---
title: Compliance API
url: https://platform.claude.com/docs/en/api/compliance
---

# Compliance API

## Compliance API › Activities

### Query compliance activities

**GET** `/v1/compliance/activities`

List compliance activities for the authenticated tenant.

The tenant is the caller's parent organization, or — for an organization
with no parent — the organization itself. Returns a paginated list of
compliance activities that can be filtered by various criteria.

Some sign-in, failed sign-in, and sign-out activities, and some changes to
the parent organization's security settings, apply to several
organizations. The feed records a copy of such an activity for each
organization it applies to. A key restricted to one organization returns
that organization's copies. A copy has its own `id`, and its
`organization_id` and `organization_uuid` identify the organization it was
copied to. A key for the parent organization never returns copies, even
when the request filters by `organization_ids[]`.

A page can hold fewer than `limit` activities while `has_more` is `true`,
so keep paging until `has_more` is `false`.

#### Query parameters

- `"activity_types[]": optional array of "abuse_decision_received" or "account_deleted" or "account_migration_completed" or 711 more`

  Filter activities by type. See the response `data` schema for the additional fields each type returns. Cannot be combined with `exclude_activity_types[]`.

  - `"abuse_decision_received"`

    An external anti-abuse service reported a consequential decision about a sign-in or sign-up attempt.

  - `"account_deleted"`

    User-initiated self-service account deletion.

  - `"account_migration_completed"`

    A personal Claude account's migration into the organization finished: the migrated data is now part of the organization.

  - `"account_migration_failed"`

    A personal Claude account's migration into the organization did not complete.

  - `"account_migration_started"`

    A personal Claude account began migrating into the organization: its data, including conversations, projects and files, is being moved from the member's personal account into this organization.

  - `"admin_api_key_created"`

    An admin API key was created.

  - `"admin_api_key_deleted"`

    An admin API key was deleted.

  - `"admin_api_key_updated"`

    An admin API key was updated (renamed or activated/deactivated).

  - `"admin_connector_request_resolved"`

    Admin approved or dismissed pending member requests to enable an MCP connector.

  - `"admin_request_created"`

    Admin request created by an org member (seat upgrade, role upgrade, limit increase, join org, end-user invite).

  - `"admin_request_resolved"`

    A member's request for admin action, such as a request for the Developer role, was approved or dismissed. Recorded even when the decision changed nothing else about the member.

  - `"admin_setup_checklist_step_delegated"`

    A step of the Claude Enterprise admin setup checklist was delegated to a teammate — an organization member, or an email address that has not joined the organization yet — replacing any earlier delegation of that step.

  - `"admin_setup_checklist_step_delegation_cancelled"`

    The delegation of a Claude Enterprise admin setup checklist step was cancelled.

  - `"age_verified"`

    User age was verified.

    This activity type is retired: this feed no longer records age
    verifications. Activities of this type recorded earlier are still returned.

  - `"anonymous_mobile_login_attempted"`

    Anonymous mobile login was attempted.

  - `"anthropic_access"`

    An Anthropic employee accessed customer data under a permitted access reason.

  - `"api_key_created"`

    Activity logged when a new API key is created.

  - `"apple_watch_login_succeeded"`

    A user's Apple Watch was signed in to Claude through the Claude app on their iPhone.

  - `"audit_log_export_accessed"`

    Audit log export file was accessed/downloaded via signed URL.

  - `"audit_log_export_started"`

    Audit log export was initiated.

  - `"billing_detail_updated"`

    One of the organization's billing details was changed (a value was set or removed, or a change Anthropic proposed was accepted or declined); the value itself is not included.

  - `"billing_emails_updated"`

    The organization's billing email recipients were updated.

  - `"ccr_agent_created"`

    A Claude Code agent was created.

  - `"ccr_agent_deleted"`

    A Claude Code agent was deleted.

  - `"ccr_agent_proxy_anthropic_oidc_token_exchanged"`

    The Claude Code agent proxy exchanged a minted identity token for short-lived credentials in the organization's own cloud. Recorded for exchange targets only (such as "aws" and "gcp"; the "direct" target has no exchange step). One event is recorded per exchange call; a request served from the proxy's exchanged-credential cache does not exchange again and is not recorded here. Per-request detail for traffic the credentials were injected into is available in the agent proxy network events.

  - `"ccr_agent_proxy_anthropic_oidc_token_minted"`

    The Claude Code agent proxy minted a short-lived identity token for an anthropic_oidc credential. One event is recorded per fresh token issuance; a request served from the proxy's short-lived token cache does not mint a new token and is not recorded here. Per-request detail for traffic the credential was injected into is available in the agent proxy network events.

  - `"ccr_agent_proxy_credential_created"`

    A Claude Code agent proxy credential was created. Credentials hold the secrets the agent proxy injects into requests Claude Code sessions send to approved external services; each credential belongs to an agent proxy profile. Audit events carry only credential names and settings, never the secret material itself.

  - `"ccr_agent_proxy_credential_deleted"`

    A Claude Code agent proxy credential was deleted. Its secret material was removed and can no longer be sent to any host.

  - `"ccr_agent_proxy_credential_rotated"`

    A Claude Code agent proxy credential's secret material was replaced. The replacement keeps the same name, profile, and allowed hosts under a new credential identifier, and everything that referenced the old credential now uses the replacement.

  - `"ccr_agent_proxy_credential_updated"`

    A Claude Code agent proxy credential's settings were updated. Only the display name and the allowed host patterns can be updated; the secret material can only be replaced through a rotation.

  - `"ccr_agent_proxy_destination_created"`

    An agent proxy destination was created: a server to which a rule can send a session's allowed outbound requests in place of the host each request names.

  - `"ccr_agent_proxy_destination_deleted"`

    An agent proxy destination was deleted.

  - `"ccr_agent_proxy_network_events_listed"`

    A Claude Code network activity export was accessed for the given hour.

  - `"ccr_agent_proxy_profile_bound"`

    A Claude Code agent proxy profile was bound to a scope, applying its policy to Claude Code sessions in that scope.

  - `"ccr_agent_proxy_profile_created"`

    A Claude Code agent proxy profile was created. Agent proxy profiles are named, reusable bundles of access policy that administrators bind to parts of the organization.

  - `"ccr_agent_proxy_profile_deleted"`

    A Claude Code agent proxy profile was deleted, removing its policy from everything it was bound to.

  - `"ccr_agent_proxy_profile_unbound"`

    A Claude Code agent proxy profile was unbound from a scope, removing its policy from Claude Code sessions in that scope.

  - `"ccr_agent_proxy_profile_updated"`

    A Claude Code agent proxy profile's configuration was updated.

  - `"ccr_agent_proxy_provisioning_credential_rejected"`

    An organization owner rejected a credential that a teammate submitted via an agent proxy provisioning link: the credential and its disabled rule were deleted and the link was revoked. The actor is the owner; the submitter is recorded for attribution.

  - `"ccr_agent_proxy_provisioning_link_enabled"`

    An organization owner enabled a credential that a teammate submitted via an agent proxy provisioning link: the disabled rule created at submission was switched to enforce, so the credential now takes traffic. The actor is the owner; the submitter is the actor on the prior ccr_agent_proxy_provisioning_link_submitted event.

  - `"ccr_agent_proxy_provisioning_link_generated"`

    An organization owner generated a one-time agent proxy credential provisioning link so a teammate can submit a credential into the target agent proxy profile without holding the owner role.

  - `"ccr_agent_proxy_provisioning_link_revoked"`

    An organization owner revoked an unfilled agent proxy provisioning link.

  - `"ccr_agent_proxy_provisioning_link_submitted"`

    A teammate submitted a credential via an agent proxy provisioning link. The credential and a disabled rule are created; the credential takes traffic only after an organization owner enables the submitted credential. This event records the link-mediated lifecycle; the credential itself additionally emits ccr_agent_proxy_credential_created.

  - `"ccr_agent_proxy_rule_created"`

    An agent proxy rule was created. A rule decides what happens to a session's outbound requests that match it.

  - `"ccr_agent_proxy_rule_deleted"`

    An agent proxy rule was deleted.

  - `"ccr_agent_proxy_rule_updated"`

    An agent proxy rule was updated. An update replaces everything the rule matches and does, so the host name patterns here are the rule's complete set after the update.

  - `"ccr_agent_slack_access_scope_created"`

    A Claude Code agent was granted access to read or write in an additional Slack channel beyond the one it is assigned to.

  - `"ccr_agent_slack_access_scope_deleted"`

    A Claude Code agent's access to an additional Slack channel was revoked.

  - `"ccr_agent_slack_binding_created"`

    A Claude Code agent was assigned to a Slack channel or workspace as its dedicated agent.

  - `"ccr_agent_slack_binding_deleted"`

    A Claude Code agent's assignment to a Slack channel or workspace was removed.

  - `"ccr_agent_updated"`

    A Claude Code agent's configuration was updated. Also emitted with updated_fields ["is_virtual"] alone when an auto-provisioned agent is promoted to a configured one, whether by an update request targeting it or by binding an agent proxy profile to it.

  - `"ccr_channel_manager_added"`

    An org owner/admin assigned an organization member to manage the Claude-in-Slack configuration of one Slack channel.

  - `"ccr_channel_manager_removed"`

    An org owner/admin removed an organization member's assignment to manage the Claude-in-Slack configuration of one Slack channel.

  - `"ccr_cross_session_message_accepted"`

    A message from one of a user's Claude Code cloud sessions was accepted into another of the same user's sessions that requires a trusted device. A cloud session has no device, so the server checked that the sending session requires a trusted device too. The message text is not recorded.

  - `"ccr_role_channel_assignment_deleted"`

    CcrRoleChannelAssignmentDeleted is emitted when an org owner/admin removes an RBAC role's channel assignment row (the role reverts to granting zero channels).

  - `"ccr_role_channel_assignment_updated"`

    CcrRoleChannelAssignmentUpdated is emitted when an org owner/admin sets or replaces the list of Slack channels an RBAC role's holders may configure via the delegated Claude-in-Slack channel-manage surface.

  - `"ccr_routine_tags_updated"`

    The tags on a Claude Code routine (also called a scheduled task in the apps) were changed: a value was set or changed for some tag keys, or removed for others.

  - `"ccr_session_created"`

    A Claude Code session was created. A session is one coding interaction with Claude.

  - `"ccr_session_deleted"`

    A Claude Code session was deleted.

  - `"ccr_session_feedback_submitted"`

    A user sent feedback on a Claude Code session to Anthropic with part of the session's transcript, or with the ID of a model response in it; not every such report produces this activity.

  - `"ccr_session_file_added"`

    A user added a file to a Claude Code session; not every file added to a session produces this activity.

  - `"ccr_session_tags_updated"`

    The tags on a Claude Code session were changed: a value was set or changed for some tag keys, or removed for others.

  - `"ccr_session_updated"`

    A Claude Code session's settings were updated.

  - `"ccr_slack_channel_joined"`

    Claude's Slack app joined a public Slack channel at an organization administrator's request.

  - `"claude_artifact_access_failed"`

    An attempt to access an artifact failed.

  - `"claude_artifact_commented"`

    Comment activity on a published artifact: a comment was added, a thread's resolved state was changed, or a thread was deleted. The actor is the user who performed the action; the comment text itself is stored with the artifact and is not part of this record.

  - `"claude_artifact_comments_viewed"`

    An artifact's comments were viewed.

  - `"claude_artifact_connector_share_created"`

    A member turned on Live sharing for one of their connectors on an artifact. The calls they approved run with their access when other people view the artifact, as the organization's sharing settings allow. Results can be saved in the artifact.

  - `"claude_artifact_connector_share_revoked"`

    A member's share of a connector (MCP server) on an artifact was revoked, so the artifact no longer runs that connector's calls with the member's access; the actor is whoever revoked it, or the system when the sharing member was found to have view access only. A share can also stop working, for a time or for good, with no such record: for example when the artifact is deleted (see claude_published_artifact_deleted), when the member removes the connector or their account is removed, when the sharing member has not opened the artifact for a long time, when the sharing member no longer has direct access to the artifact, or when an administrator turns Live sharing off.

  - `"claude_artifact_created"`

    An artifact was created.

  - `"claude_artifact_duplicated"`

    A user duplicated an artifact they could view into a new artifact that they own. The actor is the user who created the copy; the source artifact is not modified.

  - `"claude_artifact_exported"`

    A person exported a Claude Docs document from its page on claude.ai, saved a file from an artifact's page, or sent a Claude Docs, Sheets or Slides file to Google Drive, or Claude or an artifact's code exported a document through the Claude Docs connector; one export can record more than one activity, and some exports by an artifact's code are not recorded.

  - `"claude_artifact_external_sharing_permission_updated"`

    An organization admin allowed one artifact to be shared outside the organization by link while the organization-wide external sharing setting was off, or revoked that permission.

  - `"claude_artifact_folder_created"`

    A folder for artifacts was created, inside another folder or in none.

  - `"claude_artifact_folder_moved"`

    A folder for artifacts was moved into, out of or between other folders, by its owner or by someone else, whether or not a folder is shared; the artifacts and folders inside it moved with it and were not recorded as moves of their own.

  - `"claude_artifact_invite_accepted"`

    Someone outside the organization signed in with a verified account and accepted an invitation to an artifact, and can now open it; recorded in the artifact owner's organization. The person who accepted is identified by `invitee_user_id`.

  - `"claude_artifact_invite_created"`

    A member invited (or re-invited) an email address outside the organization to an artifact; recorded in the artifact owner's organization with the inviting member as the actor.

  - `"claude_artifact_invite_revoked"`

    A member withdrew an invitation to an artifact for someone outside the organization, removing any access that invitation had granted; recorded in the artifact owner's organization with that member as the actor.

  - `"claude_artifact_invite_role_updated"`

    A member changed the access level of an email invitation to an artifact for someone outside the organization, whether the invitation was still pending or had been accepted; recorded in the artifact owner's organization with that member as the actor.

  - `"claude_artifact_listing_lock_updated"`

    An organization admin locked an artifact as unlisted, so that its owner cannot list it again, or removed the lock. A lock does not change who can open the artifact.

  - `"claude_artifact_moved"`

    An artifact was moved into, out of or between folders, by its owner or by someone else, whether or not a folder is shared; an artifact that leaves its folder as part of another event, such as its own deletion or the erasure of an account, might not be recorded as a move.

  - `"claude_artifact_organization_pin_updated"`

    An artifact was pinned so that members see it first among the organization's shared artifacts, or the pin was removed. Pinning does not change who can open the artifact.

  - `"claude_artifact_partner_send_requested"`

    A member used "Send to" on an artifact to ask Claude to make a copy in a partner application, whether or not Claude made it; the member's Claude app reports these requests, and some may not be recorded.

  - `"claude_artifact_published"`

    A new version of an artifact was published — for an artifact created in a chat this is the action that made it publicly viewable; for an artifact created outside a chat it is recorded when the artifact is saved, including saves of private artifacts and, for some artifacts, edits to stored content that make no new version, except that such edits, and automatic saves made while a person keeps editing, may be recorded periodically for that person rather than once per save; changes to who can access the artifact are recorded separately as claude_artifact_sharing_updated.

  - `"claude_artifact_sent_to_partner"`

    A member sent an export of an artifact to a partner application ("Send to …" on the artifact; a partner is a third-party application listed in Claude's connector directory): a file exported from the artifact was made available over a temporary link for the chosen partner to fetch. One activity is recorded per send, in the artifact owner's organization with the sending member as actor, whether or not the partner then retrieved the file; the partner's own import of the file is not part of this record. The file's name and contents are not recorded.

  - `"claude_artifact_sharing_updated"`

    An artifact's sharing settings were updated.

  - `"claude_artifact_type_default_updated"`

    An organization's default artifact for an artifact type (for example, its default design system) was set or cleared. Neither artifact named is itself modified.

  - `"claude_artifact_type_pin_updated"`

    An artifact was pinned or unpinned for an artifact type (for example, a design system was pinned so every member sees it in their picker). Neither artifact named is itself modified, and pinning does not change who can open it.

  - `"claude_artifact_viewed"`

    An artifact was viewed.

  - `"claude_chat_access_failed"`

    A user was denied access to a Claude.ai chat conversation.

  - `"claude_chat_created"`

    User created a chat.

  - `"claude_chat_deleted"`

    A Claude.ai chat conversation was deleted.

  - `"claude_chat_deletion_failed"`

    A request to delete a Claude.ai chat conversation failed.

  - `"claude_chat_settings_updated"`

    User updated the settings for a conversation.

  - `"claude_chat_snapshot_created"`

    User created/shared a chat snapshot.

  - `"claude_chat_snapshot_deleted"`

    User deleted/unshared a chat snapshot.

  - `"claude_chat_snapshot_viewed"`

    User viewed a chat snapshot (authenticated or public/unauthenticated).

  - `"claude_chat_sync_source_created"`

    A sync source was connected for syncing external content into Claude chats.

  - `"claude_chat_sync_source_deleted"`

    A sync source was disconnected from Claude chats.

  - `"claude_chat_sync_source_updated"`

    A Claude chat sync source's configuration was updated.

  - `"claude_chat_tags_updated"`

    The tags on a chat were changed: a value was set or changed for some tag keys, or removed for others.

  - `"claude_chat_updated"`

    A chat's metadata, such as its name or model, was updated.

  - `"claude_chat_viewed"`

    A user viewed a Claude.ai chat conversation.

  - `"claude_code_approvals_org_policy_updated"`

    An admin changed the organization policy setting of Claude Approvals for one GitHub organization: whether its policy applies, or which repository holds it.

  - `"claude_code_approvals_org_settings_updated"`

    Claude Approvals was set to on or off for the whole Claude organization. When the actor is a person, that person set it in the organization's settings. With a `system_actor`, a policy file in one of the organization's repositories turned it on. With an `anthropic_actor`, Anthropic staff turned it off. These last two happen only where the organization had no saved value.

  - `"claude_code_credential_revoked"`

    A Claude Code credential (runner pool key, agent proxy key, runner token, or session token) was revoked. The credential itself is never recorded.

  - `"claude_code_review_config_updated"`

    Claude Code Review configuration was enabled/disabled for an org.

  - `"claude_code_review_promo_enrolled"`

    An organization admin enrolled the organization in a Claude Code Review promotion, for example by claiming promotional credits.

  - `"claude_code_review_repository_added"`

    A repository was added to org-level Claude Code Review configuration.

  - `"claude_code_review_repository_removed"`

    A repository was removed from org-level Claude Code Review configuration.

  - `"claude_code_review_repository_updated"`

    A Claude Code Review repository configuration was updated.

  - `"claude_code_runner_deleted"`

    A self-hosted runner was forcibly removed from its pool. Sessions assigned to the runner were returned to the pool queue, unless a session had already been requeued repeatedly, in which case it was marked stuck instead of being requeued again.

  - `"claude_code_runner_pool_created"`

    A self-hosted runner pool for Claude Code was created.

  - `"claude_code_runner_pool_deleted"`

    A self-hosted runner pool was deleted.

  - `"claude_code_runner_pool_proxy_key_minted"`

    An administrator minted an agent proxy key for a self-hosted runner pool: a key a customer-run agent proxy trades for short-lived proxy tokens. It cannot register runners. The key itself is never recorded.

  - `"claude_code_runner_pool_secret_minted"`

    A registration key for a self-hosted runner pool was minted. Runners present this key to join the pool. The key itself is never recorded.

  - `"claude_code_runner_pool_session_queue_updated"`

    An admin changed a session's position in its self-hosted runner pool's queue: requeued it onto a different runner, dismissed it from the queue, or re-admitted it for another runner provisioning attempt.

  - `"claude_code_runner_pool_updated"`

    A self-hosted runner pool's settings were updated.

  - `"claude_code_security_center_config_updated"`

    Claude Code Security Center scanning was enabled/disabled for an org.

  - `"claude_code_security_scan_cancelled"`

    In-flight Claude Code Security scans were cancelled for a project.

  - `"claude_code_security_scan_created"`

    A Claude Code Security scan was started.

  - `"claude_code_security_scan_project_member_updated"`

    A person's access to a Claude Code Security scan project was granted, changed, or revoked.

  - `"claude_code_security_scan_project_updated"`

    A Claude Code Security scan project was archived, unarchived, created, or migrated to a new product experience, or a user paused the project's scheduled scanning, unpaused it, lifted a billing pause on it, or changed the project's settings.

  - `"claude_code_security_scan_project_visibility_updated"`

    A Claude Code Security scan project was shared with the organization or made private.

  - `"claude_code_security_scan_run_updated"`

    A single Claude Code Security scan run was archived, unarchived, or resumed after a billing pause.

  - `"claude_code_security_scan_schedule_deleted"`

    A recurring scan schedule was deleted for a Claude Code Security project.

  - `"claude_code_security_scan_schedule_updated"`

    A recurring scan schedule was set or replaced for a Claude Code Security project.

  - `"claude_code_security_vulnerability_deleted"`

    A Claude Code Security vulnerability finding was permanently deleted.

  - `"claude_code_security_vulnerability_fix_session_created"`

    A Claude Code remediation session was created for a Claude Code Security vulnerability finding.

  - `"claude_code_security_vulnerability_updated"`

    A Claude Code Security vulnerability finding was dismissed, restored, marked fixed, or reopened.

  - `"claude_code_security_webhook_created"`

    A Claude Code Security outbound webhook was created.

  - `"claude_code_security_webhook_deleted"`

    A Claude Code Security outbound webhook was deleted.

  - `"claude_code_security_webhook_secret_updated"`

    The HMAC signing secret for a Claude Code Security webhook was rotated.

  - `"claude_code_security_webhook_updated"`

    A Claude Code Security outbound webhook was updated.

  - `"claude_code_team_memory_acl_updated"`

    An RBAC group was added to or removed from the Claude Code team-memory ACL.

  - `"claude_code_team_memory_updated"`

    Claude Code team memory shared with the organization was updated.

  - `"claude_code_team_onboarding_guide_updated"`

    A Claude Code team onboarding guide was created, updated, or deleted.

  - `"claude_code_usage_data_deleted"`

    All of the organization's Claude Code usage data was deleted from its usage analytics.

  - `"claude_code_user_marketplaces_updated"`

    A user's Claude Code plugin marketplace selections were updated on Anthropic servers.

  - `"claude_code_user_memory_updated"`

    A user's synced private Claude Code memory was updated or deleted on Anthropic servers.

  - `"claude_code_user_plugins_updated"`

    A user's Claude Code plugin selections — which plugins are installed and enabled — were updated on Anthropic servers.

  - `"claude_code_user_settings_updated"`

    A user's synced Claude Code settings were updated or deleted on Anthropic servers.

  - `"claude_command_created"`

    Command was created.

  - `"claude_command_deleted"`

    Command was deleted.

  - `"claude_command_replaced"`

    Command was replaced.

  - `"claude_desktop_deployment_configuration_updated"`

    An administrator created or replaced the organization's Claude Desktop deployment configuration, which tells members' desktop apps which inference provider to use and which desktop policies apply; the event records the resulting provider, status and version, which endpoint settings changed and the host names they pointed at before and after, which settings that run or read something on members' machines changed, and which non-URL provider / project / account / client settings changed -- not the configuration content.

  - `"claude_directory_case_created"`

    A member of the organization opened a case in the Claude directory, such as a request for Verified status or an appeal of a directory decision.

  - `"claude_directory_case_replied"`

    A member of the organization replied to one of the organization's open cases in the Claude directory.

  - `"claude_directory_domain_added"`

    An organization added a domain name it intends to prove it controls; this is separate from the organization's email domains.

  - `"claude_directory_domain_checked"`

    A check was made of whether an organization controls a domain name it added; this is separate from the organization's email domains.

  - `"claude_directory_domain_removed"`

    An organization removed a domain name it had added; this is separate from the organization's email domains. Also recorded when an organization adds again a domain name that it did not prove in the time allowed: the name is removed and added anew, so a `claude_directory_domain_added` record for the same name is created just after this one.

  - `"claude_enterprise_upgrade_credit_updated"`

    An organization admin cancelled, or turned back on, the monthly usage credit the organization receives for upgrading from the Team plan to the Enterprise plan, together with the recurring monthly charge that accompanies it.

  - `"claude_file_access_failed"`

    A user was denied access to a file in Claude.ai.

  - `"claude_file_deleted"`

    A file was deleted.

  - `"claude_file_exported"`

    A file was exported from Claude to an external storage destination, or a person used a Claude app to download a file from the sandbox of a chat, their own or one shared with them. Downloading several files at once is one activity. A file downloaded by its file ID is recorded as `claude_file_viewed` instead.

  - `"claude_file_imported"`

    Claude downloaded a file, or part of one, from a connector.

  - `"claude_file_text_extracted"`

    Text was extracted from a file that a user added, and the file had a Microsoft Purview sensitivity label.

  - `"claude_file_uploaded"`

    A file was uploaded.

  - `"claude_file_viewed"`

    A user viewed a file in Claude.ai.

  - `"claude_gdrive_integration_created"`

    A Google Drive integration was enabled for the organization.

  - `"claude_gdrive_integration_deleted"`

    A Google Drive integration was disabled for the organization.

  - `"claude_gdrive_integration_updated"`

    A Google Drive integration's configuration was updated.

  - `"claude_github_integration_created"`

    A GitHub integration was enabled for the organization.

  - `"claude_github_integration_deleted"`

    A GitHub integration was disabled for the organization.

  - `"claude_github_integration_updated"`

    A GitHub integration's configuration was updated.

  - `"claude_insights_attribution_setting_updated"`

    An organization admin set the organization's setting that allows Smart Reports to be opened in the rendering that attributes findings to individual, identified members (off: no member can open that rendering). Every write is recorded, so the two values are equal when the setting was written with the value it already had.

  - `"claude_insights_report_archived"`

    A Smart Report was archived, hiding it from the organization's default report list, by an organization admin or by the delegate who ran it (a member the organization allowed to run reports on a limited scope).

  - `"claude_insights_report_attribution_viewed"`

    A Smart Report was viewed or downloaded with its usage findings attributed to individual, identified members of the organization (rather than in the default rendering, which identifies no member), one session it lists was inspected from that attributed rendering, or an organization admin was shown which members one of its recommendations suggests.

  - `"claude_insights_report_deleted"`

    An archived Smart Report was permanently deleted, by an organization admin or by the delegate who ran it (a member the organization allowed to run reports on a limited scope): its document was removed; purge_confirmed says whether it was also removed from the organization's report list.

  - `"claude_insights_report_feedback_submitted"`

    Feedback was submitted on a Smart Report by an organization admin, by the delegate who ran it (a member the organization allowed to run reports on a limited scope), or by a member it was shared with. The event records which report was rated, not the ratings themselves or the member's written comment.

  - `"claude_insights_report_renamed"`

    A Smart Report was renamed, by an organization admin or by the delegate who ran it (a member the organization allowed to run reports on a limited scope).

  - `"claude_insights_report_sharing_updated"`

    An organization admin, or the delegate who ran the report (a member the organization allowed to run reports on a limited scope), changed who a Smart Report is shared with: the organization members who may open the report by link, and whether they may open the rendering that attributes findings to individual members.

  - `"claude_insights_report_template_created"`

    An organization admin saved a new Smart Reports template that reports can be started from.

  - `"claude_insights_report_template_deleted"`

    An organization admin permanently deleted one of the organization's Smart Reports templates; reports already started from it are kept.

  - `"claude_insights_report_template_updated"`

    An organization admin saved changes to one of the organization's Smart Reports templates.

  - `"claude_insights_report_triggered"`

    A Smart Report was triggered by an organization admin, or by a delegate: a member the organization allowed to run reports on a limited scope. A Smart Report is an aggregate analysis of the organization's usage over a date range, optionally scoped to one or more directory groups, to a directory attribute's values, or to product surfaces.

  - `"claude_insights_report_unarchived"`

    An archived Smart Report was restored to the organization's default report list, by an organization admin or by the delegate who ran it (a member the organization allowed to run reports on a limited scope).

  - `"claude_insights_report_viewed"`

    A Smart Report was viewed or downloaded in its default rendering, which identifies no member of the organization (viewing or downloading the rendering that attributes findings to individual members is recorded as a separate activity).

  - `"claude_insights_resource_access_updated"`

    Which directory groups, or which values of one directory attribute, a member may run Smart Reports on (the member's delegated scope) changed: an organization admin set or revoked it, or Smart Reports itself (a system actor) revoked it when the member left the organization.

  - `"claude_organization_settings_updated"`

    Organization settings were updated.

  - `"claude_plugin_archive_accessed"`

    A version archive of a member-owned plugin, containing that member's own files, was downloaded.

  - `"claude_plugin_created"`

    Plugin was created.

  - `"claude_plugin_deleted"`

    Plugin was deleted.

  - `"claude_plugin_disabled"`

    User disabled a plugin for their account.

  - `"claude_plugin_downloaded"`

    The archive of the plugin version a member was served was downloaded to install or update the plugin in one of the member's Claude apps (Claude in the browser, the Claude desktop app, Claude Code, or a cloud session). Recorded when the member explicitly installs, updates or downloads the plugin (user_action), and when a fetch creates the member's install record for the plugin — its first delivery to them, whether a background sync of a plugin distributed to them or their own first install, which then carries both records (first_delivery). A plugin the member enabled in Claude is on the feed as claude_plugin_enabled and its later delivery by a client's background sync is not recorded again; nor are re-syncs, or fetches that only display the plugin's files in the browser.

  - `"claude_plugin_enabled"`

    User enabled a plugin for their account.

  - `"claude_plugin_listed_web_request_sites_accepted"`

    The new sites in a plugin version were accepted for the organization by an admin, so Claude can reach them.

  - `"claude_plugin_replaced"`

    Plugin was replaced.

  - `"claude_plugin_security_scan_completed"`

    A security scan of a plugin completed and produced a verdict.

  - `"claude_plugin_security_scan_override_updated"`

    An administrator allowed a plugin version despite its security scan's verdict, or that allowance was revoked.

  - `"claude_plugin_served_version_updated"`

    A plugin's served version was updated: an administrator or the owner chose a version, a saved or synchronized version became the served version, or an accepted library submission was published into the plugin.

  - `"claude_plugin_updated"`

    Plugin was updated.

  - `"claude_plugin_version_created"`

    A new version of a plugin was created.

  - `"claude_project_archived"`

    A Claude project was archived.

  - `"claude_project_created"`

    A Claude project was created.

  - `"claude_project_deleted"`

    A Claude project was deleted.

  - `"claude_project_document_access_failed"`

    An attempt to access a document in a Claude project failed.

  - `"claude_project_document_bulk_deletion_audit_truncated"`

    A bulk request to delete documents from a Claude project failed with more documents requested than were individually recorded in the audit log.

  - `"claude_project_document_deleted"`

    A document was deleted from a Claude project.

  - `"claude_project_document_deletion_failed"`

    A request to delete a document from a Claude project failed.

  - `"claude_project_document_updated"`

    The content of a document in a Claude project was replaced in place.

  - `"claude_project_document_uploaded"`

    A document was uploaded to a Claude project.

  - `"claude_project_document_viewed"`

    A document in a Claude project was viewed.

  - `"claude_project_file_access_failed"`

    An attempt to access a file in a Claude project failed.

  - `"claude_project_file_bulk_deletion_audit_truncated"`

    A bulk request to delete files from a Claude project failed with more files requested than were individually recorded in the audit log.

  - `"claude_project_file_deleted"`

    A file was deleted from a Claude project.

  - `"claude_project_file_deletion_failed"`

    A request to delete a file from a Claude project failed.

  - `"claude_project_file_uploaded"`

    A file was uploaded to a Claude project.

  - `"claude_project_reported"`

    A Claude project was reported.

  - `"claude_project_sharing_updated"`

    A Claude project's sharing settings were updated.

  - `"claude_project_sync_source_created"`

    A sync source was connected to a Claude project's knowledge base.

  - `"claude_project_sync_source_deleted"`

    A sync source was disconnected from a Claude project's knowledge base.

  - `"claude_project_sync_source_updated"`

    A Claude project sync source's configuration was updated.

  - `"claude_project_tag_key_created"`

    A tag key for Claude projects, such as a cost code, was created.

  - `"claude_project_tag_key_updated"`

    A tag key for Claude projects was archived or made active again, its setting for asking for a value on new projects or for allowing or requiring the key on chats and sessions was changed, or it was switched between accepting any value and accepting only values from its list.

  - `"claude_project_tag_key_values_updated"`

    Values were added to, put back on or archived from the list of values a tag key for Claude projects accepts.

  - `"claude_project_tags_updated"`

    The tags on a Claude project were changed: a value was set or changed for some tag keys, or removed for others.

  - `"claude_project_viewed"`

    A Claude project was viewed.

  - `"claude_published_artifact_deleted"`

    A published artifact was deleted or unpublished — by its creator, by an organization admin, through the Compliance API, or by Anthropic (for example, when it was removed for a policy violation); one artifact can have more than one of these activities, such as when its deletion is retried.

  - `"claude_published_artifact_restored"`

    A published artifact that Anthropic had unpublished was made available again by Anthropic, reversing any `claude_published_artifact_deleted` activity recorded for it.

  - `"claude_pubsec_identity_configured"`

    SAML IdP configuration updated for a public sector organization.

  - `"claude_security_access_token_created"`

    A user created a personal access token for the Claude Security API.

  - `"claude_security_access_token_revoked"`

    A user revoked one of their personal access tokens for the Claude Security API. Some revocations are not recorded, such as those made outside Claude Security.

  - `"claude_security_finding_deleted"`

    A Claude Security finding was permanently deleted by a user.

  - `"claude_security_finding_updated"`

    A Claude Security finding was resolved or reopened by a user, or by an automated Claude Security process (a system actor whose service field names the process).

  - `"claude_security_knowledge_document_created"`

    A knowledge document was created in a Claude Security scan project.

  - `"claude_security_knowledge_document_deleted"`

    A knowledge document was deleted from a Claude Security scan project.

  - `"claude_security_knowledge_document_updated"`

    A Claude Security scan project's knowledge document, such as its threat model, was changed.

  - `"claude_security_knowledge_document_version_restored"`

    An earlier version of a Claude Security scan project's knowledge document, such as its threat model, was written back as the document's newest version.

  - `"claude_security_scan_project_asset_added"`

    A repository was added to a Claude Security scan project.

  - `"claude_security_scan_project_asset_removed"`

    A repository was removed from a Claude Security scan project.

  - `"claude_security_scan_project_asset_updated"`

    A repository's scan settings, such as its branch or directories, were changed in a Claude Security scan project.

  - `"claude_security_scan_project_ownership_transferred"`

    Ownership of a Claude Security scan project was transferred to a member of the organization.

  - `"claude_skill_auto_disabled"`

    A skill that had been turned on for a member automatically was turned off for them automatically, not by the member; reason says why.

  - `"claude_skill_auto_enabled"`

    A skill was turned on for a member automatically, not by the member; trigger gives the cause, such as another member sharing an eligible skill with them.

  - `"claude_skill_created"`

    Skill was created.

    For a skill that works as a plugin, claude_plugin_created is recorded
    instead.

  - `"claude_skill_deleted"`

    Skill was deleted.

    For a skill that works as a plugin, claude_plugin_deleted is recorded
    instead.

  - `"claude_skill_disabled"`

    User disabled a skill for their account.

    For a skill that works as a plugin, claude_plugin_disabled is recorded
    instead.

  - `"claude_skill_downloaded"`

    A member explicitly downloaded a skill's files to their device: the Download action in Claude, a single file saved from the skill viewer, or an install they asked one of their Claude apps for. Background syncs to the Claude apps, viewing a skill in the app and services reading a skill on the member's behalf are not recorded.

  - `"claude_skill_enabled"`

    User enabled a skill for their account.

    For a skill that works as a plugin, claude_plugin_enabled is recorded
    instead.

  - `"claude_skill_replaced"`

    Skill was replaced.

    For a skill that works as a plugin, claude_plugin_version_created is
    recorded instead.

  - `"claude_skill_security_scan_completed"`

    A security scan of a skill completed and produced a verdict.

    For a skill that works as a plugin, claude_plugin_security_scan_completed
    is recorded instead.

  - `"claude_skill_security_scan_override_updated"`

    An administrator allowed a skill version despite its security scan's verdict, or that allowance was revoked.

    For a skill that works as a plugin,
    claude_plugin_security_scan_override_updated is recorded instead.

  - `"claude_skill_served_version_updated"`

    A skill's served version, the version that members get, was updated: an administrator or the owner chose a version, a saved version became the served version, or an accepted library submission was published into the skill. A new version that is served as soon as it is saved may appear only as claude_skill_version_created.

    For a skill that works as a plugin, claude_plugin_served_version_updated is
    recorded instead.

  - `"claude_skill_version_created"`

    A new version of a skill was created.

    For a skill that works as a plugin, claude_plugin_version_created is
    recorded instead.

  - `"claude_survey_closed"`

    An organization admin closed an in-app survey before its end date, ending the collection of responses; a survey that reaches its end date records no event.

  - `"claude_survey_created"`

    An organization admin launched an in-app survey to its chosen audience, opening it immediately or at a scheduled start time.

  - `"claude_survey_deleted"`

    An organization admin permanently deleted a closed in-app survey together with every response collected for it.

  - `"claude_survey_response_submitted"`

    A member submitted their response to an in-app survey run by their organization; the record omits the response content, and a retried submission can produce more than one record for the same response.

  - `"claude_survey_responses_exported"`

    An organization admin downloaded a survey's responses as a CSV file, one row per response with the member's email address (blank if it is no longer available, for example because they left the organization), the groups, department and cost center they were invited through, the product they answered in, the submission time, and their answers.

  - `"claude_user_role_updated"`

    A user's role within the organization was changed, or the user was added to or removed from the organization.

  - `"claude_user_seat_tier_updated"`

    An organization member's seat tier was changed. A null `previous_seat_tier` means the member previously had no seat assigned; a null `current_seat_tier` means the seat was removed.

  - `"claude_user_settings_updated"`

    User updated their personal settings. Only changes to `account_advisor_memory_enabled`, `analysis_tool_enabled`, `artifacts_enabled`, `claude_code_pr_steward_enabled`, `claude_code_pr_steward_instructions`, `claude_code_workflows_enabled`, `cli_op_permissions_enabled`, `conversation_preferences`, `cowork_global_instructions`, `enabled_saffron` (memory, when saved for one organization), `google_calendar_integration_enabled`, `mcp_tools_enabled`, `past_chat_search_enabled` (when saved for one organization) and `web_search_enabled` are recorded; older events may also list other settings. The `previous_value` and `current_value` of `mcp_tools_enabled` can be null or absent, and are always null when `organization_id` is null.

  - `"cli_plugin_exec_policy_updated"`

    Admin set or cleared the per-op permission ceiling for a plugin CLI.

  - `"compliance_api_accessed"`

    Logging event auto-generated for each compliance API request.

  - `"compliance_review_case_responded"`

    A customer's response closed a review case through the Compliance API.

  - `"cowork_session_updated"`

    A Cowork session was updated.

  - `"design_project_artifact_published"`

    A Claude Design project's content was published as a claude.ai artifact, making a snapshot of one of its files viewable outside the project's sharing settings.

  - `"design_project_created"`

    A Claude Design project was created.

  - `"design_project_deleted"`

    A Claude Design project was deleted.

  - `"design_project_member_added"`

    A member was granted access to a Claude Design project.

  - `"design_project_member_removed"`

    A member's access to a Claude Design project was revoked.

  - `"design_project_member_role_updated"`

    A Claude Design project member's role was changed.

  - `"design_project_published"`

    A Claude Design template or design system was published, making it discoverable by everyone in its organization.

  - `"design_project_sharing_updated"`

    A Claude Design project's link-sharing settings were changed — who the project's link works for, and what people opening it through the link may do. Access granted to individual members is reported separately (see design_project_member_added).

  - `"design_project_statement_accepted"`

    A member at a HIPAA organization chose to move Claude Design projects to claude.ai artifacts after being shown a statement about the move.

  - `"design_project_unpublished"`

    A Claude Design template or design system was unpublished, removing it from its organization's shared gallery.

  - `"design_project_updated"`

    A Claude Design project's metadata was updated.

  - `"design_project_version_restored"`

    A Claude Design project's working tree was rolled back to a previously saved version, replacing its current files with that version's files.

  - `"design_project_viewed"`

    A Claude Design project's content was read. The surface field records which kind of read — a project open, a full-content read, a single-file read, a saved-version read, or an export request. The actor is the reader.

    This activity type is retired: project content reads are no longer
    recorded. Events of this type may still appear in feeds for reads that
    occurred while it was active.

  - `"design_systems_migration_started"`

    A member started a migration run that publishes Claude Design projects, of the types listed in project_types, as claude.ai artifacts.

  - `"design_systems_migration_stop_requested"`

    A member asked to stop a migration of Claude Design projects to claude.ai artifacts before it ended: from then on the migration starts publishing no further projects and does not interrupt any it is already publishing. Only an accepted request is recorded, and at most one for each migration.

  - `"desktop_extension_allowlisted"`

    A desktop extension was added to an org's allowlist.

  - `"desktop_extension_blocklisted"`

    A desktop extension was added to the global blocklist.

  - `"desktop_extension_deleted"`

    A desktop extension was deleted, either globally by an admin or org-scoped by an org owner.

  - `"desktop_extension_removed_from_allowlist"`

    A desktop extension was removed from an org's allowlist.

  - `"desktop_extension_unblocked"`

    A desktop extension was removed from the global blocklist.

  - `"desktop_extension_uploaded"`

    A desktop extension was uploaded, either globally by an admin or org-scoped by an org owner.

  - `"desktop_extension_version_uploaded"`

    A new version of an existing org-owned desktop extension was uploaded.

  - `"domain_claim_cancelled"`

    A pending domain claim was cancelled before it took effect, so the personal accounts on the claimed domains will no longer be migrated or deactivated at its deadline.

  - `"domain_claim_deadline_updated"`

    The migration deadline of a pending domain claim was moved to a later or an earlier date by Anthropic staff or an automated process.

  - `"domain_claim_initiated"`

    Domain capture claim initiated over personal accounts on verified domains.

  - `"end_user_invite_requested"`

    Non-admin member submitted an invite request for a new org member.

  - `"environment_archived"`

    An environment was archived.

  - `"environment_created"`

    An environment was created.

  - `"environment_deleted"`

    An environment was deleted.

  - `"environment_token_minted"`

    An environment access token, which the Claude Console calls an environment key, was generated.

  - `"environment_token_revoked"`

    An environment access token, which the Claude Console calls an environment key, was revoked.

  - `"environment_updated"`

    An environment was updated.

  - `"extra_usage_billing_enabled"`

    Usage credit billing was enabled for an organization.

  - `"extra_usage_credit_granted"`

    A promotional usage credit grant was claimed.

  - `"extra_usage_spend_limit_created"`

    Usage credit spend limit was created.

  - `"extra_usage_spend_limit_deleted"`

    Usage credit spend limit was deleted.

  - `"extra_usage_spend_limit_increase_request_approved"`

    A usage credit spend limit increase request was approved.

  - `"extra_usage_spend_limit_increase_request_denied"`

    A usage credit spend limit increase request was denied.

  - `"extra_usage_spend_limit_updated"`

    Usage credit spend limit was updated.

  - `"ghe_configuration_created"`

    Admin created a GHE configuration.

  - `"ghe_configuration_deleted"`

    Admin deleted a GHE configuration.

  - `"ghe_configuration_updated"`

    Admin updated a GHE configuration. Previous/new field pairs are recorded only for settings that changed in the update; secret credentials are never recorded, only whether they were replaced.

  - `"ghe_user_connected"`

    User connected to a GHE instance.

  - `"ghe_user_disconnected"`

    User disconnected from a GHE instance.

  - `"ghe_webhook_signature_invalid"`

    Webhook signature validation failed.

  - `"github_app_installation_linked"`

    An installation of the Claude GitHub App or the Claude Approvals GitHub App (a GitHub organization or user account where the App is installed) was linked to the organization, letting the organization's Claude Code features act on that GitHub account's repositories through it.

  - `"github_app_installation_unlinked"`

    An installation of the Claude GitHub App or the Claude Approvals GitHub App was unlinked from the organization, so the organization's Claude Code features can no longer act on that GitHub account's repositories through it.

  - `"github_app_link_allowlist_updated"`

    The organization's allowlist of GitHub accounts for the Claude GitHub App was turned on or off, or the accounts on it were changed.

  - `"github_token_import"`

    A user attempted to import a personal GitHub access token for use with Claude Code. The `result` field indicates the outcome of the import (imported, rejected, or failed).

  - `"gitlab_configuration_created"`

    An organization admin created a self-managed GitLab configuration for syncing plugin marketplaces.

  - `"gitlab_configuration_deleted"`

    An organization admin deleted a self-managed GitLab configuration.

  - `"gitlab_configuration_updated"`

    An organization admin updated a self-managed GitLab configuration. Previous/new field pairs are recorded only for settings that changed in the update; secret credentials are never recorded, only whether they were replaced.

  - `"group_created"`

    A group was created (RBAC admin or SCIM provisioning).

  - `"group_deleted"`

    A group was deleted (RBAC admin or SCIM provisioning).

  - `"group_list_viewed"`

    Admin viewed the list of RBAC groups.

  - `"group_member_added"`

    One or more members were added to a group.

  - `"group_member_addition_failed"`

    A request to add members to a group failed. Some of the requested members may have been added before the failure.

  - `"group_member_list_viewed"`

    Admin viewed the members of an RBAC group.

  - `"group_member_removal_failed"`

    A request to remove members from a group failed. Some of the requested members may have been removed before the failure.

  - `"group_member_removed"`

    One or more members were removed from a group.

  - `"group_project_shares_revoked"`

    An RBAC group's project shares in one organization were revoked in bulk.

  - `"group_skill_shares_revoked"`

    An RBAC group's skill shares in one organization were revoked in bulk.

  - `"group_updated"`

    A group was updated (RBAC admin or SCIM provisioning).

  - `"group_viewed"`

    A group was viewed.

  - `"group_visibility_updated"`

    An RBAC group's visibility policy was updated.

  - `"inference_hooks_circuit_breaker_tripped"`

    The organization's Inference hooks circuit breaker tripped automatically: calls to the organization's Inference hooks endpoint crossed a failure threshold, and inspection was suspended to protect live traffic. While tripped, requests are handled according to the organization's failure handling setting — allowed through uninspected (fail open) or rejected (fail closed) — and no per-request Inference hooks activities are recorded. Inspection turns back on by itself once the organization's Inference hooks endpoint returns a valid allow or deny answer to Anthropic's test request again, at least 3 minutes after the trip. An administrator can also end the tripped state by re-enabling Inference hooks inspection. If an administrator saves the Inference hooks settings after the trip (even without changing anything) or generates a new signing secret, inspection no longer turns back on by itself and stays off until an administrator re-enables it.

  - `"inference_hooks_config_deleted"`

    Inference hooks configuration was removed for the organization.

  - `"inference_hooks_config_updated"`

    Inference hooks configuration was created or updated for the organization.

  - `"inference_hooks_request_denied"`

    Inference hooks inspection denied a request. The request was blocked.

  - `"inference_hooks_request_failed_open"`

    A request proceeded without Inference hooks inspection because a verdict could not be obtained and the organization's Inference hooks configuration is set to fail open.

  - `"inference_hooks_signing_secret_generated"`

    A request signing secret was generated for the organization's Inference hooks configuration.

  - `"integration_user_connected"`

    User connected to an integration.

  - `"integration_user_disconnected"`

    User disconnected from an integration.

  - `"invoice_collection_method_updated"`

    Invoice collection method was changed.

  - `"lti_launch_initiated"`

    LTI launch was initiated.

  - `"lti_launch_success"`

    LTI launch completed successfully.

  - `"lti_platform_created"`

    Anthropic staff created an LTI platform integration on behalf of an org.

  - `"lti_platform_updated"`

    Anthropic staff updated an LTI platform integration on behalf of an org.

  - `"magic_link_login_failed"`

    A magic link sign-in attempt failed.

  - `"magic_link_login_initiated"`

    A user requested a magic link sign-in email.

  - `"magic_link_login_succeeded"`

    A user successfully signed in with a magic link email.

  - `"managed_organization_setup_completed"`

    Managed (AWS Marketplace) organization setup was completed.

  - `"marketplace_created"`

    Admin created an organization marketplace.

  - `"marketplace_deleted"`

    Admin deleted an organization marketplace.

  - `"marketplace_manager_role_assigned"`

    Admin allowed an RBAC custom role to manage an organization plugin marketplace.

  - `"marketplace_manager_role_unassigned"`

    Admin stopped an RBAC custom role from managing an organization plugin marketplace.

  - `"marketplace_updated"`

    Admin updated an organization marketplace.

  - `"marketplace_webhook_deleted"`

    Admin removed the GitHub push webhook for a marketplace.

  - `"marketplace_webhook_provisioned"`

    Admin provisioned a GitHub push webhook for a marketplace.

  - `"mcp_directory_server_created"`

    The organization created a draft MCP directory listing.

  - `"mcp_directory_server_deleted"`

    The organization deleted its MCP directory listing.

  - `"mcp_directory_server_published"`

    The organization published its approved MCP directory listing.

  - `"mcp_directory_server_updated"`

    The organization changed its MCP directory listing.

  - `"mcp_server_created"`

    An MCP server was added to the organization.

  - `"mcp_server_deleted"`

    An MCP server was removed from the organization.

  - `"mcp_server_managed_auth_issuer_registered"`

    An administrator asked an MCP server's authorization server to trust an identity issuer for the organization's enterprise managed authorization (auto-connect); the event is recorded whether the server accepted the request, refused it or gave no clear answer. Most attempts that ended before Claude tried to send the request, for example because the administrator declined at the authorization server's sign-in page, are not recorded, and rarely an attempt that got further may also go unrecorded.

  - `"mcp_server_managed_auth_token_exchanged"`

    A user attempted to obtain an access token for an MCP server via enterprise managed authorization (auto-connect). This event reports the outcomes of attempted token exchanges. Repeated failures with the same cause may be reported once until the cause changes, and requests refused before a token exchange is attempted are not reported, except the "connector_scope_not_granted" and "identity_assertion_refused" failures described under error_type.

  - `"mcp_server_managed_auth_updated"`

    An MCP server's enterprise managed authorization (auto-connect) settings were set, changed, or cleared, including when they were supplied while the server was being added or edited. Fields without a "previous_" prefix describe the settings after the change and are null when the server has no managed authorization settings afterwards; "previous_" fields describe the settings before the change and are null when the server had none before (always the case for a newly added server).

  - `"mcp_server_updated"`

    An MCP server's configuration was updated.

  - `"mcp_tool_policy_updated"`

    The permission restriction for an MCP tool was set or cleared.

  - `"meeting_assistant_access_failed"`

    A request to start or stop the Claude Meetings assistant was refused.

  - `"meeting_assistant_started"`

    The Claude Meetings assistant was started for a meeting on a member's behalf, to join as a separate participant and write its notes to a Claude project.

  - `"meeting_assistant_stopped"`

    The Claude Meetings assistant was stopped by a member or by the service.

  - `"meeting_assistant_updated"`

    The Claude Meetings assistant joined a meeting, did not join it or left it, was asked to pause or resume, or was told whether to treat an external guest as a colleague in the meeting.

  - `"meeting_notes_distributed"`

    The Claude Meetings assistant's notes of a meeting were distributed after the meeting, or could not be.

  - `"meeting_trusted_guest_added"`

    A member added an external guest to their list of trusted guests for meetings.

  - `"meeting_trusted_guest_removed"`

    A member removed an external guest from their list of trusted guests for meetings.

  - `"org_analytics_api_capability_updated"`

    Organization analytics_api capability was enabled or disabled.

  - `"org_ban_appeal_submitted"`

    A member asked Anthropic to review a ban on the organization.

  - `"org_bulk_delete_initiated"`

    Organization bulk deletion was initiated.

  - `"org_capability_grant_added"`

    A capability grant was added to a workspace, a role, or a cloud account linked in the Verification Portal.

  - `"org_capability_grant_removed"`

    A capability grant was removed from a workspace, a role, or a cloud account linked in the Verification Portal.

  - `"org_chat_cowork_unified_disabled"`

    The organization's setting for the unified Chat and Cowork experience was turned off.

  - `"org_chat_cowork_unified_enabled"`

    The organization's setting for the unified Chat and Cowork experience was turned on.

  - `"org_claude_code_data_sharing_disabled"`

    Organization Claude Code data sharing was disabled.

  - `"org_claude_code_data_sharing_enabled"`

    Organization Claude Code data sharing was enabled.

  - `"org_claude_code_desktop_disabled"`

    Organization Claude Code Desktop was disabled.

  - `"org_claude_code_desktop_enabled"`

    Organization Claude Code Desktop was enabled.

  - `"org_claude_code_managed_settings_assignment_deactivated"`

    A group with an assigned Claude Code managed-settings profile was deleted, so the profile no longer applies through that group.

  - `"org_claude_code_managed_settings_assignments_updated"`

    The organization's Claude Code group-based managed-settings assignment list was replaced: the ranked mapping of user groups to settings profiles, and the optional catch-all profile for users in no listed group.

  - `"org_claude_code_managed_settings_mode_updated"`

    The organization's Claude Code managed-settings serving mode was switched between the single organization-wide settings document and group-based profiles.

  - `"org_claude_code_managed_settings_profile_created"`

    A Claude Code managed-settings profile was created for the organization. Profile contents are referenced by identifier and version; the settings document itself is not part of the activity record.

  - `"org_claude_code_managed_settings_profile_deleted"`

    A Claude Code managed-settings profile was deleted.

  - `"org_claude_code_managed_settings_profile_updated"`

    A Claude Code managed-settings profile was updated (renamed, or its settings document replaced). Profile contents are referenced by identifier and version; the settings document itself is not part of the activity record.

  - `"org_claude_code_zero_data_retention_disabled"`

    A primary owner disabled zero data retention for Claude Code, so Claude Code content is retained according to the organization's data retention settings.

  - `"org_compliance_api_settings_updated"`

    Organization compliance API settings were updated.

  - `"org_connector_domain_guard_updated"`

    Enterprise admin changed whether connectors are restricted to verified domains.

  - `"org_cowork_act_without_asking_mode_disabled"`

    The "Act without asking" mode in Cowork was disabled for the organization, so members can no longer let Claude act without asking for approval.

  - `"org_cowork_act_without_asking_mode_enabled"`

    The "Act without asking" mode in Cowork was enabled for the organization, allowing members to let Claude act without asking for approval.

  - `"org_cowork_agent_disabled"`

    Organization Cowork Agent was disabled.

  - `"org_cowork_agent_enabled"`

    Organization Cowork Agent was enabled.

  - `"org_cowork_auto_mode_disabled"`

    The "Auto" permission mode in Cowork was disabled for the organization, so members can no longer let Claude approve its own actions after a safety check.

  - `"org_cowork_auto_mode_enabled"`

    The "Auto" permission mode in Cowork was enabled for the organization, allowing members to let Claude approve its own actions after a safety check.

  - `"org_cowork_browser_pane_disabled"`

    The in-app browser in Cowork was disabled for the organization, so Claude can no longer open or use websites in a browser pane during members' Cowork sessions.

  - `"org_cowork_browser_pane_enabled"`

    The in-app browser in Cowork was enabled for the organization, letting Claude open and use websites in a browser pane during members' Cowork sessions.

  - `"org_cowork_disabled"`

    Organization cowork was disabled.

  - `"org_cowork_enabled"`

    Organization cowork was enabled.

  - `"org_cowork_mcp_always_allow_disabled"`

    The "Always allow" option for connector tools in Cowork was disabled for the organization, so each use of a connector tool that can make changes requires approval. Read-only connector tools are not affected by this setting.

  - `"org_cowork_mcp_always_allow_enabled"`

    The "Always allow" option for connector tools in Cowork was enabled for the organization, letting members approve a connector tool that can make changes once and allow its later uses automatically. Read-only connector tools are not affected by this setting.

  - `"org_cowork_otlp_settings_updated"`

    The organization's Cowork OpenTelemetry monitoring export settings were updated.

  - `"org_cowork_remote_disabled"`

    Running Cowork in the cloud was disabled for the organization, so members can no longer run Cowork sessions in Anthropic-hosted remote environments.

  - `"org_cowork_remote_enabled"`

    Running Cowork in the cloud was enabled for the organization, allowing members to run Cowork sessions in Anthropic-hosted remote environments.

  - `"org_creation_blocked"`

    Organization creation was blocked.

  - `"org_data_export_accessed"`

    Organization data export file was accessed/downloaded via signed URL.

  - `"org_data_export_completed"`

    Organization data export was completed.

  - `"org_data_export_started"`

    Organization data export was started.

  - `"org_data_residency_updated"`

    The organization's inference data residency settings were updated.

  - `"org_deleted_via_bulk"`

    Organization was deleted via bulk operation.

  - `"org_deletion_requested"`

    Organization deletion was requested.

  - `"org_directory_resync_completed"`

    Organization directory resync completed successfully.

  - `"org_directory_resync_failed"`

    Organization directory resync failed.

  - `"org_directory_resync_started"`

    Organization directory resync was started asynchronously.

  - `"org_directory_sync_activated"`

    Organization directory sync was activated.

  - `"org_directory_sync_add_initiated"`

    Organization directory sync setup was initiated.

  - `"org_directory_sync_deleted"`

    Organization directory sync was deleted.

  - `"org_discoverability_disabled"`

    Admin disabled organization discoverability.

  - `"org_discoverability_enabled"`

    Admin enabled organization discoverability.

  - `"org_discoverability_settings_updated"`

    Admin updated organization discoverability settings.

  - `"org_domain_add_initiated"`

    Organization domain verification was initiated.

  - `"org_domain_removed"`

    Organization domain was removed.

  - `"org_domain_sso_enforcement_updated"`

    A verified domain's single sign-on requirement changed, per surface.

  - `"org_domain_sso_routing_updated"`

    A verified domain's single sign-on routing was saved or changed. Lists the identity provider connections the domain's users sign in through before and after; the two lists are the same when a save changed nothing.

  - `"org_domain_verified"`

    Organization domain was verified.

  - `"org_entra_tenant_linked"`

    A Microsoft Entra tenant was linked to the organization.

  - `"org_entra_tenant_unlinked"`

    A Microsoft Entra tenant was unlinked from the organization.

  - `"org_external_key_created"`

    A CMEK external key config was created.

  - `"org_external_key_deleted"`

    A CMEK external key config was deleted.

  - `"org_external_key_updated"`

    A CMEK external key config was updated.

  - `"org_external_key_validated"`

    A CMEK external key config was validated against the customer's KMS.

  - `"org_external_storage_activated"`

    An organization activated its External Storage after the storage passed verification.

  - `"org_external_storage_created"`

    An organization registered a storage bucket it owns as External Storage.

  - `"org_external_storage_deleted"`

    An organization deleted its External Storage.

  - `"org_external_storage_draining"`

    External Storage began draining: the workspace update or archive that detached it left no workspace using it. Once that detach takes effect, no new data goes to the storage's bucket; the data already in the bucket is kept until it expires.

  - `"org_external_storage_updated"`

    An organization updated its External Storage.

  - `"org_hipaa_artifacts_terms_accepted"`

    An owner of the organization accepted the terms for using artifacts with the HIPAA configuration enabled.

  - `"org_hipaa_claude_code_cowork_restrictions_deferred"`

    The HIPAA configuration for Claude Code (local mode) and Cowork (local mode) was left off for the organization when the configuration launched, and stays off until it is applied.

  - `"org_hipaa_claude_code_cowork_restrictions_enabled"`

    The HIPAA configuration was applied to Claude Code (local mode) and Cowork (local mode) for the organization.

  - `"org_hipaa_full_configuration_enabled"`

    The unified HIPAA configuration, which extends the HIPAA configuration to unified Claude, Claude Code cloud sessions and other cloud features, was enabled for the organization.

  - `"org_hipaa_self_serve_enabled"`

    A primary owner accepted the Business Associate Agreement and enabled the HIPAA configuration for the organization through the self-serve flow.

  - `"org_idp_connection_created"`

    An identity provider connection was added to the parent organization.

  - `"org_idp_connection_deleted"`

    An identity provider connection was removed from the parent organization, along with the settings that referenced it.

  - `"org_idp_connection_updated"`

    An identity provider connection's settings were changed.

  - `"org_invite_link_disabled"`

    Organization invite link was disabled.

  - `"org_invite_link_generated"`

    Organization invite link was generated.

  - `"org_invite_link_regenerated"`

    Organization invite link was regenerated (previous link invalidated).

  - `"org_invite_viewed"`

    An organization invite was viewed.

  - `"org_invites_listed"`

    Organization invites were listed.

  - `"org_ip_restriction_created"`

    Organization IP restriction was created.

  - `"org_ip_restriction_deleted"`

    Organization IP restriction was deleted.

  - `"org_ip_restriction_updated"`

    Organization IP restriction was updated.

  - `"org_join_proposal_decided"`

    Approve or reject decision on a parent-org join proposal.

  - `"org_join_request_approved"`

    Admin approved a join request.

  - `"org_join_request_created"`

    User requested to join an organization.

  - `"org_join_request_dismissed"`

    Admin dismissed a join request.

  - `"org_join_request_instant_approved"`

    Join request was instantly approved.

  - `"org_join_requests_bulk_dismissed"`

    Admin bulk-dismissed join requests.

  - `"org_library_submission_created"`

    A member submitted one of their own skills or plugins for publication into the organization library.

  - `"org_library_submission_resolved"`

    A member's submission of a skill or plugin to the organization library was accepted or denied, or an accepted one finished publishing.

  - `"org_library_submission_withdrawn"`

    A pending submission to the organization library was withdrawn before any reviewer decided on it.

  - `"org_magic_link_second_factor_toggled"`

    Organization magic link second factor was toggled.

  - `"org_member_avatar_removed"`

    An administrator removed another member's profile picture.

  - `"org_member_invites_disabled"`

    Admin disabled member invites for the organization.

  - `"org_member_invites_enabled"`

    Admin enabled member invites for the organization.

  - `"org_members_exported"`

    Organization members list was exported as CSV.

  - `"org_model_default_updated"`

    An organization or role default model setting was changed by an administrator.

  - `"org_model_low_agentic_mode_updated"`

    An administrator turned efficient mode for unified Chat and Cowork on or off for an organization or a role.

  - `"org_model_router_updated"`

    An administrator turned the model router for unified Chat and Cowork on or off for an organization or a role.

  - `"org_office_agents_otlp_settings_updated"`

    The organization's Office agents OpenTelemetry monitoring export settings were updated.

  - `"org_parent_join_proposal_created"`

    Organization parent join proposal was created.

  - `"org_parent_search_performed"`

    Organization parent search was performed.

  - `"org_product_data_deletion_requested"`

    Deletion of a product's data for all members of the organization was requested.

  - `"org_purview_sensitivity_label_updated"`

    A Microsoft Purview sensitivity label was added to or removed from the organization's list of blocked labels.

  - `"org_security_control_attestation_updated"`

    The organization's attestation for a security control was recorded, changed, renewed or cleared by an administrator, or was ended automatically.

  - `"org_sso_add_initiated"`

    Organization SSO setup was initiated.

  - `"org_sso_connection_activated"`

    Organization SSO connection was activated.

  - `"org_sso_connection_deactivated"`

    Organization SSO connection was deactivated.

  - `"org_sso_connection_deleted"`

    Organization SSO connection was deleted.

  - `"org_sso_group_role_mappings_updated"`

    Organization SSO group role mappings were updated.

  - `"org_sso_provisioning_mode_changed"`

    Organization SSO provisioning mode was changed.

  - `"org_sso_scim_welcome_email_toggled"`

    Organization SCIM-provisioned welcome email was toggled.

  - `"org_sso_seat_tier_assignment_toggled"`

    Organization SSO seat tier assignment was toggled.

  - `"org_sso_seat_tier_mappings_updated"`

    Organization SSO seat tier mappings were updated.

  - `"org_sso_toggled"`

    Organization SSO was toggled on or off.

  - `"org_sync_deleting_synchronized_files_started"`

    Organization started deleting synchronized files.

  - `"org_sync_synchronized_files_deleted"`

    Organization synchronized files were deleted.

  - `"org_taint_added"`

    A compliance marker (taint) was added to an organization, for example the marker that records its HIPAA configuration.

  - `"org_taint_removed"`

    A compliance marker (taint) was removed from an organization.

  - `"org_user_deleted"`

    User was removed from organization.

  - `"org_user_invite_accepted"`

    Organization user invite was accepted.

  - `"org_user_invite_deleted"`

    Organization user invite was deleted.

  - `"org_user_invite_re_sent"`

    Organization user invite was re-sent.

  - `"org_user_invite_rejected"`

    Organization user invite was rejected.

  - `"org_user_invite_sent"`

    Organization user invite was sent.

  - `"org_user_left"`

    User removed themselves from organization.

  - `"org_user_shares_retained"`

    A member left or was removed from the organization while projects, skills, plugins, or chats they had shared were still shared, and those shares were kept.

  - `"org_user_trusted_devices_revoked"`

    An organization admin revoked a member's trusted devices and signed the member out of all active sessions.

  - `"org_user_viewed"`

    An organization user was viewed.

  - `"org_users_listed"`

    Organization users were listed.

  - `"org_warning_appeal_submitted"`

    A member sent Anthropic a request to review a usage policy warning.

  - `"org_work_across_apps_disabled"`

    The organization's "Let Claude work across apps" setting was turned off.

  - `"org_work_across_apps_enabled"`

    The organization's "Let Claude work across apps" setting was turned on.

  - `"org_workspace_policy_updated"`

    An organization updated its Workspace Policy. Each member is included only when the organization is enabled for it.

  - `"organization_address_updated"`

    The organization's billing or shipping address was updated.

  - `"organization_icon_deleted"`

    Organization's custom icon deleted.

  - `"organization_icon_updated"`

    Organization's custom icon uploaded or replaced.

  - `"owned_projects_access_restored"`

    Access to owned projects was restored.

  - `"parent_organization_centralized_management_enrolled"`

    A parent organization was enrolled in centralized management.

  - `"parent_organization_centralized_management_organization_updated"`

    An organization's approval of its parent organization's Centralized Management setup changed, or its administrators were reminded to approve.

  - `"parent_organization_centralized_management_setup_updated"`

    The Centralized Management setup of a parent organization changed: it was started or abandoned, its proposed administrators changed, its remaining organizations were force approved, or it completed.

  - `"parent_organization_centralized_management_unenrolled"`

    A parent organization was unenrolled from centralized management.

  - `"parent_organization_child_attached"`

    An organization was attached to a parent organization.

  - `"parent_organization_child_detached"`

    An organization was detached from its parent organization.

  - `"parent_organization_member_removed"`

    A parent-organization admin role was removed from a user.

  - `"parent_organization_member_updated"`

    A parent-organization admin role was granted or changed for a user.

  - `"parent_organization_settings_updated"`

    Parent organization settings were updated.

  - `"payment_method_removed"`

    A saved payment method was removed from the organization.

  - `"payment_method_updated"`

    The organization's default payment method was updated.

  - `"pending_share_created"`

    A pending share of a project or skill was created for an email address that is not yet an organization member.

  - `"pending_share_revoked"`

    A pending share of a project or skill was revoked before the invitee joined the organization.

  - `"phone_code_sent"`

    User requested a phone verification code.

  - `"phone_code_verified"`

    User successfully verified their phone code.

  - `"platform_agent_archived"`

    An agent was archived on the API platform.

  - `"platform_agent_created"`

    An agent was created on the API platform.

  - `"platform_agent_deleted"`

    An agent was deleted from the API platform.

  - `"platform_agent_deployment_archived"`

    An agent deployment was archived on the API platform.

  - `"platform_agent_deployment_created"`

    An agent deployment was created on the API platform.

  - `"platform_agent_deployment_deleted"`

    An agent deployment was deleted from the API platform.

  - `"platform_agent_deployment_paused"`

    An agent deployment was paused on the API platform.

  - `"platform_agent_deployment_run_triggered"`

    An agent deployment was run on demand on the API platform.

  - `"platform_agent_deployment_unpaused"`

    An agent deployment was resumed on the API platform.

  - `"platform_agent_deployment_updated"`

    An agent deployment was updated on the API platform.

  - `"platform_agent_session_archived"`

    An agent session was archived on the API platform.

  - `"platform_agent_session_created"`

    An agent session was created on the API platform.

  - `"platform_agent_session_deleted"`

    An agent session was deleted from the API platform.

  - `"platform_agent_session_resource_added"`

    A resource was attached to an agent session.

  - `"platform_agent_session_resource_deleted"`

    A resource attached to an agent session was removed.

  - `"platform_agent_session_resource_updated"`

    A resource attached to an agent session was updated.

  - `"platform_agent_session_thread_archived"`

    A thread within an agent session was archived.

  - `"platform_agent_session_updated"`

    An agent session was updated on the API platform.

  - `"platform_agent_updated"`

    An agent was updated on the API platform.

  - `"platform_api_key_created"`

    An API key was created.

  - `"platform_api_key_updated"`

    An API key was updated.

  - `"platform_app_attest_authentication"`

    An attested mobile device attempted to exchange an Apple App Attest assertion for Anthropic API credentials.

  - `"platform_billing_upgraded_to_prepaid"`

    The organization's API billing was upgraded to the prepaid plan.

  - `"platform_clearance_workspace_grant_request_cleared"`

    A workspace's clearance grant request was removed.

  - `"platform_clearance_workspace_grant_request_set"`

    A workspace's clearance grant request was created or updated.

  - `"platform_clearance_workspace_program_request_cleared"`

    A workspace's clearance program assignment was removed.

  - `"platform_clearance_workspace_program_request_set"`

    A workspace's clearance program assignment was created or updated.

  - `"platform_cost_report_viewed"`

    The cost report was viewed.

  - `"platform_dream_archived"`

    A Dream (asynchronous memory-consolidation job) was archived.

  - `"platform_dream_cancelled"`

    A Dream (asynchronous memory-consolidation job) was cancelled before it completed.

  - `"platform_dream_created"`

    A Dream (asynchronous memory-consolidation job) was created.

  - `"platform_federated_authentication"`

    A federated workload identity attempted to exchange an OIDC token for Anthropic API credentials, or an OAuth app attempted to authenticate with a token from its identity provider.

  - `"platform_federation_issuer_archived"`

    An OIDC federation issuer was archived.

  - `"platform_federation_issuer_created"`

    An OIDC federation issuer was created, registering an external identity provider that federation rules can trust for workload authentication.

  - `"platform_federation_issuer_updated"`

    An OIDC federation issuer was updated.

  - `"platform_federation_rule_archived"`

    An OIDC federation rule was archived.

  - `"platform_federation_rule_created"`

    An OIDC federation rule was created, allowing tokens from a federation issuer to authenticate as a service account, a user or an OAuth app. Rules may additionally match on token claims or a condition expression, which are not included in this event.

  - `"platform_federation_rule_updated"`

    An OIDC federation rule was updated.

  - `"platform_federation_rule_workspace_added"`

    A federation rule was enabled for a workspace.

  - `"platform_federation_rule_workspace_removed"`

    A federation rule was disabled for a workspace.

  - `"platform_file_content_downloaded"`

    Activity logged when file content is downloaded via GET /v1/files/{file_id}/content.

  - `"platform_file_deleted"`

    Activity logged when a file is deleted via DELETE /v1/files/{file_id}.

  - `"platform_file_uploaded"`

    Activity logged when a file is uploaded via POST /v1/files.

  - `"platform_google_managed_project_data_controls_updated"`

    The Google-managed data controls of a Google Cloud project were updated.

  - `"platform_memory_created"`

    An agent memory document was created.

  - `"platform_memory_deleted"`

    An agent memory document was deleted.

  - `"platform_memory_store_archived"`

    An agent memory store was archived. Archived stores reject new memory writes and cannot be attached to new sessions; deletion and redaction remain permitted for privacy scrubbing.

  - `"platform_memory_store_created"`

    An agent memory store was created.

  - `"platform_memory_store_deleted"`

    An agent memory store was deleted. Memory content removal may complete asynchronously for very large stores.

  - `"platform_memory_store_updated"`

    An agent memory store's name, description, or metadata was updated.

  - `"platform_memory_updated"`

    An agent memory document's content or path was updated.

  - `"platform_memory_version_redacted"`

    A historical version of an agent memory document was redacted. Redaction scrubs the stored content of a specific version while preserving the version's existence in the history.

  - `"platform_message_batch_deleted"`

    A Message Batch, with its results, was deleted via DELETE /v1/messages/batches/{message_batch_id}.

  - `"platform_oauth_app_client_secret_created"`

    A client secret was created for an OAuth app, so the app can authenticate with it.

  - `"platform_oauth_app_client_secret_revoked"`

    A client secret of an OAuth app was revoked, so the app can no longer authenticate with it.

  - `"platform_oauth_app_created"`

    An OAuth app was created.

  - `"platform_oauth_app_revoked"`

    An OAuth app was revoked.

  - `"platform_oauth_app_updated"`

    An OAuth app was updated.

  - `"platform_oauth_connection_granted"`

    A member of the organization approved an OAuth app's request to connect, creating a new OAuth connection.

  - `"platform_oauth_connection_revoked"`

    An OAuth connection, the consent given to an OAuth app, was revoked, so the app can no longer get new tokens through it. Not every revocation is recorded. One by the app, or by the organization that registered the app, is recorded, if at all, only in that organization.

  - `"platform_organization_created"`

    An owner of the organization created a Claude Console organization under the same parent organization.

  - `"platform_plugin_directory_submission_created"`

    A plugin directory submission was created on the API platform. A plugin directory submission is a request to list a plugin in the public plugin directory.

  - `"platform_plugin_directory_submission_deleted"`

    A plugin directory submission was deleted on the API platform.

  - `"platform_plugin_directory_submission_updated"`

    A plugin directory submission was updated on the API platform.

  - `"platform_prepaid_credits_purchased"`

    Prepaid credits were purchased for the organization.

  - `"platform_service_account_archived"`

    A service account was archived.

  - `"platform_service_account_created"`

    A service account was created.

  - `"platform_service_account_updated"`

    A service account was updated.

  - `"platform_service_account_workspace_member_added"`

    A service account was added as a member of a workspace.

  - `"platform_service_account_workspace_member_removed"`

    A service account was removed from a workspace.

  - `"platform_service_account_workspace_member_updated"`

    A service account's workspace membership role was updated.

  - `"platform_signing_key_created"`

    Activity logged when a new request-signing key is registered for the org.

  - `"platform_signing_key_deleted"`

    Activity logged when a signing key is permanently deleted.

  - `"platform_signing_key_rotated"`

    Activity logged when an in-memory signing key is rotated.

  - `"platform_skill_version_content_downloaded"`

    The content of a skill version was downloaded through the Skills API.

  - `"platform_skill_version_created"`

    Activity logged when a skill version is created via POST /v1/skills/{skill_id}/versions.

  - `"platform_skill_version_deleted"`

    Activity logged when a skill version is deleted via DELETE /v1/skills/{skill_id}/versions/{version}.

  - `"platform_spend_limit_alert_emails_updated"`

    Spend limit alert email addresses and role targets were updated for an org.

  - `"platform_spend_limit_created"`

    An org-level fixed-dollar spend limit was created.

  - `"platform_spend_limit_deleted"`

    An org-level spend limit was removed.

  - `"platform_spend_limit_updated"`

    The amount of an org-level spend limit was changed, or the limit was snoozed or its snooze was removed.

  - `"platform_telemetry_destination_auto_disabled"`

    A telemetry destination was disabled automatically after deliveries to it failed, so no telemetry is sent to it until an administrator enables it again.

  - `"platform_telemetry_destination_created"`

    A telemetry destination was registered for the organization.

  - `"platform_telemetry_destination_deleted"`

    A telemetry destination was deleted.

  - `"platform_telemetry_destination_updated"`

    A telemetry destination's configuration was updated. State changes and changes of its workspace scope (the type, or the list through an update's workspace_ids) are included; the workspaces an update took off or put on the list are also recorded as workspace_removed and workspace_added activities. Previous and current values are recorded only for the endpoint URL, the traces URL, the content mode and the workspaces type.

  - `"platform_telemetry_destination_workspace_added"`

    A workspace was added to the workspace list of a telemetry destination. When the list type is "include", the destination starts to receive the spans of that workspace; when it is "exclude", the destination stops receiving them.

  - `"platform_telemetry_destination_workspace_removed"`

    A workspace was removed from the workspace list of a telemetry destination, by a change to the list or because the destination was deleted. When the list type is "include", the destination stops receiving the spans of that workspace; when it is "exclude", the destination receives them again unless the destination was deleted.

  - `"platform_usage_report_claude_code_viewed"`

    The Claude Code usage report was viewed.

  - `"platform_usage_report_messages_viewed"`

    The messages usage report was viewed.

  - `"platform_user_profile_deleted"`

    A user profile was deleted.

  - `"platform_user_profile_google_managed_data_controls_updated"`

    The Google-managed data controls of a user profile were updated.

  - `"platform_vault_archived"`

    A vault was archived on the API platform. Credentials stored in the vault were archived with it.

  - `"platform_vault_created"`

    A vault was created on the API platform. Vaults are workspace-scoped containers that store credentials that agents use to access external tools.

  - `"platform_vault_credential_archived"`

    A vault credential was archived on the API platform.

  - `"platform_vault_credential_created"`

    A credential was added to a vault on the API platform.

  - `"platform_vault_credential_deleted"`

    A vault credential was permanently deleted on the API platform.

  - `"platform_vault_credential_updated"`

    A vault credential's settings were updated on the API platform.

  - `"platform_vault_deleted"`

    A vault was permanently deleted on the API platform. Credentials stored in the vault were deleted with it.

  - `"platform_vault_updated"`

    A vault's settings were updated on the API platform.

  - `"platform_webhook_endpoint_created"`

    A webhook endpoint was created.

  - `"platform_webhook_endpoint_deleted"`

    A webhook endpoint was deleted.

  - `"platform_webhook_endpoint_secret_updated"`

    A webhook endpoint's signing secret was rotated. The previous secret was invalidated immediately.

  - `"platform_webhook_endpoint_updated"`

    A webhook endpoint's configuration was updated.

  - `"platform_workspace_anthropic_human_review_updated"`

    The Anthropic human review setting of a workspace was enabled or disabled.

  - `"platform_workspace_archived"`

    A workspace was archived.

  - `"platform_workspace_created"`

    A workspace was created.

  - `"platform_workspace_external_storage_attached"`

    External Storage was attached to a workspace. Once the attach takes effect, the prompts and completions Anthropic retains from the workspace go to the storage's bucket.

  - `"platform_workspace_external_storage_detached"`

    External Storage was detached from a workspace, by an update that cleared or changed the workspace's storage, or by archiving the workspace.

  - `"platform_workspace_inference_data_retention_disabled"`

    The zero data retention override was disabled for a workspace.

  - `"platform_workspace_inference_data_retention_enabled"`

    The zero data retention override was enabled for a workspace.

  - `"platform_workspace_member_added"`

    A member was added to a workspace.

  - `"platform_workspace_member_removed"`

    A member was removed from a workspace.

  - `"platform_workspace_member_updated"`

    A workspace member was updated.

  - `"platform_workspace_member_viewed"`

    A workspace member was viewed.

  - `"platform_workspace_members_listed"`

    Workspace members were listed.

  - `"platform_workspace_rate_limit_deleted"`

    A workspace rate limit was deleted.

  - `"platform_workspace_rate_limit_updated"`

    A workspace rate limit was created or updated.

  - `"platform_workspace_updated"`

    A workspace was updated.

  - `"platform_workspace_user_profile_attached"`

    A user profile was attached to a workspace, so that inference requests served by the workspace must name that profile.

  - `"plugin_installation_preference_updated"`

    An org admin changed the installation preference for a plugin.

  - `"prepaid_auto_recharge_disabled"`

    Auto-recharge was disabled for API prepaid org.

  - `"prepaid_auto_recharge_updated"`

    Auto-recharge settings were updated for API prepaid org.

  - `"prepaid_extra_usage_auto_reload_disabled"`

    Prepaid usage credit auto-reload was disabled.

  - `"prepaid_extra_usage_auto_reload_enabled"`

    Prepaid usage credit auto-reload was enabled.

  - `"prepaid_extra_usage_auto_reload_settings_updated"`

    Prepaid usage credit auto-reload settings were updated.

  - `"primary_owner_transferred"`

    Primary owner role was transferred to another org member.

  - `"rbac_role_assigned"`

    Admin assigned an RBAC custom role to a principal.

  - `"rbac_role_created"`

    Admin created an RBAC custom role.

  - `"rbac_role_deleted"`

    Admin deleted an RBAC custom role.

  - `"rbac_role_grant_updated"`

    Admin requested a capability grant for an RBAC custom role, or removed it.

    Records the admin's change to the role. Whether the grant is currently in
    effect on the role is reported separately.

  - `"rbac_role_permission_added"`

    A permission was added to an RBAC custom role.

    A request records one activity per permission it asks to add, including any
    the role already had, so a retry still leaves a complete audit record.

  - `"rbac_role_permission_removed"`

    A permission was removed from an RBAC custom role.

    A request records one activity per permission it asks to remove, including
    any the role already lacked, so a retry still leaves a complete audit
    record.

  - `"rbac_role_unassigned"`

    Admin unassigned an RBAC custom role from a principal.

  - `"rbac_role_updated"`

    Admin updated an RBAC custom role.

  - `"role_assignment_granted"`

    Role assignment was granted.

  - `"role_assignment_revoked"`

    Role assignment was revoked.

  - `"scim_user_created"`

    A SCIM user was provisioned.

  - `"scim_user_deleted"`

    A SCIM user was deleted.

  - `"scim_user_updated"`

    A SCIM user was updated.

  - `"scoped_api_key_deleted"`

    A scoped API key was deleted.

  - `"scoped_api_key_updated"`

    A scoped API key was renamed or its activation state changed.

  - `"seat_tier_changes_cancelled"`

    Scheduled seat tier downgrades were cancelled.

  - `"seat_tiers_purchased"`

    Seat tiers were purchased or upgraded on a subscription.

  - `"service_created"`

    Activity logged when an org service is explicitly created.

  - `"service_deleted"`

    Activity logged when an org service is deleted.

  - `"service_key_created"`

    Activity logged when a new org service key is created.

  - `"service_key_revoked"`

    Activity logged when an org service key is revoked.

  - `"session_revoked"`

    User revoked a specific session.

  - `"session_share_accessed"`

    Session share was accessed.

  - `"session_share_created"`

    Session share was created.

  - `"session_share_revoked"`

    Session share was revoked.

  - `"slack_workspace_claim_revoked"`

    A Slack workspace or Enterprise Grid organization was disconnected from the organization for Claude in Slack.

  - `"slack_workspace_claimed"`

    A Slack workspace or Enterprise Grid organization was connected to the organization for Claude in Slack.

  - `"social_login_succeeded"`

    A user successfully signed in with a social identity provider (Google, Apple, or Microsoft).

  - `"sso_login_failed"`

    An SSO sign-in attempt failed.

  - `"sso_login_initiated"`

    A user started an SSO sign-in flow.

  - `"sso_login_succeeded"`

    A user successfully signed in with SSO.

  - `"sso_second_factor_magic_link"`

    SSO second factor magic link was used.

  - `"step_up_authentication_failed"`

    An additional identity check failed.

  - `"step_up_authentication_succeeded"`

    The user completed an additional identity check to confirm a sensitive action.

  - `"step_up_credential_enrolled"`

    A user enrolled a passkey for confirming sensitive actions on their account.

  - `"step_up_credential_revoked"`

    A passkey for confirming sensitive actions was removed from a user's account.

  - `"subscription_cancellation_scheduled"`

    Subscription cancellation was scheduled at end of billing period.

  - `"subscription_quantity_updated"`

    Contracted subscription seat quantity was updated.

  - `"subscription_renewed"`

    A subscription was renewed.

  - `"subscription_resumed"`

    A scheduled subscription cancellation was reversed.

  - `"subscription_started"`

    A new subscription was created (Team or Enterprise).

  - `"subscription_upgraded"`

    Subscription plan was upgraded (e.g. Team to Enterprise).

  - `"trusted_device_credential_rotated"`

    The identity-verification credential of a trusted device was rotated to a new key.

  - `"trusted_device_enrolled"`

    A device was enrolled as a trusted device for the user's account. Trusted devices can be used to confirm the user's identity for sensitive actions.

  - `"trusted_device_revoked"`

    A trusted device was removed from the user's account.

  - `"tunnel_archived"`

    An MCP tunnel was archived.

  - `"tunnel_certificate_added"`

    An inner-TLS CA certificate was added to a tunnel.

  - `"tunnel_certificate_revoked"`

    An inner-TLS CA certificate was revoked from a tunnel.

  - `"tunnel_created"`

    An MCP tunnel was created.

  - `"tunnel_token_minted"`

    An access token for MCP tunnels was created.

  - `"tunnel_token_revealed"`

    The Cloudflare connector secret for a tunnel was revealed to the caller.

  - `"tunnel_token_revoked"`

    An access token for MCP tunnels was revoked.

  - `"tunnel_token_rotated"`

    The Cloudflare connector secret for a tunnel was rotated.

    `tunnel_token_id` is the id of the *newly-issued* token. The previous
    token is invalidated by the rotation and its id is not recorded here.

  - `"two_step_verification_method_added"`

    A two-step verification method was added to a user's account.

  - `"two_step_verification_method_removed"`

    A two-step verification method was removed from a user's account.

  - `"user_consent_recorded"`

    User granted a consent for a specific entity (e.g. consumer health consent for an MCP server).

  - `"user_consent_revoked"`

    User revoked a previously granted consent for a specific entity.

  - `"user_logged_out"`

    A user signed out of one or all sessions.

  - `"verification_evidence_submitted"`

    Verification evidence was submitted for an organization's verification.

  - `"verification_portal_account_linked"`

    An account was linked to the organization in the Verification Portal.

  - `"verification_portal_account_unlinked"`

    An account that had been linked in the Verification Portal was unlinked from the organization.

  - `"verification_program_application_created"`

    An organization applied to a verification program.

  - `"verification_program_role_invite_sent"`

    A person was invited by email to hold a role in the organization's verification program.

  - `"workspace_member_spend_limit_created"`

    A per-member or workspace-default Claude Code spend limit was created.

  - `"workspace_member_spend_limit_deleted"`

    A per-member or workspace-default Claude Code spend limit was deleted.

  - `"workspace_member_spend_limit_updated"`

    A per-member Claude Code spend limit amount was updated.

  - `"workspace_spend_limit_alert_emails_updated"`

    Spend limit alert email recipients were updated for a workspace.

  - `"workspace_spend_limit_created"`

    A workspace-level API spend limit was created.

  - `"workspace_spend_limit_deleted"`

    A workspace-level API spend limit was deleted.

  - `"workspace_spend_limit_updated"`

    The amount of a workspace-level API spend limit was changed.

- `"actor_ids[]": optional array of string`

  Filter activities by actor IDs (currently only `user_...` IDs are supported). Enumerate IDs via `GET /v1/compliance/organizations/{org_uuid}/users`.

- `after_id: optional string`

  Pagination cursor for retrieving the next page of results. To paginate, pass the `last_id` value from the most recent response. Clients should treat this value as an opaque string and not attempt to parse or interpret its contents, as the format may change without notice.

- `before_id: optional string`

  Pagination cursor for retrieving the previous page of results. To paginate, pass the `first_id` value from the most recent response. Clients should treat this value as an opaque string and not attempt to parse or interpret its contents, as the format may change without notice.

- `created_at: optional object`

  - `gt: optional string`

    Filter activities created after this time (RFC 3339 format)

    format: date-time

  - `gte: optional string`

    Filter activities created at or after this time (RFC 3339 format)

    format: date-time

  - `lt: optional string`

    Filter activities created before this time (RFC 3339 format)

    format: date-time

  - `lte: optional string`

    Filter activities created at or before this time (RFC 3339 format)

    format: date-time

- `"exclude_activity_types[]": optional array of "abuse_decision_received" or "account_deleted" or "account_migration_completed" or 711 more`

  Exclude activities of these types. Cannot be combined with `activity_types[]`.

  - `"abuse_decision_received"`

    An external anti-abuse service reported a consequential decision about a sign-in or sign-up attempt.

  - `"account_deleted"`

    User-initiated self-service account deletion.

  - `"account_migration_completed"`

    A personal Claude account's migration into the organization finished: the migrated data is now part of the organization.

  - `"account_migration_failed"`

    A personal Claude account's migration into the organization did not complete.

  - `"account_migration_started"`

    A personal Claude account began migrating into the organization: its data, including conversations, projects and files, is being moved from the member's personal account into this organization.

  - `"admin_api_key_created"`

    An admin API key was created.

  - `"admin_api_key_deleted"`

    An admin API key was deleted.

  - `"admin_api_key_updated"`

    An admin API key was updated (renamed or activated/deactivated).

  - `"admin_connector_request_resolved"`

    Admin approved or dismissed pending member requests to enable an MCP connector.

  - `"admin_request_created"`

    Admin request created by an org member (seat upgrade, role upgrade, limit increase, join org, end-user invite).

  - `"admin_request_resolved"`

    A member's request for admin action, such as a request for the Developer role, was approved or dismissed. Recorded even when the decision changed nothing else about the member.

  - `"admin_setup_checklist_step_delegated"`

    A step of the Claude Enterprise admin setup checklist was delegated to a teammate — an organization member, or an email address that has not joined the organization yet — replacing any earlier delegation of that step.

  - `"admin_setup_checklist_step_delegation_cancelled"`

    The delegation of a Claude Enterprise admin setup checklist step was cancelled.

  - `"age_verified"`

    User age was verified.

    This activity type is retired: this feed no longer records age
    verifications. Activities of this type recorded earlier are still returned.

  - `"anonymous_mobile_login_attempted"`

    Anonymous mobile login was attempted.

  - `"anthropic_access"`

    An Anthropic employee accessed customer data under a permitted access reason.

  - `"api_key_created"`

    Activity logged when a new API key is created.

  - `"apple_watch_login_succeeded"`

    A user's Apple Watch was signed in to Claude through the Claude app on their iPhone.

  - `"audit_log_export_accessed"`

    Audit log export file was accessed/downloaded via signed URL.

  - `"audit_log_export_started"`

    Audit log export was initiated.

  - `"billing_detail_updated"`

    One of the organization's billing details was changed (a value was set or removed, or a change Anthropic proposed was accepted or declined); the value itself is not included.

  - `"billing_emails_updated"`

    The organization's billing email recipients were updated.

  - `"ccr_agent_created"`

    A Claude Code agent was created.

  - `"ccr_agent_deleted"`

    A Claude Code agent was deleted.

  - `"ccr_agent_proxy_anthropic_oidc_token_exchanged"`

    The Claude Code agent proxy exchanged a minted identity token for short-lived credentials in the organization's own cloud. Recorded for exchange targets only (such as "aws" and "gcp"; the "direct" target has no exchange step). One event is recorded per exchange call; a request served from the proxy's exchanged-credential cache does not exchange again and is not recorded here. Per-request detail for traffic the credentials were injected into is available in the agent proxy network events.

  - `"ccr_agent_proxy_anthropic_oidc_token_minted"`

    The Claude Code agent proxy minted a short-lived identity token for an anthropic_oidc credential. One event is recorded per fresh token issuance; a request served from the proxy's short-lived token cache does not mint a new token and is not recorded here. Per-request detail for traffic the credential was injected into is available in the agent proxy network events.

  - `"ccr_agent_proxy_credential_created"`

    A Claude Code agent proxy credential was created. Credentials hold the secrets the agent proxy injects into requests Claude Code sessions send to approved external services; each credential belongs to an agent proxy profile. Audit events carry only credential names and settings, never the secret material itself.

  - `"ccr_agent_proxy_credential_deleted"`

    A Claude Code agent proxy credential was deleted. Its secret material was removed and can no longer be sent to any host.

  - `"ccr_agent_proxy_credential_rotated"`

    A Claude Code agent proxy credential's secret material was replaced. The replacement keeps the same name, profile, and allowed hosts under a new credential identifier, and everything that referenced the old credential now uses the replacement.

  - `"ccr_agent_proxy_credential_updated"`

    A Claude Code agent proxy credential's settings were updated. Only the display name and the allowed host patterns can be updated; the secret material can only be replaced through a rotation.

  - `"ccr_agent_proxy_destination_created"`

    An agent proxy destination was created: a server to which a rule can send a session's allowed outbound requests in place of the host each request names.

  - `"ccr_agent_proxy_destination_deleted"`

    An agent proxy destination was deleted.

  - `"ccr_agent_proxy_network_events_listed"`

    A Claude Code network activity export was accessed for the given hour.

  - `"ccr_agent_proxy_profile_bound"`

    A Claude Code agent proxy profile was bound to a scope, applying its policy to Claude Code sessions in that scope.

  - `"ccr_agent_proxy_profile_created"`

    A Claude Code agent proxy profile was created. Agent proxy profiles are named, reusable bundles of access policy that administrators bind to parts of the organization.

  - `"ccr_agent_proxy_profile_deleted"`

    A Claude Code agent proxy profile was deleted, removing its policy from everything it was bound to.

  - `"ccr_agent_proxy_profile_unbound"`

    A Claude Code agent proxy profile was unbound from a scope, removing its policy from Claude Code sessions in that scope.

  - `"ccr_agent_proxy_profile_updated"`

    A Claude Code agent proxy profile's configuration was updated.

  - `"ccr_agent_proxy_provisioning_credential_rejected"`

    An organization owner rejected a credential that a teammate submitted via an agent proxy provisioning link: the credential and its disabled rule were deleted and the link was revoked. The actor is the owner; the submitter is recorded for attribution.

  - `"ccr_agent_proxy_provisioning_link_enabled"`

    An organization owner enabled a credential that a teammate submitted via an agent proxy provisioning link: the disabled rule created at submission was switched to enforce, so the credential now takes traffic. The actor is the owner; the submitter is the actor on the prior ccr_agent_proxy_provisioning_link_submitted event.

  - `"ccr_agent_proxy_provisioning_link_generated"`

    An organization owner generated a one-time agent proxy credential provisioning link so a teammate can submit a credential into the target agent proxy profile without holding the owner role.

  - `"ccr_agent_proxy_provisioning_link_revoked"`

    An organization owner revoked an unfilled agent proxy provisioning link.

  - `"ccr_agent_proxy_provisioning_link_submitted"`

    A teammate submitted a credential via an agent proxy provisioning link. The credential and a disabled rule are created; the credential takes traffic only after an organization owner enables the submitted credential. This event records the link-mediated lifecycle; the credential itself additionally emits ccr_agent_proxy_credential_created.

  - `"ccr_agent_proxy_rule_created"`

    An agent proxy rule was created. A rule decides what happens to a session's outbound requests that match it.

  - `"ccr_agent_proxy_rule_deleted"`

    An agent proxy rule was deleted.

  - `"ccr_agent_proxy_rule_updated"`

    An agent proxy rule was updated. An update replaces everything the rule matches and does, so the host name patterns here are the rule's complete set after the update.

  - `"ccr_agent_slack_access_scope_created"`

    A Claude Code agent was granted access to read or write in an additional Slack channel beyond the one it is assigned to.

  - `"ccr_agent_slack_access_scope_deleted"`

    A Claude Code agent's access to an additional Slack channel was revoked.

  - `"ccr_agent_slack_binding_created"`

    A Claude Code agent was assigned to a Slack channel or workspace as its dedicated agent.

  - `"ccr_agent_slack_binding_deleted"`

    A Claude Code agent's assignment to a Slack channel or workspace was removed.

  - `"ccr_agent_updated"`

    A Claude Code agent's configuration was updated. Also emitted with updated_fields ["is_virtual"] alone when an auto-provisioned agent is promoted to a configured one, whether by an update request targeting it or by binding an agent proxy profile to it.

  - `"ccr_channel_manager_added"`

    An org owner/admin assigned an organization member to manage the Claude-in-Slack configuration of one Slack channel.

  - `"ccr_channel_manager_removed"`

    An org owner/admin removed an organization member's assignment to manage the Claude-in-Slack configuration of one Slack channel.

  - `"ccr_cross_session_message_accepted"`

    A message from one of a user's Claude Code cloud sessions was accepted into another of the same user's sessions that requires a trusted device. A cloud session has no device, so the server checked that the sending session requires a trusted device too. The message text is not recorded.

  - `"ccr_role_channel_assignment_deleted"`

    CcrRoleChannelAssignmentDeleted is emitted when an org owner/admin removes an RBAC role's channel assignment row (the role reverts to granting zero channels).

  - `"ccr_role_channel_assignment_updated"`

    CcrRoleChannelAssignmentUpdated is emitted when an org owner/admin sets or replaces the list of Slack channels an RBAC role's holders may configure via the delegated Claude-in-Slack channel-manage surface.

  - `"ccr_routine_tags_updated"`

    The tags on a Claude Code routine (also called a scheduled task in the apps) were changed: a value was set or changed for some tag keys, or removed for others.

  - `"ccr_session_created"`

    A Claude Code session was created. A session is one coding interaction with Claude.

  - `"ccr_session_deleted"`

    A Claude Code session was deleted.

  - `"ccr_session_feedback_submitted"`

    A user sent feedback on a Claude Code session to Anthropic with part of the session's transcript, or with the ID of a model response in it; not every such report produces this activity.

  - `"ccr_session_file_added"`

    A user added a file to a Claude Code session; not every file added to a session produces this activity.

  - `"ccr_session_tags_updated"`

    The tags on a Claude Code session were changed: a value was set or changed for some tag keys, or removed for others.

  - `"ccr_session_updated"`

    A Claude Code session's settings were updated.

  - `"ccr_slack_channel_joined"`

    Claude's Slack app joined a public Slack channel at an organization administrator's request.

  - `"claude_artifact_access_failed"`

    An attempt to access an artifact failed.

  - `"claude_artifact_commented"`

    Comment activity on a published artifact: a comment was added, a thread's resolved state was changed, or a thread was deleted. The actor is the user who performed the action; the comment text itself is stored with the artifact and is not part of this record.

  - `"claude_artifact_comments_viewed"`

    An artifact's comments were viewed.

  - `"claude_artifact_connector_share_created"`

    A member turned on Live sharing for one of their connectors on an artifact. The calls they approved run with their access when other people view the artifact, as the organization's sharing settings allow. Results can be saved in the artifact.

  - `"claude_artifact_connector_share_revoked"`

    A member's share of a connector (MCP server) on an artifact was revoked, so the artifact no longer runs that connector's calls with the member's access; the actor is whoever revoked it, or the system when the sharing member was found to have view access only. A share can also stop working, for a time or for good, with no such record: for example when the artifact is deleted (see claude_published_artifact_deleted), when the member removes the connector or their account is removed, when the sharing member has not opened the artifact for a long time, when the sharing member no longer has direct access to the artifact, or when an administrator turns Live sharing off.

  - `"claude_artifact_created"`

    An artifact was created.

  - `"claude_artifact_duplicated"`

    A user duplicated an artifact they could view into a new artifact that they own. The actor is the user who created the copy; the source artifact is not modified.

  - `"claude_artifact_exported"`

    A person exported a Claude Docs document from its page on claude.ai, saved a file from an artifact's page, or sent a Claude Docs, Sheets or Slides file to Google Drive, or Claude or an artifact's code exported a document through the Claude Docs connector; one export can record more than one activity, and some exports by an artifact's code are not recorded.

  - `"claude_artifact_external_sharing_permission_updated"`

    An organization admin allowed one artifact to be shared outside the organization by link while the organization-wide external sharing setting was off, or revoked that permission.

  - `"claude_artifact_folder_created"`

    A folder for artifacts was created, inside another folder or in none.

  - `"claude_artifact_folder_moved"`

    A folder for artifacts was moved into, out of or between other folders, by its owner or by someone else, whether or not a folder is shared; the artifacts and folders inside it moved with it and were not recorded as moves of their own.

  - `"claude_artifact_invite_accepted"`

    Someone outside the organization signed in with a verified account and accepted an invitation to an artifact, and can now open it; recorded in the artifact owner's organization. The person who accepted is identified by `invitee_user_id`.

  - `"claude_artifact_invite_created"`

    A member invited (or re-invited) an email address outside the organization to an artifact; recorded in the artifact owner's organization with the inviting member as the actor.

  - `"claude_artifact_invite_revoked"`

    A member withdrew an invitation to an artifact for someone outside the organization, removing any access that invitation had granted; recorded in the artifact owner's organization with that member as the actor.

  - `"claude_artifact_invite_role_updated"`

    A member changed the access level of an email invitation to an artifact for someone outside the organization, whether the invitation was still pending or had been accepted; recorded in the artifact owner's organization with that member as the actor.

  - `"claude_artifact_listing_lock_updated"`

    An organization admin locked an artifact as unlisted, so that its owner cannot list it again, or removed the lock. A lock does not change who can open the artifact.

  - `"claude_artifact_moved"`

    An artifact was moved into, out of or between folders, by its owner or by someone else, whether or not a folder is shared; an artifact that leaves its folder as part of another event, such as its own deletion or the erasure of an account, might not be recorded as a move.

  - `"claude_artifact_organization_pin_updated"`

    An artifact was pinned so that members see it first among the organization's shared artifacts, or the pin was removed. Pinning does not change who can open the artifact.

  - `"claude_artifact_partner_send_requested"`

    A member used "Send to" on an artifact to ask Claude to make a copy in a partner application, whether or not Claude made it; the member's Claude app reports these requests, and some may not be recorded.

  - `"claude_artifact_published"`

    A new version of an artifact was published — for an artifact created in a chat this is the action that made it publicly viewable; for an artifact created outside a chat it is recorded when the artifact is saved, including saves of private artifacts and, for some artifacts, edits to stored content that make no new version, except that such edits, and automatic saves made while a person keeps editing, may be recorded periodically for that person rather than once per save; changes to who can access the artifact are recorded separately as claude_artifact_sharing_updated.

  - `"claude_artifact_sent_to_partner"`

    A member sent an export of an artifact to a partner application ("Send to …" on the artifact; a partner is a third-party application listed in Claude's connector directory): a file exported from the artifact was made available over a temporary link for the chosen partner to fetch. One activity is recorded per send, in the artifact owner's organization with the sending member as actor, whether or not the partner then retrieved the file; the partner's own import of the file is not part of this record. The file's name and contents are not recorded.

  - `"claude_artifact_sharing_updated"`

    An artifact's sharing settings were updated.

  - `"claude_artifact_type_default_updated"`

    An organization's default artifact for an artifact type (for example, its default design system) was set or cleared. Neither artifact named is itself modified.

  - `"claude_artifact_type_pin_updated"`

    An artifact was pinned or unpinned for an artifact type (for example, a design system was pinned so every member sees it in their picker). Neither artifact named is itself modified, and pinning does not change who can open it.

  - `"claude_artifact_viewed"`

    An artifact was viewed.

  - `"claude_chat_access_failed"`

    A user was denied access to a Claude.ai chat conversation.

  - `"claude_chat_created"`

    User created a chat.

  - `"claude_chat_deleted"`

    A Claude.ai chat conversation was deleted.

  - `"claude_chat_deletion_failed"`

    A request to delete a Claude.ai chat conversation failed.

  - `"claude_chat_settings_updated"`

    User updated the settings for a conversation.

  - `"claude_chat_snapshot_created"`

    User created/shared a chat snapshot.

  - `"claude_chat_snapshot_deleted"`

    User deleted/unshared a chat snapshot.

  - `"claude_chat_snapshot_viewed"`

    User viewed a chat snapshot (authenticated or public/unauthenticated).

  - `"claude_chat_sync_source_created"`

    A sync source was connected for syncing external content into Claude chats.

  - `"claude_chat_sync_source_deleted"`

    A sync source was disconnected from Claude chats.

  - `"claude_chat_sync_source_updated"`

    A Claude chat sync source's configuration was updated.

  - `"claude_chat_tags_updated"`

    The tags on a chat were changed: a value was set or changed for some tag keys, or removed for others.

  - `"claude_chat_updated"`

    A chat's metadata, such as its name or model, was updated.

  - `"claude_chat_viewed"`

    A user viewed a Claude.ai chat conversation.

  - `"claude_code_approvals_org_policy_updated"`

    An admin changed the organization policy setting of Claude Approvals for one GitHub organization: whether its policy applies, or which repository holds it.

  - `"claude_code_approvals_org_settings_updated"`

    Claude Approvals was set to on or off for the whole Claude organization. When the actor is a person, that person set it in the organization's settings. With a `system_actor`, a policy file in one of the organization's repositories turned it on. With an `anthropic_actor`, Anthropic staff turned it off. These last two happen only where the organization had no saved value.

  - `"claude_code_credential_revoked"`

    A Claude Code credential (runner pool key, agent proxy key, runner token, or session token) was revoked. The credential itself is never recorded.

  - `"claude_code_review_config_updated"`

    Claude Code Review configuration was enabled/disabled for an org.

  - `"claude_code_review_promo_enrolled"`

    An organization admin enrolled the organization in a Claude Code Review promotion, for example by claiming promotional credits.

  - `"claude_code_review_repository_added"`

    A repository was added to org-level Claude Code Review configuration.

  - `"claude_code_review_repository_removed"`

    A repository was removed from org-level Claude Code Review configuration.

  - `"claude_code_review_repository_updated"`

    A Claude Code Review repository configuration was updated.

  - `"claude_code_runner_deleted"`

    A self-hosted runner was forcibly removed from its pool. Sessions assigned to the runner were returned to the pool queue, unless a session had already been requeued repeatedly, in which case it was marked stuck instead of being requeued again.

  - `"claude_code_runner_pool_created"`

    A self-hosted runner pool for Claude Code was created.

  - `"claude_code_runner_pool_deleted"`

    A self-hosted runner pool was deleted.

  - `"claude_code_runner_pool_proxy_key_minted"`

    An administrator minted an agent proxy key for a self-hosted runner pool: a key a customer-run agent proxy trades for short-lived proxy tokens. It cannot register runners. The key itself is never recorded.

  - `"claude_code_runner_pool_secret_minted"`

    A registration key for a self-hosted runner pool was minted. Runners present this key to join the pool. The key itself is never recorded.

  - `"claude_code_runner_pool_session_queue_updated"`

    An admin changed a session's position in its self-hosted runner pool's queue: requeued it onto a different runner, dismissed it from the queue, or re-admitted it for another runner provisioning attempt.

  - `"claude_code_runner_pool_updated"`

    A self-hosted runner pool's settings were updated.

  - `"claude_code_security_center_config_updated"`

    Claude Code Security Center scanning was enabled/disabled for an org.

  - `"claude_code_security_scan_cancelled"`

    In-flight Claude Code Security scans were cancelled for a project.

  - `"claude_code_security_scan_created"`

    A Claude Code Security scan was started.

  - `"claude_code_security_scan_project_member_updated"`

    A person's access to a Claude Code Security scan project was granted, changed, or revoked.

  - `"claude_code_security_scan_project_updated"`

    A Claude Code Security scan project was archived, unarchived, created, or migrated to a new product experience, or a user paused the project's scheduled scanning, unpaused it, lifted a billing pause on it, or changed the project's settings.

  - `"claude_code_security_scan_project_visibility_updated"`

    A Claude Code Security scan project was shared with the organization or made private.

  - `"claude_code_security_scan_run_updated"`

    A single Claude Code Security scan run was archived, unarchived, or resumed after a billing pause.

  - `"claude_code_security_scan_schedule_deleted"`

    A recurring scan schedule was deleted for a Claude Code Security project.

  - `"claude_code_security_scan_schedule_updated"`

    A recurring scan schedule was set or replaced for a Claude Code Security project.

  - `"claude_code_security_vulnerability_deleted"`

    A Claude Code Security vulnerability finding was permanently deleted.

  - `"claude_code_security_vulnerability_fix_session_created"`

    A Claude Code remediation session was created for a Claude Code Security vulnerability finding.

  - `"claude_code_security_vulnerability_updated"`

    A Claude Code Security vulnerability finding was dismissed, restored, marked fixed, or reopened.

  - `"claude_code_security_webhook_created"`

    A Claude Code Security outbound webhook was created.

  - `"claude_code_security_webhook_deleted"`

    A Claude Code Security outbound webhook was deleted.

  - `"claude_code_security_webhook_secret_updated"`

    The HMAC signing secret for a Claude Code Security webhook was rotated.

  - `"claude_code_security_webhook_updated"`

    A Claude Code Security outbound webhook was updated.

  - `"claude_code_team_memory_acl_updated"`

    An RBAC group was added to or removed from the Claude Code team-memory ACL.

  - `"claude_code_team_memory_updated"`

    Claude Code team memory shared with the organization was updated.

  - `"claude_code_team_onboarding_guide_updated"`

    A Claude Code team onboarding guide was created, updated, or deleted.

  - `"claude_code_usage_data_deleted"`

    All of the organization's Claude Code usage data was deleted from its usage analytics.

  - `"claude_code_user_marketplaces_updated"`

    A user's Claude Code plugin marketplace selections were updated on Anthropic servers.

  - `"claude_code_user_memory_updated"`

    A user's synced private Claude Code memory was updated or deleted on Anthropic servers.

  - `"claude_code_user_plugins_updated"`

    A user's Claude Code plugin selections — which plugins are installed and enabled — were updated on Anthropic servers.

  - `"claude_code_user_settings_updated"`

    A user's synced Claude Code settings were updated or deleted on Anthropic servers.

  - `"claude_command_created"`

    Command was created.

  - `"claude_command_deleted"`

    Command was deleted.

  - `"claude_command_replaced"`

    Command was replaced.

  - `"claude_desktop_deployment_configuration_updated"`

    An administrator created or replaced the organization's Claude Desktop deployment configuration, which tells members' desktop apps which inference provider to use and which desktop policies apply; the event records the resulting provider, status and version, which endpoint settings changed and the host names they pointed at before and after, which settings that run or read something on members' machines changed, and which non-URL provider / project / account / client settings changed -- not the configuration content.

  - `"claude_directory_case_created"`

    A member of the organization opened a case in the Claude directory, such as a request for Verified status or an appeal of a directory decision.

  - `"claude_directory_case_replied"`

    A member of the organization replied to one of the organization's open cases in the Claude directory.

  - `"claude_directory_domain_added"`

    An organization added a domain name it intends to prove it controls; this is separate from the organization's email domains.

  - `"claude_directory_domain_checked"`

    A check was made of whether an organization controls a domain name it added; this is separate from the organization's email domains.

  - `"claude_directory_domain_removed"`

    An organization removed a domain name it had added; this is separate from the organization's email domains. Also recorded when an organization adds again a domain name that it did not prove in the time allowed: the name is removed and added anew, so a `claude_directory_domain_added` record for the same name is created just after this one.

  - `"claude_enterprise_upgrade_credit_updated"`

    An organization admin cancelled, or turned back on, the monthly usage credit the organization receives for upgrading from the Team plan to the Enterprise plan, together with the recurring monthly charge that accompanies it.

  - `"claude_file_access_failed"`

    A user was denied access to a file in Claude.ai.

  - `"claude_file_deleted"`

    A file was deleted.

  - `"claude_file_exported"`

    A file was exported from Claude to an external storage destination, or a person used a Claude app to download a file from the sandbox of a chat, their own or one shared with them. Downloading several files at once is one activity. A file downloaded by its file ID is recorded as `claude_file_viewed` instead.

  - `"claude_file_imported"`

    Claude downloaded a file, or part of one, from a connector.

  - `"claude_file_text_extracted"`

    Text was extracted from a file that a user added, and the file had a Microsoft Purview sensitivity label.

  - `"claude_file_uploaded"`

    A file was uploaded.

  - `"claude_file_viewed"`

    A user viewed a file in Claude.ai.

  - `"claude_gdrive_integration_created"`

    A Google Drive integration was enabled for the organization.

  - `"claude_gdrive_integration_deleted"`

    A Google Drive integration was disabled for the organization.

  - `"claude_gdrive_integration_updated"`

    A Google Drive integration's configuration was updated.

  - `"claude_github_integration_created"`

    A GitHub integration was enabled for the organization.

  - `"claude_github_integration_deleted"`

    A GitHub integration was disabled for the organization.

  - `"claude_github_integration_updated"`

    A GitHub integration's configuration was updated.

  - `"claude_insights_attribution_setting_updated"`

    An organization admin set the organization's setting that allows Smart Reports to be opened in the rendering that attributes findings to individual, identified members (off: no member can open that rendering). Every write is recorded, so the two values are equal when the setting was written with the value it already had.

  - `"claude_insights_report_archived"`

    A Smart Report was archived, hiding it from the organization's default report list, by an organization admin or by the delegate who ran it (a member the organization allowed to run reports on a limited scope).

  - `"claude_insights_report_attribution_viewed"`

    A Smart Report was viewed or downloaded with its usage findings attributed to individual, identified members of the organization (rather than in the default rendering, which identifies no member), one session it lists was inspected from that attributed rendering, or an organization admin was shown which members one of its recommendations suggests.

  - `"claude_insights_report_deleted"`

    An archived Smart Report was permanently deleted, by an organization admin or by the delegate who ran it (a member the organization allowed to run reports on a limited scope): its document was removed; purge_confirmed says whether it was also removed from the organization's report list.

  - `"claude_insights_report_feedback_submitted"`

    Feedback was submitted on a Smart Report by an organization admin, by the delegate who ran it (a member the organization allowed to run reports on a limited scope), or by a member it was shared with. The event records which report was rated, not the ratings themselves or the member's written comment.

  - `"claude_insights_report_renamed"`

    A Smart Report was renamed, by an organization admin or by the delegate who ran it (a member the organization allowed to run reports on a limited scope).

  - `"claude_insights_report_sharing_updated"`

    An organization admin, or the delegate who ran the report (a member the organization allowed to run reports on a limited scope), changed who a Smart Report is shared with: the organization members who may open the report by link, and whether they may open the rendering that attributes findings to individual members.

  - `"claude_insights_report_template_created"`

    An organization admin saved a new Smart Reports template that reports can be started from.

  - `"claude_insights_report_template_deleted"`

    An organization admin permanently deleted one of the organization's Smart Reports templates; reports already started from it are kept.

  - `"claude_insights_report_template_updated"`

    An organization admin saved changes to one of the organization's Smart Reports templates.

  - `"claude_insights_report_triggered"`

    A Smart Report was triggered by an organization admin, or by a delegate: a member the organization allowed to run reports on a limited scope. A Smart Report is an aggregate analysis of the organization's usage over a date range, optionally scoped to one or more directory groups, to a directory attribute's values, or to product surfaces.

  - `"claude_insights_report_unarchived"`

    An archived Smart Report was restored to the organization's default report list, by an organization admin or by the delegate who ran it (a member the organization allowed to run reports on a limited scope).

  - `"claude_insights_report_viewed"`

    A Smart Report was viewed or downloaded in its default rendering, which identifies no member of the organization (viewing or downloading the rendering that attributes findings to individual members is recorded as a separate activity).

  - `"claude_insights_resource_access_updated"`

    Which directory groups, or which values of one directory attribute, a member may run Smart Reports on (the member's delegated scope) changed: an organization admin set or revoked it, or Smart Reports itself (a system actor) revoked it when the member left the organization.

  - `"claude_organization_settings_updated"`

    Organization settings were updated.

  - `"claude_plugin_archive_accessed"`

    A version archive of a member-owned plugin, containing that member's own files, was downloaded.

  - `"claude_plugin_created"`

    Plugin was created.

  - `"claude_plugin_deleted"`

    Plugin was deleted.

  - `"claude_plugin_disabled"`

    User disabled a plugin for their account.

  - `"claude_plugin_downloaded"`

    The archive of the plugin version a member was served was downloaded to install or update the plugin in one of the member's Claude apps (Claude in the browser, the Claude desktop app, Claude Code, or a cloud session). Recorded when the member explicitly installs, updates or downloads the plugin (user_action), and when a fetch creates the member's install record for the plugin — its first delivery to them, whether a background sync of a plugin distributed to them or their own first install, which then carries both records (first_delivery). A plugin the member enabled in Claude is on the feed as claude_plugin_enabled and its later delivery by a client's background sync is not recorded again; nor are re-syncs, or fetches that only display the plugin's files in the browser.

  - `"claude_plugin_enabled"`

    User enabled a plugin for their account.

  - `"claude_plugin_listed_web_request_sites_accepted"`

    The new sites in a plugin version were accepted for the organization by an admin, so Claude can reach them.

  - `"claude_plugin_replaced"`

    Plugin was replaced.

  - `"claude_plugin_security_scan_completed"`

    A security scan of a plugin completed and produced a verdict.

  - `"claude_plugin_security_scan_override_updated"`

    An administrator allowed a plugin version despite its security scan's verdict, or that allowance was revoked.

  - `"claude_plugin_served_version_updated"`

    A plugin's served version was updated: an administrator or the owner chose a version, a saved or synchronized version became the served version, or an accepted library submission was published into the plugin.

  - `"claude_plugin_updated"`

    Plugin was updated.

  - `"claude_plugin_version_created"`

    A new version of a plugin was created.

  - `"claude_project_archived"`

    A Claude project was archived.

  - `"claude_project_created"`

    A Claude project was created.

  - `"claude_project_deleted"`

    A Claude project was deleted.

  - `"claude_project_document_access_failed"`

    An attempt to access a document in a Claude project failed.

  - `"claude_project_document_bulk_deletion_audit_truncated"`

    A bulk request to delete documents from a Claude project failed with more documents requested than were individually recorded in the audit log.

  - `"claude_project_document_deleted"`

    A document was deleted from a Claude project.

  - `"claude_project_document_deletion_failed"`

    A request to delete a document from a Claude project failed.

  - `"claude_project_document_updated"`

    The content of a document in a Claude project was replaced in place.

  - `"claude_project_document_uploaded"`

    A document was uploaded to a Claude project.

  - `"claude_project_document_viewed"`

    A document in a Claude project was viewed.

  - `"claude_project_file_access_failed"`

    An attempt to access a file in a Claude project failed.

  - `"claude_project_file_bulk_deletion_audit_truncated"`

    A bulk request to delete files from a Claude project failed with more files requested than were individually recorded in the audit log.

  - `"claude_project_file_deleted"`

    A file was deleted from a Claude project.

  - `"claude_project_file_deletion_failed"`

    A request to delete a file from a Claude project failed.

  - `"claude_project_file_uploaded"`

    A file was uploaded to a Claude project.

  - `"claude_project_reported"`

    A Claude project was reported.

  - `"claude_project_sharing_updated"`

    A Claude project's sharing settings were updated.

  - `"claude_project_sync_source_created"`

    A sync source was connected to a Claude project's knowledge base.

  - `"claude_project_sync_source_deleted"`

    A sync source was disconnected from a Claude project's knowledge base.

  - `"claude_project_sync_source_updated"`

    A Claude project sync source's configuration was updated.

  - `"claude_project_tag_key_created"`

    A tag key for Claude projects, such as a cost code, was created.

  - `"claude_project_tag_key_updated"`

    A tag key for Claude projects was archived or made active again, its setting for asking for a value on new projects or for allowing or requiring the key on chats and sessions was changed, or it was switched between accepting any value and accepting only values from its list.

  - `"claude_project_tag_key_values_updated"`

    Values were added to, put back on or archived from the list of values a tag key for Claude projects accepts.

  - `"claude_project_tags_updated"`

    The tags on a Claude project were changed: a value was set or changed for some tag keys, or removed for others.

  - `"claude_project_viewed"`

    A Claude project was viewed.

  - `"claude_published_artifact_deleted"`

    A published artifact was deleted or unpublished — by its creator, by an organization admin, through the Compliance API, or by Anthropic (for example, when it was removed for a policy violation); one artifact can have more than one of these activities, such as when its deletion is retried.

  - `"claude_published_artifact_restored"`

    A published artifact that Anthropic had unpublished was made available again by Anthropic, reversing any `claude_published_artifact_deleted` activity recorded for it.

  - `"claude_pubsec_identity_configured"`

    SAML IdP configuration updated for a public sector organization.

  - `"claude_security_access_token_created"`

    A user created a personal access token for the Claude Security API.

  - `"claude_security_access_token_revoked"`

    A user revoked one of their personal access tokens for the Claude Security API. Some revocations are not recorded, such as those made outside Claude Security.

  - `"claude_security_finding_deleted"`

    A Claude Security finding was permanently deleted by a user.

  - `"claude_security_finding_updated"`

    A Claude Security finding was resolved or reopened by a user, or by an automated Claude Security process (a system actor whose service field names the process).

  - `"claude_security_knowledge_document_created"`

    A knowledge document was created in a Claude Security scan project.

  - `"claude_security_knowledge_document_deleted"`

    A knowledge document was deleted from a Claude Security scan project.

  - `"claude_security_knowledge_document_updated"`

    A Claude Security scan project's knowledge document, such as its threat model, was changed.

  - `"claude_security_knowledge_document_version_restored"`

    An earlier version of a Claude Security scan project's knowledge document, such as its threat model, was written back as the document's newest version.

  - `"claude_security_scan_project_asset_added"`

    A repository was added to a Claude Security scan project.

  - `"claude_security_scan_project_asset_removed"`

    A repository was removed from a Claude Security scan project.

  - `"claude_security_scan_project_asset_updated"`

    A repository's scan settings, such as its branch or directories, were changed in a Claude Security scan project.

  - `"claude_security_scan_project_ownership_transferred"`

    Ownership of a Claude Security scan project was transferred to a member of the organization.

  - `"claude_skill_auto_disabled"`

    A skill that had been turned on for a member automatically was turned off for them automatically, not by the member; reason says why.

  - `"claude_skill_auto_enabled"`

    A skill was turned on for a member automatically, not by the member; trigger gives the cause, such as another member sharing an eligible skill with them.

  - `"claude_skill_created"`

    Skill was created.

    For a skill that works as a plugin, claude_plugin_created is recorded
    instead.

  - `"claude_skill_deleted"`

    Skill was deleted.

    For a skill that works as a plugin, claude_plugin_deleted is recorded
    instead.

  - `"claude_skill_disabled"`

    User disabled a skill for their account.

    For a skill that works as a plugin, claude_plugin_disabled is recorded
    instead.

  - `"claude_skill_downloaded"`

    A member explicitly downloaded a skill's files to their device: the Download action in Claude, a single file saved from the skill viewer, or an install they asked one of their Claude apps for. Background syncs to the Claude apps, viewing a skill in the app and services reading a skill on the member's behalf are not recorded.

  - `"claude_skill_enabled"`

    User enabled a skill for their account.

    For a skill that works as a plugin, claude_plugin_enabled is recorded
    instead.

  - `"claude_skill_replaced"`

    Skill was replaced.

    For a skill that works as a plugin, claude_plugin_version_created is
    recorded instead.

  - `"claude_skill_security_scan_completed"`

    A security scan of a skill completed and produced a verdict.

    For a skill that works as a plugin, claude_plugin_security_scan_completed
    is recorded instead.

  - `"claude_skill_security_scan_override_updated"`

    An administrator allowed a skill version despite its security scan's verdict, or that allowance was revoked.

    For a skill that works as a plugin,
    claude_plugin_security_scan_override_updated is recorded instead.

  - `"claude_skill_served_version_updated"`

    A skill's served version, the version that members get, was updated: an administrator or the owner chose a version, a saved version became the served version, or an accepted library submission was published into the skill. A new version that is served as soon as it is saved may appear only as claude_skill_version_created.

    For a skill that works as a plugin, claude_plugin_served_version_updated is
    recorded instead.

  - `"claude_skill_version_created"`

    A new version of a skill was created.

    For a skill that works as a plugin, claude_plugin_version_created is
    recorded instead.

  - `"claude_survey_closed"`

    An organization admin closed an in-app survey before its end date, ending the collection of responses; a survey that reaches its end date records no event.

  - `"claude_survey_created"`

    An organization admin launched an in-app survey to its chosen audience, opening it immediately or at a scheduled start time.

  - `"claude_survey_deleted"`

    An organization admin permanently deleted a closed in-app survey together with every response collected for it.

  - `"claude_survey_response_submitted"`

    A member submitted their response to an in-app survey run by their organization; the record omits the response content, and a retried submission can produce more than one record for the same response.

  - `"claude_survey_responses_exported"`

    An organization admin downloaded a survey's responses as a CSV file, one row per response with the member's email address (blank if it is no longer available, for example because they left the organization), the groups, department and cost center they were invited through, the product they answered in, the submission time, and their answers.

  - `"claude_user_role_updated"`

    A user's role within the organization was changed, or the user was added to or removed from the organization.

  - `"claude_user_seat_tier_updated"`

    An organization member's seat tier was changed. A null `previous_seat_tier` means the member previously had no seat assigned; a null `current_seat_tier` means the seat was removed.

  - `"claude_user_settings_updated"`

    User updated their personal settings. Only changes to `account_advisor_memory_enabled`, `analysis_tool_enabled`, `artifacts_enabled`, `claude_code_pr_steward_enabled`, `claude_code_pr_steward_instructions`, `claude_code_workflows_enabled`, `cli_op_permissions_enabled`, `conversation_preferences`, `cowork_global_instructions`, `enabled_saffron` (memory, when saved for one organization), `google_calendar_integration_enabled`, `mcp_tools_enabled`, `past_chat_search_enabled` (when saved for one organization) and `web_search_enabled` are recorded; older events may also list other settings. The `previous_value` and `current_value` of `mcp_tools_enabled` can be null or absent, and are always null when `organization_id` is null.

  - `"cli_plugin_exec_policy_updated"`

    Admin set or cleared the per-op permission ceiling for a plugin CLI.

  - `"compliance_api_accessed"`

    Logging event auto-generated for each compliance API request.

  - `"compliance_review_case_responded"`

    A customer's response closed a review case through the Compliance API.

  - `"cowork_session_updated"`

    A Cowork session was updated.

  - `"design_project_artifact_published"`

    A Claude Design project's content was published as a claude.ai artifact, making a snapshot of one of its files viewable outside the project's sharing settings.

  - `"design_project_created"`

    A Claude Design project was created.

  - `"design_project_deleted"`

    A Claude Design project was deleted.

  - `"design_project_member_added"`

    A member was granted access to a Claude Design project.

  - `"design_project_member_removed"`

    A member's access to a Claude Design project was revoked.

  - `"design_project_member_role_updated"`

    A Claude Design project member's role was changed.

  - `"design_project_published"`

    A Claude Design template or design system was published, making it discoverable by everyone in its organization.

  - `"design_project_sharing_updated"`

    A Claude Design project's link-sharing settings were changed — who the project's link works for, and what people opening it through the link may do. Access granted to individual members is reported separately (see design_project_member_added).

  - `"design_project_statement_accepted"`

    A member at a HIPAA organization chose to move Claude Design projects to claude.ai artifacts after being shown a statement about the move.

  - `"design_project_unpublished"`

    A Claude Design template or design system was unpublished, removing it from its organization's shared gallery.

  - `"design_project_updated"`

    A Claude Design project's metadata was updated.

  - `"design_project_version_restored"`

    A Claude Design project's working tree was rolled back to a previously saved version, replacing its current files with that version's files.

  - `"design_project_viewed"`

    A Claude Design project's content was read. The surface field records which kind of read — a project open, a full-content read, a single-file read, a saved-version read, or an export request. The actor is the reader.

    This activity type is retired: project content reads are no longer
    recorded. Events of this type may still appear in feeds for reads that
    occurred while it was active.

  - `"design_systems_migration_started"`

    A member started a migration run that publishes Claude Design projects, of the types listed in project_types, as claude.ai artifacts.

  - `"design_systems_migration_stop_requested"`

    A member asked to stop a migration of Claude Design projects to claude.ai artifacts before it ended: from then on the migration starts publishing no further projects and does not interrupt any it is already publishing. Only an accepted request is recorded, and at most one for each migration.

  - `"desktop_extension_allowlisted"`

    A desktop extension was added to an org's allowlist.

  - `"desktop_extension_blocklisted"`

    A desktop extension was added to the global blocklist.

  - `"desktop_extension_deleted"`

    A desktop extension was deleted, either globally by an admin or org-scoped by an org owner.

  - `"desktop_extension_removed_from_allowlist"`

    A desktop extension was removed from an org's allowlist.

  - `"desktop_extension_unblocked"`

    A desktop extension was removed from the global blocklist.

  - `"desktop_extension_uploaded"`

    A desktop extension was uploaded, either globally by an admin or org-scoped by an org owner.

  - `"desktop_extension_version_uploaded"`

    A new version of an existing org-owned desktop extension was uploaded.

  - `"domain_claim_cancelled"`

    A pending domain claim was cancelled before it took effect, so the personal accounts on the claimed domains will no longer be migrated or deactivated at its deadline.

  - `"domain_claim_deadline_updated"`

    The migration deadline of a pending domain claim was moved to a later or an earlier date by Anthropic staff or an automated process.

  - `"domain_claim_initiated"`

    Domain capture claim initiated over personal accounts on verified domains.

  - `"end_user_invite_requested"`

    Non-admin member submitted an invite request for a new org member.

  - `"environment_archived"`

    An environment was archived.

  - `"environment_created"`

    An environment was created.

  - `"environment_deleted"`

    An environment was deleted.

  - `"environment_token_minted"`

    An environment access token, which the Claude Console calls an environment key, was generated.

  - `"environment_token_revoked"`

    An environment access token, which the Claude Console calls an environment key, was revoked.

  - `"environment_updated"`

    An environment was updated.

  - `"extra_usage_billing_enabled"`

    Usage credit billing was enabled for an organization.

  - `"extra_usage_credit_granted"`

    A promotional usage credit grant was claimed.

  - `"extra_usage_spend_limit_created"`

    Usage credit spend limit was created.

  - `"extra_usage_spend_limit_deleted"`

    Usage credit spend limit was deleted.

  - `"extra_usage_spend_limit_increase_request_approved"`

    A usage credit spend limit increase request was approved.

  - `"extra_usage_spend_limit_increase_request_denied"`

    A usage credit spend limit increase request was denied.

  - `"extra_usage_spend_limit_updated"`

    Usage credit spend limit was updated.

  - `"ghe_configuration_created"`

    Admin created a GHE configuration.

  - `"ghe_configuration_deleted"`

    Admin deleted a GHE configuration.

  - `"ghe_configuration_updated"`

    Admin updated a GHE configuration. Previous/new field pairs are recorded only for settings that changed in the update; secret credentials are never recorded, only whether they were replaced.

  - `"ghe_user_connected"`

    User connected to a GHE instance.

  - `"ghe_user_disconnected"`

    User disconnected from a GHE instance.

  - `"ghe_webhook_signature_invalid"`

    Webhook signature validation failed.

  - `"github_app_installation_linked"`

    An installation of the Claude GitHub App or the Claude Approvals GitHub App (a GitHub organization or user account where the App is installed) was linked to the organization, letting the organization's Claude Code features act on that GitHub account's repositories through it.

  - `"github_app_installation_unlinked"`

    An installation of the Claude GitHub App or the Claude Approvals GitHub App was unlinked from the organization, so the organization's Claude Code features can no longer act on that GitHub account's repositories through it.

  - `"github_app_link_allowlist_updated"`

    The organization's allowlist of GitHub accounts for the Claude GitHub App was turned on or off, or the accounts on it were changed.

  - `"github_token_import"`

    A user attempted to import a personal GitHub access token for use with Claude Code. The `result` field indicates the outcome of the import (imported, rejected, or failed).

  - `"gitlab_configuration_created"`

    An organization admin created a self-managed GitLab configuration for syncing plugin marketplaces.

  - `"gitlab_configuration_deleted"`

    An organization admin deleted a self-managed GitLab configuration.

  - `"gitlab_configuration_updated"`

    An organization admin updated a self-managed GitLab configuration. Previous/new field pairs are recorded only for settings that changed in the update; secret credentials are never recorded, only whether they were replaced.

  - `"group_created"`

    A group was created (RBAC admin or SCIM provisioning).

  - `"group_deleted"`

    A group was deleted (RBAC admin or SCIM provisioning).

  - `"group_list_viewed"`

    Admin viewed the list of RBAC groups.

  - `"group_member_added"`

    One or more members were added to a group.

  - `"group_member_addition_failed"`

    A request to add members to a group failed. Some of the requested members may have been added before the failure.

  - `"group_member_list_viewed"`

    Admin viewed the members of an RBAC group.

  - `"group_member_removal_failed"`

    A request to remove members from a group failed. Some of the requested members may have been removed before the failure.

  - `"group_member_removed"`

    One or more members were removed from a group.

  - `"group_project_shares_revoked"`

    An RBAC group's project shares in one organization were revoked in bulk.

  - `"group_skill_shares_revoked"`

    An RBAC group's skill shares in one organization were revoked in bulk.

  - `"group_updated"`

    A group was updated (RBAC admin or SCIM provisioning).

  - `"group_viewed"`

    A group was viewed.

  - `"group_visibility_updated"`

    An RBAC group's visibility policy was updated.

  - `"inference_hooks_circuit_breaker_tripped"`

    The organization's Inference hooks circuit breaker tripped automatically: calls to the organization's Inference hooks endpoint crossed a failure threshold, and inspection was suspended to protect live traffic. While tripped, requests are handled according to the organization's failure handling setting — allowed through uninspected (fail open) or rejected (fail closed) — and no per-request Inference hooks activities are recorded. Inspection turns back on by itself once the organization's Inference hooks endpoint returns a valid allow or deny answer to Anthropic's test request again, at least 3 minutes after the trip. An administrator can also end the tripped state by re-enabling Inference hooks inspection. If an administrator saves the Inference hooks settings after the trip (even without changing anything) or generates a new signing secret, inspection no longer turns back on by itself and stays off until an administrator re-enables it.

  - `"inference_hooks_config_deleted"`

    Inference hooks configuration was removed for the organization.

  - `"inference_hooks_config_updated"`

    Inference hooks configuration was created or updated for the organization.

  - `"inference_hooks_request_denied"`

    Inference hooks inspection denied a request. The request was blocked.

  - `"inference_hooks_request_failed_open"`

    A request proceeded without Inference hooks inspection because a verdict could not be obtained and the organization's Inference hooks configuration is set to fail open.

  - `"inference_hooks_signing_secret_generated"`

    A request signing secret was generated for the organization's Inference hooks configuration.

  - `"integration_user_connected"`

    User connected to an integration.

  - `"integration_user_disconnected"`

    User disconnected from an integration.

  - `"invoice_collection_method_updated"`

    Invoice collection method was changed.

  - `"lti_launch_initiated"`

    LTI launch was initiated.

  - `"lti_launch_success"`

    LTI launch completed successfully.

  - `"lti_platform_created"`

    Anthropic staff created an LTI platform integration on behalf of an org.

  - `"lti_platform_updated"`

    Anthropic staff updated an LTI platform integration on behalf of an org.

  - `"magic_link_login_failed"`

    A magic link sign-in attempt failed.

  - `"magic_link_login_initiated"`

    A user requested a magic link sign-in email.

  - `"magic_link_login_succeeded"`

    A user successfully signed in with a magic link email.

  - `"managed_organization_setup_completed"`

    Managed (AWS Marketplace) organization setup was completed.

  - `"marketplace_created"`

    Admin created an organization marketplace.

  - `"marketplace_deleted"`

    Admin deleted an organization marketplace.

  - `"marketplace_manager_role_assigned"`

    Admin allowed an RBAC custom role to manage an organization plugin marketplace.

  - `"marketplace_manager_role_unassigned"`

    Admin stopped an RBAC custom role from managing an organization plugin marketplace.

  - `"marketplace_updated"`

    Admin updated an organization marketplace.

  - `"marketplace_webhook_deleted"`

    Admin removed the GitHub push webhook for a marketplace.

  - `"marketplace_webhook_provisioned"`

    Admin provisioned a GitHub push webhook for a marketplace.

  - `"mcp_directory_server_created"`

    The organization created a draft MCP directory listing.

  - `"mcp_directory_server_deleted"`

    The organization deleted its MCP directory listing.

  - `"mcp_directory_server_published"`

    The organization published its approved MCP directory listing.

  - `"mcp_directory_server_updated"`

    The organization changed its MCP directory listing.

  - `"mcp_server_created"`

    An MCP server was added to the organization.

  - `"mcp_server_deleted"`

    An MCP server was removed from the organization.

  - `"mcp_server_managed_auth_issuer_registered"`

    An administrator asked an MCP server's authorization server to trust an identity issuer for the organization's enterprise managed authorization (auto-connect); the event is recorded whether the server accepted the request, refused it or gave no clear answer. Most attempts that ended before Claude tried to send the request, for example because the administrator declined at the authorization server's sign-in page, are not recorded, and rarely an attempt that got further may also go unrecorded.

  - `"mcp_server_managed_auth_token_exchanged"`

    A user attempted to obtain an access token for an MCP server via enterprise managed authorization (auto-connect). This event reports the outcomes of attempted token exchanges. Repeated failures with the same cause may be reported once until the cause changes, and requests refused before a token exchange is attempted are not reported, except the "connector_scope_not_granted" and "identity_assertion_refused" failures described under error_type.

  - `"mcp_server_managed_auth_updated"`

    An MCP server's enterprise managed authorization (auto-connect) settings were set, changed, or cleared, including when they were supplied while the server was being added or edited. Fields without a "previous_" prefix describe the settings after the change and are null when the server has no managed authorization settings afterwards; "previous_" fields describe the settings before the change and are null when the server had none before (always the case for a newly added server).

  - `"mcp_server_updated"`

    An MCP server's configuration was updated.

  - `"mcp_tool_policy_updated"`

    The permission restriction for an MCP tool was set or cleared.

  - `"meeting_assistant_access_failed"`

    A request to start or stop the Claude Meetings assistant was refused.

  - `"meeting_assistant_started"`

    The Claude Meetings assistant was started for a meeting on a member's behalf, to join as a separate participant and write its notes to a Claude project.

  - `"meeting_assistant_stopped"`

    The Claude Meetings assistant was stopped by a member or by the service.

  - `"meeting_assistant_updated"`

    The Claude Meetings assistant joined a meeting, did not join it or left it, was asked to pause or resume, or was told whether to treat an external guest as a colleague in the meeting.

  - `"meeting_notes_distributed"`

    The Claude Meetings assistant's notes of a meeting were distributed after the meeting, or could not be.

  - `"meeting_trusted_guest_added"`

    A member added an external guest to their list of trusted guests for meetings.

  - `"meeting_trusted_guest_removed"`

    A member removed an external guest from their list of trusted guests for meetings.

  - `"org_analytics_api_capability_updated"`

    Organization analytics_api capability was enabled or disabled.

  - `"org_ban_appeal_submitted"`

    A member asked Anthropic to review a ban on the organization.

  - `"org_bulk_delete_initiated"`

    Organization bulk deletion was initiated.

  - `"org_capability_grant_added"`

    A capability grant was added to a workspace, a role, or a cloud account linked in the Verification Portal.

  - `"org_capability_grant_removed"`

    A capability grant was removed from a workspace, a role, or a cloud account linked in the Verification Portal.

  - `"org_chat_cowork_unified_disabled"`

    The organization's setting for the unified Chat and Cowork experience was turned off.

  - `"org_chat_cowork_unified_enabled"`

    The organization's setting for the unified Chat and Cowork experience was turned on.

  - `"org_claude_code_data_sharing_disabled"`

    Organization Claude Code data sharing was disabled.

  - `"org_claude_code_data_sharing_enabled"`

    Organization Claude Code data sharing was enabled.

  - `"org_claude_code_desktop_disabled"`

    Organization Claude Code Desktop was disabled.

  - `"org_claude_code_desktop_enabled"`

    Organization Claude Code Desktop was enabled.

  - `"org_claude_code_managed_settings_assignment_deactivated"`

    A group with an assigned Claude Code managed-settings profile was deleted, so the profile no longer applies through that group.

  - `"org_claude_code_managed_settings_assignments_updated"`

    The organization's Claude Code group-based managed-settings assignment list was replaced: the ranked mapping of user groups to settings profiles, and the optional catch-all profile for users in no listed group.

  - `"org_claude_code_managed_settings_mode_updated"`

    The organization's Claude Code managed-settings serving mode was switched between the single organization-wide settings document and group-based profiles.

  - `"org_claude_code_managed_settings_profile_created"`

    A Claude Code managed-settings profile was created for the organization. Profile contents are referenced by identifier and version; the settings document itself is not part of the activity record.

  - `"org_claude_code_managed_settings_profile_deleted"`

    A Claude Code managed-settings profile was deleted.

  - `"org_claude_code_managed_settings_profile_updated"`

    A Claude Code managed-settings profile was updated (renamed, or its settings document replaced). Profile contents are referenced by identifier and version; the settings document itself is not part of the activity record.

  - `"org_claude_code_zero_data_retention_disabled"`

    A primary owner disabled zero data retention for Claude Code, so Claude Code content is retained according to the organization's data retention settings.

  - `"org_compliance_api_settings_updated"`

    Organization compliance API settings were updated.

  - `"org_connector_domain_guard_updated"`

    Enterprise admin changed whether connectors are restricted to verified domains.

  - `"org_cowork_act_without_asking_mode_disabled"`

    The "Act without asking" mode in Cowork was disabled for the organization, so members can no longer let Claude act without asking for approval.

  - `"org_cowork_act_without_asking_mode_enabled"`

    The "Act without asking" mode in Cowork was enabled for the organization, allowing members to let Claude act without asking for approval.

  - `"org_cowork_agent_disabled"`

    Organization Cowork Agent was disabled.

  - `"org_cowork_agent_enabled"`

    Organization Cowork Agent was enabled.

  - `"org_cowork_auto_mode_disabled"`

    The "Auto" permission mode in Cowork was disabled for the organization, so members can no longer let Claude approve its own actions after a safety check.

  - `"org_cowork_auto_mode_enabled"`

    The "Auto" permission mode in Cowork was enabled for the organization, allowing members to let Claude approve its own actions after a safety check.

  - `"org_cowork_browser_pane_disabled"`

    The in-app browser in Cowork was disabled for the organization, so Claude can no longer open or use websites in a browser pane during members' Cowork sessions.

  - `"org_cowork_browser_pane_enabled"`

    The in-app browser in Cowork was enabled for the organization, letting Claude open and use websites in a browser pane during members' Cowork sessions.

  - `"org_cowork_disabled"`

    Organization cowork was disabled.

  - `"org_cowork_enabled"`

    Organization cowork was enabled.

  - `"org_cowork_mcp_always_allow_disabled"`

    The "Always allow" option for connector tools in Cowork was disabled for the organization, so each use of a connector tool that can make changes requires approval. Read-only connector tools are not affected by this setting.

  - `"org_cowork_mcp_always_allow_enabled"`

    The "Always allow" option for connector tools in Cowork was enabled for the organization, letting members approve a connector tool that can make changes once and allow its later uses automatically. Read-only connector tools are not affected by this setting.

  - `"org_cowork_otlp_settings_updated"`

    The organization's Cowork OpenTelemetry monitoring export settings were updated.

  - `"org_cowork_remote_disabled"`

    Running Cowork in the cloud was disabled for the organization, so members can no longer run Cowork sessions in Anthropic-hosted remote environments.

  - `"org_cowork_remote_enabled"`

    Running Cowork in the cloud was enabled for the organization, allowing members to run Cowork sessions in Anthropic-hosted remote environments.

  - `"org_creation_blocked"`

    Organization creation was blocked.

  - `"org_data_export_accessed"`

    Organization data export file was accessed/downloaded via signed URL.

  - `"org_data_export_completed"`

    Organization data export was completed.

  - `"org_data_export_started"`

    Organization data export was started.

  - `"org_data_residency_updated"`

    The organization's inference data residency settings were updated.

  - `"org_deleted_via_bulk"`

    Organization was deleted via bulk operation.

  - `"org_deletion_requested"`

    Organization deletion was requested.

  - `"org_directory_resync_completed"`

    Organization directory resync completed successfully.

  - `"org_directory_resync_failed"`

    Organization directory resync failed.

  - `"org_directory_resync_started"`

    Organization directory resync was started asynchronously.

  - `"org_directory_sync_activated"`

    Organization directory sync was activated.

  - `"org_directory_sync_add_initiated"`

    Organization directory sync setup was initiated.

  - `"org_directory_sync_deleted"`

    Organization directory sync was deleted.

  - `"org_discoverability_disabled"`

    Admin disabled organization discoverability.

  - `"org_discoverability_enabled"`

    Admin enabled organization discoverability.

  - `"org_discoverability_settings_updated"`

    Admin updated organization discoverability settings.

  - `"org_domain_add_initiated"`

    Organization domain verification was initiated.

  - `"org_domain_removed"`

    Organization domain was removed.

  - `"org_domain_sso_enforcement_updated"`

    A verified domain's single sign-on requirement changed, per surface.

  - `"org_domain_sso_routing_updated"`

    A verified domain's single sign-on routing was saved or changed. Lists the identity provider connections the domain's users sign in through before and after; the two lists are the same when a save changed nothing.

  - `"org_domain_verified"`

    Organization domain was verified.

  - `"org_entra_tenant_linked"`

    A Microsoft Entra tenant was linked to the organization.

  - `"org_entra_tenant_unlinked"`

    A Microsoft Entra tenant was unlinked from the organization.

  - `"org_external_key_created"`

    A CMEK external key config was created.

  - `"org_external_key_deleted"`

    A CMEK external key config was deleted.

  - `"org_external_key_updated"`

    A CMEK external key config was updated.

  - `"org_external_key_validated"`

    A CMEK external key config was validated against the customer's KMS.

  - `"org_external_storage_activated"`

    An organization activated its External Storage after the storage passed verification.

  - `"org_external_storage_created"`

    An organization registered a storage bucket it owns as External Storage.

  - `"org_external_storage_deleted"`

    An organization deleted its External Storage.

  - `"org_external_storage_draining"`

    External Storage began draining: the workspace update or archive that detached it left no workspace using it. Once that detach takes effect, no new data goes to the storage's bucket; the data already in the bucket is kept until it expires.

  - `"org_external_storage_updated"`

    An organization updated its External Storage.

  - `"org_hipaa_artifacts_terms_accepted"`

    An owner of the organization accepted the terms for using artifacts with the HIPAA configuration enabled.

  - `"org_hipaa_claude_code_cowork_restrictions_deferred"`

    The HIPAA configuration for Claude Code (local mode) and Cowork (local mode) was left off for the organization when the configuration launched, and stays off until it is applied.

  - `"org_hipaa_claude_code_cowork_restrictions_enabled"`

    The HIPAA configuration was applied to Claude Code (local mode) and Cowork (local mode) for the organization.

  - `"org_hipaa_full_configuration_enabled"`

    The unified HIPAA configuration, which extends the HIPAA configuration to unified Claude, Claude Code cloud sessions and other cloud features, was enabled for the organization.

  - `"org_hipaa_self_serve_enabled"`

    A primary owner accepted the Business Associate Agreement and enabled the HIPAA configuration for the organization through the self-serve flow.

  - `"org_idp_connection_created"`

    An identity provider connection was added to the parent organization.

  - `"org_idp_connection_deleted"`

    An identity provider connection was removed from the parent organization, along with the settings that referenced it.

  - `"org_idp_connection_updated"`

    An identity provider connection's settings were changed.

  - `"org_invite_link_disabled"`

    Organization invite link was disabled.

  - `"org_invite_link_generated"`

    Organization invite link was generated.

  - `"org_invite_link_regenerated"`

    Organization invite link was regenerated (previous link invalidated).

  - `"org_invite_viewed"`

    An organization invite was viewed.

  - `"org_invites_listed"`

    Organization invites were listed.

  - `"org_ip_restriction_created"`

    Organization IP restriction was created.

  - `"org_ip_restriction_deleted"`

    Organization IP restriction was deleted.

  - `"org_ip_restriction_updated"`

    Organization IP restriction was updated.

  - `"org_join_proposal_decided"`

    Approve or reject decision on a parent-org join proposal.

  - `"org_join_request_approved"`

    Admin approved a join request.

  - `"org_join_request_created"`

    User requested to join an organization.

  - `"org_join_request_dismissed"`

    Admin dismissed a join request.

  - `"org_join_request_instant_approved"`

    Join request was instantly approved.

  - `"org_join_requests_bulk_dismissed"`

    Admin bulk-dismissed join requests.

  - `"org_library_submission_created"`

    A member submitted one of their own skills or plugins for publication into the organization library.

  - `"org_library_submission_resolved"`

    A member's submission of a skill or plugin to the organization library was accepted or denied, or an accepted one finished publishing.

  - `"org_library_submission_withdrawn"`

    A pending submission to the organization library was withdrawn before any reviewer decided on it.

  - `"org_magic_link_second_factor_toggled"`

    Organization magic link second factor was toggled.

  - `"org_member_avatar_removed"`

    An administrator removed another member's profile picture.

  - `"org_member_invites_disabled"`

    Admin disabled member invites for the organization.

  - `"org_member_invites_enabled"`

    Admin enabled member invites for the organization.

  - `"org_members_exported"`

    Organization members list was exported as CSV.

  - `"org_model_default_updated"`

    An organization or role default model setting was changed by an administrator.

  - `"org_model_low_agentic_mode_updated"`

    An administrator turned efficient mode for unified Chat and Cowork on or off for an organization or a role.

  - `"org_model_router_updated"`

    An administrator turned the model router for unified Chat and Cowork on or off for an organization or a role.

  - `"org_office_agents_otlp_settings_updated"`

    The organization's Office agents OpenTelemetry monitoring export settings were updated.

  - `"org_parent_join_proposal_created"`

    Organization parent join proposal was created.

  - `"org_parent_search_performed"`

    Organization parent search was performed.

  - `"org_product_data_deletion_requested"`

    Deletion of a product's data for all members of the organization was requested.

  - `"org_purview_sensitivity_label_updated"`

    A Microsoft Purview sensitivity label was added to or removed from the organization's list of blocked labels.

  - `"org_security_control_attestation_updated"`

    The organization's attestation for a security control was recorded, changed, renewed or cleared by an administrator, or was ended automatically.

  - `"org_sso_add_initiated"`

    Organization SSO setup was initiated.

  - `"org_sso_connection_activated"`

    Organization SSO connection was activated.

  - `"org_sso_connection_deactivated"`

    Organization SSO connection was deactivated.

  - `"org_sso_connection_deleted"`

    Organization SSO connection was deleted.

  - `"org_sso_group_role_mappings_updated"`

    Organization SSO group role mappings were updated.

  - `"org_sso_provisioning_mode_changed"`

    Organization SSO provisioning mode was changed.

  - `"org_sso_scim_welcome_email_toggled"`

    Organization SCIM-provisioned welcome email was toggled.

  - `"org_sso_seat_tier_assignment_toggled"`

    Organization SSO seat tier assignment was toggled.

  - `"org_sso_seat_tier_mappings_updated"`

    Organization SSO seat tier mappings were updated.

  - `"org_sso_toggled"`

    Organization SSO was toggled on or off.

  - `"org_sync_deleting_synchronized_files_started"`

    Organization started deleting synchronized files.

  - `"org_sync_synchronized_files_deleted"`

    Organization synchronized files were deleted.

  - `"org_taint_added"`

    A compliance marker (taint) was added to an organization, for example the marker that records its HIPAA configuration.

  - `"org_taint_removed"`

    A compliance marker (taint) was removed from an organization.

  - `"org_user_deleted"`

    User was removed from organization.

  - `"org_user_invite_accepted"`

    Organization user invite was accepted.

  - `"org_user_invite_deleted"`

    Organization user invite was deleted.

  - `"org_user_invite_re_sent"`

    Organization user invite was re-sent.

  - `"org_user_invite_rejected"`

    Organization user invite was rejected.

  - `"org_user_invite_sent"`

    Organization user invite was sent.

  - `"org_user_left"`

    User removed themselves from organization.

  - `"org_user_shares_retained"`

    A member left or was removed from the organization while projects, skills, plugins, or chats they had shared were still shared, and those shares were kept.

  - `"org_user_trusted_devices_revoked"`

    An organization admin revoked a member's trusted devices and signed the member out of all active sessions.

  - `"org_user_viewed"`

    An organization user was viewed.

  - `"org_users_listed"`

    Organization users were listed.

  - `"org_warning_appeal_submitted"`

    A member sent Anthropic a request to review a usage policy warning.

  - `"org_work_across_apps_disabled"`

    The organization's "Let Claude work across apps" setting was turned off.

  - `"org_work_across_apps_enabled"`

    The organization's "Let Claude work across apps" setting was turned on.

  - `"org_workspace_policy_updated"`

    An organization updated its Workspace Policy. Each member is included only when the organization is enabled for it.

  - `"organization_address_updated"`

    The organization's billing or shipping address was updated.

  - `"organization_icon_deleted"`

    Organization's custom icon deleted.

  - `"organization_icon_updated"`

    Organization's custom icon uploaded or replaced.

  - `"owned_projects_access_restored"`

    Access to owned projects was restored.

  - `"parent_organization_centralized_management_enrolled"`

    A parent organization was enrolled in centralized management.

  - `"parent_organization_centralized_management_organization_updated"`

    An organization's approval of its parent organization's Centralized Management setup changed, or its administrators were reminded to approve.

  - `"parent_organization_centralized_management_setup_updated"`

    The Centralized Management setup of a parent organization changed: it was started or abandoned, its proposed administrators changed, its remaining organizations were force approved, or it completed.

  - `"parent_organization_centralized_management_unenrolled"`

    A parent organization was unenrolled from centralized management.

  - `"parent_organization_child_attached"`

    An organization was attached to a parent organization.

  - `"parent_organization_child_detached"`

    An organization was detached from its parent organization.

  - `"parent_organization_member_removed"`

    A parent-organization admin role was removed from a user.

  - `"parent_organization_member_updated"`

    A parent-organization admin role was granted or changed for a user.

  - `"parent_organization_settings_updated"`

    Parent organization settings were updated.

  - `"payment_method_removed"`

    A saved payment method was removed from the organization.

  - `"payment_method_updated"`

    The organization's default payment method was updated.

  - `"pending_share_created"`

    A pending share of a project or skill was created for an email address that is not yet an organization member.

  - `"pending_share_revoked"`

    A pending share of a project or skill was revoked before the invitee joined the organization.

  - `"phone_code_sent"`

    User requested a phone verification code.

  - `"phone_code_verified"`

    User successfully verified their phone code.

  - `"platform_agent_archived"`

    An agent was archived on the API platform.

  - `"platform_agent_created"`

    An agent was created on the API platform.

  - `"platform_agent_deleted"`

    An agent was deleted from the API platform.

  - `"platform_agent_deployment_archived"`

    An agent deployment was archived on the API platform.

  - `"platform_agent_deployment_created"`

    An agent deployment was created on the API platform.

  - `"platform_agent_deployment_deleted"`

    An agent deployment was deleted from the API platform.

  - `"platform_agent_deployment_paused"`

    An agent deployment was paused on the API platform.

  - `"platform_agent_deployment_run_triggered"`

    An agent deployment was run on demand on the API platform.

  - `"platform_agent_deployment_unpaused"`

    An agent deployment was resumed on the API platform.

  - `"platform_agent_deployment_updated"`

    An agent deployment was updated on the API platform.

  - `"platform_agent_session_archived"`

    An agent session was archived on the API platform.

  - `"platform_agent_session_created"`

    An agent session was created on the API platform.

  - `"platform_agent_session_deleted"`

    An agent session was deleted from the API platform.

  - `"platform_agent_session_resource_added"`

    A resource was attached to an agent session.

  - `"platform_agent_session_resource_deleted"`

    A resource attached to an agent session was removed.

  - `"platform_agent_session_resource_updated"`

    A resource attached to an agent session was updated.

  - `"platform_agent_session_thread_archived"`

    A thread within an agent session was archived.

  - `"platform_agent_session_updated"`

    An agent session was updated on the API platform.

  - `"platform_agent_updated"`

    An agent was updated on the API platform.

  - `"platform_api_key_created"`

    An API key was created.

  - `"platform_api_key_updated"`

    An API key was updated.

  - `"platform_app_attest_authentication"`

    An attested mobile device attempted to exchange an Apple App Attest assertion for Anthropic API credentials.

  - `"platform_billing_upgraded_to_prepaid"`

    The organization's API billing was upgraded to the prepaid plan.

  - `"platform_clearance_workspace_grant_request_cleared"`

    A workspace's clearance grant request was removed.

  - `"platform_clearance_workspace_grant_request_set"`

    A workspace's clearance grant request was created or updated.

  - `"platform_clearance_workspace_program_request_cleared"`

    A workspace's clearance program assignment was removed.

  - `"platform_clearance_workspace_program_request_set"`

    A workspace's clearance program assignment was created or updated.

  - `"platform_cost_report_viewed"`

    The cost report was viewed.

  - `"platform_dream_archived"`

    A Dream (asynchronous memory-consolidation job) was archived.

  - `"platform_dream_cancelled"`

    A Dream (asynchronous memory-consolidation job) was cancelled before it completed.

  - `"platform_dream_created"`

    A Dream (asynchronous memory-consolidation job) was created.

  - `"platform_federated_authentication"`

    A federated workload identity attempted to exchange an OIDC token for Anthropic API credentials, or an OAuth app attempted to authenticate with a token from its identity provider.

  - `"platform_federation_issuer_archived"`

    An OIDC federation issuer was archived.

  - `"platform_federation_issuer_created"`

    An OIDC federation issuer was created, registering an external identity provider that federation rules can trust for workload authentication.

  - `"platform_federation_issuer_updated"`

    An OIDC federation issuer was updated.

  - `"platform_federation_rule_archived"`

    An OIDC federation rule was archived.

  - `"platform_federation_rule_created"`

    An OIDC federation rule was created, allowing tokens from a federation issuer to authenticate as a service account, a user or an OAuth app. Rules may additionally match on token claims or a condition expression, which are not included in this event.

  - `"platform_federation_rule_updated"`

    An OIDC federation rule was updated.

  - `"platform_federation_rule_workspace_added"`

    A federation rule was enabled for a workspace.

  - `"platform_federation_rule_workspace_removed"`

    A federation rule was disabled for a workspace.

  - `"platform_file_content_downloaded"`

    Activity logged when file content is downloaded via GET /v1/files/{file_id}/content.

  - `"platform_file_deleted"`

    Activity logged when a file is deleted via DELETE /v1/files/{file_id}.

  - `"platform_file_uploaded"`

    Activity logged when a file is uploaded via POST /v1/files.

  - `"platform_google_managed_project_data_controls_updated"`

    The Google-managed data controls of a Google Cloud project were updated.

  - `"platform_memory_created"`

    An agent memory document was created.

  - `"platform_memory_deleted"`

    An agent memory document was deleted.

  - `"platform_memory_store_archived"`

    An agent memory store was archived. Archived stores reject new memory writes and cannot be attached to new sessions; deletion and redaction remain permitted for privacy scrubbing.

  - `"platform_memory_store_created"`

    An agent memory store was created.

  - `"platform_memory_store_deleted"`

    An agent memory store was deleted. Memory content removal may complete asynchronously for very large stores.

  - `"platform_memory_store_updated"`

    An agent memory store's name, description, or metadata was updated.

  - `"platform_memory_updated"`

    An agent memory document's content or path was updated.

  - `"platform_memory_version_redacted"`

    A historical version of an agent memory document was redacted. Redaction scrubs the stored content of a specific version while preserving the version's existence in the history.

  - `"platform_message_batch_deleted"`

    A Message Batch, with its results, was deleted via DELETE /v1/messages/batches/{message_batch_id}.

  - `"platform_oauth_app_client_secret_created"`

    A client secret was created for an OAuth app, so the app can authenticate with it.

  - `"platform_oauth_app_client_secret_revoked"`

    A client secret of an OAuth app was revoked, so the app can no longer authenticate with it.

  - `"platform_oauth_app_created"`

    An OAuth app was created.

  - `"platform_oauth_app_revoked"`

    An OAuth app was revoked.

  - `"platform_oauth_app_updated"`

    An OAuth app was updated.

  - `"platform_oauth_connection_granted"`

    A member of the organization approved an OAuth app's request to connect, creating a new OAuth connection.

  - `"platform_oauth_connection_revoked"`

    An OAuth connection, the consent given to an OAuth app, was revoked, so the app can no longer get new tokens through it. Not every revocation is recorded. One by the app, or by the organization that registered the app, is recorded, if at all, only in that organization.

  - `"platform_organization_created"`

    An owner of the organization created a Claude Console organization under the same parent organization.

  - `"platform_plugin_directory_submission_created"`

    A plugin directory submission was created on the API platform. A plugin directory submission is a request to list a plugin in the public plugin directory.

  - `"platform_plugin_directory_submission_deleted"`

    A plugin directory submission was deleted on the API platform.

  - `"platform_plugin_directory_submission_updated"`

    A plugin directory submission was updated on the API platform.

  - `"platform_prepaid_credits_purchased"`

    Prepaid credits were purchased for the organization.

  - `"platform_service_account_archived"`

    A service account was archived.

  - `"platform_service_account_created"`

    A service account was created.

  - `"platform_service_account_updated"`

    A service account was updated.

  - `"platform_service_account_workspace_member_added"`

    A service account was added as a member of a workspace.

  - `"platform_service_account_workspace_member_removed"`

    A service account was removed from a workspace.

  - `"platform_service_account_workspace_member_updated"`

    A service account's workspace membership role was updated.

  - `"platform_signing_key_created"`

    Activity logged when a new request-signing key is registered for the org.

  - `"platform_signing_key_deleted"`

    Activity logged when a signing key is permanently deleted.

  - `"platform_signing_key_rotated"`

    Activity logged when an in-memory signing key is rotated.

  - `"platform_skill_version_content_downloaded"`

    The content of a skill version was downloaded through the Skills API.

  - `"platform_skill_version_created"`

    Activity logged when a skill version is created via POST /v1/skills/{skill_id}/versions.

  - `"platform_skill_version_deleted"`

    Activity logged when a skill version is deleted via DELETE /v1/skills/{skill_id}/versions/{version}.

  - `"platform_spend_limit_alert_emails_updated"`

    Spend limit alert email addresses and role targets were updated for an org.

  - `"platform_spend_limit_created"`

    An org-level fixed-dollar spend limit was created.

  - `"platform_spend_limit_deleted"`

    An org-level spend limit was removed.

  - `"platform_spend_limit_updated"`

    The amount of an org-level spend limit was changed, or the limit was snoozed or its snooze was removed.

  - `"platform_telemetry_destination_auto_disabled"`

    A telemetry destination was disabled automatically after deliveries to it failed, so no telemetry is sent to it until an administrator enables it again.

  - `"platform_telemetry_destination_created"`

    A telemetry destination was registered for the organization.

  - `"platform_telemetry_destination_deleted"`

    A telemetry destination was deleted.

  - `"platform_telemetry_destination_updated"`

    A telemetry destination's configuration was updated. State changes and changes of its workspace scope (the type, or the list through an update's workspace_ids) are included; the workspaces an update took off or put on the list are also recorded as workspace_removed and workspace_added activities. Previous and current values are recorded only for the endpoint URL, the traces URL, the content mode and the workspaces type.

  - `"platform_telemetry_destination_workspace_added"`

    A workspace was added to the workspace list of a telemetry destination. When the list type is "include", the destination starts to receive the spans of that workspace; when it is "exclude", the destination stops receiving them.

  - `"platform_telemetry_destination_workspace_removed"`

    A workspace was removed from the workspace list of a telemetry destination, by a change to the list or because the destination was deleted. When the list type is "include", the destination stops receiving the spans of that workspace; when it is "exclude", the destination receives them again unless the destination was deleted.

  - `"platform_usage_report_claude_code_viewed"`

    The Claude Code usage report was viewed.

  - `"platform_usage_report_messages_viewed"`

    The messages usage report was viewed.

  - `"platform_user_profile_deleted"`

    A user profile was deleted.

  - `"platform_user_profile_google_managed_data_controls_updated"`

    The Google-managed data controls of a user profile were updated.

  - `"platform_vault_archived"`

    A vault was archived on the API platform. Credentials stored in the vault were archived with it.

  - `"platform_vault_created"`

    A vault was created on the API platform. Vaults are workspace-scoped containers that store credentials that agents use to access external tools.

  - `"platform_vault_credential_archived"`

    A vault credential was archived on the API platform.

  - `"platform_vault_credential_created"`

    A credential was added to a vault on the API platform.

  - `"platform_vault_credential_deleted"`

    A vault credential was permanently deleted on the API platform.

  - `"platform_vault_credential_updated"`

    A vault credential's settings were updated on the API platform.

  - `"platform_vault_deleted"`

    A vault was permanently deleted on the API platform. Credentials stored in the vault were deleted with it.

  - `"platform_vault_updated"`

    A vault's settings were updated on the API platform.

  - `"platform_webhook_endpoint_created"`

    A webhook endpoint was created.

  - `"platform_webhook_endpoint_deleted"`

    A webhook endpoint was deleted.

  - `"platform_webhook_endpoint_secret_updated"`

    A webhook endpoint's signing secret was rotated. The previous secret was invalidated immediately.

  - `"platform_webhook_endpoint_updated"`

    A webhook endpoint's configuration was updated.

  - `"platform_workspace_anthropic_human_review_updated"`

    The Anthropic human review setting of a workspace was enabled or disabled.

  - `"platform_workspace_archived"`

    A workspace was archived.

  - `"platform_workspace_created"`

    A workspace was created.

  - `"platform_workspace_external_storage_attached"`

    External Storage was attached to a workspace. Once the attach takes effect, the prompts and completions Anthropic retains from the workspace go to the storage's bucket.

  - `"platform_workspace_external_storage_detached"`

    External Storage was detached from a workspace, by an update that cleared or changed the workspace's storage, or by archiving the workspace.

  - `"platform_workspace_inference_data_retention_disabled"`

    The zero data retention override was disabled for a workspace.

  - `"platform_workspace_inference_data_retention_enabled"`

    The zero data retention override was enabled for a workspace.

  - `"platform_workspace_member_added"`

    A member was added to a workspace.

  - `"platform_workspace_member_removed"`

    A member was removed from a workspace.

  - `"platform_workspace_member_updated"`

    A workspace member was updated.

  - `"platform_workspace_member_viewed"`

    A workspace member was viewed.

  - `"platform_workspace_members_listed"`

    Workspace members were listed.

  - `"platform_workspace_rate_limit_deleted"`

    A workspace rate limit was deleted.

  - `"platform_workspace_rate_limit_updated"`

    A workspace rate limit was created or updated.

  - `"platform_workspace_updated"`

    A workspace was updated.

  - `"platform_workspace_user_profile_attached"`

    A user profile was attached to a workspace, so that inference requests served by the workspace must name that profile.

  - `"plugin_installation_preference_updated"`

    An org admin changed the installation preference for a plugin.

  - `"prepaid_auto_recharge_disabled"`

    Auto-recharge was disabled for API prepaid org.

  - `"prepaid_auto_recharge_updated"`

    Auto-recharge settings were updated for API prepaid org.

  - `"prepaid_extra_usage_auto_reload_disabled"`

    Prepaid usage credit auto-reload was disabled.

  - `"prepaid_extra_usage_auto_reload_enabled"`

    Prepaid usage credit auto-reload was enabled.

  - `"prepaid_extra_usage_auto_reload_settings_updated"`

    Prepaid usage credit auto-reload settings were updated.

  - `"primary_owner_transferred"`

    Primary owner role was transferred to another org member.

  - `"rbac_role_assigned"`

    Admin assigned an RBAC custom role to a principal.

  - `"rbac_role_created"`

    Admin created an RBAC custom role.

  - `"rbac_role_deleted"`

    Admin deleted an RBAC custom role.

  - `"rbac_role_grant_updated"`

    Admin requested a capability grant for an RBAC custom role, or removed it.

    Records the admin's change to the role. Whether the grant is currently in
    effect on the role is reported separately.

  - `"rbac_role_permission_added"`

    A permission was added to an RBAC custom role.

    A request records one activity per permission it asks to add, including any
    the role already had, so a retry still leaves a complete audit record.

  - `"rbac_role_permission_removed"`

    A permission was removed from an RBAC custom role.

    A request records one activity per permission it asks to remove, including
    any the role already lacked, so a retry still leaves a complete audit
    record.

  - `"rbac_role_unassigned"`

    Admin unassigned an RBAC custom role from a principal.

  - `"rbac_role_updated"`

    Admin updated an RBAC custom role.

  - `"role_assignment_granted"`

    Role assignment was granted.

  - `"role_assignment_revoked"`

    Role assignment was revoked.

  - `"scim_user_created"`

    A SCIM user was provisioned.

  - `"scim_user_deleted"`

    A SCIM user was deleted.

  - `"scim_user_updated"`

    A SCIM user was updated.

  - `"scoped_api_key_deleted"`

    A scoped API key was deleted.

  - `"scoped_api_key_updated"`

    A scoped API key was renamed or its activation state changed.

  - `"seat_tier_changes_cancelled"`

    Scheduled seat tier downgrades were cancelled.

  - `"seat_tiers_purchased"`

    Seat tiers were purchased or upgraded on a subscription.

  - `"service_created"`

    Activity logged when an org service is explicitly created.

  - `"service_deleted"`

    Activity logged when an org service is deleted.

  - `"service_key_created"`

    Activity logged when a new org service key is created.

  - `"service_key_revoked"`

    Activity logged when an org service key is revoked.

  - `"session_revoked"`

    User revoked a specific session.

  - `"session_share_accessed"`

    Session share was accessed.

  - `"session_share_created"`

    Session share was created.

  - `"session_share_revoked"`

    Session share was revoked.

  - `"slack_workspace_claim_revoked"`

    A Slack workspace or Enterprise Grid organization was disconnected from the organization for Claude in Slack.

  - `"slack_workspace_claimed"`

    A Slack workspace or Enterprise Grid organization was connected to the organization for Claude in Slack.

  - `"social_login_succeeded"`

    A user successfully signed in with a social identity provider (Google, Apple, or Microsoft).

  - `"sso_login_failed"`

    An SSO sign-in attempt failed.

  - `"sso_login_initiated"`

    A user started an SSO sign-in flow.

  - `"sso_login_succeeded"`

    A user successfully signed in with SSO.

  - `"sso_second_factor_magic_link"`

    SSO second factor magic link was used.

  - `"step_up_authentication_failed"`

    An additional identity check failed.

  - `"step_up_authentication_succeeded"`

    The user completed an additional identity check to confirm a sensitive action.

  - `"step_up_credential_enrolled"`

    A user enrolled a passkey for confirming sensitive actions on their account.

  - `"step_up_credential_revoked"`

    A passkey for confirming sensitive actions was removed from a user's account.

  - `"subscription_cancellation_scheduled"`

    Subscription cancellation was scheduled at end of billing period.

  - `"subscription_quantity_updated"`

    Contracted subscription seat quantity was updated.

  - `"subscription_renewed"`

    A subscription was renewed.

  - `"subscription_resumed"`

    A scheduled subscription cancellation was reversed.

  - `"subscription_started"`

    A new subscription was created (Team or Enterprise).

  - `"subscription_upgraded"`

    Subscription plan was upgraded (e.g. Team to Enterprise).

  - `"trusted_device_credential_rotated"`

    The identity-verification credential of a trusted device was rotated to a new key.

  - `"trusted_device_enrolled"`

    A device was enrolled as a trusted device for the user's account. Trusted devices can be used to confirm the user's identity for sensitive actions.

  - `"trusted_device_revoked"`

    A trusted device was removed from the user's account.

  - `"tunnel_archived"`

    An MCP tunnel was archived.

  - `"tunnel_certificate_added"`

    An inner-TLS CA certificate was added to a tunnel.

  - `"tunnel_certificate_revoked"`

    An inner-TLS CA certificate was revoked from a tunnel.

  - `"tunnel_created"`

    An MCP tunnel was created.

  - `"tunnel_token_minted"`

    An access token for MCP tunnels was created.

  - `"tunnel_token_revealed"`

    The Cloudflare connector secret for a tunnel was revealed to the caller.

  - `"tunnel_token_revoked"`

    An access token for MCP tunnels was revoked.

  - `"tunnel_token_rotated"`

    The Cloudflare connector secret for a tunnel was rotated.

    `tunnel_token_id` is the id of the *newly-issued* token. The previous
    token is invalidated by the rotation and its id is not recorded here.

  - `"two_step_verification_method_added"`

    A two-step verification method was added to a user's account.

  - `"two_step_verification_method_removed"`

    A two-step verification method was removed from a user's account.

  - `"user_consent_recorded"`

    User granted a consent for a specific entity (e.g. consumer health consent for an MCP server).

  - `"user_consent_revoked"`

    User revoked a previously granted consent for a specific entity.

  - `"user_logged_out"`

    A user signed out of one or all sessions.

  - `"verification_evidence_submitted"`

    Verification evidence was submitted for an organization's verification.

  - `"verification_portal_account_linked"`

    An account was linked to the organization in the Verification Portal.

  - `"verification_portal_account_unlinked"`

    An account that had been linked in the Verification Portal was unlinked from the organization.

  - `"verification_program_application_created"`

    An organization applied to a verification program.

  - `"verification_program_role_invite_sent"`

    A person was invited by email to hold a role in the organization's verification program.

  - `"workspace_member_spend_limit_created"`

    A per-member or workspace-default Claude Code spend limit was created.

  - `"workspace_member_spend_limit_deleted"`

    A per-member or workspace-default Claude Code spend limit was deleted.

  - `"workspace_member_spend_limit_updated"`

    A per-member Claude Code spend limit amount was updated.

  - `"workspace_spend_limit_alert_emails_updated"`

    Spend limit alert email recipients were updated for a workspace.

  - `"workspace_spend_limit_created"`

    A workspace-level API spend limit was created.

  - `"workspace_spend_limit_deleted"`

    A workspace-level API spend limit was deleted.

  - `"workspace_spend_limit_updated"`

    The amount of a workspace-level API spend limit was changed.

- `limit: optional number`

  Maximum results (default: 100, max: 5000)

  default: 100, minimum: 1, maximum: 5000

- `order: optional "asc" or "desc"`

  Sort direction by `created_at`. `desc` (default) returns newest-first; `asc` returns oldest-first for incremental sync. Activities become queryable after a short asynchronous ingestion delay. When using `asc` with `after_id` for incremental sync, late-arriving rows with timestamps behind the cursor will be skipped; consumers that need at-least-once delivery should periodically re-poll an overlap window via `created_at.gte` and deduplicate by `id`. `after_id` and `before_id` are relative to this order.

  default: desc

  - `"asc"`

  - `"desc"`

- `"organization_ids[]": optional array of string`

  Filter activities by organization IDs (accepts `org_...` or organization UUID, up to 20). Enumerate IDs via `GET /v1/compliance/organizations`.

- `"user_ids[]": optional array of string`

  Alias for `actor_ids[]`, for consistency with other compliance routes. If both are provided, the lists are merged.

#### Headers

- `"anthropic-version": string`

  The version of the Claude API to use. Send an available version on every request. A request that sends any other value, including an empty one, returns a 400 error. This endpoint treats a request that omits this header as version `2023-06-01`; some other Compliance API endpoints return a 400 error instead.

  See [API versions](https://platform.claude.com/docs/en/api/versioning?sdk=http) for the available versions.

- `"x-api-key": optional string`

#### Returns

- `data: optional array of AbuseDecisionReceived or AccountDeleted or AccountMigrationCompleted or 711 more`

  List of activity records. Each element's `type` field identifies which activity it is and which additional fields are present.

  - `AbuseDecisionReceived object`

    An external anti-abuse service reported a consequential decision about a sign-in or sign-up attempt.

    - `type: optional "abuse_decision_received"`

      default: abuse_decision_received

    - `actor: APIActor or UserActor or UnauthenticatedUserActor or 9 more`

      - `APIActor object`

        - `type: optional "api_actor"`

          default: api_actor

        - `api_key_id: string`

        - `ip_address: string`

        - `user_agent: string`

      - `UserActor object`

        - `type: optional "user_actor"`

          default: user_actor

        - `email_address: string`

          format: email

        - `ip_address: string`

        - `user_agent: string`

        - `user_id: string`

      - `UnauthenticatedUserActor object`

        - `type: optional "unauthenticated_user_actor"`

          default: unauthenticated_user_actor

        - `ip_address: string`

        - `user_agent: string`

        - `unauthenticated_email_address: optional string or null`

          format: email

      - `AnthropicActor object`

        - `type: optional "anthropic_actor"`

          default: anthropic_actor

        - `email_address: optional string or null`

          format: email

      - `SystemActor object`

        Automated background processing performed by Anthropic systems, acting
        without a user or customer credential.

        - `type: optional "system_actor"`

          default: system_actor

        - `service: optional string or null`

          Name of the automated process that performed the action, when known.

      - `AgentActor object`

        An agent acting under its own identity rather than a user's.

        - `type: optional "agent_actor"`

          default: agent_actor

        - `agent_id: string`

          The agent's ID, such as "cagt_01HX...".

      - `AdminAPIKeyActor object`

        - `type: optional "admin_api_key_actor"`

          default: admin_api_key_actor

        - `admin_api_key_id: string`

        - `ip_address: string`

        - `user_agent: string`

      - `ServiceAccountActor object`

        - `type: optional "service_account_actor"`

          default: service_account_actor

        - `ip_address: string`

        - `service_account_id: string`

        - `user_agent: string`

      - `ScimDirectorySyncActor object`

        - `type: optional "scim_directory_sync_actor"`

          default: scim_directory_sync_actor

        - `directory_id: string`

        - `workos_event_id: string`

        - `idp_connection_type: optional string or null`

      - `FederatedIdentityActor object`

        A federated external workload authenticated via a verified OIDC token.

        Carries the verified issuer, subject, and audience claims from the
        presented JWT.

        - `type: optional "federated_identity_actor"`

          default: federated_identity_actor

        - `issuer: string`

        - `subject: string`

        - `audience: optional array of string`

        - `ip_address: optional string or null`

        - `user_agent: optional string or null`

      - `FederatedActor object`

        An external identity asserted by a trusted provider — a cloud-provider
        gateway or a customer-registered federation issuer — acting without an
        Anthropic-provisioned account or service account.

        - `type: optional "federated_actor"`

          default: federated_actor

        - `provider: Aws or Azure or Gcp or Oidc`

          - `Aws object`

            Asserting party: the AWS account the organization is bound to.

            - `type: optional "aws"`

              default: aws

            - `account_id: string`

            - `signed_principal: string`

              The AWS-signed ARN of the IAM principal that requested the token.

          - `Azure object`

            Asserting party: the Azure subscription the organization is bound to.

            - `type: optional "azure"`

              default: azure

            - `subscription_id: string`

          - `Gcp object`

            Asserting party: the GCP project the organization is bound to.

            - `type: optional "gcp"`

              default: gcp

            - `project_number: string`

          - `Oidc object`

            Asserting party: a customer-registered OIDC federation issuer.

            - `type: optional "oidc"`

              default: oidc

            - `issuer: optional string or null`

              The federation issuer's URL. Null when the presented credential failed verification.

        - `ip_address: optional string or null`

        - `subject: optional string or null`

          The provider's verified identifier for the caller; its form depends on the provider.

        - `user_agent: optional string or null`

      - `AttestedDeviceActor object`

        An attested mobile device authenticated via Apple App Attest.

        - `type: optional "attested_device_actor"`

          default: attested_device_actor

        - `external_client_id: string`

        - `kid_hash: string`

        - `ip_address: optional string or null`

        - `user_agent: optional string or null`

    - `decision: "blocked" or "unspecified"`

      The decision applied to the session.

      - `"blocked"`

      - `"unspecified"`

    - `id: optional string`

      Unique identifier for the activity e.g. 'activity_abcd1234'

    - `abuse_session_id: optional string or null`

      The anti-abuse service's opaque session identifier for correlation.

    - `created_at: optional string`

      When this activity occurred.

      format: date-time

    - `organization_id: optional string or null`

      Organization ID this activity is associated with

    - `organization_uuid: optional string or null`

      Organization UUID where the activity occurred. Null when the activity is not tied to an organization (for example, login and logout events or calls to the Compliance API).

  - `AccountDeleted object`

    User-initiated self-service account deletion.

    - `type: optional "account_deleted"`

      default: account_deleted

    - `actor: APIActor or UserActor or UnauthenticatedUserActor or 9 more`

      - `APIActor object`

        - `type: optional "api_actor"`

          default: api_actor

        - `api_key_id: string`

        - `ip_address: string`

        - `user_agent: string`

      - `UserActor object`

        - `type: optional "user_actor"`

          default: user_actor

        - `email_address: string`

          format: email

        - `ip_address: string`

        - `user_agent: string`

        - `user_id: string`

      - `UnauthenticatedUserActor object`

        - `type: optional "unauthenticated_user_actor"`

          default: unauthenticated_user_actor

        - `ip_address: string`

        - `user_agent: string`

        - `unauthenticated_email_address: optional string or null`

          format: email

      - `AnthropicActor object`

        - `type: optional "anthropic_actor"`

          default: anthropic_actor

        - `email_address: optional string or null`

          format: email

      - `SystemActor object`

        Automated background processing performed by Anthropic systems, acting
        without a user or customer credential.

        - `type: optional "system_actor"`

          default: system_actor

        - `service: optional string or null`

          Name of the automated process that performed the action, when known.

      - `AgentActor object`

        An agent acting under its own identity rather than a user's.

        - `type: optional "agent_actor"`

          default: agent_actor

        - `agent_id: string`

          The agent's ID, such as "cagt_01HX...".

      - `AdminAPIKeyActor object`

        - `type: optional "admin_api_key_actor"`

          default: admin_api_key_actor

        - `admin_api_key_id: string`

        - `ip_address: string`

        - `user_agent: string`

      - `ServiceAccountActor object`

        - `type: optional "service_account_actor"`

          default: service_account_actor

        - `ip_address: string`

        - `service_account_id: string`

        - `user_agent: string`

      - `ScimDirectorySyncActor object`

        - `type: optional "scim_directory_sync_actor"`

          default: scim_directory_sync_actor

        - `directory_id: string`

        - `workos_event_id: string`

        - `idp_connection_type: optional string or null`

      - `FederatedIdentityActor object`

        A federated external workload authenticated via a verified OIDC token.

        Carries the verified issuer, subject, and audience claims from the
        presented JWT.

        - `type: optional "federated_identity_actor"`

          default: federated_identity_actor

        - `issuer: string`

        - `subject: string`

        - `audience: optional array of string`

        - `ip_address: optional string or null`

        - `user_agent: optional string or null`

      - `FederatedActor object`

        An external identity asserted by a trusted provider — a cloud-provider
        gateway or a customer-registered federation issuer — acting without an
        Anthropic-provisioned account or service account.

        - `type: optional "federated_actor"`

          default: federated_actor

        - `provider: Aws or Azure or Gcp or Oidc`

          - `Aws object`

            Asserting party: the AWS account the organization is bound to.

            - `type: optional "aws"`

              default: aws

            - `account_id: string`

            - `signed_principal: string`

              The AWS-signed ARN of the IAM principal that requested the token.

          - `Azure object`

            Asserting party: the Azure subscription the organization is bound to.

            - `type: optional "azure"`

              default: azure

            - `subscription_id: string`

          - `Gcp object`

            Asserting party: the GCP project the organization is bound to.

            - `type: optional "gcp"`

              default: gcp

            - `project_number: string`

          - `Oidc object`

            Asserting party: a customer-registered OIDC federation issuer.

            - `type: optional "oidc"`

              default: oidc

            - `issuer: optional string or null`

              The federation issuer's URL. Null when the presented credential failed verification.

        - `ip_address: optional string or null`

        - `subject: optional string or null`

          The provider's verified identifier for the caller; its form depends on the provider.

        - `user_agent: optional string or null`

      - `AttestedDeviceActor object`

        An attested mobile device authenticated via Apple App Attest.

        - `type: optional "attested_device_actor"`

          default: attested_device_actor

        - `external_client_id: string`

        - `kid_hash: string`

        - `ip_address: optional string or null`

        - `user_agent: optional string or null`

    - `id: optional string`

      Unique identifier for the activity e.g. 'activity_abcd1234'

    - `created_at: optional string`

      When this activity occurred.

      format: date-time

    - `organization_id: optional string or null`

      Organization ID this activity is associated with

    - `organization_uuid: optional string or null`

      Organization UUID where the activity occurred. Null when the activity is not tied to an organization (for example, login and logout events or calls to the Compliance API).

  - `AccountMigrationCompleted object`

    A personal Claude account's migration into the organization finished: the migrated data is now part of the organization.

    - `type: optional "account_migration_completed"`

      default: account_migration_completed

    - `account_migration_id: string`

      Tagged ID of the migration, e.g. "amig_...", matching the account_migration_started activity that opened it.

    - `actor: APIActor or UserActor or UnauthenticatedUserActor or 9 more`

      - `APIActor object`

        - `type: optional "api_actor"`

          default: api_actor

        - `api_key_id: string`

        - `ip_address: string`

        - `user_agent: string`

      - `UserActor object`

        - `type: optional "user_actor"`

          default: user_actor

        - `email_address: string`

          format: email

        - `ip_address: string`

        - `user_agent: string`

        - `user_id: string`

      - `UnauthenticatedUserActor object`

        - `type: optional "unauthenticated_user_actor"`

          default: unauthenticated_user_actor

        - `ip_address: string`

        - `user_agent: string`

        - `unauthenticated_email_address: optional string or null`

          format: email

      - `AnthropicActor object`

        - `type: optional "anthropic_actor"`

          default: anthropic_actor

        - `email_address: optional string or null`

          format: email

      - `SystemActor object`

        Automated background processing performed by Anthropic systems, acting
        without a user or customer credential.

        - `type: optional "system_actor"`

          default: system_actor

        - `service: optional string or null`

          Name of the automated process that performed the action, when known.

      - `AgentActor object`

        An agent acting under its own identity rather than a user's.

        - `type: optional "agent_actor"`

          default: agent_actor

        - `agent_id: string`

          The agent's ID, such as "cagt_01HX...".

      - `AdminAPIKeyActor object`

        - `type: optional "admin_api_key_actor"`

          default: admin_api_key_actor

        - `admin_api_key_id: string`

        - `ip_address: string`

        - `user_agent: string`

      - `ServiceAccountActor object`

        - `type: optional "service_account_actor"`

          default: service_account_actor

        - `ip_address: string`

        - `service_account_id: string`

        - `user_agent: string`

      - `ScimDirectorySyncActor object`

        - `type: optional "scim_directory_sync_actor"`

          default: scim_directory_sync_actor

        - `directory_id: string`

        - `workos_event_id: string`

        - `idp_connection_type: optional string or null`

      - `FederatedIdentityActor object`

        A federated external workload authenticated via a verified OIDC token.

        Carries the verified issuer, subject, and audience claims from the
        presented JWT.

        - `type: optional "federated_identity_actor"`

          default: federated_identity_actor

        - `issuer: string`

        - `subject: string`

        - `audience: optional array of string`

        - `ip_address: optional string or null`

        - `user_agent: optional string or null`

      - `FederatedActor object`

        An external identity asserted by a trusted provider — a cloud-provider
        gateway or a customer-registered federation issuer — acting without an
        Anthropic-provisioned account or service account.

        - `type: optional "federated_actor"`

          default: federated_actor

        - `provider: Aws or Azure or Gcp or Oidc`

          - `Aws object`

            Asserting party: the AWS account the organization is bound to.

            - `type: optional "aws"`

              default: aws

            - `account_id: string`

            - `signed_principal: string`

              The AWS-signed ARN of the IAM principal that requested the token.

          - `Azure object`

            Asserting party: the Azure subscription the organization is bound to.

            - `type: optional "azure"`

              default: azure

            - `subscription_id: string`

          - `Gcp object`

            Asserting party: the GCP project the organization is bound to.

            - `type: optional "gcp"`

              default: gcp

            - `project_number: string`

          - `Oidc object`

            Asserting party: a customer-registered OIDC federation issuer.

            - `type: optional "oidc"`

              default: oidc

            - `issuer: optional string or null`

              The federation issuer's URL. Null when the presented credential failed verification.

        - `ip_address: optional string or null`

        - `subject: optional string or null`

          The provider's verified identifier for the caller; its form depends on the provider.

        - `user_agent: optional string or null`

      - `AttestedDeviceActor object`

        An attested mobile device authenticated via Apple App Attest.

        - `type: optional "attested_device_actor"`

          default: attested_device_actor

        - `external_client_id: string`

        - `kid_hash: string`

        - `ip_address: optional string or null`

        - `user_agent: optional string or null`

    - `id: optional string`

      Unique identifier for the activity e.g. 'activity_abcd1234'

    - `created_at: optional string`

      When this activity occurred.

      format: date-time

    - `migrated_user_email: optional string or null`

      Email address of the user whose personal account was migrated, when known.

    - `migrated_user_id: optional string or null`

      Tagged ID of the user whose personal account was migrated, e.g. "user_...", when known.

    - `organization_id: optional string or null`

      Organization ID this activity is associated with

    - `organization_uuid: optional string or null`

      Organization UUID where the activity occurred. Null when the activity is not tied to an organization (for example, login and logout events or calls to the Compliance API).

  - `AccountMigrationFailed object`

    A personal Claude account's migration into the organization did not complete.

    - `type: optional "account_migration_failed"`

      default: account_migration_failed

    - `account_migration_id: string`

      Tagged ID of the migration, e.g. "amig_...", matching the account_migration_started activity that opened it, if one was recorded; a later retry is a new migration with its own ID.

    - `actor: APIActor or UserActor or UnauthenticatedUserActor or 9 more`

      - `APIActor object`

        - `type: optional "api_actor"`

          default: api_actor

        - `api_key_id: string`

        - `ip_address: string`

        - `user_agent: string`

      - `UserActor object`

        - `type: optional "user_actor"`

          default: user_actor

        - `email_address: string`

          format: email

        - `ip_address: string`

        - `user_agent: string`

        - `user_id: string`

      - `UnauthenticatedUserActor object`

        - `type: optional "unauthenticated_user_actor"`

          default: unauthenticated_user_actor

        - `ip_address: string`

        - `user_agent: string`

        - `unauthenticated_email_address: optional string or null`

          format: email

      - `AnthropicActor object`

        - `type: optional "anthropic_actor"`

          default: anthropic_actor

        - `email_address: optional string or null`

          format: email

      - `SystemActor object`

        Automated background processing performed by Anthropic systems, acting
        without a user or customer credential.

        - `type: optional "system_actor"`

          default: system_actor

        - `service: optional string or null`

          Name of the automated process that performed the action, when known.

      - `AgentActor object`

        An agent acting under its own identity rather than a user's.

        - `type: optional "agent_actor"`

          default: agent_actor

        - `agent_id: string`

          The agent's ID, such as "cagt_01HX...".

      - `AdminAPIKeyActor object`

        - `type: optional "admin_api_key_actor"`

          default: admin_api_key_actor

        - `admin_api_key_id: string`

        - `ip_address: string`

        - `user_agent: string`

      - `ServiceAccountActor object`

        - `type: optional "service_account_actor"`

          default: service_account_actor

        - `ip_address: string`

        - `service_account_id: string`

        - `user_agent: string`

      - `ScimDirectorySyncActor object`

        - `type: optional "scim_directory_sync_actor"`

          default: scim_directory_sync_actor

        - `directory_id: string`

        - `workos_event_id: string`

        - `idp_connection_type: optional string or null`

      - `FederatedIdentityActor object`

        A federated external workload authenticated via a verified OIDC token.

        Carries the verified issuer, subject, and audience claims from the
        presented JWT.

        - `type: optional "federated_identity_actor"`

          default: federated_identity_actor

        - `issuer: string`

        - `subject: string`

        - `audience: optional array of string`

        - `ip_address: optional string or null`

        - `user_agent: optional string or null`

      - `FederatedActor object`

        An external identity asserted by a trusted provider — a cloud-provider
        gateway or a customer-registered federation issuer — acting without an
        Anthropic-provisioned account or service account.

        - `type: optional "federated_actor"`

          default: federated_actor

        - `provider: Aws or Azure or Gcp or Oidc`

          - `Aws object`

            Asserting party: the AWS account the organization is bound to.

            - `type: optional "aws"`

              default: aws

            - `account_id: string`

            - `signed_principal: string`

              The AWS-signed ARN of the IAM principal that requested the token.

          - `Azure object`

            Asserting party: the Azure subscription the organization is bound to.

            - `type: optional "azure"`

              default: azure

            - `subscription_id: string`

          - `Gcp object`

            Asserting party: the GCP project the organization is bound to.

            - `type: optional "gcp"`

              default: gcp

            - `project_number: string`

          - `Oidc object`

            Asserting party: a customer-registered OIDC federation issuer.

            - `type: optional "oidc"`

              default: oidc

            - `issuer: optional string or null`

              The federation issuer's URL. Null when the presented credential failed verification.

        - `ip_address: optional string or null`

        - `subject: optional string or null`

          The provider's verified identifier for the caller; its form depends on the provider.

        - `user_agent: optional string or null`

      - `AttestedDeviceActor object`

        An attested mobile device authenticated via Apple App Attest.

        - `type: optional "attested_device_actor"`

          default: attested_device_actor

        - `external_client_id: string`

        - `kid_hash: string`

        - `ip_address: optional string or null`

        - `user_agent: optional string or null`

    - `id: optional string`

      Unique identifier for the activity e.g. 'activity_abcd1234'

    - `created_at: optional string`

      When this activity occurred.

      format: date-time

    - `failure_reasons: optional array of "already_member_of_target" or "already_migrating" or "anthropic_staff_action" or 12 more`

      Why the migration did not complete, each reason listed once. In these values "source" is the member's personal account and "target" is this organization. "source_equals_target", "source_not_personal_org", "user_not_member_of_source" and "user_not_sole_member_of_source": the account is not a single-member personal account that can be migrated. "target_not_enterprise_org": this organization's plan does not accept the migration. "already_member_of_target": the migration already happened. "target_membership_not_provisioned" and "target_membership_unassigned_no_seats": the member has no usable seat in this organization. "already_migrating": another migration of the same account is in progress. "source_too_large": the personal account holds more data than a migration can move. "target_became_inactive": this organization became inactive before the migration finished. "migration_failed": an error stopped the migration. "anthropic_staff_action": Anthropic staff stopped the migration. "migration_blocked_redacted": stands in for every reason that is not shared with the organization. Values may be added over time; treat an unrecognized value as a generic failure. "unspecified" is never emitted.

      - `"already_member_of_target"`

      - `"already_migrating"`

      - `"anthropic_staff_action"`

      - `"migration_blocked_redacted"`

      - `"migration_failed"`

      - `"source_equals_target"`

      - `"source_not_personal_org"`

      - `"source_too_large"`

      - `"target_became_inactive"`

      - `"target_membership_not_provisioned"`

      - `"target_membership_unassigned_no_seats"`

      - `"target_not_enterprise_org"`

      - `"unspecified"`

      - `"user_not_member_of_source"`

      - `"user_not_sole_member_of_source"`

    - `migrated_user_email: optional string or null`

      Email address of the user whose personal account was being migrated, when known.

    - `migrated_user_id: optional string or null`

      Tagged ID of the user whose personal account was being migrated, e.g. "user_...", when known.

    - `organization_id: optional string or null`

      Organization ID this activity is associated with

    - `organization_uuid: optional string or null`

      Organization UUID where the activity occurred. Null when the activity is not tied to an organization (for example, login and logout events or calls to the Compliance API).

  - `AccountMigrationStarted object`

    A personal Claude account began migrating into the organization: its data, including conversations, projects and files, is being moved from the member's personal account into this organization.

    - `type: optional "account_migration_started"`

      default: account_migration_started

    - `account_migration_id: string`

      Tagged ID of the migration, e.g. "amig_...". The same ID appears on the completed or failed activity that closes the migration, when one is recorded.

    - `actor: APIActor or UserActor or UnauthenticatedUserActor or 9 more`

      - `APIActor object`

        - `type: optional "api_actor"`

          default: api_actor

        - `api_key_id: string`

        - `ip_address: string`

        - `user_agent: string`

      - `UserActor object`

        - `type: optional "user_actor"`

          default: user_actor

        - `email_address: string`

          format: email

        - `ip_address: string`

        - `user_agent: string`

        - `user_id: string`

      - `UnauthenticatedUserActor object`

        - `type: optional "unauthenticated_user_actor"`

          default: unauthenticated_user_actor

        - `ip_address: string`

        - `user_agent: string`

        - `unauthenticated_email_address: optional string or null`

          format: email

      - `AnthropicActor object`

        - `type: optional "anthropic_actor"`

          default: anthropic_actor

        - `email_address: optional string or null`

          format: email

      - `SystemActor object`

        Automated background processing performed by Anthropic systems, acting
        without a user or customer credential.

        - `type: optional "system_actor"`

          default: system_actor

        - `service: optional string or null`

          Name of the automated process that performed the action, when known.

      - `AgentActor object`

        An agent acting under its own identity rather than a user's.

        - `type: optional "agent_actor"`

          default: agent_actor

        - `agent_id: string`

          The agent's ID, such as "cagt_01HX...".

      - `AdminAPIKeyActor object`

        - `type: optional "admin_api_key_actor"`

          default: admin_api_key_actor

        - `admin_api_key_id: string`

        - `ip_address: string`

        - `user_agent: string`

      - `ServiceAccountActor object`

        - `type: optional "service_account_actor"`

          default: service_account_actor

        - `ip_address: string`

        - `service_account_id: string`

        - `user_agent: string`

      - `ScimDirectorySyncActor object`

        - `type: optional "scim_directory_sync_actor"`

          default: scim_directory_sync_actor

        - `directory_id: string`

        - `workos_event_id: string`

        - `idp_connection_type: optional string or null`

      - `FederatedIdentityActor object`

        A federated external workload authenticated via a verified OIDC token.

        Carries the verified issuer, subject, and audience claims from the
        presented JWT.

        - `type: optional "federated_identity_actor"`

          default: federated_identity_actor

        - `issuer: string`

        - `subject: string`

        - `audience: optional array of string`

        - `ip_address: optional string or null`

        - `user_agent: optional string or null`

      - `FederatedActor object`

        An external identity asserted by a trusted provider — a cloud-provider
        gateway or a customer-registered federation issuer — acting without an
        Anthropic-provisioned account or service account.

        - `type: optional "federated_actor"`

          default: federated_actor

        - `provider: Aws or Azure or Gcp or Oidc`

          - `Aws object`

            Asserting party: the AWS account the organization is bound to.

            - `type: optional "aws"`

              default: aws

            - `account_id: string`

            - `signed_principal: string`

              The AWS-signed ARN of the IAM principal that requested the token.

          - `Azure object`

            Asserting party: the Azure subscription the organization is bound to.

            - `type: optional "azure"`

              default: azure

            - `subscription_id: string`

          - `Gcp object`

            Asserting party: the GCP project the organization is bound to.

            - `type: optional "gcp"`

              default: gcp

            - `project_number: string`

          - `Oidc object`

            Asserting party: a customer-registered OIDC federation issuer.

            - `type: optional "oidc"`

              default: oidc

            - `issuer: optional string or null`

              The federation issuer's URL. Null when the presented credential failed verification.

        - `ip_address: optional string or null`

        - `subject: optional string or null`

          The provider's verified identifier for the caller; its form depends on the provider.

        - `user_agent: optional string or null`

      - `AttestedDeviceActor object`

        An attested mobile device authenticated via Apple App Attest.

        - `type: optional "attested_device_actor"`

          default: attested_device_actor

        - `external_client_id: string`

        - `kid_hash: string`

        - `ip_address: optional string or null`

        - `user_agent: optional string or null`

    - `migrated_user_email: string`

      Email address of the user whose personal account is being migrated.

    - `migrated_user_id: string`

      Tagged ID of the user whose personal account is being migrated, e.g. "user_...".

    - `id: optional string`

      Unique identifier for the activity e.g. 'activity_abcd1234'

    - `created_at: optional string`

      When this activity occurred.

      format: date-time

    - `organization_id: optional string or null`

      Organization ID this activity is associated with

    - `organization_uuid: optional string or null`

      Organization UUID where the activity occurred. Null when the activity is not tied to an organization (for example, login and logout events or calls to the Compliance API).

  - `AdminAPIKeyCreated object`

    An admin API key was created.

    - `type: optional "admin_api_key_created"`

      default: admin_api_key_created

    - `actor: APIActor or UserActor or UnauthenticatedUserActor or 9 more`

      - `APIActor object`

        - `type: optional "api_actor"`

          default: api_actor

        - `api_key_id: string`

        - `ip_address: string`

        - `user_agent: string`

      - `UserActor object`

        - `type: optional "user_actor"`

          default: user_actor

        - `email_address: string`

          format: email

        - `ip_address: string`

        - `user_agent: string`

        - `user_id: string`

      - `UnauthenticatedUserActor object`

        - `type: optional "unauthenticated_user_actor"`

          default: unauthenticated_user_actor

        - `ip_address: string`

        - `user_agent: string`

        - `unauthenticated_email_address: optional string or null`

          format: email

      - `AnthropicActor object`

        - `type: optional "anthropic_actor"`

          default: anthropic_actor

        - `email_address: optional string or null`

          format: email

      - `SystemActor object`

        Automated background processing performed by Anthropic systems, acting
        without a user or customer credential.

        - `type: optional "system_actor"`

          default: system_actor

        - `service: optional string or null`

          Name of the automated process that performed the action, when known.

      - `AgentActor object`

        An agent acting under its own identity rather than a user's.

        - `type: optional "agent_actor"`

          default: agent_actor

        - `agent_id: string`

          The agent's ID, such as "cagt_01HX...".

      - `AdminAPIKeyActor object`

        - `type: optional "admin_api_key_actor"`

          default: admin_api_key_actor

        - `admin_api_key_id: string`

        - `ip_address: string`

        - `user_agent: string`

      - `ServiceAccountActor object`

        - `type: optional "service_account_actor"`

          default: service_account_actor

        - `ip_address: string`

        - `service_account_id: string`

        - `user_agent: string`

      - `ScimDirectorySyncActor object`

        - `type: optional "scim_directory_sync_actor"`

          default: scim_directory_sync_actor

        - `directory_id: string`

        - `workos_event_id: string`

        - `idp_connection_type: optional string or null`

      - `FederatedIdentityActor object`

        A federated external workload authenticated via a verified OIDC token.

        Carries the verified issuer, subject, and audience claims from the
        presented JWT.

        - `type: optional "federated_identity_actor"`

          default: federated_identity_actor

        - `issuer: string`

        - `subject: string`

        - `audience: optional array of string`

        - `ip_address: optional string or null`

        - `user_agent: optional string or null`

      - `FederatedActor object`

        An external identity asserted by a trusted provider — a cloud-provider
        gateway or a customer-registered federation issuer — acting without an
        Anthropic-provisioned account or service account.

        - `type: optional "federated_actor"`

          default: federated_actor

        - `provider: Aws or Azure or Gcp or Oidc`

          - `Aws object`

            Asserting party: the AWS account the organization is bound to.

            - `type: optional "aws"`

              default: aws

            - `account_id: string`

            - `signed_principal: string`

              The AWS-signed ARN of the IAM principal that requested the token.

          - `Azure object`

            Asserting party: the Azure subscription the organization is bound to.

            - `type: optional "azure"`

              default: azure

            - `subscription_id: string`

          - `Gcp object`

            Asserting party: the GCP project the organization is bound to.

            - `type: optional "gcp"`

              default: gcp

            - `project_number: string`

          - `Oidc object`

            Asserting party: a customer-registered OIDC federation issuer.

            - `type: optional "oidc"`

              default: oidc

            - `issuer: optional string or null`

              The federation issuer's URL. Null when the presented credential failed verification.

        - `ip_address: optional string or null`

        - `subject: optional string or null`

          The provider's verified identifier for the caller; its form depends on the provider.

        - `user_agent: optional string or null`

      - `AttestedDeviceActor object`

        An attested mobile device authenticated via Apple App Attest.

        - `type: optional "attested_device_actor"`

          default: attested_device_actor

        - `external_client_id: string`

        - `kid_hash: string`

        - `ip_address: optional string or null`

        - `user_agent: optional string or null`

    - `admin_api_key_id: string`

      Tagged ID of the created admin API key

    - `id: optional string`

      Unique identifier for the activity e.g. 'activity_abcd1234'

    - `created_at: optional string`

      When this activity occurred.

      format: date-time

    - `organization_id: optional string or null`

      Organization ID this activity is associated with

    - `organization_uuid: optional string or null`

      Organization UUID where the activity occurred. Null when the activity is not tied to an organization (for example, login and logout events or calls to the Compliance API).

    - `scopes: optional array of string`

      Scopes granted to the key (empty for legacy non-scoped admin keys)

  - `AdminAPIKeyDeleted object`

    An admin API key was deleted.

    - `type: optional "admin_api_key_deleted"`

      default: admin_api_key_deleted

    - `actor: APIActor or UserActor or UnauthenticatedUserActor or 9 more`

      - `APIActor object`

        - `type: optional "api_actor"`

          default: api_actor

        - `api_key_id: string`

        - `ip_address: string`

        - `user_agent: string`

      - `UserActor object`

        - `type: optional "user_actor"`

          default: user_actor

        - `email_address: string`

          format: email

        - `ip_address: string`

        - `user_agent: string`

        - `user_id: string`

      - `UnauthenticatedUserActor object`

        - `type: optional "unauthenticated_user_actor"`

          default: unauthenticated_user_actor

        - `ip_address: string`

        - `user_agent: string`

        - `unauthenticated_email_address: optional string or null`

          format: email

      - `AnthropicActor object`

        - `type: optional "anthropic_actor"`

          default: anthropic_actor

        - `email_address: optional string or null`

          format: email

      - `SystemActor object`

        Automated background processing performed by Anthropic systems, acting
        without a user or customer credential.

        - `type: optional "system_actor"`

          default: system_actor

        - `service: optional string or null`

          Name of the automated process that performed the action, when known.

      - `AgentActor object`

        An agent acting under its own identity rather than a user's.

        - `type: optional "agent_actor"`

          default: agent_actor

        - `agent_id: string`

          The agent's ID, such as "cagt_01HX...".

      - `AdminAPIKeyActor object`

        - `type: optional "admin_api_key_actor"`

          default: admin_api_key_actor

        - `admin_api_key_id: string`

        - `ip_address: string`

        - `user_agent: string`

      - `ServiceAccountActor object`

        - `type: optional "service_account_actor"`

          default: service_account_actor

        - `ip_address: string`

        - `service_account_id: string`

        - `user_agent: string`

      - `ScimDirectorySyncActor object`

        - `type: optional "scim_directory_sync_actor"`

          default: scim_directory_sync_actor

        - `directory_id: string`

        - `workos_event_id: string`

        - `idp_connection_type: optional string or null`

      - `FederatedIdentityActor object`

        A federated external workload authenticated via a verified OIDC token.

        Carries the verified issuer, subject, and audience claims from the
        presented JWT.

        - `type: optional "federated_identity_actor"`

          default: federated_identity_actor

        - `issuer: string`

        - `subject: string`

        - `audience: optional array of string`

        - `ip_address: optional string or null`

        - `user_agent: optional string or null`

      - `FederatedActor object`

        An external identity asserted by a trusted provider — a cloud-provider
        gateway or a customer-registered federation issuer — acting without an
        Anthropic-provisioned account or service account.

        - `type: optional "federated_actor"`

          default: federated_actor

        - `provider: Aws or Azure or Gcp or Oidc`

          - `Aws object`

            Asserting party: the AWS account the organization is bound to.

            - `type: optional "aws"`

              default: aws

            - `account_id: string`

            - `signed_principal: string`

              The AWS-signed ARN of the IAM principal that requested the token.

          - `Azure object`

            Asserting party: the Azure subscription the organization is bound to.

            - `type: optional "azure"`

              default: azure

            - `subscription_id: string`

          - `Gcp object`

            Asserting party: the GCP project the organization is bound to.

            - `type: optional "gcp"`

              default: gcp

            - `project_number: string`

          - `Oidc object`

            Asserting party: a customer-registered OIDC federation issuer.

            - `type: optional "oidc"`

              default: oidc

            - `issuer: optional string or null`

              The federation issuer's URL. Null when the presented credential failed verification.

        - `ip_address: optional string or null`

        - `subject: optional string or null`

          The provider's verified identifier for the caller; its form depends on the provider.

        - `user_agent: optional string or null`

      - `AttestedDeviceActor object`

        An attested mobile device authenticated via Apple App Attest.

        - `type: optional "attested_device_actor"`

          default: attested_device_actor

        - `external_client_id: string`

        - `kid_hash: string`

        - `ip_address: optional string or null`

        - `user_agent: optional string or null`

    - `admin_api_key_id: string`

      Tagged ID of the deleted admin API key

    - `id: optional string`

      Unique identifier for the activity e.g. 'activity_abcd1234'

    - `created_at: optional string`

      When this activity occurred.

      format: date-time

    - `organization_id: optional string or null`

      Organization ID this activity is associated with

    - `organization_uuid: optional string or null`

      Organization UUID where the activity occurred. Null when the activity is not tied to an organization (for example, login and logout events or calls to the Compliance API).

  - `AdminAPIKeyUpdated object`

    An admin API key was updated (renamed or activated/deactivated).

    - `type: optional "admin_api_key_updated"`

      default: admin_api_key_updated

    - `actor: APIActor or UserActor or UnauthenticatedUserActor or 9 more`

      - `APIActor object`

        - `type: optional "api_actor"`

          default: api_actor

        - `api_key_id: string`

        - `ip_address: string`

        - `user_agent: string`

      - `UserActor object`

        - `type: optional "user_actor"`

          default: user_actor

        - `email_address: string`

          format: email

        - `ip_address: string`

        - `user_agent: string`

        - `user_id: string`

      - `UnauthenticatedUserActor object`

        - `type: optional "unauthenticated_user_actor"`

          default: unauthenticated_user_actor

        - `ip_address: string`

        - `user_agent: string`

        - `unauthenticated_email_address: optional string or null`

          format: email

      - `AnthropicActor object`

        - `type: optional "anthropic_actor"`

          default: anthropic_actor

        - `email_address: optional string or null`

          format: email

      - `SystemActor object`

        Automated background processing performed by Anthropic systems, acting
        without a user or customer credential.

        - `type: optional "system_actor"`

          default: system_actor

        - `service: optional string or null`

          Name of the automated process that performed the action, when known.

      - `AgentActor object`

        An agent acting under its own identity rather than a user's.

        - `type: optional "agent_actor"`

          default: agent_actor

        - `agent_id: string`

          The agent's ID, such as "cagt_01HX...".

      - `AdminAPIKeyActor object`

        - `type: optional "admin_api_key_actor"`

          default: admin_api_key_actor

        - `admin_api_key_id: string`

        - `ip_address: string`

        - `user_agent: string`

      - `ServiceAccountActor object`

        - `type: optional "service_account_actor"`

          default: service_account_actor

        - `ip_address: string`

        - `service_account_id: string`

        - `user_agent: string`

      - `ScimDirectorySyncActor object`

        - `type: optional "scim_directory_sync_actor"`

          default: scim_directory_sync_actor

        - `directory_id: string`

        - `workos_event_id: string`

        - `idp_connection_type: optional string or null`

      - `FederatedIdentityActor object`

        A federated external workload authenticated via a verified OIDC token.

        Carries the verified issuer, subject, and audience claims from the
        presented JWT.

        - `type: optional "federated_identity_actor"`

          default: federated_identity_actor

        - `issuer: string`

        - `subject: string`

        - `audience: optional array of string`

        - `ip_address: optional string or null`

        - `user_agent: optional string or null`

      - `FederatedActor object`

        An external identity asserted by a trusted provider — a cloud-provider
        gateway or a customer-registered federation issuer — acting without an
        Anthropic-provisioned account or service account.

        - `type: optional "federated_actor"`

          default: federated_actor

        - `provider: Aws or Azure or Gcp or Oidc`

          - `Aws object`

            Asserting party: the AWS account the organization is bound to.

            - `type: optional "aws"`

              default: aws

            - `account_id: string`

            - `signed_principal: string`

              The AWS-signed ARN of the IAM principal that requested the token.

          - `Azure object`

            Asserting party: the Azure subscription the organization is bound to.

            - `type: optional "azure"`

              default: azure

            - `subscription_id: string`

          - `Gcp object`

            Asserting party: the GCP project the organization is bound to.

            - `type: optional "gcp"`

              default: gcp

            - `project_number: string`

          - `Oidc object`

            Asserting party: a customer-registered OIDC federation issuer.

            - `type: optional "oidc"`

              default: oidc

            - `issuer: optional string or null`

              The federation issuer's URL. Null when the presented credential failed verification.

        - `ip_address: optional string or null`

        - `subject: optional string or null`

          The provider's verified identifier for the caller; its form depends on the provider.

        - `user_agent: optional string or null`

      - `AttestedDeviceActor object`

        An attested mobile device authenticated via Apple App Attest.

        - `type: optional "attested_device_actor"`

          default: attested_device_actor

        - `external_client_id: string`

        - `kid_hash: string`

        - `ip_address: optional string or null`

        - `user_agent: optional string or null`

    - `admin_api_key_id: string`

      Tagged ID of the updated admin API key

    - `id: optional string`

      Unique identifier for the activity e.g. 'activity_abcd1234'

    - `created_at: optional string`

      When this activity occurred.

      format: date-time

    - `organization_id: optional string or null`

      Organization ID this activity is associated with

    - `organization_uuid: optional string or null`

      Organization UUID where the activity occurred. Null when the activity is not tied to an organization (for example, login and logout events or calls to the Compliance API).

    - `updates: optional array of object`

      The field-level changes applied in this update

      - `type: "name" or "status" or "unspecified"`

        The admin API key field that changed

        - `"name"`

        - `"status"`

        - `"unspecified"`

      - `current_value: string`

        Field value immediately after this change

      - `previous_value: string`

        Field value immediately before this change

  - `AdminConnectorRequestResolved object`

    Admin approved or dismissed pending member requests to enable an MCP connector.

    - `type: optional "admin_connector_request_resolved"`

      default: admin_connector_request_resolved

    - `actor: APIActor or UserActor or UnauthenticatedUserActor or 9 more`

      - `APIActor object`

        - `type: optional "api_actor"`

          default: api_actor

        - `api_key_id: string`

        - `ip_address: string`

        - `user_agent: string`

      - `UserActor object`

        - `type: optional "user_actor"`

          default: user_actor

        - `email_address: string`

          format: email

        - `ip_address: string`

        - `user_agent: string`

        - `user_id: string`

      - `UnauthenticatedUserActor object`

        - `type: optional "unauthenticated_user_actor"`

          default: unauthenticated_user_actor

        - `ip_address: string`

        - `user_agent: string`

        - `unauthenticated_email_address: optional string or null`

          format: email

      - `AnthropicActor object`

        - `type: optional "anthropic_actor"`

          default: anthropic_actor

        - `email_address: optional string or null`

          format: email

      - `SystemActor object`

        Automated background processing performed by Anthropic systems, acting
        without a user or customer credential.

        - `type: optional "system_actor"`

          default: system_actor

        - `service: optional string or null`

          Name of the automated process that performed the action, when known.

      - `AgentActor object`

        An agent acting under its own identity rather than a user's.

        - `type: optional "agent_actor"`

          default: agent_actor

        - `agent_id: string`

          The agent's ID, such as "cagt_01HX...".

      - `AdminAPIKeyActor object`

        - `type: optional "admin_api_key_actor"`

          default: admin_api_key_actor

        - `admin_api_key_id: string`

        - `ip_address: string`

        - `user_agent: string`

      - `ServiceAccountActor object`

        - `type: optional "service_account_actor"`

          default: service_account_actor

        - `ip_address: string`

        - `service_account_id: string`

        - `user_agent: string`

      - `ScimDirectorySyncActor object`

        - `type: optional "scim_directory_sync_actor"`

          default: scim_directory_sync_actor

        - `directory_id: string`

        - `workos_event_id: string`

        - `idp_connection_type: optional string or null`

      - `FederatedIdentityActor object`

        A federated external workload authenticated via a verified OIDC token.

        Carries the verified issuer, subject, and audience claims from the
        presented JWT.

        - `type: optional "federated_identity_actor"`

          default: federated_identity_actor

        - `issuer: string`

        - `subject: string`

        - `audience: optional array of string`

        - `ip_address: optional string or null`

        - `user_agent: optional string or null`

      - `FederatedActor object`

        An external identity asserted by a trusted provider — a cloud-provider
        gateway or a customer-registered federation issuer — acting without an
        Anthropic-provisioned account or service account.

        - `type: optional "federated_actor"`

          default: federated_actor

        - `provider: Aws or Azure or Gcp or Oidc`

          - `Aws object`

            Asserting party: the AWS account the organization is bound to.

            - `type: optional "aws"`

              default: aws

            - `account_id: string`

            - `signed_principal: string`

              The AWS-signed ARN of the IAM principal that requested the token.

          - `Azure object`

            Asserting party: the Azure subscription the organization is bound to.

            - `type: optional "azure"`

              default: azure

            - `subscription_id: string`

          - `Gcp object`

            Asserting party: the GCP project the organization is bound to.

            - `type: optional "gcp"`

              default: gcp

            - `project_number: string`

          - `Oidc object`

            Asserting party: a customer-registered OIDC federation issuer.

            - `type: optional "oidc"`

              default: oidc

            - `issuer: optional string or null`

              The federation issuer's URL. Null when the presented credential failed verification.

        - `ip_address: optional string or null`

        - `subject: optional string or null`

          The provider's verified identifier for the caller; its form depends on the provider.

        - `user_agent: optional string or null`

      - `AttestedDeviceActor object`

        An attested mobile device authenticated via Apple App Attest.

        - `type: optional "attested_device_actor"`

          default: attested_device_actor

        - `external_client_id: string`

        - `kid_hash: string`

        - `ip_address: optional string or null`

        - `user_agent: optional string or null`

    - `decision: "approved" or "dismissed" or "unspecified"`

      - `"approved"`

      - `"dismissed"`

      - `"unspecified"`

    - `mcp_server_id: string`

    - `resolved_count: number`

    - `id: optional string`

      Unique identifier for the activity e.g. 'activity_abcd1234'

    - `created_at: optional string`

      When this activity occurred.

      format: date-time

    - `organization_id: optional string or null`

      Organization ID this activity is associated with

    - `organization_uuid: optional string or null`

      Organization UUID where the activity occurred. Null when the activity is not tied to an organization (for example, login and logout events or calls to the Compliance API).

  - `AdminRequestCreated object`

    Admin request created by an org member (seat upgrade, role upgrade, limit increase, join org, end-user invite).

    - `type: optional "admin_request_created"`

      default: admin_request_created

    - `actor: APIActor or UserActor or UnauthenticatedUserActor or 9 more`

      - `APIActor object`

        - `type: optional "api_actor"`

          default: api_actor

        - `api_key_id: string`

        - `ip_address: string`

        - `user_agent: string`

      - `UserActor object`

        - `type: optional "user_actor"`

          default: user_actor

        - `email_address: string`

          format: email

        - `ip_address: string`

        - `user_agent: string`

        - `user_id: string`

      - `UnauthenticatedUserActor object`

        - `type: optional "unauthenticated_user_actor"`

          default: unauthenticated_user_actor

        - `ip_address: string`

        - `user_agent: string`

        - `unauthenticated_email_address: optional string or null`

          format: email

      - `AnthropicActor object`

        - `type: optional "anthropic_actor"`

          default: anthropic_actor

        - `email_address: optional string or null`

          format: email

      - `SystemActor object`

        Automated background processing performed by Anthropic systems, acting
        without a user or customer credential.

        - `type: optional "system_actor"`

          default: system_actor

        - `service: optional string or null`

          Name of the automated process that performed the action, when known.

      - `AgentActor object`

        An agent acting under its own identity rather than a user's.

        - `type: optional "agent_actor"`

          default: agent_actor

        - `agent_id: string`

          The agent's ID, such as "cagt_01HX...".

      - `AdminAPIKeyActor object`

        - `type: optional "admin_api_key_actor"`

          default: admin_api_key_actor

        - `admin_api_key_id: string`

        - `ip_address: string`

        - `user_agent: string`

      - `ServiceAccountActor object`

        - `type: optional "service_account_actor"`

          default: service_account_actor

        - `ip_address: string`

        - `service_account_id: string`

        - `user_agent: string`

      - `ScimDirectorySyncActor object`

        - `type: optional "scim_directory_sync_actor"`

          default: scim_directory_sync_actor

        - `directory_id: string`

        - `workos_event_id: string`

        - `idp_connection_type: optional string or null`

      - `FederatedIdentityActor object`

        A federated external workload authenticated via a verified OIDC token.

        Carries the verified issuer, subject, and audience claims from the
        presented JWT.

        - `type: optional "federated_identity_actor"`

          default: federated_identity_actor

        - `issuer: string`

        - `subject: string`

        - `audience: optional array of string`

        - `ip_address: optional string or null`

        - `user_agent: optional string or null`

      - `FederatedActor object`

        An external identity asserted by a trusted provider — a cloud-provider
        gateway or a customer-registered federation issuer — acting without an
        Anthropic-provisioned account or service account.

        - `type: optional "federated_actor"`

          default: federated_actor

        - `provider: Aws or Azure or Gcp or Oidc`

          - `Aws object`

            Asserting party: the AWS account the organization is bound to.

            - `type: optional "aws"`

              default: aws

            - `account_id: string`

            - `signed_principal: string`

              The AWS-signed ARN of the IAM principal that requested the token.

          - `Azure object`

            Asserting party: the Azure subscription the organization is bound to.

            - `type: optional "azure"`

              default: azure

            - `subscription_id: string`

          - `Gcp object`

            Asserting party: the GCP project the organization is bound to.

            - `type: optional "gcp"`

              default: gcp

            - `project_number: string`

          - `Oidc object`

            Asserting party: a customer-registered OIDC federation issuer.

            - `type: optional "oidc"`

              default: oidc

            - `issuer: optional string or null`

              The federation issuer's URL. Null when the presented credential failed verification.

        - `ip_address: optional string or null`

        - `subject: optional string or null`

          The provider's verified identifier for the caller; its form depends on the provider.

        - `user_agent: optional string or null`

      - `AttestedDeviceActor object`

        An attested mobile device authenticated via Apple App Attest.

        - `type: optional "attested_device_actor"`

          default: attested_device_actor

        - `external_client_id: string`

        - `kid_hash: string`

        - `ip_address: optional string or null`

        - `user_agent: optional string or null`

    - `request_type: string`

    - `id: optional string`

      Unique identifier for the activity e.g. 'activity_abcd1234'

    - `created_at: optional string`

      When this activity occurred.

      format: date-time

    - `organization_id: optional string or null`

      Organization ID this activity is associated with

    - `organization_uuid: optional string or null`

      Organization UUID where the activity occurred. Null when the activity is not tied to an organization (for example, login and logout events or calls to the Compliance API).

  - `AdminRequestResolved object`

    A member's request for admin action, such as a request for the Developer role, was approved or dismissed. Recorded even when the decision changed nothing else about the member.

    - `type: optional "admin_request_resolved"`

      default: admin_request_resolved

    - `actor: APIActor or UserActor or UnauthenticatedUserActor or 9 more`

      - `APIActor object`

        - `type: optional "api_actor"`

          default: api_actor

        - `api_key_id: string`

        - `ip_address: string`

        - `user_agent: string`

      - `UserActor object`

        - `type: optional "user_actor"`

          default: user_actor

        - `email_address: string`

          format: email

        - `ip_address: string`

        - `user_agent: string`

        - `user_id: string`

      - `UnauthenticatedUserActor object`

        - `type: optional "unauthenticated_user_actor"`

          default: unauthenticated_user_actor

        - `ip_address: string`

        - `user_agent: string`

        - `unauthenticated_email_address: optional string or null`

          format: email

      - `AnthropicActor object`

        - `type: optional "anthropic_actor"`

          default: anthropic_actor

        - `email_address: optional string or null`

          format: email

      - `SystemActor object`

        Automated background processing performed by Anthropic systems, acting
        without a user or customer credential.

        - `type: optional "system_actor"`

          default: system_actor

        - `service: optional string or null`

          Name of the automated process that performed the action, when known.

      - `AgentActor object`

        An agent acting under its own identity rather than a user's.

        - `type: optional "agent_actor"`

          default: agent_actor

        - `agent_id: string`

          The agent's ID, such as "cagt_01HX...".

      - `AdminAPIKeyActor object`

        - `type: optional "admin_api_key_actor"`

          default: admin_api_key_actor

        - `admin_api_key_id: string`

        - `ip_address: string`

        - `user_agent: string`

      - `ServiceAccountActor object`

        - `type: optional "service_account_actor"`

          default: service_account_actor

        - `ip_address: string`

        - `service_account_id: string`

        - `user_agent: string`

      - `ScimDirectorySyncActor object`

        - `type: optional "scim_directory_sync_actor"`

          default: scim_directory_sync_actor

        - `directory_id: string`

        - `workos_event_id: string`

        - `idp_connection_type: optional string or null`

      - `FederatedIdentityActor object`

        A federated external workload authenticated via a verified OIDC token.

        Carries the verified issuer, subject, and audience claims from the
        presented JWT.

        - `type: optional "federated_identity_actor"`

          default: federated_identity_actor

        - `issuer: string`

        - `subject: string`

        - `audience: optional array of string`

        - `ip_address: optional string or null`

        - `user_agent: optional string or null`

      - `FederatedActor object`

        An external identity asserted by a trusted provider — a cloud-provider
        gateway or a customer-registered federation issuer — acting without an
        Anthropic-provisioned account or service account.

        - `type: optional "federated_actor"`

          default: federated_actor

        - `provider: Aws or Azure or Gcp or Oidc`

          - `Aws object`

            Asserting party: the AWS account the organization is bound to.

            - `type: optional "aws"`

              default: aws

            - `account_id: string`

            - `signed_principal: string`

              The AWS-signed ARN of the IAM principal that requested the token.

          - `Azure object`

            Asserting party: the Azure subscription the organization is bound to.

            - `type: optional "azure"`

              default: azure

            - `subscription_id: string`

          - `Gcp object`

            Asserting party: the GCP project the organization is bound to.

            - `type: optional "gcp"`

              default: gcp

            - `project_number: string`

          - `Oidc object`

            Asserting party: a customer-registered OIDC federation issuer.

            - `type: optional "oidc"`

              default: oidc

            - `issuer: optional string or null`

              The federation issuer's URL. Null when the presented credential failed verification.

        - `ip_address: optional string or null`

        - `subject: optional string or null`

          The provider's verified identifier for the caller; its form depends on the provider.

        - `user_agent: optional string or null`

      - `AttestedDeviceActor object`

        An attested mobile device authenticated via Apple App Attest.

        - `type: optional "attested_device_actor"`

          default: attested_device_actor

        - `external_client_id: string`

        - `kid_hash: string`

        - `ip_address: optional string or null`

        - `user_agent: optional string or null`

    - `admin_request_id: string`

      Tagged ID (adrq_...) of the request that was answered.

    - `decision: "approved" or "dismissed" or "unspecified"`

      Whether the request was approved or dismissed.

      - `"approved"`

      - `"dismissed"`

      - `"unspecified"`

    - `request_type: string`

      The kind of request that was answered, for example "role_upgrade".

    - `id: optional string`

      Unique identifier for the activity e.g. 'activity_abcd1234'

    - `created_at: optional string`

      When this activity occurred.

      format: date-time

    - `organization_id: optional string or null`

      Organization ID this activity is associated with

    - `organization_uuid: optional string or null`

      Organization UUID where the activity occurred. Null when the activity is not tied to an organization (for example, login and logout events or calls to the Compliance API).

    - `requested_role: optional string or null`

      The role the member asked for, when the request was for a role.

    - `requester_user_id: optional string or null`

      The member who filed the request; unset for request types filed by no member account.

    - `resolution: optional "decision" or "unspecified" or null`

      How the request was resolved. `decision`: an admin of the organization approved or dismissed it. Omitted on records stored before this field existed. Values may be added over time.

      - `"decision"`

      - `"unspecified"`

  - `AdminSetupChecklistStepDelegated object`

    A step of the Claude Enterprise admin setup checklist was delegated to a teammate — an organization member, or an email address that has not joined the organization yet — replacing any earlier delegation of that step.

    - `type: optional "admin_setup_checklist_step_delegated"`

      default: admin_setup_checklist_step_delegated

    - `actor: APIActor or UserActor or UnauthenticatedUserActor or 9 more`

      - `APIActor object`

        - `type: optional "api_actor"`

          default: api_actor

        - `api_key_id: string`

        - `ip_address: string`

        - `user_agent: string`

      - `UserActor object`

        - `type: optional "user_actor"`

          default: user_actor

        - `email_address: string`

          format: email

        - `ip_address: string`

        - `user_agent: string`

        - `user_id: string`

      - `UnauthenticatedUserActor object`

        - `type: optional "unauthenticated_user_actor"`

          default: unauthenticated_user_actor

        - `ip_address: string`

        - `user_agent: string`

        - `unauthenticated_email_address: optional string or null`

          format: email

      - `AnthropicActor object`

        - `type: optional "anthropic_actor"`

          default: anthropic_actor

        - `email_address: optional string or null`

          format: email

      - `SystemActor object`

        Automated background processing performed by Anthropic systems, acting
        without a user or customer credential.

        - `type: optional "system_actor"`

          default: system_actor

        - `service: optional string or null`

          Name of the automated process that performed the action, when known.

      - `AgentActor object`

        An agent acting under its own identity rather than a user's.

        - `type: optional "agent_actor"`

          default: agent_actor

        - `agent_id: string`

          The agent's ID, such as "cagt_01HX...".

      - `AdminAPIKeyActor object`

        - `type: optional "admin_api_key_actor"`

          default: admin_api_key_actor

        - `admin_api_key_id: string`

        - `ip_address: string`

        - `user_agent: string`

      - `ServiceAccountActor object`

        - `type: optional "service_account_actor"`

          default: service_account_actor

        - `ip_address: string`

        - `service_account_id: string`

        - `user_agent: string`

      - `ScimDirectorySyncActor object`

        - `type: optional "scim_directory_sync_actor"`

          default: scim_directory_sync_actor

        - `directory_id: string`

        - `workos_event_id: string`

        - `idp_connection_type: optional string or null`

      - `FederatedIdentityActor object`

        A federated external workload authenticated via a verified OIDC token.

        Carries the verified issuer, subject, and audience claims from the
        presented JWT.

        - `type: optional "federated_identity_actor"`

          default: federated_identity_actor

        - `issuer: string`

        - `subject: string`

        - `audience: optional array of string`

        - `ip_address: optional string or null`

        - `user_agent: optional string or null`

      - `FederatedActor object`

        An external identity asserted by a trusted provider — a cloud-provider
        gateway or a customer-registered federation issuer — acting without an
        Anthropic-provisioned account or service account.

        - `type: optional "federated_actor"`

          default: federated_actor

        - `provider: Aws or Azure or Gcp or Oidc`

          - `Aws object`

            Asserting party: the AWS account the organization is bound to.

            - `type: optional "aws"`

              default: aws

            - `account_id: string`

            - `signed_principal: string`

              The AWS-signed ARN of the IAM principal that requested the token.

          - `Azure object`

            Asserting party: the Azure subscription the organization is bound to.

            - `type: optional "azure"`

              default: azure

            - `subscription_id: string`

          - `Gcp object`

            Asserting party: the GCP project the organization is bound to.

            - `type: optional "gcp"`

              default: gcp

            - `project_number: string`

          - `Oidc object`

            Asserting party: a customer-registered OIDC federation issuer.

            - `type: optional "oidc"`

              default: oidc

            - `issuer: optional string or null`

              The federation issuer's URL. Null when the presented credential failed verification.

        - `ip_address: optional string or null`

        - `subject: optional string or null`

          The provider's verified identifier for the caller; its form depends on the provider.

        - `user_agent: optional string or null`

      - `AttestedDeviceActor object`

        An attested mobile device authenticated via Apple App Attest.

        - `type: optional "attested_device_actor"`

          default: attested_device_actor

        - `external_client_id: string`

        - `kid_hash: string`

        - `ip_address: optional string or null`

        - `user_agent: optional string or null`

    - `step: string`

      The checklist step that was delegated, for example `enable_sso` or `verify_domain`.

    - `id: optional string`

      Unique identifier for the activity e.g. 'activity_abcd1234'

    - `created_at: optional string`

      When this activity occurred.

      format: date-time

    - `delegate_email: optional string or null`

      Email address the step was delegated to; present only when the delegate is not yet an organization member.

    - `delegate_user_id: optional string or null`

      Tagged ID of the organization member the step was delegated to; absent when the step was delegated to an email address that has not joined the organization.

    - `organization_id: optional string or null`

      Organization ID this activity is associated with

    - `organization_uuid: optional string or null`

      Organization UUID where the activity occurred. Null when the activity is not tied to an organization (for example, login and logout events or calls to the Compliance API).

  - `AdminSetupChecklistStepDelegationCancelled object`

    The delegation of a Claude Enterprise admin setup checklist step was cancelled.

    - `type: optional "admin_setup_checklist_step_delegation_cancelled"`

      default: admin_setup_checklist_step_delegation_cancelled

    - `actor: APIActor or UserActor or UnauthenticatedUserActor or 9 more`

      - `APIActor object`

        - `type: optional "api_actor"`

          default: api_actor

        - `api_key_id: string`

        - `ip_address: string`

        - `user_agent: string`

      - `UserActor object`

        - `type: optional "user_actor"`

          default: user_actor

        - `email_address: string`

          format: email

        - `ip_address: string`

        - `user_agent: string`

        - `user_id: string`

      - `UnauthenticatedUserActor object`

        - `type: optional "unauthenticated_user_actor"`

          default: unauthenticated_user_actor

        - `ip_address: string`

        - `user_agent: string`

        - `unauthenticated_email_address: optional string or null`

          format: email

      - `AnthropicActor object`

        - `type: optional "anthropic_actor"`

          default: anthropic_actor

        - `email_address: optional string or null`

          format: email

      - `SystemActor object`

        Automated background processing performed by Anthropic systems, acting
        without a user or customer credential.

        - `type: optional "system_actor"`

          default: system_actor

        - `service: optional string or null`

          Name of the automated process that performed the action, when known.

      - `AgentActor object`

        An agent acting under its own identity rather than a user's.

        - `type: optional "agent_actor"`

          default: agent_actor

        - `agent_id: string`

          The agent's ID, such as "cagt_01HX...".

      - `AdminAPIKeyActor object`

        - `type: optional "admin_api_key_actor"`

          default: admin_api_key_actor

        - `admin_api_key_id: string`

        - `ip_address: string`

        - `user_agent: string`

      - `ServiceAccountActor object`

        - `type: optional "service_account_actor"`

          default: service_account_actor

        - `ip_address: string`

        - `service_account_id: string`

        - `user_agent: string`

      - `ScimDirectorySyncActor object`

        - `type: optional "scim_directory_sync_actor"`

          default: scim_directory_sync_actor

        - `directory_id: string`

        - `workos_event_id: string`

        - `idp_connection_type: optional string or null`

      - `FederatedIdentityActor object`

        A federated external workload authenticated via a verified OIDC token.

        Carries the verified issuer, subject, and audience claims from the
        presented JWT.

        - `type: optional "federated_identity_actor"`

          default: federated_identity_actor

        - `issuer: string`

        - `subject: string`

        - `audience: optional array of string`

        - `ip_address: optional string or null`

        - `user_agent: optional string or null`

      - `FederatedActor object`

        An external identity asserted by a trusted provider — a cloud-provider
        gateway or a customer-registered federation issuer — acting without an
        Anthropic-provisioned account or service account.

        - `type: optional "federated_actor"`

          default: federated_actor

        - `provider: Aws or Azure or Gcp or Oidc`

          - `Aws object`

            Asserting party: the AWS account the organization is bound to.

            - `type: optional "aws"`

              default: aws

            - `account_id: string`

            - `signed_principal: string`

              The AWS-signed ARN of the IAM principal that requested the token.

          - `Azure object`

            Asserting party: the Azure subscription the organization is bound to.

            - `type: optional "azure"`

              default: azure

            - `subscription_id: string`

          - `Gcp object`

            Asserting party: the GCP project the organization is bound to.

            - `type: optional "gcp"`

              default: gcp

            - `project_number: string`

          - `Oidc object`

            Asserting party: a customer-registered OIDC federation issuer.

            - `type: optional "oidc"`

              default: oidc

            - `issuer: optional string or null`

              The federation issuer's URL. Null when the presented credential failed verification.

        - `ip_address: optional string or null`

        - `subject: optional string or null`

          The provider's verified identifier for the caller; its form depends on the provider.

        - `user_agent: optional string or null`

      - `AttestedDeviceActor object`

        An attested mobile device authenticated via Apple App Attest.

        - `type: optional "attested_device_actor"`

          default: attested_device_actor

        - `external_client_id: string`

        - `kid_hash: string`

        - `ip_address: optional string or null`

        - `user_agent: optional string or null`

    - `step: string`

      The checklist step whose delegation was cancelled.

    - `id: optional string`

      Unique identifier for the activity e.g. 'activity_abcd1234'

    - `created_at: optional string`

      When this activity occurred.

      format: date-time

    - `organization_id: optional string or null`

      Organization ID this activity is associated with

    - `organization_uuid: optional string or null`

      Organization UUID where the activity occurred. Null when the activity is not tied to an organization (for example, login and logout events or calls to the Compliance API).

  - `AgeVerified object`

    User age was verified.

    This activity type is retired: this feed no longer records age
    verifications. Activities of this type recorded earlier are still returned.

    - `type: optional "age_verified"`

      default: age_verified

    - `actor: APIActor or UserActor or UnauthenticatedUserActor or 9 more`

      - `APIActor object`

        - `type: optional "api_actor"`

          default: api_actor

        - `api_key_id: string`

        - `ip_address: string`

        - `user_agent: string`

      - `UserActor object`

        - `type: optional "user_actor"`

          default: user_actor

        - `email_address: string`

          format: email

        - `ip_address: string`

        - `user_agent: string`

        - `user_id: string`

      - `UnauthenticatedUserActor object`

        - `type: optional "unauthenticated_user_actor"`

          default: unauthenticated_user_actor

        - `ip_address: string`

        - `user_agent: string`

        - `unauthenticated_email_address: optional string or null`

          format: email

      - `AnthropicActor object`

        - `type: optional "anthropic_actor"`

          default: anthropic_actor

        - `email_address: optional string or null`

          format: email

      - `SystemActor object`

        Automated background processing performed by Anthropic systems, acting
        without a user or customer credential.

        - `type: optional "system_actor"`

          default: system_actor

        - `service: optional string or null`

          Name of the automated process that performed the action, when known.

      - `AgentActor object`

        An agent acting under its own identity rather than a user's.

        - `type: optional "agent_actor"`

          default: agent_actor

        - `agent_id: string`

          The agent's ID, such as "cagt_01HX...".

      - `AdminAPIKeyActor object`

        - `type: optional "admin_api_key_actor"`

          default: admin_api_key_actor

        - `admin_api_key_id: string`

        - `ip_address: string`

        - `user_agent: string`

      - `ServiceAccountActor object`

        - `type: optional "service_account_actor"`

          default: service_account_actor

        - `ip_address: string`

        - `service_account_id: string`

        - `user_agent: string`

      - `ScimDirectorySyncActor object`

        - `type: optional "scim_directory_sync_actor"`

          default: scim_directory_sync_actor

        - `directory_id: string`

        - `workos_event_id: string`

        - `idp_connection_type: optional string or null`

      - `FederatedIdentityActor object`

        A federated external workload authenticated via a verified OIDC token.

        Carries the verified issuer, subject, and audience claims from the
        presented JWT.

        - `type: optional "federated_identity_actor"`

          default: federated_identity_actor

        - `issuer: string`

        - `subject: string`

        - `audience: optional array of string`

        - `ip_address: optional string or null`

        - `user_agent: optional string or null`

      - `FederatedActor object`

        An external identity asserted by a trusted provider — a cloud-provider
        gateway or a customer-registered federation issuer — acting without an
        Anthropic-provisioned account or service account.

        - `type: optional "federated_actor"`

          default: federated_actor

        - `provider: Aws or Azure or Gcp or Oidc`

          - `Aws object`

            Asserting party: the AWS account the organization is bound to.

            - `type: optional "aws"`

              default: aws

            - `account_id: string`

            - `signed_principal: string`

              The AWS-signed ARN of the IAM principal that requested the token.

          - `Azure object`

            Asserting party: the Azure subscription the organization is bound to.

            - `type: optional "azure"`

              default: azure

            - `subscription_id: string`

          - `Gcp object`

            Asserting party: the GCP project the organization is bound to.

            - `type: optional "gcp"`

              default: gcp

            - `project_number: string`

          - `Oidc object`

            Asserting party: a customer-registered OIDC federation issuer.

            - `type: optional "oidc"`

              default: oidc

            - `issuer: optional string or null`

              The federation issuer's URL. Null when the presented credential failed verification.

        - `ip_address: optional string or null`

        - `subject: optional string or null`

          The provider's verified identifier for the caller; its form depends on the provider.

        - `user_agent: optional string or null`

      - `AttestedDeviceActor object`

        An attested mobile device authenticated via Apple App Attest.

        - `type: optional "attested_device_actor"`

          default: attested_device_actor

        - `external_client_id: string`

        - `kid_hash: string`

        - `ip_address: optional string or null`

        - `user_agent: optional string or null`

    - `id: optional string`

      Unique identifier for the activity e.g. 'activity_abcd1234'

    - `created_at: optional string`

      When this activity occurred.

      format: date-time

    - `organization_id: optional string or null`

      Organization ID this activity is associated with

    - `organization_uuid: optional string or null`

      Organization UUID where the activity occurred. Null when the activity is not tied to an organization (for example, login and logout events or calls to the Compliance API).

  - `AnonymousMobileLoginAttempted object`

    Anonymous mobile login was attempted.

    - `type: optional "anonymous_mobile_login_attempted"`

      default: anonymous_mobile_login_attempted

    - `actor: APIActor or UserActor or UnauthenticatedUserActor or 9 more`

      - `APIActor object`

        - `type: optional "api_actor"`

          default: api_actor

        - `api_key_id: string`

        - `ip_address: string`

        - `user_agent: string`

      - `UserActor object`

        - `type: optional "user_actor"`

          default: user_actor

        - `email_address: string`

          format: email

        - `ip_address: string`

        - `user_agent: string`

        - `user_id: string`

      - `UnauthenticatedUserActor object`

        - `type: optional "unauthenticated_user_actor"`

          default: unauthenticated_user_actor

        - `ip_address: string`

        - `user_agent: string`

        - `unauthenticated_email_address: optional string or null`

          format: email

      - `AnthropicActor object`

        - `type: optional "anthropic_actor"`

          default: anthropic_actor

        - `email_address: optional string or null`

          format: email

      - `SystemActor object`

        Automated background processing performed by Anthropic systems, acting
        without a user or customer credential.

        - `type: optional "system_actor"`

          default: system_actor

        - `service: optional string or null`

          Name of the automated process that performed the action, when known.

      - `AgentActor object`

        An agent acting under its own identity rather than a user's.

        - `type: optional "agent_actor"`

          default: agent_actor

        - `agent_id: string`

          The agent's ID, such as "cagt_01HX...".

      - `AdminAPIKeyActor object`

        - `type: optional "admin_api_key_actor"`

          default: admin_api_key_actor

        - `admin_api_key_id: string`

        - `ip_address: string`

        - `user_agent: string`

      - `ServiceAccountActor object`

        - `type: optional "service_account_actor"`

          default: service_account_actor

        - `ip_address: string`

        - `service_account_id: string`

        - `user_agent: string`

      - `ScimDirectorySyncActor object`

        - `type: optional "scim_directory_sync_actor"`

          default: scim_directory_sync_actor

        - `directory_id: string`

        - `workos_event_id: string`

        - `idp_connection_type: optional string or null`

      - `FederatedIdentityActor object`

        A federated external workload authenticated via a verified OIDC token.

        Carries the verified issuer, subject, and audience claims from the
        presented JWT.

        - `type: optional "federated_identity_actor"`

          default: federated_identity_actor

        - `issuer: string`

        - `subject: string`

        - `audience: optional array of string`

        - `ip_address: optional string or null`

        - `user_agent: optional string or null`

      - `FederatedActor object`

        An external identity asserted by a trusted provider — a cloud-provider
        gateway or a customer-registered federation issuer — acting without an
        Anthropic-provisioned account or service account.

        - `type: optional "federated_actor"`

          default: federated_actor

        - `provider: Aws or Azure or Gcp or Oidc`

          - `Aws object`

            Asserting party: the AWS account the organization is bound to.

            - `type: optional "aws"`

              default: aws

            - `account_id: string`

            - `signed_principal: string`

              The AWS-signed ARN of the IAM principal that requested the token.

          - `Azure object`

            Asserting party: the Azure subscription the organization is bound to.

            - `type: optional "azure"`

              default: azure

            - `subscription_id: string`

          - `Gcp object`

            Asserting party: the GCP project the organization is bound to.

            - `type: optional "gcp"`

              default: gcp

            - `project_number: string`

          - `Oidc object`

            Asserting party: a customer-registered OIDC federation issuer.

            - `type: optional "oidc"`

              default: oidc

            - `issuer: optional string or null`

              The federation issuer's URL. Null when the presented credential failed verification.

        - `ip_address: optional string or null`

        - `subject: optional string or null`

          The provider's verified identifier for the caller; its form depends on the provider.

        - `user_agent: optional string or null`

      - `AttestedDeviceActor object`

        An attested mobile device authenticated via Apple App Attest.

        - `type: optional "attested_device_actor"`

          default: attested_device_actor

        - `external_client_id: string`

        - `kid_hash: string`

        - `ip_address: optional string or null`

        - `user_agent: optional string or null`

    - `id: optional string`

      Unique identifier for the activity e.g. 'activity_abcd1234'

    - `created_at: optional string`

      When this activity occurred.

      format: date-time

    - `organization_id: optional string or null`

      Organization ID this activity is associated with

    - `organization_uuid: optional string or null`

      Organization UUID where the activity occurred. Null when the activity is not tied to an organization (for example, login and logout events or calls to the Compliance API).

  - `AnthropicAccess object`

    An Anthropic employee accessed customer data under a permitted access reason.

    - `type: optional "anthropic_access"`

      default: anthropic_access

    - `actor: APIActor or UserActor or UnauthenticatedUserActor or 9 more`

      - `APIActor object`

        - `type: optional "api_actor"`

          default: api_actor

        - `api_key_id: string`

        - `ip_address: string`

        - `user_agent: string`

      - `UserActor object`

        - `type: optional "user_actor"`

          default: user_actor

        - `email_address: string`

          format: email

        - `ip_address: string`

        - `user_agent: string`

        - `user_id: string`

      - `UnauthenticatedUserActor object`

        - `type: optional "unauthenticated_user_actor"`

          default: unauthenticated_user_actor

        - `ip_address: string`

        - `user_agent: string`

        - `unauthenticated_email_address: optional string or null`

          format: email

      - `AnthropicActor object`

        - `type: optional "anthropic_actor"`

          default: anthropic_actor

        - `email_address: optional string or null`

          format: email

      - `SystemActor object`

        Automated background processing performed by Anthropic systems, acting
        without a user or customer credential.

        - `type: optional "system_actor"`

          default: system_actor

        - `service: optional string or null`

          Name of the automated process that performed the action, when known.

      - `AgentActor object`

        An agent acting under its own identity rather than a user's.

        - `type: optional "agent_actor"`

          default: agent_actor

        - `agent_id: string`

          The agent's ID, such as "cagt_01HX...".

      - `AdminAPIKeyActor object`

        - `type: optional "admin_api_key_actor"`

          default: admin_api_key_actor

        - `admin_api_key_id: string`

        - `ip_address: string`

        - `user_agent: string`

      - `ServiceAccountActor object`

        - `type: optional "service_account_actor"`

          default: service_account_actor

        - `ip_address: string`

        - `service_account_id: string`

        - `user_agent: string`

      - `ScimDirectorySyncActor object`

        - `type: optional "scim_directory_sync_actor"`

          default: scim_directory_sync_actor

        - `directory_id: string`

        - `workos_event_id: string`

        - `idp_connection_type: optional string or null`

      - `FederatedIdentityActor object`

        A federated external workload authenticated via a verified OIDC token.

        Carries the verified issuer, subject, and audience claims from the
        presented JWT.

        - `type: optional "federated_identity_actor"`

          default: federated_identity_actor

        - `issuer: string`

        - `subject: string`

        - `audience: optional array of string`

        - `ip_address: optional string or null`

        - `user_agent: optional string or null`

      - `FederatedActor object`

        An external identity asserted by a trusted provider — a cloud-provider
        gateway or a customer-registered federation issuer — acting without an
        Anthropic-provisioned account or service account.

        - `type: optional "federated_actor"`

          default: federated_actor

        - `provider: Aws or Azure or Gcp or Oidc`

          - `Aws object`

            Asserting party: the AWS account the organization is bound to.

            - `type: optional "aws"`

              default: aws

            - `account_id: string`

            - `signed_principal: string`

              The AWS-signed ARN of the IAM principal that requested the token.

          - `Azure object`

            Asserting party: the Azure subscription the organization is bound to.

            - `type: optional "azure"`

              default: azure

            - `subscription_id: string`

          - `Gcp object`

            Asserting party: the GCP project the organization is bound to.

            - `type: optional "gcp"`

              default: gcp

            - `project_number: string`

          - `Oidc object`

            Asserting party: a customer-registered OIDC federation issuer.

            - `type: optional "oidc"`

              default: oidc

            - `issuer: optional string or null`

              The federation issuer's URL. Null when the presented credential failed verification.

        - `ip_address: optional string or null`

        - `subject: optional string or null`

          The provider's verified identifier for the caller; its form depends on the provider.

        - `user_agent: optional string or null`

      - `AttestedDeviceActor object`

        An attested mobile device authenticated via Apple App Attest.

        - `type: optional "attested_device_actor"`

          default: attested_device_actor

        - `external_client_id: string`

        - `kid_hash: string`

        - `ip_address: optional string or null`

        - `user_agent: optional string or null`

    - `reason_code: "incident_response" or "safety_review" or "unspecified"`

      The permitted access reason under which the data was accessed.

      - `"incident_response"`

      - `"safety_review"`

      - `"unspecified"`

    - `id: optional string`

      Unique identifier for the activity e.g. 'activity_abcd1234'

    - `accessed_at: optional string or null`

      When the data was accessed.

      format: date-time

    - `accessor_department: optional string or null`

      The team or department of the Anthropic employee who accessed the data.

    - `created_at: optional string`

      When this activity occurred.

      format: date-time

    - `organization_id: optional string or null`

      Organization ID this activity is associated with

    - `organization_uuid: optional string or null`

      Organization UUID where the activity occurred. Null when the activity is not tied to an organization (for example, login and logout events or calls to the Compliance API).

    - `resource_details: optional object or null`

      The resource that was accessed. Some records do not name one.

      - `type: string`

        The kind of resource, for example "message" (a Messages API request). More kinds will be added, so clients should accept any value.

      - `id: string`

        The resource's identifier as the organization knows it, e.g. the tagged ID "msg_01HX...".

    - `transparency_log_leaf_index: optional number or null`

      The transparency log's org-scoped leaf index for this activity, when it was ingested through the tamper-evident log. An UNVERIFIED lookup hint: presence is never evidence of log inclusion — verify via the log's inclusion proof before treating the activity as tamper-logged. Absent for activities recorded before transparency-log coverage or outside it.

    - `user_profile_id: optional string or null`

      Tagged ID of the user profile the accessed data was created under, e.g. "uprof_01HX...". Present only when the data was created under a user profile.

    - `workspace_id: optional string or null`

      Tagged workspace ID, e.g. "wrkspc_01HX...". Not set when the data is not attributed to a workspace.

    - `workspace_uuid: optional string or null`

      **Deprecated**

      The workspace's ID as a UUID. Deprecated: use workspace_id instead.

  - `APIKeyCreated object`

    Activity logged when a new API key is created.

    - `type: optional "api_key_created"`

      default: api_key_created

    - `actor: APIActor or UserActor or UnauthenticatedUserActor or 9 more`

      - `APIActor object`

        - `type: optional "api_actor"`

          default: api_actor

        - `api_key_id: string`

        - `ip_address: string`

        - `user_agent: string`

      - `UserActor object`

        - `type: optional "user_actor"`

          default: user_actor

        - `email_address: string`

          format: email

        - `ip_address: string`

        - `user_agent: string`

        - `user_id: string`

      - `UnauthenticatedUserActor object`

        - `type: optional "unauthenticated_user_actor"`

          default: unauthenticated_user_actor

        - `ip_address: string`

        - `user_agent: string`

        - `unauthenticated_email_address: optional string or null`

          format: email

      - `AnthropicActor object`

        - `type: optional "anthropic_actor"`

          default: anthropic_actor

        - `email_address: optional string or null`

          format: email

      - `SystemActor object`

        Automated background processing performed by Anthropic systems, acting
        without a user or customer credential.

        - `type: optional "system_actor"`

          default: system_actor

        - `service: optional string or null`

          Name of the automated process that performed the action, when known.

      - `AgentActor object`

        An agent acting under its own identity rather than a user's.

        - `type: optional "agent_actor"`

          default: agent_actor

        - `agent_id: string`

          The agent's ID, such as "cagt_01HX...".

      - `AdminAPIKeyActor object`

        - `type: optional "admin_api_key_actor"`

          default: admin_api_key_actor

        - `admin_api_key_id: string`

        - `ip_address: string`

        - `user_agent: string`

      - `ServiceAccountActor object`

        - `type: optional "service_account_actor"`

          default: service_account_actor

        - `ip_address: string`

        - `service_account_id: string`

        - `user_agent: string`

      - `ScimDirectorySyncActor object`

        - `type: optional "scim_directory_sync_actor"`

          default: scim_directory_sync_actor

        - `directory_id: string`

        - `workos_event_id: string`

        - `idp_connection_type: optional string or null`

      - `FederatedIdentityActor object`

        A federated external workload authenticated via a verified OIDC token.

        Carries the verified issuer, subject, and audience claims from the
        presented JWT.

        - `type: optional "federated_identity_actor"`

          default: federated_identity_actor

        - `issuer: string`

        - `subject: string`

        - `audience: optional array of string`

        - `ip_address: optional string or null`

        - `user_agent: optional string or null`

      - `FederatedActor object`

        An external identity asserted by a trusted provider — a cloud-provider
        gateway or a customer-registered federation issuer — acting without an
        Anthropic-provisioned account or service account.

        - `type: optional "federated_actor"`

          default: federated_actor

        - `provider: Aws or Azure or Gcp or Oidc`

          - `Aws object`

            Asserting party: the AWS account the organization is bound to.

            - `type: optional "aws"`

              default: aws

            - `account_id: string`

            - `signed_principal: string`

              The AWS-signed ARN of the IAM principal that requested the token.

          - `Azure object`

            Asserting party: the Azure subscription the organization is bound to.

            - `type: optional "azure"`

              default: azure

            - `subscription_id: string`

          - `Gcp object`

            Asserting party: the GCP project the organization is bound to.

            - `type: optional "gcp"`

              default: gcp

            - `project_number: string`

          - `Oidc object`

            Asserting party: a customer-registered OIDC federation issuer.

            - `type: optional "oidc"`

              default: oidc

            - `issuer: optional string or null`

              The federation issuer's URL. Null when the presented credential failed verification.

        - `ip_address: optional string or null`

        - `subject: optional string or null`

          The provider's verified identifier for the caller; its form depends on the provider.

        - `user_agent: optional string or null`

      - `AttestedDeviceActor object`

        An attested mobile device authenticated via Apple App Attest.

        - `type: optional "attested_device_actor"`

          default: attested_device_actor

        - `external_client_id: string`

        - `kid_hash: string`

        - `ip_address: optional string or null`

        - `user_agent: optional string or null`

    - `api_key_id: string`

      The tagged ID of the created API key

    - `id: optional string`

      Unique identifier for the activity e.g. 'activity_abcd1234'

    - `created_at: optional string`

      When this activity occurred.

      format: date-time

    - `organization_id: optional string or null`

      Organization ID this activity is associated with

    - `organization_uuid: optional string or null`

      Organization UUID where the activity occurred. Null when the activity is not tied to an organization (for example, login and logout events or calls to the Compliance API).

    - `restricted_to_organization: optional boolean or null`

      Whether the key was restricted to the creating organization, rather than granted access across the whole parent organization

    - `scopes: optional array of string`

      The scopes for this API key

  - `AppleWatchLoginSucceeded object`

    A user's Apple Watch was signed in to Claude through the Claude app on their iPhone.

    - `type: optional "apple_watch_login_succeeded"`

      default: apple_watch_login_succeeded

    - `actor: APIActor or UserActor or UnauthenticatedUserActor or 9 more`

      - `APIActor object`

        - `type: optional "api_actor"`

          default: api_actor

        - `api_key_id: string`

        - `ip_address: string`

        - `user_agent: string`

      - `UserActor object`

        - `type: optional "user_actor"`

          default: user_actor

        - `email_address: string`

          format: email

        - `ip_address: string`

        - `user_agent: string`

        - `user_id: string`

      - `UnauthenticatedUserActor object`

        - `type: optional "unauthenticated_user_actor"`

          default: unauthenticated_user_actor

        - `ip_address: string`

        - `user_agent: string`

        - `unauthenticated_email_address: optional string or null`

          format: email

      - `AnthropicActor object`

        - `type: optional "anthropic_actor"`

          default: anthropic_actor

        - `email_address: optional string or null`

          format: email

      - `SystemActor object`

        Automated background processing performed by Anthropic systems, acting
        without a user or customer credential.

        - `type: optional "system_actor"`

          default: system_actor

        - `service: optional string or null`

          Name of the automated process that performed the action, when known.

      - `AgentActor object`

        An agent acting under its own identity rather than a user's.

        - `type: optional "agent_actor"`

          default: agent_actor

        - `agent_id: string`

          The agent's ID, such as "cagt_01HX...".

      - `AdminAPIKeyActor object`

        - `type: optional "admin_api_key_actor"`

          default: admin_api_key_actor

        - `admin_api_key_id: string`

        - `ip_address: string`

        - `user_agent: string`

      - `ServiceAccountActor object`

        - `type: optional "service_account_actor"`

          default: service_account_actor

        - `ip_address: string`

        - `service_account_id: string`

        - `user_agent: string`

      - `ScimDirectorySyncActor object`

        - `type: optional "scim_directory_sync_actor"`

          default: scim_directory_sync_actor

        - `directory_id: string`

        - `workos_event_id: string`

        - `idp_connection_type: optional string or null`

      - `FederatedIdentityActor object`

        A federated external workload authenticated via a verified OIDC token.

        Carries the verified issuer, subject, and audience claims from the
        presented JWT.

        - `type: optional "federated_identity_actor"`

          default: federated_identity_actor

        - `issuer: string`

        - `subject: string`

        - `audience: optional array of string`

        - `ip_address: optional string or null`

        - `user_agent: optional string or null`

      - `FederatedActor object`

        An external identity asserted by a trusted provider — a cloud-provider
        gateway or a customer-registered federation issuer — acting without an
        Anthropic-provisioned account or service account.

        - `type: optional "federated_actor"`

          default: federated_actor

        - `provider: Aws or Azure or Gcp or Oidc`

          - `Aws object`

            Asserting party: the AWS account the organization is bound to.

            - `type: optional "aws"`

              default: aws

            - `account_id: string`

            - `signed_principal: string`

              The AWS-signed ARN of the IAM principal that requested the token.

          - `Azure object`

            Asserting party: the Azure subscription the organization is bound to.

            - `type: optional "azure"`

              default: azure

            - `subscription_id: string`

          - `Gcp object`

            Asserting party: the GCP project the organization is bound to.

            - `type: optional "gcp"`

              default: gcp

            - `project_number: string`

          - `Oidc object`

            Asserting party: a customer-registered OIDC federation issuer.

            - `type: optional "oidc"`

              default: oidc

            - `issuer: optional string or null`

              The federation issuer's URL. Null when the presented credential failed verification.

        - `ip_address: optional string or null`

        - `subject: optional string or null`

          The provider's verified identifier for the caller; its form depends on the provider.

        - `user_agent: optional string or null`

      - `AttestedDeviceActor object`

        An attested mobile device authenticated via Apple App Attest.

        - `type: optional "attested_device_actor"`

          default: attested_device_actor

        - `external_client_id: string`

        - `kid_hash: string`

        - `ip_address: optional string or null`

        - `user_agent: optional string or null`

    - `id: optional string`

      Unique identifier for the activity e.g. 'activity_abcd1234'

    - `created_at: optional string`

      When this activity occurred.

      format: date-time

    - `organization_id: optional string or null`

      Organization ID this activity is associated with

    - `organization_uuid: optional string or null`

      Organization UUID where the activity occurred. Null when the activity is not tied to an organization (for example, login and logout events or calls to the Compliance API).

  - `ClaudeArtifactAccessFailed object`

    An attempt to access an artifact failed.

    - `type: optional "claude_artifact_access_failed"`

      default: claude_artifact_access_failed

    - `actor: APIActor or UserActor or UnauthenticatedUserActor or 9 more`

      - `APIActor object`

        - `type: optional "api_actor"`

          default: api_actor

        - `api_key_id: string`

        - `ip_address: string`

        - `user_agent: string`

      - `UserActor object`

        - `type: optional "user_actor"`

          default: user_actor

        - `email_address: string`

          format: email

        - `ip_address: string`

        - `user_agent: string`

        - `user_id: string`

      - `UnauthenticatedUserActor object`

        - `type: optional "unauthenticated_user_actor"`

          default: unauthenticated_user_actor

        - `ip_address: string`

        - `user_agent: string`

        - `unauthenticated_email_address: optional string or null`

          format: email

      - `AnthropicActor object`

        - `type: optional "anthropic_actor"`

          default: anthropic_actor

        - `email_address: optional string or null`

          format: email

      - `SystemActor object`

        Automated background processing performed by Anthropic systems, acting
        without a user or customer credential.

        - `type: optional "system_actor"`

          default: system_actor

        - `service: optional string or null`

          Name of the automated process that performed the action, when known.

      - `AgentActor object`

        An agent acting under its own identity rather than a user's.

        - `type: optional "agent_actor"`

          default: agent_actor

        - `agent_id: string`

          The agent's ID, such as "cagt_01HX...".

      - `AdminAPIKeyActor object`

        - `type: optional "admin_api_key_actor"`

          default: admin_api_key_actor

        - `admin_api_key_id: string`

        - `ip_address: string`

        - `user_agent: string`

      - `ServiceAccountActor object`

        - `type: optional "service_account_actor"`

          default: service_account_actor

        - `ip_address: string`

        - `service_account_id: string`

        - `user_agent: string`

      - `ScimDirectorySyncActor object`

        - `type: optional "scim_directory_sync_actor"`

          default: scim_directory_sync_actor

        - `directory_id: string`

        - `workos_event_id: string`

        - `idp_connection_type: optional string or null`

      - `FederatedIdentityActor object`

        A federated external workload authenticated via a verified OIDC token.

        Carries the verified issuer, subject, and audience claims from the
        presented JWT.

        - `type: optional "federated_identity_actor"`

          default: federated_identity_actor

        - `issuer: string`

        - `subject: string`

        - `audience: optional array of string`

        - `ip_address: optional string or null`

        - `user_agent: optional string or null`

      - `FederatedActor object`

        An external identity asserted by a trusted provider — a cloud-provider
        gateway or a customer-registered federation issuer — acting without an
        Anthropic-provisioned account or service account.

        - `type: optional "federated_actor"`

          default: federated_actor

        - `provider: Aws or Azure or Gcp or Oidc`

          - `Aws object`

            Asserting party: the AWS account the organization is bound to.

            - `type: optional "aws"`

              default: aws

            - `account_id: string`

            - `signed_principal: string`

              The AWS-signed ARN of the IAM principal that requested the token.

          - `Azure object`

            Asserting party: the Azure subscription the organization is bound to.

            - `type: optional "azure"`

              default: azure

            - `subscription_id: string`

          - `Gcp object`

            Asserting party: the GCP project the organization is bound to.

            - `type: optional "gcp"`

              default: gcp

            - `project_number: string`

          - `Oidc object`

            Asserting party: a customer-registered OIDC federation issuer.

            - `type: optional "oidc"`

              default: oidc

            - `issuer: optional string or null`

              The federation issuer's URL. Null when the presented credential failed verification.

        - `ip_address: optional string or null`

        - `subject: optional string or null`

          The provider's verified identifier for the caller; its form depends on the provider.

        - `user_agent: optional string or null`

      - `AttestedDeviceActor object`

        An attested mobile device authenticated via Apple App Attest.

        - `type: optional "attested_device_actor"`

          default: attested_device_actor

        - `external_client_id: string`

        - `kid_hash: string`

        - `ip_address: optional string or null`

        - `user_agent: optional string or null`

    - `id: optional string`

      Unique identifier for the activity e.g. 'activity_abcd1234'

    - `claude_artifact_id: optional string or null`

      The artifact's identifier, when known.

    - `claude_artifact_version_id: optional string or null`

      The version of the artifact the user attempted to access, when known.

    - `created_at: optional string`

      When this activity occurred.

      format: date-time

    - `organization_id: optional string or null`

      Organization ID this activity is associated with

    - `organization_uuid: optional string or null`

      Organization UUID where the activity occurred. Null when the activity is not tied to an organization (for example, login and logout events or calls to the Compliance API).

    - `reason: optional string or null`

      The reason access was denied, when recorded.

  - `ClaudeArtifactCommented object`

    Comment activity on a published artifact: a comment was added, a thread's resolved state was changed, or a thread was deleted. The actor is the user who performed the action; the comment text itself is stored with the artifact and is not part of this record.

    - `type: optional "claude_artifact_commented"`

      default: claude_artifact_commented

    - `actor: APIActor or UserActor or UnauthenticatedUserActor or 9 more`

      - `APIActor object`

        - `type: optional "api_actor"`

          default: api_actor

        - `api_key_id: string`

        - `ip_address: string`

        - `user_agent: string`

      - `UserActor object`

        - `type: optional "user_actor"`

          default: user_actor

        - `email_address: string`

          format: email

        - `ip_address: string`

        - `user_agent: string`

        - `user_id: string`

      - `UnauthenticatedUserActor object`

        - `type: optional "unauthenticated_user_actor"`

          default: unauthenticated_user_actor

        - `ip_address: string`

        - `user_agent: string`

        - `unauthenticated_email_address: optional string or null`

          format: email

      - `AnthropicActor object`

        - `type: optional "anthropic_actor"`

          default: anthropic_actor

        - `email_address: optional string or null`

          format: email

      - `SystemActor object`

        Automated background processing performed by Anthropic systems, acting
        without a user or customer credential.

        - `type: optional "system_actor"`

          default: system_actor

        - `service: optional string or null`

          Name of the automated process that performed the action, when known.

      - `AgentActor object`

        An agent acting under its own identity rather than a user's.

        - `type: optional "agent_actor"`

          default: agent_actor

        - `agent_id: string`

          The agent's ID, such as "cagt_01HX...".

      - `AdminAPIKeyActor object`

        - `type: optional "admin_api_key_actor"`

          default: admin_api_key_actor

        - `admin_api_key_id: string`

        - `ip_address: string`

        - `user_agent: string`

      - `ServiceAccountActor object`

        - `type: optional "service_account_actor"`

          default: service_account_actor

        - `ip_address: string`

        - `service_account_id: string`

        - `user_agent: string`

      - `ScimDirectorySyncActor object`

        - `type: optional "scim_directory_sync_actor"`

          default: scim_directory_sync_actor

        - `directory_id: string`

        - `workos_event_id: string`

        - `idp_connection_type: optional string or null`

      - `FederatedIdentityActor object`

        A federated external workload authenticated via a verified OIDC token.

        Carries the verified issuer, subject, and audience claims from the
        presented JWT.

        - `type: optional "federated_identity_actor"`

          default: federated_identity_actor

        - `issuer: string`

        - `subject: string`

        - `audience: optional array of string`

        - `ip_address: optional string or null`

        - `user_agent: optional string or null`

      - `FederatedActor object`

        An external identity asserted by a trusted provider — a cloud-provider
        gateway or a customer-registered federation issuer — acting without an
        Anthropic-provisioned account or service account.

        - `type: optional "federated_actor"`

          default: federated_actor

        - `provider: Aws or Azure or Gcp or Oidc`

          - `Aws object`

            Asserting party: the AWS account the organization is bound to.

            - `type: optional "aws"`

              default: aws

            - `account_id: string`

            - `signed_principal: string`

              The AWS-signed ARN of the IAM principal that requested the token.

          - `Azure object`

            Asserting party: the Azure subscription the organization is bound to.

            - `type: optional "azure"`

              default: azure

            - `subscription_id: string`

          - `Gcp object`

            Asserting party: the GCP project the organization is bound to.

            - `type: optional "gcp"`

              default: gcp

            - `project_number: string`

          - `Oidc object`

            Asserting party: a customer-registered OIDC federation issuer.

            - `type: optional "oidc"`

              default: oidc

            - `issuer: optional string or null`

              The federation issuer's URL. Null when the presented credential failed verification.

        - `ip_address: optional string or null`

        - `subject: optional string or null`

          The provider's verified identifier for the caller; its form depends on the provider.

        - `user_agent: optional string or null`

      - `AttestedDeviceActor object`

        An attested mobile device authenticated via Apple App Attest.

        - `type: optional "attested_device_actor"`

          default: attested_device_actor

        - `external_client_id: string`

        - `kid_hash: string`

        - `ip_address: optional string or null`

        - `user_agent: optional string or null`

    - `claude_artifact_id: string`

      The artifact's identifier.

    - `comment_action: "activate_thread" or "asked_resolve" or "create_thread" or 12 more`

      The action recorded: for example a new comment thread, a reply to an existing thread, a thread resolved, reopened, or deleted, a thread's Claude activation granted or revoked, a comment's text rewritten by its author, an existing comment sent to Claude or withdrawn from Claude, or a thread resolved by a Claude session.

      - `"activate_thread"`

      - `"asked_resolve"`

      - `"create_thread"`

      - `"deactivate_thread"`

      - `"delete_comment"`

      - `"delete_thread"`

      - `"edit_comment"`

      - `"move_thread"`

      - `"reopen"`

      - `"reply"`

      - `"resolve"`

      - `"send_to_claude"`

      - `"session_resolve"`

      - `"unsend_to_claude"`

      - `"unspecified"`

    - `id: optional string`

      Unique identifier for the activity e.g. 'activity_abcd1234'

    - `actor_outside_organization: optional boolean or null`

      True when the person who acted belongs to a different organization than the artifact's owner organization, such as someone invited by email who accepted commenter or editor access. Absent on older events; treat absence as false.

    - `claude_artifact_comment_id: optional string or null`

      The comment's identifier. Present when the activity relates to a specific comment, for example a new comment, an author's edit of one, or an existing comment sent to Claude or withdrawn from Claude; absent for thread-level actions performed without a comment, such as resolve, reopen, deletion, an activation change, or a resolve by a Claude session.

    - `claude_artifact_comment_thread_id: optional string or null`

      The comment thread's identifier.

    - `claude_artifact_version_id: optional string or null`

      The artifact version the comment activity applied to, when known.

    - `created_at: optional string`

      When this activity occurred.

      format: date-time

    - `organization_id: optional string or null`

      Organization ID this activity is associated with

    - `organization_uuid: optional string or null`

      Organization UUID where the activity occurred. Null when the activity is not tied to an organization (for example, login and logout events or calls to the Compliance API).

  - `ClaudeArtifactCommentsViewed object`

    An artifact's comments were viewed.

    - `type: optional "claude_artifact_comments_viewed"`

      default: claude_artifact_comments_viewed

    - `actor: APIActor or UserActor or UnauthenticatedUserActor or 9 more`

      - `APIActor object`

        - `type: optional "api_actor"`

          default: api_actor

        - `api_key_id: string`

        - `ip_address: string`

        - `user_agent: string`

      - `UserActor object`

        - `type: optional "user_actor"`

          default: user_actor

        - `email_address: string`

          format: email

        - `ip_address: string`

        - `user_agent: string`

        - `user_id: string`

      - `UnauthenticatedUserActor object`

        - `type: optional "unauthenticated_user_actor"`

          default: unauthenticated_user_actor

        - `ip_address: string`

        - `user_agent: string`

        - `unauthenticated_email_address: optional string or null`

          format: email

      - `AnthropicActor object`

        - `type: optional "anthropic_actor"`

          default: anthropic_actor

        - `email_address: optional string or null`

          format: email

      - `SystemActor object`

        Automated background processing performed by Anthropic systems, acting
        without a user or customer credential.

        - `type: optional "system_actor"`

          default: system_actor

        - `service: optional string or null`

          Name of the automated process that performed the action, when known.

      - `AgentActor object`

        An agent acting under its own identity rather than a user's.

        - `type: optional "agent_actor"`

          default: agent_actor

        - `agent_id: string`

          The agent's ID, such as "cagt_01HX...".

      - `AdminAPIKeyActor object`

        - `type: optional "admin_api_key_actor"`

          default: admin_api_key_actor

        - `admin_api_key_id: string`

        - `ip_address: string`

        - `user_agent: string`

      - `ServiceAccountActor object`

        - `type: optional "service_account_actor"`

          default: service_account_actor

        - `ip_address: string`

        - `service_account_id: string`

        - `user_agent: string`

      - `ScimDirectorySyncActor object`

        - `type: optional "scim_directory_sync_actor"`

          default: scim_directory_sync_actor

        - `directory_id: string`

        - `workos_event_id: string`

        - `idp_connection_type: optional string or null`

      - `FederatedIdentityActor object`

        A federated external workload authenticated via a verified OIDC token.

        Carries the verified issuer, subject, and audience claims from the
        presented JWT.

        - `type: optional "federated_identity_actor"`

          default: federated_identity_actor

        - `issuer: string`

        - `subject: string`

        - `audience: optional array of string`

        - `ip_address: optional string or null`

        - `user_agent: optional string or null`

      - `FederatedActor object`

        An external identity asserted by a trusted provider — a cloud-provider
        gateway or a customer-registered federation issuer — acting without an
        Anthropic-provisioned account or service account.

        - `type: optional "federated_actor"`

          default: federated_actor

        - `provider: Aws or Azure or Gcp or Oidc`

          - `Aws object`

            Asserting party: the AWS account the organization is bound to.

            - `type: optional "aws"`

              default: aws

            - `account_id: string`

            - `signed_principal: string`

              The AWS-signed ARN of the IAM principal that requested the token.

          - `Azure object`

            Asserting party: the Azure subscription the organization is bound to.

            - `type: optional "azure"`

              default: azure

            - `subscription_id: string`

          - `Gcp object`

            Asserting party: the GCP project the organization is bound to.

            - `type: optional "gcp"`

              default: gcp

            - `project_number: string`

          - `Oidc object`

            Asserting party: a customer-registered OIDC federation issuer.

            - `type: optional "oidc"`

              default: oidc

            - `issuer: optional string or null`

              The federation issuer's URL. Null when the presented credential failed verification.

        - `ip_address: optional string or null`

        - `subject: optional string or null`

          The provider's verified identifier for the caller; its form depends on the provider.

        - `user_agent: optional string or null`

      - `AttestedDeviceActor object`

        An attested mobile device authenticated via Apple App Attest.

        - `type: optional "attested_device_actor"`

          default: attested_device_actor

        - `external_client_id: string`

        - `kid_hash: string`

        - `ip_address: optional string or null`

        - `user_agent: optional string or null`

    - `claude_artifact_id: string`

      The artifact's identifier.

    - `id: optional string`

      Unique identifier for the activity e.g. 'activity_abcd1234'

    - `claude_artifact_version_id: optional string or null`

      The version of the artifact whose comments were served, when known.

    - `created_at: optional string`

      When this activity occurred.

      format: date-time

    - `organization_id: optional string or null`

      Organization ID this activity is associated with

    - `organization_uuid: optional string or null`

      Organization UUID where the activity occurred. Null when the activity is not tied to an organization (for example, login and logout events or calls to the Compliance API).

  - `ClaudeArtifactCreated object`

    An artifact was created.

    - `type: optional "claude_artifact_created"`

      default: claude_artifact_created

    - `actor: APIActor or UserActor or UnauthenticatedUserActor or 9 more`

      - `APIActor object`

        - `type: optional "api_actor"`

          default: api_actor

        - `api_key_id: string`

        - `ip_address: string`

        - `user_agent: string`

      - `UserActor object`

        - `type: optional "user_actor"`

          default: user_actor

        - `email_address: string`

          format: email

        - `ip_address: string`

        - `user_agent: string`

        - `user_id: string`

      - `UnauthenticatedUserActor object`

        - `type: optional "unauthenticated_user_actor"`

          default: unauthenticated_user_actor

        - `ip_address: string`

        - `user_agent: string`

        - `unauthenticated_email_address: optional string or null`

          format: email

      - `AnthropicActor object`

        - `type: optional "anthropic_actor"`

          default: anthropic_actor

        - `email_address: optional string or null`

          format: email

      - `SystemActor object`

        Automated background processing performed by Anthropic systems, acting
        without a user or customer credential.

        - `type: optional "system_actor"`

          default: system_actor

        - `service: optional string or null`

          Name of the automated process that performed the action, when known.

      - `AgentActor object`

        An agent acting under its own identity rather than a user's.

        - `type: optional "agent_actor"`

          default: agent_actor

        - `agent_id: string`

          The agent's ID, such as "cagt_01HX...".

      - `AdminAPIKeyActor object`

        - `type: optional "admin_api_key_actor"`

          default: admin_api_key_actor

        - `admin_api_key_id: string`

        - `ip_address: string`

        - `user_agent: string`

      - `ServiceAccountActor object`

        - `type: optional "service_account_actor"`

          default: service_account_actor

        - `ip_address: string`

        - `service_account_id: string`

        - `user_agent: string`

      - `ScimDirectorySyncActor object`

        - `type: optional "scim_directory_sync_actor"`

          default: scim_directory_sync_actor

        - `directory_id: string`

        - `workos_event_id: string`

        - `idp_connection_type: optional string or null`

      - `FederatedIdentityActor object`

        A federated external workload authenticated via a verified OIDC token.

        Carries the verified issuer, subject, and audience claims from the
        presented JWT.

        - `type: optional "federated_identity_actor"`

          default: federated_identity_actor

        - `issuer: string`

        - `subject: string`

        - `audience: optional array of string`

        - `ip_address: optional string or null`

        - `user_agent: optional string or null`

      - `FederatedActor object`

        An external identity asserted by a trusted provider — a cloud-provider
        gateway or a customer-registered federation issuer — acting without an
        Anthropic-provisioned account or service account.

        - `type: optional "federated_actor"`

          default: federated_actor

        - `provider: Aws or Azure or Gcp or Oidc`

          - `Aws object`

            Asserting party: the AWS account the organization is bound to.

            - `type: optional "aws"`

              default: aws

            - `account_id: string`

            - `signed_principal: string`

              The AWS-signed ARN of the IAM principal that requested the token.

          - `Azure object`

            Asserting party: the Azure subscription the organization is bound to.

            - `type: optional "azure"`

              default: azure

            - `subscription_id: string`

          - `Gcp object`

            Asserting party: the GCP project the organization is bound to.

            - `type: optional "gcp"`

              default: gcp

            - `project_number: string`

          - `Oidc object`

            Asserting party: a customer-registered OIDC federation issuer.

            - `type: optional "oidc"`

              default: oidc

            - `issuer: optional string or null`

              The federation issuer's URL. Null when the presented credential failed verification.

        - `ip_address: optional string or null`

        - `subject: optional string or null`

          The provider's verified identifier for the caller; its form depends on the provider.

        - `user_agent: optional string or null`

      - `AttestedDeviceActor object`

        An attested mobile device authenticated via Apple App Attest.

        - `type: optional "attested_device_actor"`

          default: attested_device_actor

        - `external_client_id: string`

        - `kid_hash: string`

        - `ip_address: optional string or null`

        - `user_agent: optional string or null`

    - `claude_artifact_id: string`

      Tagged ID of the artifact that was created, e.g. "claude_artifact_01HX...".

    - `id: optional string`

      Unique identifier for the activity e.g. 'activity_abcd1234'

    - `created_at: optional string`

      When this activity occurred.

      format: date-time

    - `organization_id: optional string or null`

      Organization ID this activity is associated with

    - `organization_uuid: optional string or null`

      Organization UUID where the activity occurred. Null when the activity is not tied to an organization (for example, login and logout events or calls to the Compliance API).

  - `ClaudePublishedArtifactDeleted object`

    A published artifact was deleted or unpublished — by its creator, by an organization admin, through the Compliance API, or by Anthropic (for example, when it was removed for a policy violation); one artifact can have more than one of these activities, such as when its deletion is retried.

    - `type: optional "claude_published_artifact_deleted"`

      default: claude_published_artifact_deleted

    - `actor: APIActor or UserActor or UnauthenticatedUserActor or 9 more`

      - `APIActor object`

        - `type: optional "api_actor"`

          default: api_actor

        - `api_key_id: string`

        - `ip_address: string`

        - `user_agent: string`

      - `UserActor object`

        - `type: optional "user_actor"`

          default: user_actor

        - `email_address: string`

          format: email

        - `ip_address: string`

        - `user_agent: string`

        - `user_id: string`

      - `UnauthenticatedUserActor object`

        - `type: optional "unauthenticated_user_actor"`

          default: unauthenticated_user_actor

        - `ip_address: string`

        - `user_agent: string`

        - `unauthenticated_email_address: optional string or null`

          format: email

      - `AnthropicActor object`

        - `type: optional "anthropic_actor"`

          default: anthropic_actor

        - `email_address: optional string or null`

          format: email

      - `SystemActor object`

        Automated background processing performed by Anthropic systems, acting
        without a user or customer credential.

        - `type: optional "system_actor"`

          default: system_actor

        - `service: optional string or null`

          Name of the automated process that performed the action, when known.

      - `AgentActor object`

        An agent acting under its own identity rather than a user's.

        - `type: optional "agent_actor"`

          default: agent_actor

        - `agent_id: string`

          The agent's ID, such as "cagt_01HX...".

      - `AdminAPIKeyActor object`

        - `type: optional "admin_api_key_actor"`

          default: admin_api_key_actor

        - `admin_api_key_id: string`

        - `ip_address: string`

        - `user_agent: string`

      - `ServiceAccountActor object`

        - `type: optional "service_account_actor"`

          default: service_account_actor

        - `ip_address: string`

        - `service_account_id: string`

        - `user_agent: string`

      - `ScimDirectorySyncActor object`

        - `type: optional "scim_directory_sync_actor"`

          default: scim_directory_sync_actor

        - `directory_id: string`

        - `workos_event_id: string`

        - `idp_connection_type: optional string or null`

      - `FederatedIdentityActor object`

        A federated external workload authenticated via a verified OIDC token.

        Carries the verified issuer, subject, and audience claims from the
        presented JWT.

        - `type: optional "federated_identity_actor"`

          default: federated_identity_actor

        - `issuer: string`

        - `subject: string`

        - `audience: optional array of string`

        - `ip_address: optional string or null`

        - `user_agent: optional string or null`

      - `FederatedActor object`

        An external identity asserted by a trusted provider — a cloud-provider
        gateway or a customer-registered federation issuer — acting without an
        Anthropic-provisioned account or service account.

        - `type: optional "federated_actor"`

          default: federated_actor

        - `provider: Aws or Azure or Gcp or Oidc`

          - `Aws object`

            Asserting party: the AWS account the organization is bound to.

            - `type: optional "aws"`

              default: aws

            - `account_id: string`

            - `signed_principal: string`

              The AWS-signed ARN of the IAM principal that requested the token.

          - `Azure object`

            Asserting party: the Azure subscription the organization is bound to.

            - `type: optional "azure"`

              default: azure

            - `subscription_id: string`

          - `Gcp object`

            Asserting party: the GCP project the organization is bound to.

            - `type: optional "gcp"`

              default: gcp

            - `project_number: string`

          - `Oidc object`

            Asserting party: a customer-registered OIDC federation issuer.

            - `type: optional "oidc"`

              default: oidc

            - `issuer: optional string or null`

              The federation issuer's URL. Null when the presented credential failed verification.

        - `ip_address: optional string or null`

        - `subject: optional string or null`

          The provider's verified identifier for the caller; its form depends on the provider.

        - `user_agent: optional string or null`

      - `AttestedDeviceActor object`

        An attested mobile device authenticated via Apple App Attest.

        - `type: optional "attested_device_actor"`

          default: attested_device_actor

        - `external_client_id: string`

        - `kid_hash: string`

        - `ip_address: optional string or null`

        - `user_agent: optional string or null`

    - `claude_published_artifact_id: string`

      The published artifact's identifier.

    - `id: optional string`

      Unique identifier for the activity e.g. 'activity_abcd1234'

    - `created_at: optional string`

      When this activity occurred.

      format: date-time

    - `organization_id: optional string or null`

      Organization ID this activity is associated with

    - `organization_uuid: optional string or null`

      Organization UUID where the activity occurred. Null when the activity is not tied to an organization (for example, login and logout events or calls to the Compliance API).

  - `ClaudeArtifactPublished object`

    A new version of an artifact was published — for an artifact created in a chat this is the action that made it publicly viewable; for an artifact created outside a chat it is recorded when the artifact is saved, including saves of private artifacts and, for some artifacts, edits to stored content that make no new version, except that such edits, and automatic saves made while a person keeps editing, may be recorded periodically for that person rather than once per save; changes to who can access the artifact are recorded separately as claude_artifact_sharing_updated.

    - `type: optional "claude_artifact_published"`

      default: claude_artifact_published

    - `actor: APIActor or UserActor or UnauthenticatedUserActor or 9 more`

      - `APIActor object`

        - `type: optional "api_actor"`

          default: api_actor

        - `api_key_id: string`

        - `ip_address: string`

        - `user_agent: string`

      - `UserActor object`

        - `type: optional "user_actor"`

          default: user_actor

        - `email_address: string`

          format: email

        - `ip_address: string`

        - `user_agent: string`

        - `user_id: string`

      - `UnauthenticatedUserActor object`

        - `type: optional "unauthenticated_user_actor"`

          default: unauthenticated_user_actor

        - `ip_address: string`

        - `user_agent: string`

        - `unauthenticated_email_address: optional string or null`

          format: email

      - `AnthropicActor object`

        - `type: optional "anthropic_actor"`

          default: anthropic_actor

        - `email_address: optional string or null`

          format: email

      - `SystemActor object`

        Automated background processing performed by Anthropic systems, acting
        without a user or customer credential.

        - `type: optional "system_actor"`

          default: system_actor

        - `service: optional string or null`

          Name of the automated process that performed the action, when known.

      - `AgentActor object`

        An agent acting under its own identity rather than a user's.

        - `type: optional "agent_actor"`

          default: agent_actor

        - `agent_id: string`

          The agent's ID, such as "cagt_01HX...".

      - `AdminAPIKeyActor object`

        - `type: optional "admin_api_key_actor"`

          default: admin_api_key_actor

        - `admin_api_key_id: string`

        - `ip_address: string`

        - `user_agent: string`

      - `ServiceAccountActor object`

        - `type: optional "service_account_actor"`

          default: service_account_actor

        - `ip_address: string`

        - `service_account_id: string`

        - `user_agent: string`

      - `ScimDirectorySyncActor object`

        - `type: optional "scim_directory_sync_actor"`

          default: scim_directory_sync_actor

        - `directory_id: string`

        - `workos_event_id: string`

        - `idp_connection_type: optional string or null`

      - `FederatedIdentityActor object`

        A federated external workload authenticated via a verified OIDC token.

        Carries the verified issuer, subject, and audience claims from the
        presented JWT.

        - `type: optional "federated_identity_actor"`

          default: federated_identity_actor

        - `issuer: string`

        - `subject: string`

        - `audience: optional array of string`

        - `ip_address: optional string or null`

        - `user_agent: optional string or null`

      - `FederatedActor object`

        An external identity asserted by a trusted provider — a cloud-provider
        gateway or a customer-registered federation issuer — acting without an
        Anthropic-provisioned account or service account.

        - `type: optional "federated_actor"`

          default: federated_actor

        - `provider: Aws or Azure or Gcp or Oidc`

          - `Aws object`

            Asserting party: the AWS account the organization is bound to.

            - `type: optional "aws"`

              default: aws

            - `account_id: string`

            - `signed_principal: string`

              The AWS-signed ARN of the IAM principal that requested the token.

          - `Azure object`

            Asserting party: the Azure subscription the organization is bound to.

            - `type: optional "azure"`

              default: azure

            - `subscription_id: string`

          - `Gcp object`

            Asserting party: the GCP project the organization is bound to.

            - `type: optional "gcp"`

              default: gcp

            - `project_number: string`

          - `Oidc object`

            Asserting party: a customer-registered OIDC federation issuer.

            - `type: optional "oidc"`

              default: oidc

            - `issuer: optional string or null`

              The federation issuer's URL. Null when the presented credential failed verification.

        - `ip_address: optional string or null`

        - `subject: optional string or null`

          The provider's verified identifier for the caller; its form depends on the provider.

        - `user_agent: optional string or null`

      - `AttestedDeviceActor object`

        An attested mobile device authenticated via Apple App Attest.

        - `type: optional "attested_device_actor"`

          default: attested_device_actor

        - `external_client_id: string`

        - `kid_hash: string`

        - `ip_address: optional string or null`

        - `user_agent: optional string or null`

    - `artifact_type: string`

      Artifact type (code, html, react, etc.)

    - `claude_published_artifact_id: string`

      The published artifact's identifier.

    - `id: optional string`

      Unique identifier for the activity e.g. 'activity_abcd1234'

    - `actor_outside_organization: optional boolean or null`

      True when the person who published belongs to a different organization than the artifact's owner organization, such as someone invited by email who accepted editor access. Absent on older events; treat absence as false.

    - `claude_artifact_version_id: optional string or null`

      The version identifier recorded as live by this publish.

    - `created_at: optional string`

      When this activity occurred.

      format: date-time

    - `description: optional string or null`

      No longer populated: the gallery-card description supplied at publish time is intentionally omitted from this feed.

    - `is_redeploy: optional boolean or null`

      True when the publish updated an existing artifact; false when the publish created the artifact.

    - `organization_id: optional string or null`

      Organization ID this activity is associated with

    - `organization_uuid: optional string or null`

      Organization UUID where the activity occurred. Null when the activity is not tied to an organization (for example, login and logout events or calls to the Compliance API).

    - `title: string`

      **Deprecated**

      No longer populated. For Code Artifacts (`claude_published_artifact_id` starts with `cart_`), find that artifact in List Code Artifacts: the title is the `name` of its `versions` entry whose `id` equals `claude_artifact_version_id`, while that version is still retained (a `name` equal to the version id means the title is no longer kept). For other artifacts, look up `claude_artifact_version_id` with Get artifact metadata. That id is absent when the publish isn't linked to an artifact version, and neither lookup works once the artifact is deleted.

  - `ClaudeArtifactSharingUpdated object`

    An artifact's sharing settings were updated.

    - `type: optional "claude_artifact_sharing_updated"`

      default: claude_artifact_sharing_updated

    - `actor: APIActor or UserActor or UnauthenticatedUserActor or 9 more`

      - `APIActor object`

        - `type: optional "api_actor"`

          default: api_actor

        - `api_key_id: string`

        - `ip_address: string`

        - `user_agent: string`

      - `UserActor object`

        - `type: optional "user_actor"`

          default: user_actor

        - `email_address: string`

          format: email

        - `ip_address: string`

        - `user_agent: string`

        - `user_id: string`

      - `UnauthenticatedUserActor object`

        - `type: optional "unauthenticated_user_actor"`

          default: unauthenticated_user_actor

        - `ip_address: string`

        - `user_agent: string`

        - `unauthenticated_email_address: optional string or null`

          format: email

      - `AnthropicActor object`

        - `type: optional "anthropic_actor"`

          default: anthropic_actor

        - `email_address: optional string or null`

          format: email

      - `SystemActor object`

        Automated background processing performed by Anthropic systems, acting
        without a user or customer credential.

        - `type: optional "system_actor"`

          default: system_actor

        - `service: optional string or null`

          Name of the automated process that performed the action, when known.

      - `AgentActor object`

        An agent acting under its own identity rather than a user's.

        - `type: optional "agent_actor"`

          default: agent_actor

        - `agent_id: string`

          The agent's ID, such as "cagt_01HX...".

      - `AdminAPIKeyActor object`

        - `type: optional "admin_api_key_actor"`

          default: admin_api_key_actor

        - `admin_api_key_id: string`

        - `ip_address: string`

        - `user_agent: string`

      - `ServiceAccountActor object`

        - `type: optional "service_account_actor"`

          default: service_account_actor

        - `ip_address: string`

        - `service_account_id: string`

        - `user_agent: string`

      - `ScimDirectorySyncActor object`

        - `type: optional "scim_directory_sync_actor"`

          default: scim_directory_sync_actor

        - `directory_id: string`

        - `workos_event_id: string`

        - `idp_connection_type: optional string or null`

      - `FederatedIdentityActor object`

        A federated external workload authenticated via a verified OIDC token.

        Carries the verified issuer, subject, and audience claims from the
        presented JWT.

        - `type: optional "federated_identity_actor"`

          default: federated_identity_actor

        - `issuer: string`

        - `subject: string`

        - `audience: optional array of string`

        - `ip_address: optional string or null`

        - `user_agent: optional string or null`

      - `FederatedActor object`

        An external identity asserted by a trusted provider — a cloud-provider
        gateway or a customer-registered federation issuer — acting without an
        Anthropic-provisioned account or service account.

        - `type: optional "federated_actor"`

          default: federated_actor

        - `provider: Aws or Azure or Gcp or Oidc`

          - `Aws object`

            Asserting party: the AWS account the organization is bound to.

            - `type: optional "aws"`

              default: aws

            - `account_id: string`

            - `signed_principal: string`

              The AWS-signed ARN of the IAM principal that requested the token.

          - `Azure object`

            Asserting party: the Azure subscription the organization is bound to.

            - `type: optional "azure"`

              default: azure

            - `subscription_id: string`

          - `Gcp object`

            Asserting party: the GCP project the organization is bound to.

            - `type: optional "gcp"`

              default: gcp

            - `project_number: string`

          - `Oidc object`

            Asserting party: a customer-registered OIDC federation issuer.

            - `type: optional "oidc"`

              default: oidc

            - `issuer: optional string or null`

              The federation issuer's URL. Null when the presented credential failed verification.

        - `ip_address: optional string or null`

        - `subject: optional string or null`

          The provider's verified identifier for the caller; its form depends on the provider.

        - `user_agent: optional string or null`

      - `AttestedDeviceActor object`

        An attested mobile device authenticated via Apple App Attest.

        - `type: optional "attested_device_actor"`

          default: attested_device_actor

        - `external_client_id: string`

        - `kid_hash: string`

        - `ip_address: optional string or null`

        - `user_agent: optional string or null`

    - `audience: array of Organization or Users or AnyoneWithLink`

      The artifact's own sharing audience after the change. If empty, the artifact itself is not shared with named users, its organization or anyone with the link, but people can still have access in other ways, such as through a folder it is in or a folder above that one. Changes people make to a folder's sharing are recorded as `role_assignment_granted` and `role_assignment_revoked` activities on the folder, and moves as `claude_artifact_moved` and `claude_artifact_folder_moved`.

      - `Organization object`

        Sharing audience: visible to the owning organization.

        - `type: optional "organization"`

          default: organization

      - `Users object`

        Sharing audience: visible to an explicit allowlist of users.

        - `type: optional "users"`

          default: users

      - `AnyoneWithLink object`

        Sharing audience: anyone with the link, including anonymous viewers (an artifact shared to the open internet).

        - `type: optional "anyone_with_link"`

          default: anyone_with_link

    - `claude_artifact_id: string`

      The artifact's identifier.

    - `claude_artifact_version_id: string`

      The artifact version's identifier.

    - `id: optional string`

      Unique identifier for the activity e.g. 'activity_abcd1234'

    - `created_at: optional string`

      When this activity occurred.

      format: date-time

    - `new_mode: optional string or null`

      The read-axis sharing mode after the change: `owner`, `users`, `org`, or `public` (anyone on the internet).

    - `new_user_count: optional number or null`

      The number of accounts on the explicit read allowlist after the change. Only meaningful when `new_mode` is `users`.

    - `new_write_mode: optional string or null`

      The write-axis sharing mode after the change: `owner`, `users`, or `org`.

    - `new_write_user_count: optional number or null`

      The number of accounts on the explicit write allowlist after the change. Only meaningful when `new_write_mode` is `users`.

    - `organization_id: optional string or null`

      Organization ID this activity is associated with

    - `organization_uuid: optional string or null`

      Organization UUID where the activity occurred. Null when the activity is not tied to an organization (for example, login and logout events or calls to the Compliance API).

    - `previous_mode: optional string or null`

      The read-axis sharing mode before the change: `owner`, `users`, `org`, or `public` (anyone on the internet).

    - `previous_read_agent_ids: optional array of string`

      The Claude agents (`cagt_…` identifiers) whose channel held view access to the artifact before the change. Empty when none.

    - `previous_read_group_ids: optional array of string`

      The admin-managed groups (`rbac_group_…` identifiers) whose members held view access to the artifact before the change. Edit access implies view access, so every `previous_write_group_ids` entry also appears here. Empty when none.

    - `previous_user_count: optional number or null`

      The number of accounts on the explicit read allowlist before the change. Only meaningful when `previous_mode` is `users`.

    - `previous_write_agent_ids: optional array of string`

      The Claude agents (`cagt_…` identifiers) whose channel held edit access to the artifact before the change. Empty when none.

    - `previous_write_group_ids: optional array of string`

      The admin-managed groups (`rbac_group_…` identifiers) whose members held edit access to the artifact before the change. Empty when none.

    - `previous_write_mode: optional string or null`

      The write-axis sharing mode before the change: `owner`, `users`, or `org`.

    - `previous_write_user_count: optional number or null`

      The number of accounts on the explicit write allowlist before the change. Only meaningful when `previous_write_mode` is `users`.

    - `read_agent_ids: optional array of string`

      The Claude agents (`cagt_…` identifiers) whose channel holds view access to the artifact after the change. Reflects the standing grants, so it is populated on every sharing update for an artifact shared with agents, not only when an agent grant changed. Empty when none.

    - `read_group_ids: optional array of string`

      The admin-managed groups (`rbac_group_…` identifiers) whose members hold view access to the artifact after the change (including every `write_group_ids` entry). Reflects the standing grants, so it is populated on every sharing update for an artifact shared with groups, not only when a group grant changed. Empty when none.

    - `write_agent_ids: optional array of string`

      The Claude agents (`cagt_…` identifiers) whose channel holds edit access to the artifact after the change. Reflects the standing grants, so it is populated on every sharing update for an artifact shared with agents, not only when an agent grant changed. Empty when none.

    - `write_group_ids: optional array of string`

      The admin-managed groups (`rbac_group_…` identifiers) whose members hold edit access to the artifact after the change. Reflects the standing grants, like `read_group_ids`. Empty when none.

  - `ClaudeArtifactViewed object`

    An artifact was viewed.

    - `type: optional "claude_artifact_viewed"`

      default: claude_artifact_viewed

    - `actor: APIActor or UserActor or UnauthenticatedUserActor or 9 more`

      - `APIActor object`

        - `type: optional "api_actor"`

          default: api_actor

        - `api_key_id: string`

        - `ip_address: string`

        - `user_agent: string`

      - `UserActor object`

        - `type: optional "user_actor"`

          default: user_actor

        - `email_address: string`

          format: email

        - `ip_address: string`

        - `user_agent: string`

        - `user_id: string`

      - `UnauthenticatedUserActor object`

        - `type: optional "unauthenticated_user_actor"`

          default: unauthenticated_user_actor

        - `ip_address: string`

        - `user_agent: string`

        - `unauthenticated_email_address: optional string or null`

          format: email

      - `AnthropicActor object`

        - `type: optional "anthropic_actor"`

          default: anthropic_actor

        - `email_address: optional string or null`

          format: email

      - `SystemActor object`

        Automated background processing performed by Anthropic systems, acting
        without a user or customer credential.

        - `type: optional "system_actor"`

          default: system_actor

        - `service: optional string or null`

          Name of the automated process that performed the action, when known.

      - `AgentActor object`

        An agent acting under its own identity rather than a user's.

        - `type: optional "agent_actor"`

          default: agent_actor

        - `agent_id: string`

          The agent's ID, such as "cagt_01HX...".

      - `AdminAPIKeyActor object`

        - `type: optional "admin_api_key_actor"`

          default: admin_api_key_actor

        - `admin_api_key_id: string`

        - `ip_address: string`

        - `user_agent: string`

      - `ServiceAccountActor object`

        - `type: optional "service_account_actor"`

          default: service_account_actor

        - `ip_address: string`

        - `service_account_id: string`

        - `user_agent: string`

      - `ScimDirectorySyncActor object`

        - `type: optional "scim_directory_sync_actor"`

          default: scim_directory_sync_actor

        - `directory_id: string`

        - `workos_event_id: string`

        - `idp_connection_type: optional string or null`

      - `FederatedIdentityActor object`

        A federated external workload authenticated via a verified OIDC token.

        Carries the verified issuer, subject, and audience claims from the
        presented JWT.

        - `type: optional "federated_identity_actor"`

          default: federated_identity_actor

        - `issuer: string`

        - `subject: string`

        - `audience: optional array of string`

        - `ip_address: optional string or null`

        - `user_agent: optional string or null`

      - `FederatedActor object`

        An external identity asserted by a trusted provider — a cloud-provider
        gateway or a customer-registered federation issuer — acting without an
        Anthropic-provisioned account or service account.

        - `type: optional "federated_actor"`

          default: federated_actor

        - `provider: Aws or Azure or Gcp or Oidc`

          - `Aws object`

            Asserting party: the AWS account the organization is bound to.

            - `type: optional "aws"`

              default: aws

            - `account_id: string`

            - `signed_principal: string`

              The AWS-signed ARN of the IAM principal that requested the token.

          - `Azure object`

            Asserting party: the Azure subscription the organization is bound to.

            - `type: optional "azure"`

              default: azure

            - `subscription_id: string`

          - `Gcp object`

            Asserting party: the GCP project the organization is bound to.

            - `type: optional "gcp"`

              default: gcp

            - `project_number: string`

          - `Oidc object`

            Asserting party: a customer-registered OIDC federation issuer.

            - `type: optional "oidc"`

              default: oidc

            - `issuer: optional string or null`

              The federation issuer's URL. Null when the presented credential failed verification.

        - `ip_address: optional string or null`

        - `subject: optional string or null`

          The provider's verified identifier for the caller; its form depends on the provider.

        - `user_agent: optional string or null`

      - `AttestedDeviceActor object`

        An attested mobile device authenticated via Apple App Attest.

        - `type: optional "attested_device_actor"`

          default: attested_device_actor

        - `external_client_id: string`

        - `kid_hash: string`

        - `ip_address: optional string or null`

        - `user_agent: optional string or null`

    - `claude_artifact_id: string`

      The artifact's identifier.

    - `id: optional string`

      Unique identifier for the activity e.g. 'activity_abcd1234'

    - `claude_artifact_version_id: optional string or null`

      The version of the artifact the user was served, when known.

    - `created_at: optional string`

      When this activity occurred.

      format: date-time

    - `organization_id: optional string or null`

      Organization ID this activity is associated with

    - `organization_uuid: optional string or null`

      Organization UUID where the activity occurred. Null when the activity is not tied to an organization (for example, login and logout events or calls to the Compliance API).

  - `AuditLogExportAccessed object`

    Audit log export file was accessed/downloaded via signed URL.

    - `type: optional "audit_log_export_accessed"`

      default: audit_log_export_accessed

    - `actor: APIActor or UserActor or UnauthenticatedUserActor or 9 more`

      - `APIActor object`

        - `type: optional "api_actor"`

          default: api_actor

        - `api_key_id: string`

        - `ip_address: string`

        - `user_agent: string`

      - `UserActor object`

        - `type: optional "user_actor"`

          default: user_actor

        - `email_address: string`

          format: email

        - `ip_address: string`

        - `user_agent: string`

        - `user_id: string`

      - `UnauthenticatedUserActor object`

        - `type: optional "unauthenticated_user_actor"`

          default: unauthenticated_user_actor

        - `ip_address: string`

        - `user_agent: string`

        - `unauthenticated_email_address: optional string or null`

          format: email

      - `AnthropicActor object`

        - `type: optional "anthropic_actor"`

          default: anthropic_actor

        - `email_address: optional string or null`

          format: email

      - `SystemActor object`

        Automated background processing performed by Anthropic systems, acting
        without a user or customer credential.

        - `type: optional "system_actor"`

          default: system_actor

        - `service: optional string or null`

          Name of the automated process that performed the action, when known.

      - `AgentActor object`

        An agent acting under its own identity rather than a user's.

        - `type: optional "agent_actor"`

          default: agent_actor

        - `agent_id: string`

          The agent's ID, such as "cagt_01HX...".

      - `AdminAPIKeyActor object`

        - `type: optional "admin_api_key_actor"`

          default: admin_api_key_actor

        - `admin_api_key_id: string`

        - `ip_address: string`

        - `user_agent: string`

      - `ServiceAccountActor object`

        - `type: optional "service_account_actor"`

          default: service_account_actor

        - `ip_address: string`

        - `service_account_id: string`

        - `user_agent: string`

      - `ScimDirectorySyncActor object`

        - `type: optional "scim_directory_sync_actor"`

          default: scim_directory_sync_actor

        - `directory_id: string`

        - `workos_event_id: string`

        - `idp_connection_type: optional string or null`

      - `FederatedIdentityActor object`

        A federated external workload authenticated via a verified OIDC token.

        Carries the verified issuer, subject, and audience claims from the
        presented JWT.

        - `type: optional "federated_identity_actor"`

          default: federated_identity_actor

        - `issuer: string`

        - `subject: string`

        - `audience: optional array of string`

        - `ip_address: optional string or null`

        - `user_agent: optional string or null`

      - `FederatedActor object`

        An external identity asserted by a trusted provider — a cloud-provider
        gateway or a customer-registered federation issuer — acting without an
        Anthropic-provisioned account or service account.

        - `type: optional "federated_actor"`

          default: federated_actor

        - `provider: Aws or Azure or Gcp or Oidc`

          - `Aws object`

            Asserting party: the AWS account the organization is bound to.

            - `type: optional "aws"`

              default: aws

            - `account_id: string`

            - `signed_principal: string`

              The AWS-signed ARN of the IAM principal that requested the token.

          - `Azure object`

            Asserting party: the Azure subscription the organization is bound to.

            - `type: optional "azure"`

              default: azure

            - `subscription_id: string`

          - `Gcp object`

            Asserting party: the GCP project the organization is bound to.

            - `type: optional "gcp"`

              default: gcp

            - `project_number: string`

          - `Oidc object`

            Asserting party: a customer-registered OIDC federation issuer.

            - `type: optional "oidc"`

              default: oidc

            - `issuer: optional string or null`

              The federation issuer's URL. Null when the presented credential failed verification.

        - `ip_address: optional string or null`

        - `subject: optional string or null`

          The provider's verified identifier for the caller; its form depends on the provider.

        - `user_agent: optional string or null`

      - `AttestedDeviceActor object`

        An attested mobile device authenticated via Apple App Attest.

        - `type: optional "attested_device_actor"`

          default: attested_device_actor

        - `external_client_id: string`

        - `kid_hash: string`

        - `ip_address: optional string or null`

        - `user_agent: optional string or null`

    - `id: optional string`

      Unique identifier for the activity e.g. 'activity_abcd1234'

    - `created_at: optional string`

      When this activity occurred.

      format: date-time

    - `organization_id: optional string or null`

      Organization ID this activity is associated with

    - `organization_uuid: optional string or null`

      Organization UUID where the activity occurred. Null when the activity is not tied to an organization (for example, login and logout events or calls to the Compliance API).

  - `AuditLogExportStarted object`

    Audit log export was initiated.

    - `type: optional "audit_log_export_started"`

      default: audit_log_export_started

    - `actor: APIActor or UserActor or UnauthenticatedUserActor or 9 more`

      - `APIActor object`

        - `type: optional "api_actor"`

          default: api_actor

        - `api_key_id: string`

        - `ip_address: string`

        - `user_agent: string`

      - `UserActor object`

        - `type: optional "user_actor"`

          default: user_actor

        - `email_address: string`

          format: email

        - `ip_address: string`

        - `user_agent: string`

        - `user_id: string`

      - `UnauthenticatedUserActor object`

        - `type: optional "unauthenticated_user_actor"`

          default: unauthenticated_user_actor

        - `ip_address: string`

        - `user_agent: string`

        - `unauthenticated_email_address: optional string or null`

          format: email

      - `AnthropicActor object`

        - `type: optional "anthropic_actor"`

          default: anthropic_actor

        - `email_address: optional string or null`

          format: email

      - `SystemActor object`

        Automated background processing performed by Anthropic systems, acting
        without a user or customer credential.

        - `type: optional "system_actor"`

          default: system_actor

        - `service: optional string or null`

          Name of the automated process that performed the action, when known.

      - `AgentActor object`

        An agent acting under its own identity rather than a user's.

        - `type: optional "agent_actor"`

          default: agent_actor

        - `agent_id: string`

          The agent's ID, such as "cagt_01HX...".

      - `AdminAPIKeyActor object`

        - `type: optional "admin_api_key_actor"`

          default: admin_api_key_actor

        - `admin_api_key_id: string`

        - `ip_address: string`

        - `user_agent: string`

      - `ServiceAccountActor object`

        - `type: optional "service_account_actor"`

          default: service_account_actor

        - `ip_address: string`

        - `service_account_id: string`

        - `user_agent: string`

      - `ScimDirectorySyncActor object`

        - `type: optional "scim_directory_sync_actor"`

          default: scim_directory_sync_actor

        - `directory_id: string`

        - `workos_event_id: string`

        - `idp_connection_type: optional string or null`

      - `FederatedIdentityActor object`

        A federated external workload authenticated via a verified OIDC token.

        Carries the verified issuer, subject, and audience claims from the
        presented JWT.

        - `type: optional "federated_identity_actor"`

          default: federated_identity_actor

        - `issuer: string`

        - `subject: string`

        - `audience: optional array of string`

        - `ip_address: optional string or null`

        - `user_agent: optional string or null`

      - `FederatedActor object`

        An external identity asserted by a trusted provider — a cloud-provider
        gateway or a customer-registered federation issuer — acting without an
        Anthropic-provisioned account or service account.

        - `type: optional "federated_actor"`

          default: federated_actor

        - `provider: Aws or Azure or Gcp or Oidc`

          - `Aws object`

            Asserting party: the AWS account the organization is bound to.

            - `type: optional "aws"`

              default: aws

            - `account_id: string`

            - `signed_principal: string`

              The AWS-signed ARN of the IAM principal that requested the token.

          - `Azure object`

            Asserting party: the Azure subscription the organization is bound to.

            - `type: optional "azure"`

              default: azure

            - `subscription_id: string`

          - `Gcp object`

            Asserting party: the GCP project the organization is bound to.

            - `type: optional "gcp"`

              default: gcp

            - `project_number: string`

          - `Oidc object`

            Asserting party: a customer-registered OIDC federation issuer.

            - `type: optional "oidc"`

              default: oidc

            - `issuer: optional string or null`

              The federation issuer's URL. Null when the presented credential failed verification.

        - `ip_address: optional string or null`

        - `subject: optional string or null`

          The provider's verified identifier for the caller; its form depends on the provider.

        - `user_agent: optional string or null`

      - `AttestedDeviceActor object`

        An attested mobile device authenticated via Apple App Attest.

        - `type: optional "attested_device_actor"`

          default: attested_device_actor

        - `external_client_id: string`

        - `kid_hash: string`

        - `ip_address: optional string or null`

        - `user_agent: optional string or null`

    - `id: optional string`

      Unique identifier for the activity e.g. 'activity_abcd1234'

    - `created_at: optional string`

      When this activity occurred.

      format: date-time

    - `from_date: optional string or null`

      Start date of the export range

    - `organization_id: optional string or null`

      Organization ID this activity is associated with

    - `organization_uuid: optional string or null`

      Organization UUID where the activity occurred. Null when the activity is not tied to an organization (for example, login and logout events or calls to the Compliance API).

    - `to_date: optional string or null`

      End date of the export range

  - `BillingDetailUpdated object`

    One of the organization's billing details was changed (a value was set or removed, or a change Anthropic proposed was accepted or declined); the value itself is not included.

    - `type: optional "billing_detail_updated"`

      default: billing_detail_updated

    - `action: "proposal_accepted" or "proposal_declined" or "removed" or 2 more`

      What the member did to it.

      - `"proposal_accepted"`

      - `"proposal_declined"`

      - `"removed"`

      - `"set"`

      - `"unspecified"`

    - `actor: APIActor or UserActor or UnauthenticatedUserActor or 9 more`

      - `APIActor object`

        - `type: optional "api_actor"`

          default: api_actor

        - `api_key_id: string`

        - `ip_address: string`

        - `user_agent: string`

      - `UserActor object`

        - `type: optional "user_actor"`

          default: user_actor

        - `email_address: string`

          format: email

        - `ip_address: string`

        - `user_agent: string`

        - `user_id: string`

      - `UnauthenticatedUserActor object`

        - `type: optional "unauthenticated_user_actor"`

          default: unauthenticated_user_actor

        - `ip_address: string`

        - `user_agent: string`

        - `unauthenticated_email_address: optional string or null`

          format: email

      - `AnthropicActor object`

        - `type: optional "anthropic_actor"`

          default: anthropic_actor

        - `email_address: optional string or null`

          format: email

      - `SystemActor object`

        Automated background processing performed by Anthropic systems, acting
        without a user or customer credential.

        - `type: optional "system_actor"`

          default: system_actor

        - `service: optional string or null`

          Name of the automated process that performed the action, when known.

      - `AgentActor object`

        An agent acting under its own identity rather than a user's.

        - `type: optional "agent_actor"`

          default: agent_actor

        - `agent_id: string`

          The agent's ID, such as "cagt_01HX...".

      - `AdminAPIKeyActor object`

        - `type: optional "admin_api_key_actor"`

          default: admin_api_key_actor

        - `admin_api_key_id: string`

        - `ip_address: string`

        - `user_agent: string`

      - `ServiceAccountActor object`

        - `type: optional "service_account_actor"`

          default: service_account_actor

        - `ip_address: string`

        - `service_account_id: string`

        - `user_agent: string`

      - `ScimDirectorySyncActor object`

        - `type: optional "scim_directory_sync_actor"`

          default: scim_directory_sync_actor

        - `directory_id: string`

        - `workos_event_id: string`

        - `idp_connection_type: optional string or null`

      - `FederatedIdentityActor object`

        A federated external workload authenticated via a verified OIDC token.

        Carries the verified issuer, subject, and audience claims from the
        presented JWT.

        - `type: optional "federated_identity_actor"`

          default: federated_identity_actor

        - `issuer: string`

        - `subject: string`

        - `audience: optional array of string`

        - `ip_address: optional string or null`

        - `user_agent: optional string or null`

      - `FederatedActor object`

        An external identity asserted by a trusted provider — a cloud-provider
        gateway or a customer-registered federation issuer — acting without an
        Anthropic-provisioned account or service account.

        - `type: optional "federated_actor"`

          default: federated_actor

        - `provider: Aws or Azure or Gcp or Oidc`

          - `Aws object`

            Asserting party: the AWS account the organization is bound to.

            - `type: optional "aws"`

              default: aws

            - `account_id: string`

            - `signed_principal: string`

              The AWS-signed ARN of the IAM principal that requested the token.

          - `Azure object`

            Asserting party: the Azure subscription the organization is bound to.

            - `type: optional "azure"`

              default: azure

            - `subscription_id: string`

          - `Gcp object`

            Asserting party: the GCP project the organization is bound to.

            - `type: optional "gcp"`

              default: gcp

            - `project_number: string`

          - `Oidc object`

            Asserting party: a customer-registered OIDC federation issuer.

            - `type: optional "oidc"`

              default: oidc

            - `issuer: optional string or null`

              The federation issuer's URL. Null when the presented credential failed verification.

        - `ip_address: optional string or null`

        - `subject: optional string or null`

          The provider's verified identifier for the caller; its form depends on the provider.

        - `user_agent: optional string or null`

      - `AttestedDeviceActor object`

        An attested mobile device authenticated via Apple App Attest.

        - `type: optional "attested_device_actor"`

          default: attested_device_actor

        - `external_client_id: string`

        - `kid_hash: string`

        - `ip_address: optional string or null`

        - `user_agent: optional string or null`

    - `field: "billing_address" or "currency" or "invoice_emails" or 5 more`

      The billing detail that was changed.

      - `"billing_address"`

      - `"currency"`

      - `"invoice_emails"`

      - `"legal_name"`

      - `"payment_terms"`

      - `"purchase_order"`

      - `"tax_ids"`

      - `"unspecified"`

    - `id: optional string`

      Unique identifier for the activity e.g. 'activity_abcd1234'

    - `created_at: optional string`

      When this activity occurred.

      format: date-time

    - `organization_id: optional string or null`

      Organization ID this activity is associated with

    - `organization_uuid: optional string or null`

      Organization UUID where the activity occurred. Null when the activity is not tied to an organization (for example, login and logout events or calls to the Compliance API).

  - `BillingEmailsUpdated object`

    The organization's billing email recipients were updated.

    - `type: optional "billing_emails_updated"`

      default: billing_emails_updated

    - `actor: APIActor or UserActor or UnauthenticatedUserActor or 9 more`

      - `APIActor object`

        - `type: optional "api_actor"`

          default: api_actor

        - `api_key_id: string`

        - `ip_address: string`

        - `user_agent: string`

      - `UserActor object`

        - `type: optional "user_actor"`

          default: user_actor

        - `email_address: string`

          format: email

        - `ip_address: string`

        - `user_agent: string`

        - `user_id: string`

      - `UnauthenticatedUserActor object`

        - `type: optional "unauthenticated_user_actor"`

          default: unauthenticated_user_actor

        - `ip_address: string`

        - `user_agent: string`

        - `unauthenticated_email_address: optional string or null`

          format: email

      - `AnthropicActor object`

        - `type: optional "anthropic_actor"`

          default: anthropic_actor

        - `email_address: optional string or null`

          format: email

      - `SystemActor object`

        Automated background processing performed by Anthropic systems, acting
        without a user or customer credential.

        - `type: optional "system_actor"`

          default: system_actor

        - `service: optional string or null`

          Name of the automated process that performed the action, when known.

      - `AgentActor object`

        An agent acting under its own identity rather than a user's.

        - `type: optional "agent_actor"`

          default: agent_actor

        - `agent_id: string`

          The agent's ID, such as "cagt_01HX...".

      - `AdminAPIKeyActor object`

        - `type: optional "admin_api_key_actor"`

          default: admin_api_key_actor

        - `admin_api_key_id: string`

        - `ip_address: string`

        - `user_agent: string`

      - `ServiceAccountActor object`

        - `type: optional "service_account_actor"`

          default: service_account_actor

        - `ip_address: string`

        - `service_account_id: string`

        - `user_agent: string`

      - `ScimDirectorySyncActor object`

        - `type: optional "scim_directory_sync_actor"`

          default: scim_directory_sync_actor

        - `directory_id: string`

        - `workos_event_id: string`

        - `idp_connection_type: optional string or null`

      - `FederatedIdentityActor object`

        A federated external workload authenticated via a verified OIDC token.

        Carries the verified issuer, subject, and audience claims from the
        presented JWT.

        - `type: optional "federated_identity_actor"`

          default: federated_identity_actor

        - `issuer: string`

        - `subject: string`

        - `audience: optional array of string`

        - `ip_address: optional string or null`

        - `user_agent: optional string or null`

      - `FederatedActor object`

        An external identity asserted by a trusted provider — a cloud-provider
        gateway or a customer-registered federation issuer — acting without an
        Anthropic-provisioned account or service account.

        - `type: optional "federated_actor"`

          default: federated_actor

        - `provider: Aws or Azure or Gcp or Oidc`

          - `Aws object`

            Asserting party: the AWS account the organization is bound to.

            - `type: optional "aws"`

              default: aws

            - `account_id: string`

            - `signed_principal: string`

              The AWS-signed ARN of the IAM principal that requested the token.

          - `Azure object`

            Asserting party: the Azure subscription the organization is bound to.

            - `type: optional "azure"`

              default: azure

            - `subscription_id: string`

          - `Gcp object`

            Asserting party: the GCP project the organization is bound to.

            - `type: optional "gcp"`

              default: gcp

            - `project_number: string`

          - `Oidc object`

            Asserting party: a customer-registered OIDC federation issuer.

            - `type: optional "oidc"`

              default: oidc

            - `issuer: optional string or null`

              The federation issuer's URL. Null when the presented credential failed verification.

        - `ip_address: optional string or null`

        - `subject: optional string or null`

          The provider's verified identifier for the caller; its form depends on the provider.

        - `user_agent: optional string or null`

      - `AttestedDeviceActor object`

        An attested mobile device authenticated via Apple App Attest.

        - `type: optional "attested_device_actor"`

          default: attested_device_actor

        - `external_client_id: string`

        - `kid_hash: string`

        - `ip_address: optional string or null`

        - `user_agent: optional string or null`

    - `id: optional string`

      Unique identifier for the activity e.g. 'activity_abcd1234'

    - `cc_email_count: optional number or null`

      Number of 'cc' email recipients.

    - `created_at: optional string`

      When this activity occurred.

      format: date-time

    - `organization_id: optional string or null`

      Organization ID this activity is associated with

    - `organization_uuid: optional string or null`

      Organization UUID where the activity occurred. Null when the activity is not tied to an organization (for example, login and logout events or calls to the Compliance API).

    - `primary_email_set: optional boolean or null`

      Whether a primary billing email is configured.

    - `to_email_count: optional number or null`

      Number of 'to' email recipients.

  - `CcrAgentCreated object`

    A Claude Code agent was created.

    - `type: optional "ccr_agent_created"`

      default: ccr_agent_created

    - `actor: APIActor or UserActor or UnauthenticatedUserActor or 9 more`

      - `APIActor object`

        - `type: optional "api_actor"`

          default: api_actor

        - `api_key_id: string`

        - `ip_address: string`

        - `user_agent: string`

      - `UserActor object`

        - `type: optional "user_actor"`

          default: user_actor

        - `email_address: string`

          format: email

        - `ip_address: string`

        - `user_agent: string`

        - `user_id: string`

      - `UnauthenticatedUserActor object`

        - `type: optional "unauthenticated_user_actor"`

          default: unauthenticated_user_actor

        - `ip_address: string`

        - `user_agent: string`

        - `unauthenticated_email_address: optional string or null`

          format: email

      - `AnthropicActor object`

        - `type: optional "anthropic_actor"`

          default: anthropic_actor

        - `email_address: optional string or null`

          format: email

      - `SystemActor object`

        Automated background processing performed by Anthropic systems, acting
        without a user or customer credential.

        - `type: optional "system_actor"`

          default: system_actor

        - `service: optional string or null`

          Name of the automated process that performed the action, when known.

      - `AgentActor object`

        An agent acting under its own identity rather than a user's.

        - `type: optional "agent_actor"`

          default: agent_actor

        - `agent_id: string`

          The agent's ID, such as "cagt_01HX...".

      - `AdminAPIKeyActor object`

        - `type: optional "admin_api_key_actor"`

          default: admin_api_key_actor

        - `admin_api_key_id: string`

        - `ip_address: string`

        - `user_agent: string`

      - `ServiceAccountActor object`

        - `type: optional "service_account_actor"`

          default: service_account_actor

        - `ip_address: string`

        - `service_account_id: string`

        - `user_agent: string`

      - `ScimDirectorySyncActor object`

        - `type: optional "scim_directory_sync_actor"`

          default: scim_directory_sync_actor

        - `directory_id: string`

        - `workos_event_id: string`

        - `idp_connection_type: optional string or null`

      - `FederatedIdentityActor object`

        A federated external workload authenticated via a verified OIDC token.

        Carries the verified issuer, subject, and audience claims from the
        presented JWT.

        - `type: optional "federated_identity_actor"`

          default: federated_identity_actor

        - `issuer: string`

        - `subject: string`

        - `audience: optional array of string`

        - `ip_address: optional string or null`

        - `user_agent: optional string or null`

      - `FederatedActor object`

        An external identity asserted by a trusted provider — a cloud-provider
        gateway or a customer-registered federation issuer — acting without an
        Anthropic-provisioned account or service account.

        - `type: optional "federated_actor"`

          default: federated_actor

        - `provider: Aws or Azure or Gcp or Oidc`

          - `Aws object`

            Asserting party: the AWS account the organization is bound to.

            - `type: optional "aws"`

              default: aws

            - `account_id: string`

            - `signed_principal: string`

              The AWS-signed ARN of the IAM principal that requested the token.

          - `Azure object`

            Asserting party: the Azure subscription the organization is bound to.

            - `type: optional "azure"`

              default: azure

            - `subscription_id: string`

          - `Gcp object`

            Asserting party: the GCP project the organization is bound to.

            - `type: optional "gcp"`

              default: gcp

            - `project_number: string`

          - `Oidc object`

            Asserting party: a customer-registered OIDC federation issuer.

            - `type: optional "oidc"`

              default: oidc

            - `issuer: optional string or null`

              The federation issuer's URL. Null when the presented credential failed verification.

        - `ip_address: optional string or null`

        - `subject: optional string or null`

          The provider's verified identifier for the caller; its form depends on the provider.

        - `user_agent: optional string or null`

      - `AttestedDeviceActor object`

        An attested mobile device authenticated via Apple App Attest.

        - `type: optional "attested_device_actor"`

          default: attested_device_actor

        - `external_client_id: string`

        - `kid_hash: string`

        - `ip_address: optional string or null`

        - `user_agent: optional string or null`

    - `agent_id: string`

      The agent that was created, e.g. "cagt_01HX...".

    - `default_source_urls_truncated: boolean`

      Whether default_source_urls was capped and omits some of the granted repositories.

    - `display_name: string`

      The agent's display name at creation time.

    - `omitted_source_url_count: number`

      Number of default repository entries that could not be safely rendered as a credential-free URL and were omitted from default_source_urls. A non-zero value with an empty list means repositories were granted but could not be displayed — not that all repositories were removed.

    - `slug: string`

      The agent's URL-safe identifier, unique within the organization.

    - `id: optional string`

      Unique identifier for the activity e.g. 'activity_abcd1234'

    - `created_at: optional string`

      When this activity occurred.

      format: date-time

    - `default_source_urls: optional array of string`

      The repository URLs the agent works on by default, reduced to scheme, host, and path — credentials and query parameters are never included. Empty with a zero omitted_source_url_count means the agent was created without any default repositories; empty with a non-zero count means repositories were granted but could not be safely rendered. At most 100 entries are included; default_source_urls_truncated indicates when more were granted.

    - `delegation_result_policy: optional string or null`

      Whether members review results before Claude posts them, for Claude Tag tasks that use a member's personal connectors: "choice" (each member chooses), "review" (members review every result), or "direct" (reviewing every result is not offered). Owners set it for the whole organization, on the organization-level agent. A value stored earlier on a workspace's or channel's agent can still apply there. Takes effect only on the Enterprise plan. Omitted when the agent has no value of its own.

    - `guest_policy: optional string or null`

      Whether the agent responds in Slack channels that include guest users, and in Slack Connect channels shared with other organizations: "allow", "restrict", or "channel" (the agent responds, using only that channel's own content and configuration). In Slack Connect channels "allow" gives at most "channel" access. Omitted when the agent inherits the default policy.

    - `organization_id: optional string or null`

      Organization ID this activity is associated with

    - `organization_uuid: optional string or null`

      Organization UUID where the activity occurred. Null when the activity is not tied to an organization (for example, login and logout events or calls to the Compliance API).

    - `slack_alias: optional string or null`

      The Slack trigger word that routes mentions to this agent. An empty value means the agent responds to bare "@Claude" mentions. Omitted when the agent is not addressable from Slack.

  - `CcrAgentDeleted object`

    A Claude Code agent was deleted.

    - `type: optional "ccr_agent_deleted"`

      default: ccr_agent_deleted

    - `actor: APIActor or UserActor or UnauthenticatedUserActor or 9 more`

      - `APIActor object`

        - `type: optional "api_actor"`

          default: api_actor

        - `api_key_id: string`

        - `ip_address: string`

        - `user_agent: string`

      - `UserActor object`

        - `type: optional "user_actor"`

          default: user_actor

        - `email_address: string`

          format: email

        - `ip_address: string`

        - `user_agent: string`

        - `user_id: string`

      - `UnauthenticatedUserActor object`

        - `type: optional "unauthenticated_user_actor"`

          default: unauthenticated_user_actor

        - `ip_address: string`

        - `user_agent: string`

        - `unauthenticated_email_address: optional string or null`

          format: email

      - `AnthropicActor object`

        - `type: optional "anthropic_actor"`

          default: anthropic_actor

        - `email_address: optional string or null`

          format: email

      - `SystemActor object`

        Automated background processing performed by Anthropic systems, acting
        without a user or customer credential.

        - `type: optional "system_actor"`

          default: system_actor

        - `service: optional string or null`

          Name of the automated process that performed the action, when known.

      - `AgentActor object`

        An agent acting under its own identity rather than a user's.

        - `type: optional "agent_actor"`

          default: agent_actor

        - `agent_id: string`

          The agent's ID, such as "cagt_01HX...".

      - `AdminAPIKeyActor object`

        - `type: optional "admin_api_key_actor"`

          default: admin_api_key_actor

        - `admin_api_key_id: string`

        - `ip_address: string`

        - `user_agent: string`

      - `ServiceAccountActor object`

        - `type: optional "service_account_actor"`

          default: service_account_actor

        - `ip_address: string`

        - `service_account_id: string`

        - `user_agent: string`

      - `ScimDirectorySyncActor object`

        - `type: optional "scim_directory_sync_actor"`

          default: scim_directory_sync_actor

        - `directory_id: string`

        - `workos_event_id: string`

        - `idp_connection_type: optional string or null`

      - `FederatedIdentityActor object`

        A federated external workload authenticated via a verified OIDC token.

        Carries the verified issuer, subject, and audience claims from the
        presented JWT.

        - `type: optional "federated_identity_actor"`

          default: federated_identity_actor

        - `issuer: string`

        - `subject: string`

        - `audience: optional array of string`

        - `ip_address: optional string or null`

        - `user_agent: optional string or null`

      - `FederatedActor object`

        An external identity asserted by a trusted provider — a cloud-provider
        gateway or a customer-registered federation issuer — acting without an
        Anthropic-provisioned account or service account.

        - `type: optional "federated_actor"`

          default: federated_actor

        - `provider: Aws or Azure or Gcp or Oidc`

          - `Aws object`

            Asserting party: the AWS account the organization is bound to.

            - `type: optional "aws"`

              default: aws

            - `account_id: string`

            - `signed_principal: string`

              The AWS-signed ARN of the IAM principal that requested the token.

          - `Azure object`

            Asserting party: the Azure subscription the organization is bound to.

            - `type: optional "azure"`

              default: azure

            - `subscription_id: string`

          - `Gcp object`

            Asserting party: the GCP project the organization is bound to.

            - `type: optional "gcp"`

              default: gcp

            - `project_number: string`

          - `Oidc object`

            Asserting party: a customer-registered OIDC federation issuer.

            - `type: optional "oidc"`

              default: oidc

            - `issuer: optional string or null`

              The federation issuer's URL. Null when the presented credential failed verification.

        - `ip_address: optional string or null`

        - `subject: optional string or null`

          The provider's verified identifier for the caller; its form depends on the provider.

        - `user_agent: optional string or null`

      - `AttestedDeviceActor object`

        An attested mobile device authenticated via Apple App Attest.

        - `type: optional "attested_device_actor"`

          default: attested_device_actor

        - `external_client_id: string`

        - `kid_hash: string`

        - `ip_address: optional string or null`

        - `user_agent: optional string or null`

    - `agent_id: string`

      The agent that was deleted, e.g. "cagt_01HX...".

    - `cascaded_agent_ids_truncated: boolean`

      True when the request that deleted agent_id deleted more agents with it than cascaded_agent_ids lists, which is capped at 100. Always false on an event whose cascaded_from_agent_id is set.

    - `id: optional string`

      Unique identifier for the activity e.g. 'activity_abcd1234'

    - `cascaded_agent_ids: optional array of string`

      Agents assigned to individual Slack channels that the same request also deleted because agent_id was the agent assigned to their entire Slack workspace. Each of them normally also has an event of its own, whose cascaded_from_agent_id is this agent_id. That event can be dated later than this one. Earlier deletions may have no such events, and others may lack some. To count deleted agents without counting one twice, count distinct agent IDs across agent_id and this list. Empty when no such agents were deleted, and always empty on an event whose cascaded_from_agent_id is set. Capped at 100 entries; cascaded_agent_ids_truncated is set when more were deleted.

    - `cascaded_from_agent_id: optional string or null`

      When set, the Slack workspace's dedicated agent whose deletion attempt caused this agent to be deleted. The parent's own deletion may have failed after the cascade committed — check for a separate event with agent_id = cascaded_from_agent_id to confirm. Unset on a direct deletion.

    - `created_at: optional string`

      When this activity occurred.

      format: date-time

    - `organization_id: optional string or null`

      Organization ID this activity is associated with

    - `organization_uuid: optional string or null`

      Organization UUID where the activity occurred. Null when the activity is not tied to an organization (for example, login and logout events or calls to the Compliance API).

  - `CcrAgentProxyAnthropicOidcTokenExchanged object`

    The Claude Code agent proxy exchanged a minted identity token for short-lived credentials in the organization's own cloud. Recorded for exchange targets only (such as "aws" and "gcp"; the "direct" target has no exchange step). One event is recorded per exchange call; a request served from the proxy's exchanged-credential cache does not exchange again and is not recorded here. Per-request detail for traffic the credentials were injected into is available in the agent proxy network events.

    - `type: optional "ccr_agent_proxy_anthropic_oidc_token_exchanged"`

      default: ccr_agent_proxy_anthropic_oidc_token_exchanged

    - `actor: APIActor or UserActor or UnauthenticatedUserActor or 9 more`

      - `APIActor object`

        - `type: optional "api_actor"`

          default: api_actor

        - `api_key_id: string`

        - `ip_address: string`

        - `user_agent: string`

      - `UserActor object`

        - `type: optional "user_actor"`

          default: user_actor

        - `email_address: string`

          format: email

        - `ip_address: string`

        - `user_agent: string`

        - `user_id: string`

      - `UnauthenticatedUserActor object`

        - `type: optional "unauthenticated_user_actor"`

          default: unauthenticated_user_actor

        - `ip_address: string`

        - `user_agent: string`

        - `unauthenticated_email_address: optional string or null`

          format: email

      - `AnthropicActor object`

        - `type: optional "anthropic_actor"`

          default: anthropic_actor

        - `email_address: optional string or null`

          format: email

      - `SystemActor object`

        Automated background processing performed by Anthropic systems, acting
        without a user or customer credential.

        - `type: optional "system_actor"`

          default: system_actor

        - `service: optional string or null`

          Name of the automated process that performed the action, when known.

      - `AgentActor object`

        An agent acting under its own identity rather than a user's.

        - `type: optional "agent_actor"`

          default: agent_actor

        - `agent_id: string`

          The agent's ID, such as "cagt_01HX...".

      - `AdminAPIKeyActor object`

        - `type: optional "admin_api_key_actor"`

          default: admin_api_key_actor

        - `admin_api_key_id: string`

        - `ip_address: string`

        - `user_agent: string`

      - `ServiceAccountActor object`

        - `type: optional "service_account_actor"`

          default: service_account_actor

        - `ip_address: string`

        - `service_account_id: string`

        - `user_agent: string`

      - `ScimDirectorySyncActor object`

        - `type: optional "scim_directory_sync_actor"`

          default: scim_directory_sync_actor

        - `directory_id: string`

        - `workos_event_id: string`

        - `idp_connection_type: optional string or null`

      - `FederatedIdentityActor object`

        A federated external workload authenticated via a verified OIDC token.

        Carries the verified issuer, subject, and audience claims from the
        presented JWT.

        - `type: optional "federated_identity_actor"`

          default: federated_identity_actor

        - `issuer: string`

        - `subject: string`

        - `audience: optional array of string`

        - `ip_address: optional string or null`

        - `user_agent: optional string or null`

      - `FederatedActor object`

        An external identity asserted by a trusted provider — a cloud-provider
        gateway or a customer-registered federation issuer — acting without an
        Anthropic-provisioned account or service account.

        - `type: optional "federated_actor"`

          default: federated_actor

        - `provider: Aws or Azure or Gcp or Oidc`

          - `Aws object`

            Asserting party: the AWS account the organization is bound to.

            - `type: optional "aws"`

              default: aws

            - `account_id: string`

            - `signed_principal: string`

              The AWS-signed ARN of the IAM principal that requested the token.

          - `Azure object`

            Asserting party: the Azure subscription the organization is bound to.

            - `type: optional "azure"`

              default: azure

            - `subscription_id: string`

          - `Gcp object`

            Asserting party: the GCP project the organization is bound to.

            - `type: optional "gcp"`

              default: gcp

            - `project_number: string`

          - `Oidc object`

            Asserting party: a customer-registered OIDC federation issuer.

            - `type: optional "oidc"`

              default: oidc

            - `issuer: optional string or null`

              The federation issuer's URL. Null when the presented credential failed verification.

        - `ip_address: optional string or null`

        - `subject: optional string or null`

          The provider's verified identifier for the caller; its form depends on the provider.

        - `user_agent: optional string or null`

      - `AttestedDeviceActor object`

        An attested mobile device authenticated via Apple App Attest.

        - `type: optional "attested_device_actor"`

          default: attested_device_actor

        - `external_client_id: string`

        - `kid_hash: string`

        - `ip_address: optional string or null`

        - `user_agent: optional string or null`

    - `agent_id: string`

      The Claude Code agent that owns the session, e.g. "cagt_01HX...". Empty when the session is not owned by an agent.

    - `credential_id: string`

      The credential row the exchange ran for, e.g. "apc_01HX...".

    - `profile_id: string`

      The agent proxy profile the credential belongs to, e.g. "capp_01HX...".

    - `role_arn: string`

      The IAM role the token was exchanged for ("aws" target), e.g. "arn:aws:iam::123456789012:role/example-role". Empty for other targets.

    - `role_session_name: string`

      The role session name the temporary credentials were issued under ("aws" target), matching the session name recorded in the organization's own AWS CloudTrail log. Empty for other targets.

    - `service_account: string`

      The Google Cloud service account the federated token was exchanged into ("gcp" target), e.g. "example@example-project.iam.gserviceaccount.com". Empty when the federated token was used directly, and for other targets.

    - `session_id: string`

      The Claude Code session whose request triggered the exchange, e.g. "cse_01HX..." or "session_01HX..." (the session's ID is carried in whichever tagged form the session's credential presented).

    - `target: string`

      The credential's configured target, e.g. "aws" or "gcp".

    - `id: optional string`

      Unique identifier for the activity e.g. 'activity_abcd1234'

    - `created_at: optional string`

      When this activity occurred.

      format: date-time

    - `credentials_expire_at: optional string or null`

      When the exchanged cloud credentials expire. Unset when the cloud provider did not return a lifetime; such credentials were used for the single triggering request and not cached.

      format: date-time

    - `organization_id: optional string or null`

      Organization ID this activity is associated with

    - `organization_uuid: optional string or null`

      Organization UUID where the activity occurred. Null when the activity is not tied to an organization (for example, login and logout events or calls to the Compliance API).

    - `slack_threads: optional array of object`

      The Slack threads in the session's provenance, when the session originated from Slack. At most 64 entries are included.

      - `channel_id: string`

        The Slack channel ID, e.g. "C0123ABCDE".

      - `enterprise_id: string`

        The Slack Enterprise Grid organization ID, e.g. "E0123ABCDE". Empty for workspaces that are not part of an Enterprise Grid.

      - `team_id: string`

        The Slack workspace (team) ID, e.g. "T0123ABCDE".

      - `thread_ts: string`

        The Slack thread timestamp within the channel, e.g. "1714000000.123456". Empty when no thread is recorded, for example for a session bound to a whole channel, or one that began before its thread existed.

  - `CcrAgentProxyAnthropicOidcTokenMinted object`

    The Claude Code agent proxy minted a short-lived identity token for an anthropic_oidc credential. One event is recorded per fresh token issuance; a request served from the proxy's short-lived token cache does not mint a new token and is not recorded here. Per-request detail for traffic the credential was injected into is available in the agent proxy network events.

    - `type: optional "ccr_agent_proxy_anthropic_oidc_token_minted"`

      default: ccr_agent_proxy_anthropic_oidc_token_minted

    - `actor: APIActor or UserActor or UnauthenticatedUserActor or 9 more`

      - `APIActor object`

        - `type: optional "api_actor"`

          default: api_actor

        - `api_key_id: string`

        - `ip_address: string`

        - `user_agent: string`

      - `UserActor object`

        - `type: optional "user_actor"`

          default: user_actor

        - `email_address: string`

          format: email

        - `ip_address: string`

        - `user_agent: string`

        - `user_id: string`

      - `UnauthenticatedUserActor object`

        - `type: optional "unauthenticated_user_actor"`

          default: unauthenticated_user_actor

        - `ip_address: string`

        - `user_agent: string`

        - `unauthenticated_email_address: optional string or null`

          format: email

      - `AnthropicActor object`

        - `type: optional "anthropic_actor"`

          default: anthropic_actor

        - `email_address: optional string or null`

          format: email

      - `SystemActor object`

        Automated background processing performed by Anthropic systems, acting
        without a user or customer credential.

        - `type: optional "system_actor"`

          default: system_actor

        - `service: optional string or null`

          Name of the automated process that performed the action, when known.

      - `AgentActor object`

        An agent acting under its own identity rather than a user's.

        - `type: optional "agent_actor"`

          default: agent_actor

        - `agent_id: string`

          The agent's ID, such as "cagt_01HX...".

      - `AdminAPIKeyActor object`

        - `type: optional "admin_api_key_actor"`

          default: admin_api_key_actor

        - `admin_api_key_id: string`

        - `ip_address: string`

        - `user_agent: string`

      - `ServiceAccountActor object`

        - `type: optional "service_account_actor"`

          default: service_account_actor

        - `ip_address: string`

        - `service_account_id: string`

        - `user_agent: string`

      - `ScimDirectorySyncActor object`

        - `type: optional "scim_directory_sync_actor"`

          default: scim_directory_sync_actor

        - `directory_id: string`

        - `workos_event_id: string`

        - `idp_connection_type: optional string or null`

      - `FederatedIdentityActor object`

        A federated external workload authenticated via a verified OIDC token.

        Carries the verified issuer, subject, and audience claims from the
        presented JWT.

        - `type: optional "federated_identity_actor"`

          default: federated_identity_actor

        - `issuer: string`

        - `subject: string`

        - `audience: optional array of string`

        - `ip_address: optional string or null`

        - `user_agent: optional string or null`

      - `FederatedActor object`

        An external identity asserted by a trusted provider — a cloud-provider
        gateway or a customer-registered federation issuer — acting without an
        Anthropic-provisioned account or service account.

        - `type: optional "federated_actor"`

          default: federated_actor

        - `provider: Aws or Azure or Gcp or Oidc`

          - `Aws object`

            Asserting party: the AWS account the organization is bound to.

            - `type: optional "aws"`

              default: aws

            - `account_id: string`

            - `signed_principal: string`

              The AWS-signed ARN of the IAM principal that requested the token.

          - `Azure object`

            Asserting party: the Azure subscription the organization is bound to.

            - `type: optional "azure"`

              default: azure

            - `subscription_id: string`

          - `Gcp object`

            Asserting party: the GCP project the organization is bound to.

            - `type: optional "gcp"`

              default: gcp

            - `project_number: string`

          - `Oidc object`

            Asserting party: a customer-registered OIDC federation issuer.

            - `type: optional "oidc"`

              default: oidc

            - `issuer: optional string or null`

              The federation issuer's URL. Null when the presented credential failed verification.

        - `ip_address: optional string or null`

        - `subject: optional string or null`

          The provider's verified identifier for the caller; its form depends on the provider.

        - `user_agent: optional string or null`

      - `AttestedDeviceActor object`

        An attested mobile device authenticated via Apple App Attest.

        - `type: optional "attested_device_actor"`

          default: attested_device_actor

        - `external_client_id: string`

        - `kid_hash: string`

        - `ip_address: optional string or null`

        - `user_agent: optional string or null`

    - `agent_id: string`

      The Claude Code agent that owns the session, e.g. "cagt_01HX...". Empty when the session is not owned by an agent.

    - `audience: string`

      The minted token's audience: the fixed token-exchange audience for the "aws" target, the credential row's Google workload identity pool provider URL for the "gcp" target, or the row's configured audience for the "direct" target.

    - `credential_id: string`

      The credential row the token was minted for, e.g. "apc_01HX...".

    - `issuance_path: "broker_report" or "direct" or "proxy_record" or "unspecified"`

      Which record of the issuance this event is. Unspecified on events published before this field existed.

      - `"broker_report"`

      - `"direct"`

      - `"proxy_record"`

      - `"unspecified"`

    - `mint_jti: string`

      The identifier of the mint attempt, a bare UUID. One mint through the Claude Tag mint broker produces two minted events that carry the same value, the broker's own report and the agent proxy's record. A reader counts issuances from the broker's reports by distinct report_id. Each non-empty value belongs to at most one issued token. Empty on events for mints that did not travel through the broker.

    - `profile_id: string`

      The agent proxy profile the credential belongs to, e.g. "capp_01HX...".

    - `report_id: string`

      The identity of the mint broker's report itself, a bare UUID. The broker mints it once per report and delivery retries repeat it, so several events carrying one report_id are duplicates of one report and collapse to one issuance. Present on broker_report events only.

    - `session_id: string`

      The Claude Code session whose request triggered the mint, e.g. "cse_01HX..." or "session_01HX..." (the session's ID is carried in whichever tagged form the session's credential presented).

    - `target: string`

      The credential's configured target, e.g. "aws", "gcp", or "direct".

    - `test_mint: string`

      Set when the token was minted by the gateway verification test that runs while an admin registers a custom-gateway audience: "wrong_subject" for the probe token the gateway must reject, "right_subject" for the control token it must accept. Empty for tokens minted for live sessions.

    - `id: optional string`

      Unique identifier for the activity e.g. 'activity_abcd1234'

    - `created_at: optional string`

      When this activity occurred.

      format: date-time

    - `grant_source: optional "bundle_attach_rule" or "profile_binding" or "unspecified" or null`

      What allowed the session to use the credential's profile for this mint: "profile_binding" (a binding of the profile covers the session, such as a binding to its organization or agent; reported even when a rule also applies) or "bundle_attach_rule" (a rule attached the profile to the session's Slack channel). Values may be added over time. Set only on the mint broker's reports, whose issuance_path is `broker_report`. Absent on other events and on events published before this field existed.

      - `"bundle_attach_rule"`

      - `"profile_binding"`

      - `"unspecified"`

    - `organization_id: optional string or null`

      Organization ID this activity is associated with

    - `organization_uuid: optional string or null`

      Organization UUID where the activity occurred. Null when the activity is not tied to an organization (for example, login and logout events or calls to the Compliance API).

    - `slack_threads: optional array of object`

      The Slack threads in the session's provenance, when the session originated from Slack. At most 64 entries are included.

      - `channel_id: string`

        The Slack channel ID, e.g. "C0123ABCDE".

      - `enterprise_id: string`

        The Slack Enterprise Grid organization ID, e.g. "E0123ABCDE". Empty for workspaces that are not part of an Enterprise Grid.

      - `team_id: string`

        The Slack workspace (team) ID, e.g. "T0123ABCDE".

      - `thread_ts: string`

        The Slack thread timestamp within the channel, e.g. "1714000000.123456". Empty when no thread is recorded, for example for a session bound to a whole channel, or one that began before its thread existed.

    - `token_expires_at: optional string or null`

      When the minted token expires.

      format: date-time

    - `token_jti: optional string or null`

      The issued token's unique identifier (its `jti` claim), for matching this event to the token a gateway or cloud provider received; not the same value as mint_jti. Set only when issuance_path is `proxy_record` or `direct`, for live sessions, and only when the identifier could be read.

  - `CcrAgentProxyCredentialCreated object`

    A Claude Code agent proxy credential was created. Credentials hold the secrets the agent proxy injects into requests Claude Code sessions send to approved external services; each credential belongs to an agent proxy profile. Audit events carry only credential names and settings, never the secret material itself.

    - `type: optional "ccr_agent_proxy_credential_created"`

      default: ccr_agent_proxy_credential_created

    - `actor: APIActor or UserActor or UnauthenticatedUserActor or 9 more`

      - `APIActor object`

        - `type: optional "api_actor"`

          default: api_actor

        - `api_key_id: string`

        - `ip_address: string`

        - `user_agent: string`

      - `UserActor object`

        - `type: optional "user_actor"`

          default: user_actor

        - `email_address: string`

          format: email

        - `ip_address: string`

        - `user_agent: string`

        - `user_id: string`

      - `UnauthenticatedUserActor object`

        - `type: optional "unauthenticated_user_actor"`

          default: unauthenticated_user_actor

        - `ip_address: string`

        - `user_agent: string`

        - `unauthenticated_email_address: optional string or null`

          format: email

      - `AnthropicActor object`

        - `type: optional "anthropic_actor"`

          default: anthropic_actor

        - `email_address: optional string or null`

          format: email

      - `SystemActor object`

        Automated background processing performed by Anthropic systems, acting
        without a user or customer credential.

        - `type: optional "system_actor"`

          default: system_actor

        - `service: optional string or null`

          Name of the automated process that performed the action, when known.

      - `AgentActor object`

        An agent acting under its own identity rather than a user's.

        - `type: optional "agent_actor"`

          default: agent_actor

        - `agent_id: string`

          The agent's ID, such as "cagt_01HX...".

      - `AdminAPIKeyActor object`

        - `type: optional "admin_api_key_actor"`

          default: admin_api_key_actor

        - `admin_api_key_id: string`

        - `ip_address: string`

        - `user_agent: string`

      - `ServiceAccountActor object`

        - `type: optional "service_account_actor"`

          default: service_account_actor

        - `ip_address: string`

        - `service_account_id: string`

        - `user_agent: string`

      - `ScimDirectorySyncActor object`

        - `type: optional "scim_directory_sync_actor"`

          default: scim_directory_sync_actor

        - `directory_id: string`

        - `workos_event_id: string`

        - `idp_connection_type: optional string or null`

      - `FederatedIdentityActor object`

        A federated external workload authenticated via a verified OIDC token.

        Carries the verified issuer, subject, and audience claims from the
        presented JWT.

        - `type: optional "federated_identity_actor"`

          default: federated_identity_actor

        - `issuer: string`

        - `subject: string`

        - `audience: optional array of string`

        - `ip_address: optional string or null`

        - `user_agent: optional string or null`

      - `FederatedActor object`

        An external identity asserted by a trusted provider — a cloud-provider
        gateway or a customer-registered federation issuer — acting without an
        Anthropic-provisioned account or service account.

        - `type: optional "federated_actor"`

          default: federated_actor

        - `provider: Aws or Azure or Gcp or Oidc`

          - `Aws object`

            Asserting party: the AWS account the organization is bound to.

            - `type: optional "aws"`

              default: aws

            - `account_id: string`

            - `signed_principal: string`

              The AWS-signed ARN of the IAM principal that requested the token.

          - `Azure object`

            Asserting party: the Azure subscription the organization is bound to.

            - `type: optional "azure"`

              default: azure

            - `subscription_id: string`

          - `Gcp object`

            Asserting party: the GCP project the organization is bound to.

            - `type: optional "gcp"`

              default: gcp

            - `project_number: string`

          - `Oidc object`

            Asserting party: a customer-registered OIDC federation issuer.

            - `type: optional "oidc"`

              default: oidc

            - `issuer: optional string or null`

              The federation issuer's URL. Null when the presented credential failed verification.

        - `ip_address: optional string or null`

        - `subject: optional string or null`

          The provider's verified identifier for the caller; its form depends on the provider.

        - `user_agent: optional string or null`

      - `AttestedDeviceActor object`

        An attested mobile device authenticated via Apple App Attest.

        - `type: optional "attested_device_actor"`

          default: attested_device_actor

        - `external_client_id: string`

        - `kid_hash: string`

        - `ip_address: optional string or null`

        - `user_agent: optional string or null`

    - `credential_id: string`

      The credential that was created, e.g. "apc_01HX...".

    - `credential_type: string`

      The kind of credential, e.g. "bearer", "basic", "github_app", "mtls".

    - `display_name: string`

      The credential's display name.

    - `host_constraint_truncated: boolean`

      Whether host_constraint was capped and omits some of the configured host name patterns.

    - `profile_id: string`

      The agent proxy profile the credential belongs to, e.g. "capp_01HX...".

    - `id: optional string`

      Unique identifier for the activity e.g. 'activity_abcd1234'

    - `authorization_basis: optional object or null`

      How the actor was authorized to create this credential. Absent on system-initiated operations and on credentials created via a provisioning link.

      - `slack_channel_id: string`

        The Slack channel the credential's agent proxy profile is bound to, e.g. "C01ABC...".

      - `slack_enterprise_id: string`

        The Slack Enterprise Grid organization containing the workspace, e.g. "E01ABC...". Empty when the workspace does not belong to an Enterprise Grid organization.

      - `slack_team_id: string`

        The Slack workspace the credential's agent proxy profile is bound to, e.g. "T01ABC...".

      - `via_entitlement_leg: boolean`

        True when the actor's permission came from a custom role assigned in Roles & permissions. False when it came from a built-in Owner or Admin role.

      - `via_full_manage: boolean`

        True when the actor held the organization-wide Claude Tag management permission. False when the actor was instead authorized for the Slack channel identified below, either via the per-channel `claude_tag_channel:manage` permission or, when `via_account_assignment` is true, via a direct channel-manager assignment.

      - `granting_role_ids: optional array of string`

        The tagged IDs of the custom roles that granted the actor the per-channel `claude_tag_channel:manage` permission, e.g. "rbac_role_01HX...". Empty when `via_full_manage` is true (the actor was authorized by the organization-wide permission, so no per-channel role grant was evaluated) and when `via_account_assignment` is true (no role stands behind a direct assignment).

      - `via_account_assignment: optional boolean or null`

        True when the actor was authorized because an owner or admin assigned them directly as a manager of the Slack channel identified below (see ccr_channel_manager_added), rather than through a permission held via a role. When true, `via_full_manage` and `via_entitlement_leg` are false and `granting_role_ids` is empty. Absent on events recorded before direct channel-manager assignments existed; treat absence as false.

    - `created_at: optional string`

      When this activity occurred.

      format: date-time

    - `host_constraint: optional array of string`

      The host name patterns the credential may be sent to, e.g. "api.example.com" or "*.example.com". At most 100 entries are included; host_constraint_truncated indicates when the configured set is larger.

    - `organization_id: optional string or null`

      Organization ID this activity is associated with

    - `organization_uuid: optional string or null`

      Organization UUID where the activity occurred. Null when the activity is not tied to an organization (for example, login and logout events or calls to the Compliance API).

  - `CcrAgentProxyCredentialDeleted object`

    A Claude Code agent proxy credential was deleted. Its secret material was removed and can no longer be sent to any host.

    - `type: optional "ccr_agent_proxy_credential_deleted"`

      default: ccr_agent_proxy_credential_deleted

    - `actor: APIActor or UserActor or UnauthenticatedUserActor or 9 more`

      - `APIActor object`

        - `type: optional "api_actor"`

          default: api_actor

        - `api_key_id: string`

        - `ip_address: string`

        - `user_agent: string`

      - `UserActor object`

        - `type: optional "user_actor"`

          default: user_actor

        - `email_address: string`

          format: email

        - `ip_address: string`

        - `user_agent: string`

        - `user_id: string`

      - `UnauthenticatedUserActor object`

        - `type: optional "unauthenticated_user_actor"`

          default: unauthenticated_user_actor

        - `ip_address: string`

        - `user_agent: string`

        - `unauthenticated_email_address: optional string or null`

          format: email

      - `AnthropicActor object`

        - `type: optional "anthropic_actor"`

          default: anthropic_actor

        - `email_address: optional string or null`

          format: email

      - `SystemActor object`

        Automated background processing performed by Anthropic systems, acting
        without a user or customer credential.

        - `type: optional "system_actor"`

          default: system_actor

        - `service: optional string or null`

          Name of the automated process that performed the action, when known.

      - `AgentActor object`

        An agent acting under its own identity rather than a user's.

        - `type: optional "agent_actor"`

          default: agent_actor

        - `agent_id: string`

          The agent's ID, such as "cagt_01HX...".

      - `AdminAPIKeyActor object`

        - `type: optional "admin_api_key_actor"`

          default: admin_api_key_actor

        - `admin_api_key_id: string`

        - `ip_address: string`

        - `user_agent: string`

      - `ServiceAccountActor object`

        - `type: optional "service_account_actor"`

          default: service_account_actor

        - `ip_address: string`

        - `service_account_id: string`

        - `user_agent: string`

      - `ScimDirectorySyncActor object`

        - `type: optional "scim_directory_sync_actor"`

          default: scim_directory_sync_actor

        - `directory_id: string`

        - `workos_event_id: string`

        - `idp_connection_type: optional string or null`

      - `FederatedIdentityActor object`

        A federated external workload authenticated via a verified OIDC token.

        Carries the verified issuer, subject, and audience claims from the
        presented JWT.

        - `type: optional "federated_identity_actor"`

          default: federated_identity_actor

        - `issuer: string`

        - `subject: string`

        - `audience: optional array of string`

        - `ip_address: optional string or null`

        - `user_agent: optional string or null`

      - `FederatedActor object`

        An external identity asserted by a trusted provider — a cloud-provider
        gateway or a customer-registered federation issuer — acting without an
        Anthropic-provisioned account or service account.

        - `type: optional "federated_actor"`

          default: federated_actor

        - `provider: Aws or Azure or Gcp or Oidc`

          - `Aws object`

            Asserting party: the AWS account the organization is bound to.

            - `type: optional "aws"`

              default: aws

            - `account_id: string`

            - `signed_principal: string`

              The AWS-signed ARN of the IAM principal that requested the token.

          - `Azure object`

            Asserting party: the Azure subscription the organization is bound to.

            - `type: optional "azure"`

              default: azure

            - `subscription_id: string`

          - `Gcp object`

            Asserting party: the GCP project the organization is bound to.

            - `type: optional "gcp"`

              default: gcp

            - `project_number: string`

          - `Oidc object`

            Asserting party: a customer-registered OIDC federation issuer.

            - `type: optional "oidc"`

              default: oidc

            - `issuer: optional string or null`

              The federation issuer's URL. Null when the presented credential failed verification.

        - `ip_address: optional string or null`

        - `subject: optional string or null`

          The provider's verified identifier for the caller; its form depends on the provider.

        - `user_agent: optional string or null`

      - `AttestedDeviceActor object`

        An attested mobile device authenticated via Apple App Attest.

        - `type: optional "attested_device_actor"`

          default: attested_device_actor

        - `external_client_id: string`

        - `kid_hash: string`

        - `ip_address: optional string or null`

        - `user_agent: optional string or null`

    - `credential_id: string`

      The credential that was deleted, e.g. "apc_01HX...".

    - `profile_id: string`

      The agent proxy profile the credential belonged to, e.g. "capp_01HX...". Carried so the deletion can be correlated with the profile's other audit events after the credential row no longer exists.

    - `id: optional string`

      Unique identifier for the activity e.g. 'activity_abcd1234'

    - `authorization_basis: optional object or null`

      How the actor was authorized to delete this credential.

      - `slack_channel_id: string`

        The Slack channel the credential's agent proxy profile is bound to, e.g. "C01ABC...".

      - `slack_enterprise_id: string`

        The Slack Enterprise Grid organization containing the workspace, e.g. "E01ABC...". Empty when the workspace does not belong to an Enterprise Grid organization.

      - `slack_team_id: string`

        The Slack workspace the credential's agent proxy profile is bound to, e.g. "T01ABC...".

      - `via_entitlement_leg: boolean`

        True when the actor's permission came from a custom role assigned in Roles & permissions. False when it came from a built-in Owner or Admin role.

      - `via_full_manage: boolean`

        True when the actor held the organization-wide Claude Tag management permission. False when the actor was instead authorized for the Slack channel identified below, either via the per-channel `claude_tag_channel:manage` permission or, when `via_account_assignment` is true, via a direct channel-manager assignment.

      - `granting_role_ids: optional array of string`

        The tagged IDs of the custom roles that granted the actor the per-channel `claude_tag_channel:manage` permission, e.g. "rbac_role_01HX...". Empty when `via_full_manage` is true (the actor was authorized by the organization-wide permission, so no per-channel role grant was evaluated) and when `via_account_assignment` is true (no role stands behind a direct assignment).

      - `via_account_assignment: optional boolean or null`

        True when the actor was authorized because an owner or admin assigned them directly as a manager of the Slack channel identified below (see ccr_channel_manager_added), rather than through a permission held via a role. When true, `via_full_manage` and `via_entitlement_leg` are false and `granting_role_ids` is empty. Absent on events recorded before direct channel-manager assignments existed; treat absence as false.

    - `created_at: optional string`

      When this activity occurred.

      format: date-time

    - `organization_id: optional string or null`

      Organization ID this activity is associated with

    - `organization_uuid: optional string or null`

      Organization UUID where the activity occurred. Null when the activity is not tied to an organization (for example, login and logout events or calls to the Compliance API).

  - `CcrAgentProxyCredentialRotated object`

    A Claude Code agent proxy credential's secret material was replaced. The replacement keeps the same name, profile, and allowed hosts under a new credential identifier, and everything that referenced the old credential now uses the replacement.

    - `type: optional "ccr_agent_proxy_credential_rotated"`

      default: ccr_agent_proxy_credential_rotated

    - `actor: APIActor or UserActor or UnauthenticatedUserActor or 9 more`

      - `APIActor object`

        - `type: optional "api_actor"`

          default: api_actor

        - `api_key_id: string`

        - `ip_address: string`

        - `user_agent: string`

      - `UserActor object`

        - `type: optional "user_actor"`

          default: user_actor

        - `email_address: string`

          format: email

        - `ip_address: string`

        - `user_agent: string`

        - `user_id: string`

      - `UnauthenticatedUserActor object`

        - `type: optional "unauthenticated_user_actor"`

          default: unauthenticated_user_actor

        - `ip_address: string`

        - `user_agent: string`

        - `unauthenticated_email_address: optional string or null`

          format: email

      - `AnthropicActor object`

        - `type: optional "anthropic_actor"`

          default: anthropic_actor

        - `email_address: optional string or null`

          format: email

      - `SystemActor object`

        Automated background processing performed by Anthropic systems, acting
        without a user or customer credential.

        - `type: optional "system_actor"`

          default: system_actor

        - `service: optional string or null`

          Name of the automated process that performed the action, when known.

      - `AgentActor object`

        An agent acting under its own identity rather than a user's.

        - `type: optional "agent_actor"`

          default: agent_actor

        - `agent_id: string`

          The agent's ID, such as "cagt_01HX...".

      - `AdminAPIKeyActor object`

        - `type: optional "admin_api_key_actor"`

          default: admin_api_key_actor

        - `admin_api_key_id: string`

        - `ip_address: string`

        - `user_agent: string`

      - `ServiceAccountActor object`

        - `type: optional "service_account_actor"`

          default: service_account_actor

        - `ip_address: string`

        - `service_account_id: string`

        - `user_agent: string`

      - `ScimDirectorySyncActor object`

        - `type: optional "scim_directory_sync_actor"`

          default: scim_directory_sync_actor

        - `directory_id: string`

        - `workos_event_id: string`

        - `idp_connection_type: optional string or null`

      - `FederatedIdentityActor object`

        A federated external workload authenticated via a verified OIDC token.

        Carries the verified issuer, subject, and audience claims from the
        presented JWT.

        - `type: optional "federated_identity_actor"`

          default: federated_identity_actor

        - `issuer: string`

        - `subject: string`

        - `audience: optional array of string`

        - `ip_address: optional string or null`

        - `user_agent: optional string or null`

      - `FederatedActor object`

        An external identity asserted by a trusted provider — a cloud-provider
        gateway or a customer-registered federation issuer — acting without an
        Anthropic-provisioned account or service account.

        - `type: optional "federated_actor"`

          default: federated_actor

        - `provider: Aws or Azure or Gcp or Oidc`

          - `Aws object`

            Asserting party: the AWS account the organization is bound to.

            - `type: optional "aws"`

              default: aws

            - `account_id: string`

            - `signed_principal: string`

              The AWS-signed ARN of the IAM principal that requested the token.

          - `Azure object`

            Asserting party: the Azure subscription the organization is bound to.

            - `type: optional "azure"`

              default: azure

            - `subscription_id: string`

          - `Gcp object`

            Asserting party: the GCP project the organization is bound to.

            - `type: optional "gcp"`

              default: gcp

            - `project_number: string`

          - `Oidc object`

            Asserting party: a customer-registered OIDC federation issuer.

            - `type: optional "oidc"`

              default: oidc

            - `issuer: optional string or null`

              The federation issuer's URL. Null when the presented credential failed verification.

        - `ip_address: optional string or null`

        - `subject: optional string or null`

          The provider's verified identifier for the caller; its form depends on the provider.

        - `user_agent: optional string or null`

      - `AttestedDeviceActor object`

        An attested mobile device authenticated via Apple App Attest.

        - `type: optional "attested_device_actor"`

          default: attested_device_actor

        - `external_client_id: string`

        - `kid_hash: string`

        - `ip_address: optional string or null`

        - `user_agent: optional string or null`

    - `credential_id: string`

      The replacement credential, e.g. "apc_01HX...".

    - `credential_type: string`

      The kind of credential, e.g. "bearer", "basic", "github_app", "mtls".

    - `destinations_repointed: number`

      The number of agent proxy destinations that referenced the old credential and now reference the replacement.

    - `display_name: string`

      The credential's display name.

    - `previous_credential_id: string`

      The credential that was replaced, e.g. "apc_01HX...".

    - `profile_id: string`

      The agent proxy profile the credential belongs to, e.g. "capp_01HX...".

    - `rules_repointed: number`

      The number of agent proxy rules that referenced the old credential and now reference the replacement.

    - `id: optional string`

      Unique identifier for the activity e.g. 'activity_abcd1234'

    - `authorization_basis: optional object or null`

      How the actor was authorized to rotate this credential. Absent on automatic rotations initiated by the system rather than by a user.

      - `slack_channel_id: string`

        The Slack channel the credential's agent proxy profile is bound to, e.g. "C01ABC...".

      - `slack_enterprise_id: string`

        The Slack Enterprise Grid organization containing the workspace, e.g. "E01ABC...". Empty when the workspace does not belong to an Enterprise Grid organization.

      - `slack_team_id: string`

        The Slack workspace the credential's agent proxy profile is bound to, e.g. "T01ABC...".

      - `via_entitlement_leg: boolean`

        True when the actor's permission came from a custom role assigned in Roles & permissions. False when it came from a built-in Owner or Admin role.

      - `via_full_manage: boolean`

        True when the actor held the organization-wide Claude Tag management permission. False when the actor was instead authorized for the Slack channel identified below, either via the per-channel `claude_tag_channel:manage` permission or, when `via_account_assignment` is true, via a direct channel-manager assignment.

      - `granting_role_ids: optional array of string`

        The tagged IDs of the custom roles that granted the actor the per-channel `claude_tag_channel:manage` permission, e.g. "rbac_role_01HX...". Empty when `via_full_manage` is true (the actor was authorized by the organization-wide permission, so no per-channel role grant was evaluated) and when `via_account_assignment` is true (no role stands behind a direct assignment).

      - `via_account_assignment: optional boolean or null`

        True when the actor was authorized because an owner or admin assigned them directly as a manager of the Slack channel identified below (see ccr_channel_manager_added), rather than through a permission held via a role. When true, `via_full_manage` and `via_entitlement_leg` are false and `granting_role_ids` is empty. Absent on events recorded before direct channel-manager assignments existed; treat absence as false.

    - `created_at: optional string`

      When this activity occurred.

      format: date-time

    - `organization_id: optional string or null`

      Organization ID this activity is associated with

    - `organization_uuid: optional string or null`

      Organization UUID where the activity occurred. Null when the activity is not tied to an organization (for example, login and logout events or calls to the Compliance API).

  - `CcrAgentProxyCredentialUpdated object`

    A Claude Code agent proxy credential's settings were updated. Only the display name and the allowed host patterns can be updated; the secret material can only be replaced through a rotation.

    - `type: optional "ccr_agent_proxy_credential_updated"`

      default: ccr_agent_proxy_credential_updated

    - `actor: APIActor or UserActor or UnauthenticatedUserActor or 9 more`

      - `APIActor object`

        - `type: optional "api_actor"`

          default: api_actor

        - `api_key_id: string`

        - `ip_address: string`

        - `user_agent: string`

      - `UserActor object`

        - `type: optional "user_actor"`

          default: user_actor

        - `email_address: string`

          format: email

        - `ip_address: string`

        - `user_agent: string`

        - `user_id: string`

      - `UnauthenticatedUserActor object`

        - `type: optional "unauthenticated_user_actor"`

          default: unauthenticated_user_actor

        - `ip_address: string`

        - `user_agent: string`

        - `unauthenticated_email_address: optional string or null`

          format: email

      - `AnthropicActor object`

        - `type: optional "anthropic_actor"`

          default: anthropic_actor

        - `email_address: optional string or null`

          format: email

      - `SystemActor object`

        Automated background processing performed by Anthropic systems, acting
        without a user or customer credential.

        - `type: optional "system_actor"`

          default: system_actor

        - `service: optional string or null`

          Name of the automated process that performed the action, when known.

      - `AgentActor object`

        An agent acting under its own identity rather than a user's.

        - `type: optional "agent_actor"`

          default: agent_actor

        - `agent_id: string`

          The agent's ID, such as "cagt_01HX...".

      - `AdminAPIKeyActor object`

        - `type: optional "admin_api_key_actor"`

          default: admin_api_key_actor

        - `admin_api_key_id: string`

        - `ip_address: string`

        - `user_agent: string`

      - `ServiceAccountActor object`

        - `type: optional "service_account_actor"`

          default: service_account_actor

        - `ip_address: string`

        - `service_account_id: string`

        - `user_agent: string`

      - `ScimDirectorySyncActor object`

        - `type: optional "scim_directory_sync_actor"`

          default: scim_directory_sync_actor

        - `directory_id: string`

        - `workos_event_id: string`

        - `idp_connection_type: optional string or null`

      - `FederatedIdentityActor object`

        A federated external workload authenticated via a verified OIDC token.

        Carries the verified issuer, subject, and audience claims from the
        presented JWT.

        - `type: optional "federated_identity_actor"`

          default: federated_identity_actor

        - `issuer: string`

        - `subject: string`

        - `audience: optional array of string`

        - `ip_address: optional string or null`

        - `user_agent: optional string or null`

      - `FederatedActor object`

        An external identity asserted by a trusted provider — a cloud-provider
        gateway or a customer-registered federation issuer — acting without an
        Anthropic-provisioned account or service account.

        - `type: optional "federated_actor"`

          default: federated_actor

        - `provider: Aws or Azure or Gcp or Oidc`

          - `Aws object`

            Asserting party: the AWS account the organization is bound to.

            - `type: optional "aws"`

              default: aws

            - `account_id: string`

            - `signed_principal: string`

              The AWS-signed ARN of the IAM principal that requested the token.

          - `Azure object`

            Asserting party: the Azure subscription the organization is bound to.

            - `type: optional "azure"`

              default: azure

            - `subscription_id: string`

          - `Gcp object`

            Asserting party: the GCP project the organization is bound to.

            - `type: optional "gcp"`

              default: gcp

            - `project_number: string`

          - `Oidc object`

            Asserting party: a customer-registered OIDC federation issuer.

            - `type: optional "oidc"`

              default: oidc

            - `issuer: optional string or null`

              The federation issuer's URL. Null when the presented credential failed verification.

        - `ip_address: optional string or null`

        - `subject: optional string or null`

          The provider's verified identifier for the caller; its form depends on the provider.

        - `user_agent: optional string or null`

      - `AttestedDeviceActor object`

        An attested mobile device authenticated via Apple App Attest.

        - `type: optional "attested_device_actor"`

          default: attested_device_actor

        - `external_client_id: string`

        - `kid_hash: string`

        - `ip_address: optional string or null`

        - `user_agent: optional string or null`

    - `credential_id: string`

      The credential that was updated, e.g. "apc_01HX...".

    - `display_name: string`

      The credential's display name after the update.

    - `host_constraint_truncated: boolean`

      Whether host_constraint was capped and omits some of the configured host name patterns.

    - `profile_id: string`

      The agent proxy profile the credential belongs to, e.g. "capp_01HX...".

    - `id: optional string`

      Unique identifier for the activity e.g. 'activity_abcd1234'

    - `authorization_basis: optional object or null`

      How the actor was authorized to update this credential.

      - `slack_channel_id: string`

        The Slack channel the credential's agent proxy profile is bound to, e.g. "C01ABC...".

      - `slack_enterprise_id: string`

        The Slack Enterprise Grid organization containing the workspace, e.g. "E01ABC...". Empty when the workspace does not belong to an Enterprise Grid organization.

      - `slack_team_id: string`

        The Slack workspace the credential's agent proxy profile is bound to, e.g. "T01ABC...".

      - `via_entitlement_leg: boolean`

        True when the actor's permission came from a custom role assigned in Roles & permissions. False when it came from a built-in Owner or Admin role.

      - `via_full_manage: boolean`

        True when the actor held the organization-wide Claude Tag management permission. False when the actor was instead authorized for the Slack channel identified below, either via the per-channel `claude_tag_channel:manage` permission or, when `via_account_assignment` is true, via a direct channel-manager assignment.

      - `granting_role_ids: optional array of string`

        The tagged IDs of the custom roles that granted the actor the per-channel `claude_tag_channel:manage` permission, e.g. "rbac_role_01HX...". Empty when `via_full_manage` is true (the actor was authorized by the organization-wide permission, so no per-channel role grant was evaluated) and when `via_account_assignment` is true (no role stands behind a direct assignment).

      - `via_account_assignment: optional boolean or null`

        True when the actor was authorized because an owner or admin assigned them directly as a manager of the Slack channel identified below (see ccr_channel_manager_added), rather than through a permission held via a role. When true, `via_full_manage` and `via_entitlement_leg` are false and `granting_role_ids` is empty. Absent on events recorded before direct channel-manager assignments existed; treat absence as false.

    - `created_at: optional string`

      When this activity occurred.

      format: date-time

    - `host_constraint: optional array of string`

      The host name patterns the credential may be sent to after the update, e.g. "api.example.com" or "*.example.com". Populated only when the update changed them. At most 100 entries are included; host_constraint_truncated indicates when the configured set is larger.

    - `organization_id: optional string or null`

      Organization ID this activity is associated with

    - `organization_uuid: optional string or null`

      Organization UUID where the activity occurred. Null when the activity is not tied to an organization (for example, login and logout events or calls to the Compliance API).

    - `updated_fields: optional array of string`

      Names of the settings included in the update: "display_name", "host_constraint".

  - `CcrAgentProxyDestinationCreated object`

    An agent proxy destination was created: a server to which a rule can send a session's allowed outbound requests in place of the host each request names.

    - `type: optional "ccr_agent_proxy_destination_created"`

      default: ccr_agent_proxy_destination_created

    - `actor: APIActor or UserActor or UnauthenticatedUserActor or 9 more`

      - `APIActor object`

        - `type: optional "api_actor"`

          default: api_actor

        - `api_key_id: string`

        - `ip_address: string`

        - `user_agent: string`

      - `UserActor object`

        - `type: optional "user_actor"`

          default: user_actor

        - `email_address: string`

          format: email

        - `ip_address: string`

        - `user_agent: string`

        - `user_id: string`

      - `UnauthenticatedUserActor object`

        - `type: optional "unauthenticated_user_actor"`

          default: unauthenticated_user_actor

        - `ip_address: string`

        - `user_agent: string`

        - `unauthenticated_email_address: optional string or null`

          format: email

      - `AnthropicActor object`

        - `type: optional "anthropic_actor"`

          default: anthropic_actor

        - `email_address: optional string or null`

          format: email

      - `SystemActor object`

        Automated background processing performed by Anthropic systems, acting
        without a user or customer credential.

        - `type: optional "system_actor"`

          default: system_actor

        - `service: optional string or null`

          Name of the automated process that performed the action, when known.

      - `AgentActor object`

        An agent acting under its own identity rather than a user's.

        - `type: optional "agent_actor"`

          default: agent_actor

        - `agent_id: string`

          The agent's ID, such as "cagt_01HX...".

      - `AdminAPIKeyActor object`

        - `type: optional "admin_api_key_actor"`

          default: admin_api_key_actor

        - `admin_api_key_id: string`

        - `ip_address: string`

        - `user_agent: string`

      - `ServiceAccountActor object`

        - `type: optional "service_account_actor"`

          default: service_account_actor

        - `ip_address: string`

        - `service_account_id: string`

        - `user_agent: string`

      - `ScimDirectorySyncActor object`

        - `type: optional "scim_directory_sync_actor"`

          default: scim_directory_sync_actor

        - `directory_id: string`

        - `workos_event_id: string`

        - `idp_connection_type: optional string or null`

      - `FederatedIdentityActor object`

        A federated external workload authenticated via a verified OIDC token.

        Carries the verified issuer, subject, and audience claims from the
        presented JWT.

        - `type: optional "federated_identity_actor"`

          default: federated_identity_actor

        - `issuer: string`

        - `subject: string`

        - `audience: optional array of string`

        - `ip_address: optional string or null`

        - `user_agent: optional string or null`

      - `FederatedActor object`

        An external identity asserted by a trusted provider — a cloud-provider
        gateway or a customer-registered federation issuer — acting without an
        Anthropic-provisioned account or service account.

        - `type: optional "federated_actor"`

          default: federated_actor

        - `provider: Aws or Azure or Gcp or Oidc`

          - `Aws object`

            Asserting party: the AWS account the organization is bound to.

            - `type: optional "aws"`

              default: aws

            - `account_id: string`

            - `signed_principal: string`

              The AWS-signed ARN of the IAM principal that requested the token.

          - `Azure object`

            Asserting party: the Azure subscription the organization is bound to.

            - `type: optional "azure"`

              default: azure

            - `subscription_id: string`

          - `Gcp object`

            Asserting party: the GCP project the organization is bound to.

            - `type: optional "gcp"`

              default: gcp

            - `project_number: string`

          - `Oidc object`

            Asserting party: a customer-registered OIDC federation issuer.

            - `type: optional "oidc"`

              default: oidc

            - `issuer: optional string or null`

              The federation issuer's URL. Null when the presented credential failed verification.

        - `ip_address: optional string or null`

        - `subject: optional string or null`

          The provider's verified identifier for the caller; its form depends on the provider.

        - `user_agent: optional string or null`

      - `AttestedDeviceActor object`

        An attested mobile device authenticated via Apple App Attest.

        - `type: optional "attested_device_actor"`

          default: attested_device_actor

        - `external_client_id: string`

        - `kid_hash: string`

        - `ip_address: optional string or null`

        - `user_agent: optional string or null`

    - `custom_ca_configured: boolean`

      Whether a certificate authority bundle is configured on the destination for checking its server certificate.

    - `destination_id: string`

      The destination that was created, e.g. "apd_01HX...".

    - `profile_id: string`

      The agent proxy profile the destination belongs to, e.g. "capp_01HX...".

    - `id: optional string`

      Unique identifier for the activity e.g. 'activity_abcd1234'

    - `client_tls_credential_id: optional string or null`

      The managed credential presented as the client certificate when connecting to the destination, e.g. "apc_01HX..."; unset when none is presented.

    - `created_at: optional string`

      When this activity occurred.

      format: date-time

    - `organization_id: optional string or null`

      Organization ID this activity is associated with

    - `organization_uuid: optional string or null`

      Organization UUID where the activity occurred. Null when the activity is not tied to an organization (for example, login and logout events or calls to the Compliance API).

  - `CcrAgentProxyDestinationDeleted object`

    An agent proxy destination was deleted.

    - `type: optional "ccr_agent_proxy_destination_deleted"`

      default: ccr_agent_proxy_destination_deleted

    - `actor: APIActor or UserActor or UnauthenticatedUserActor or 9 more`

      - `APIActor object`

        - `type: optional "api_actor"`

          default: api_actor

        - `api_key_id: string`

        - `ip_address: string`

        - `user_agent: string`

      - `UserActor object`

        - `type: optional "user_actor"`

          default: user_actor

        - `email_address: string`

          format: email

        - `ip_address: string`

        - `user_agent: string`

        - `user_id: string`

      - `UnauthenticatedUserActor object`

        - `type: optional "unauthenticated_user_actor"`

          default: unauthenticated_user_actor

        - `ip_address: string`

        - `user_agent: string`

        - `unauthenticated_email_address: optional string or null`

          format: email

      - `AnthropicActor object`

        - `type: optional "anthropic_actor"`

          default: anthropic_actor

        - `email_address: optional string or null`

          format: email

      - `SystemActor object`

        Automated background processing performed by Anthropic systems, acting
        without a user or customer credential.

        - `type: optional "system_actor"`

          default: system_actor

        - `service: optional string or null`

          Name of the automated process that performed the action, when known.

      - `AgentActor object`

        An agent acting under its own identity rather than a user's.

        - `type: optional "agent_actor"`

          default: agent_actor

        - `agent_id: string`

          The agent's ID, such as "cagt_01HX...".

      - `AdminAPIKeyActor object`

        - `type: optional "admin_api_key_actor"`

          default: admin_api_key_actor

        - `admin_api_key_id: string`

        - `ip_address: string`

        - `user_agent: string`

      - `ServiceAccountActor object`

        - `type: optional "service_account_actor"`

          default: service_account_actor

        - `ip_address: string`

        - `service_account_id: string`

        - `user_agent: string`

      - `ScimDirectorySyncActor object`

        - `type: optional "scim_directory_sync_actor"`

          default: scim_directory_sync_actor

        - `directory_id: string`

        - `workos_event_id: string`

        - `idp_connection_type: optional string or null`

      - `FederatedIdentityActor object`

        A federated external workload authenticated via a verified OIDC token.

        Carries the verified issuer, subject, and audience claims from the
        presented JWT.

        - `type: optional "federated_identity_actor"`

          default: federated_identity_actor

        - `issuer: string`

        - `subject: string`

        - `audience: optional array of string`

        - `ip_address: optional string or null`

        - `user_agent: optional string or null`

      - `FederatedActor object`

        An external identity asserted by a trusted provider — a cloud-provider
        gateway or a customer-registered federation issuer — acting without an
        Anthropic-provisioned account or service account.

        - `type: optional "federated_actor"`

          default: federated_actor

        - `provider: Aws or Azure or Gcp or Oidc`

          - `Aws object`

            Asserting party: the AWS account the organization is bound to.

            - `type: optional "aws"`

              default: aws

            - `account_id: string`

            - `signed_principal: string`

              The AWS-signed ARN of the IAM principal that requested the token.

          - `Azure object`

            Asserting party: the Azure subscription the organization is bound to.

            - `type: optional "azure"`

              default: azure

            - `subscription_id: string`

          - `Gcp object`

            Asserting party: the GCP project the organization is bound to.

            - `type: optional "gcp"`

              default: gcp

            - `project_number: string`

          - `Oidc object`

            Asserting party: a customer-registered OIDC federation issuer.

            - `type: optional "oidc"`

              default: oidc

            - `issuer: optional string or null`

              The federation issuer's URL. Null when the presented credential failed verification.

        - `ip_address: optional string or null`

        - `subject: optional string or null`

          The provider's verified identifier for the caller; its form depends on the provider.

        - `user_agent: optional string or null`

      - `AttestedDeviceActor object`

        An attested mobile device authenticated via Apple App Attest.

        - `type: optional "attested_device_actor"`

          default: attested_device_actor

        - `external_client_id: string`

        - `kid_hash: string`

        - `ip_address: optional string or null`

        - `user_agent: optional string or null`

    - `deleted_with_profile: boolean`

      True when this deletion happened as part of deleting the whole profile (profile_id names the deleted profile). At most one of deleted_with_profile / cascade_trigger_credential_id is set; both unset means a direct DeleteAgentProxyDestination call.

    - `destination_id: string`

      The destination that was deleted, e.g. "apd_01HX...".

    - `profile_id: string`

      The agent proxy profile the destination belonged to, e.g. "capp_01HX...".

    - `id: optional string`

      Unique identifier for the activity e.g. 'activity_abcd1234'

    - `cascade_trigger_credential_id: optional string or null`

      Set when this deletion was triggered by a cascading DeleteAgentProxyCredential (the destination's client_tls_credential was the deleted credential). Unset for a direct DeleteAgentProxyDestination call and for the profile-delete cascade (see deleted_with_profile).

    - `created_at: optional string`

      When this activity occurred.

      format: date-time

    - `organization_id: optional string or null`

      Organization ID this activity is associated with

    - `organization_uuid: optional string or null`

      Organization UUID where the activity occurred. Null when the activity is not tied to an organization (for example, login and logout events or calls to the Compliance API).

  - `CcrAgentProxyNetworkEventsListed object`

    A Claude Code network activity export was accessed for the given hour.

    - `type: optional "ccr_agent_proxy_network_events_listed"`

      default: ccr_agent_proxy_network_events_listed

    - `actor: APIActor or UserActor or UnauthenticatedUserActor or 9 more`

      - `APIActor object`

        - `type: optional "api_actor"`

          default: api_actor

        - `api_key_id: string`

        - `ip_address: string`

        - `user_agent: string`

      - `UserActor object`

        - `type: optional "user_actor"`

          default: user_actor

        - `email_address: string`

          format: email

        - `ip_address: string`

        - `user_agent: string`

        - `user_id: string`

      - `UnauthenticatedUserActor object`

        - `type: optional "unauthenticated_user_actor"`

          default: unauthenticated_user_actor

        - `ip_address: string`

        - `user_agent: string`

        - `unauthenticated_email_address: optional string or null`

          format: email

      - `AnthropicActor object`

        - `type: optional "anthropic_actor"`

          default: anthropic_actor

        - `email_address: optional string or null`

          format: email

      - `SystemActor object`

        Automated background processing performed by Anthropic systems, acting
        without a user or customer credential.

        - `type: optional "system_actor"`

          default: system_actor

        - `service: optional string or null`

          Name of the automated process that performed the action, when known.

      - `AgentActor object`

        An agent acting under its own identity rather than a user's.

        - `type: optional "agent_actor"`

          default: agent_actor

        - `agent_id: string`

          The agent's ID, such as "cagt_01HX...".

      - `AdminAPIKeyActor object`

        - `type: optional "admin_api_key_actor"`

          default: admin_api_key_actor

        - `admin_api_key_id: string`

        - `ip_address: string`

        - `user_agent: string`

      - `ServiceAccountActor object`

        - `type: optional "service_account_actor"`

          default: service_account_actor

        - `ip_address: string`

        - `service_account_id: string`

        - `user_agent: string`

      - `ScimDirectorySyncActor object`

        - `type: optional "scim_directory_sync_actor"`

          default: scim_directory_sync_actor

        - `directory_id: string`

        - `workos_event_id: string`

        - `idp_connection_type: optional string or null`

      - `FederatedIdentityActor object`

        A federated external workload authenticated via a verified OIDC token.

        Carries the verified issuer, subject, and audience claims from the
        presented JWT.

        - `type: optional "federated_identity_actor"`

          default: federated_identity_actor

        - `issuer: string`

        - `subject: string`

        - `audience: optional array of string`

        - `ip_address: optional string or null`

        - `user_agent: optional string or null`

      - `FederatedActor object`

        An external identity asserted by a trusted provider — a cloud-provider
        gateway or a customer-registered federation issuer — acting without an
        Anthropic-provisioned account or service account.

        - `type: optional "federated_actor"`

          default: federated_actor

        - `provider: Aws or Azure or Gcp or Oidc`

          - `Aws object`

            Asserting party: the AWS account the organization is bound to.

            - `type: optional "aws"`

              default: aws

            - `account_id: string`

            - `signed_principal: string`

              The AWS-signed ARN of the IAM principal that requested the token.

          - `Azure object`

            Asserting party: the Azure subscription the organization is bound to.

            - `type: optional "azure"`

              default: azure

            - `subscription_id: string`

          - `Gcp object`

            Asserting party: the GCP project the organization is bound to.

            - `type: optional "gcp"`

              default: gcp

            - `project_number: string`

          - `Oidc object`

            Asserting party: a customer-registered OIDC federation issuer.

            - `type: optional "oidc"`

              default: oidc

            - `issuer: optional string or null`

              The federation issuer's URL. Null when the presented credential failed verification.

        - `ip_address: optional string or null`

        - `subject: optional string or null`

          The provider's verified identifier for the caller; its form depends on the provider.

        - `user_agent: optional string or null`

      - `AttestedDeviceActor object`

        An attested mobile device authenticated via Apple App Attest.

        - `type: optional "attested_device_actor"`

          default: attested_device_actor

        - `external_client_id: string`

        - `kid_hash: string`

        - `ip_address: optional string or null`

        - `user_agent: optional string or null`

    - `failed: boolean`

      True when the export request did not complete successfully.

    - `id: optional string`

      Unique identifier for the activity e.g. 'activity_abcd1234'

    - `created_at: optional string`

      When this activity occurred.

      format: date-time

    - `hour: optional string or null`

      The UTC hour that was exported.

      format: date-time

    - `organization_id: optional string or null`

      Organization ID this activity is associated with

    - `organization_uuid: optional string or null`

      Organization UUID where the activity occurred. Null when the activity is not tied to an organization (for example, login and logout events or calls to the Compliance API).

  - `CcrAgentProxyProfileBound object`

    A Claude Code agent proxy profile was bound to a scope, applying its policy to Claude Code sessions in that scope.

    - `type: optional "ccr_agent_proxy_profile_bound"`

      default: ccr_agent_proxy_profile_bound

    - `actor: APIActor or UserActor or UnauthenticatedUserActor or 9 more`

      - `APIActor object`

        - `type: optional "api_actor"`

          default: api_actor

        - `api_key_id: string`

        - `ip_address: string`

        - `user_agent: string`

      - `UserActor object`

        - `type: optional "user_actor"`

          default: user_actor

        - `email_address: string`

          format: email

        - `ip_address: string`

        - `user_agent: string`

        - `user_id: string`

      - `UnauthenticatedUserActor object`

        - `type: optional "unauthenticated_user_actor"`

          default: unauthenticated_user_actor

        - `ip_address: string`

        - `user_agent: string`

        - `unauthenticated_email_address: optional string or null`

          format: email

      - `AnthropicActor object`

        - `type: optional "anthropic_actor"`

          default: anthropic_actor

        - `email_address: optional string or null`

          format: email

      - `SystemActor object`

        Automated background processing performed by Anthropic systems, acting
        without a user or customer credential.

        - `type: optional "system_actor"`

          default: system_actor

        - `service: optional string or null`

          Name of the automated process that performed the action, when known.

      - `AgentActor object`

        An agent acting under its own identity rather than a user's.

        - `type: optional "agent_actor"`

          default: agent_actor

        - `agent_id: string`

          The agent's ID, such as "cagt_01HX...".

      - `AdminAPIKeyActor object`

        - `type: optional "admin_api_key_actor"`

          default: admin_api_key_actor

        - `admin_api_key_id: string`

        - `ip_address: string`

        - `user_agent: string`

      - `ServiceAccountActor object`

        - `type: optional "service_account_actor"`

          default: service_account_actor

        - `ip_address: string`

        - `service_account_id: string`

        - `user_agent: string`

      - `ScimDirectorySyncActor object`

        - `type: optional "scim_directory_sync_actor"`

          default: scim_directory_sync_actor

        - `directory_id: string`

        - `workos_event_id: string`

        - `idp_connection_type: optional string or null`

      - `FederatedIdentityActor object`

        A federated external workload authenticated via a verified OIDC token.

        Carries the verified issuer, subject, and audience claims from the
        presented JWT.

        - `type: optional "federated_identity_actor"`

          default: federated_identity_actor

        - `issuer: string`

        - `subject: string`

        - `audience: optional array of string`

        - `ip_address: optional string or null`

        - `user_agent: optional string or null`

      - `FederatedActor object`

        An external identity asserted by a trusted provider — a cloud-provider
        gateway or a customer-registered federation issuer — acting without an
        Anthropic-provisioned account or service account.

        - `type: optional "federated_actor"`

          default: federated_actor

        - `provider: Aws or Azure or Gcp or Oidc`

          - `Aws object`

            Asserting party: the AWS account the organization is bound to.

            - `type: optional "aws"`

              default: aws

            - `account_id: string`

            - `signed_principal: string`

              The AWS-signed ARN of the IAM principal that requested the token.

          - `Azure object`

            Asserting party: the Azure subscription the organization is bound to.

            - `type: optional "azure"`

              default: azure

            - `subscription_id: string`

          - `Gcp object`

            Asserting party: the GCP project the organization is bound to.

            - `type: optional "gcp"`

              default: gcp

            - `project_number: string`

          - `Oidc object`

            Asserting party: a customer-registered OIDC federation issuer.

            - `type: optional "oidc"`

              default: oidc

            - `issuer: optional string or null`

              The federation issuer's URL. Null when the presented credential failed verification.

        - `ip_address: optional string or null`

        - `subject: optional string or null`

          The provider's verified identifier for the caller; its form depends on the provider.

        - `user_agent: optional string or null`

      - `AttestedDeviceActor object`

        An attested mobile device authenticated via Apple App Attest.

        - `type: optional "attested_device_actor"`

          default: attested_device_actor

        - `external_client_id: string`

        - `kid_hash: string`

        - `ip_address: optional string or null`

        - `user_agent: optional string or null`

    - `profile_id: string`

      The profile that was bound, e.g. "capp_01HX...".

    - `scope_id: string`

      The identifier of the scope the profile was bound to.

    - `scope_kind: string`

      The kind of scope the profile was bound to: "organization", "environment", "account", or "agent".

    - `id: optional string`

      Unique identifier for the activity e.g. 'activity_abcd1234'

    - `created_at: optional string`

      When this activity occurred.

      format: date-time

    - `organization_id: optional string or null`

      Organization ID this activity is associated with

    - `organization_uuid: optional string or null`

      Organization UUID where the activity occurred. Null when the activity is not tied to an organization (for example, login and logout events or calls to the Compliance API).

  - `CcrAgentProxyProfileCreated object`

    A Claude Code agent proxy profile was created. Agent proxy profiles are named, reusable bundles of access policy that administrators bind to parts of the organization.

    - `type: optional "ccr_agent_proxy_profile_created"`

      default: ccr_agent_proxy_profile_created

    - `actor: APIActor or UserActor or UnauthenticatedUserActor or 9 more`

      - `APIActor object`

        - `type: optional "api_actor"`

          default: api_actor

        - `api_key_id: string`

        - `ip_address: string`

        - `user_agent: string`

      - `UserActor object`

        - `type: optional "user_actor"`

          default: user_actor

        - `email_address: string`

          format: email

        - `ip_address: string`

        - `user_agent: string`

        - `user_id: string`

      - `UnauthenticatedUserActor object`

        - `type: optional "unauthenticated_user_actor"`

          default: unauthenticated_user_actor

        - `ip_address: string`

        - `user_agent: string`

        - `unauthenticated_email_address: optional string or null`

          format: email

      - `AnthropicActor object`

        - `type: optional "anthropic_actor"`

          default: anthropic_actor

        - `email_address: optional string or null`

          format: email

      - `SystemActor object`

        Automated background processing performed by Anthropic systems, acting
        without a user or customer credential.

        - `type: optional "system_actor"`

          default: system_actor

        - `service: optional string or null`

          Name of the automated process that performed the action, when known.

      - `AgentActor object`

        An agent acting under its own identity rather than a user's.

        - `type: optional "agent_actor"`

          default: agent_actor

        - `agent_id: string`

          The agent's ID, such as "cagt_01HX...".

      - `AdminAPIKeyActor object`

        - `type: optional "admin_api_key_actor"`

          default: admin_api_key_actor

        - `admin_api_key_id: string`

        - `ip_address: string`

        - `user_agent: string`

      - `ServiceAccountActor object`

        - `type: optional "service_account_actor"`

          default: service_account_actor

        - `ip_address: string`

        - `service_account_id: string`

        - `user_agent: string`

      - `ScimDirectorySyncActor object`

        - `type: optional "scim_directory_sync_actor"`

          default: scim_directory_sync_actor

        - `directory_id: string`

        - `workos_event_id: string`

        - `idp_connection_type: optional string or null`

      - `FederatedIdentityActor object`

        A federated external workload authenticated via a verified OIDC token.

        Carries the verified issuer, subject, and audience claims from the
        presented JWT.

        - `type: optional "federated_identity_actor"`

          default: federated_identity_actor

        - `issuer: string`

        - `subject: string`

        - `audience: optional array of string`

        - `ip_address: optional string or null`

        - `user_agent: optional string or null`

      - `FederatedActor object`

        An external identity asserted by a trusted provider — a cloud-provider
        gateway or a customer-registered federation issuer — acting without an
        Anthropic-provisioned account or service account.

        - `type: optional "federated_actor"`

          default: federated_actor

        - `provider: Aws or Azure or Gcp or Oidc`

          - `Aws object`

            Asserting party: the AWS account the organization is bound to.

            - `type: optional "aws"`

              default: aws

            - `account_id: string`

            - `signed_principal: string`

              The AWS-signed ARN of the IAM principal that requested the token.

          - `Azure object`

            Asserting party: the Azure subscription the organization is bound to.

            - `type: optional "azure"`

              default: azure

            - `subscription_id: string`

          - `Gcp object`

            Asserting party: the GCP project the organization is bound to.

            - `type: optional "gcp"`

              default: gcp

            - `project_number: string`

          - `Oidc object`

            Asserting party: a customer-registered OIDC federation issuer.

            - `type: optional "oidc"`

              default: oidc

            - `issuer: optional string or null`

              The federation issuer's URL. Null when the presented credential failed verification.

        - `ip_address: optional string or null`

        - `subject: optional string or null`

          The provider's verified identifier for the caller; its form depends on the provider.

        - `user_agent: optional string or null`

      - `AttestedDeviceActor object`

        An attested mobile device authenticated via Apple App Attest.

        - `type: optional "attested_device_actor"`

          default: attested_device_actor

        - `external_client_id: string`

        - `kid_hash: string`

        - `ip_address: optional string or null`

        - `user_agent: optional string or null`

    - `display_name: string`

      The profile's display name at creation time.

    - `profile_id: string`

      The profile that was created, e.g. "capp_01HX...".

    - `slug: string`

      The profile's URL-safe identifier, unique within the organization.

    - `id: optional string`

      Unique identifier for the activity e.g. 'activity_abcd1234'

    - `created_at: optional string`

      When this activity occurred.

      format: date-time

    - `github_access: optional array of object`

      The GitHub repository access the profile grants, one entry per GitHub App installation. Empty when the profile grants no GitHub access.

      - `access_mode: string`

        How repository access is granted: "none" (no access), "list" (exactly the repositories in repos, plus those in read_only_repo_ids for reading only), or "all" — a legacy value for policies created before per-repository grants were required; it can no longer be assigned.

      - `github_installation_id: number`

        The GitHub App installation the access applies to.

      - `repo_count: number`

        The total number of repositories the profile can read and write to, including any omitted from repos.

      - `repos_truncated: boolean`

        Whether repos was capped and omits some of the granted repositories.

      - `ghe_configuration_id: optional number or null`

        The GitHub host configuration this installation belongs to. Distinguishes installations with the same numeric installation ID across github.com and GitHub Enterprise Server hosts. Absent for github.com installations.

      - `read_only_repo_count: optional number or null`

        The total number of repositories the profile can read but not write to. Not included when there are none.

      - `read_only_repo_ids: optional array of number`

        The numeric GitHub repository IDs the profile can read but not write to. They are not in repos, repo_ids or repo_count. At most 100 IDs are included; read_only_repo_count is the full number.

      - `repo_ids: optional array of number`

        The numeric GitHub repository IDs the profile can read and write to, in the same order as repos (and subject to the same 100-entry cap). These IDs are the authoritative identity of the granted repositories — access is enforced against them, not against the display names in repos.

      - `repos: optional array of string`

        Repository names (owner/name) the profile can read and write to, populated when access_mode is "list". Names are display-only labels resolved when the event was recorded and may lag a repository rename; the entries in repo_ids are the authoritative identity of the granted repositories. A repository whose name is unavailable is listed as its numeric GitHub repository ID instead. At most 100 entries are included; repos_truncated indicates when the granted set is larger.

    - `organization_id: optional string or null`

      Organization ID this activity is associated with

    - `organization_uuid: optional string or null`

      Organization UUID where the activity occurred. Null when the activity is not tied to an organization (for example, login and logout events or calls to the Compliance API).

  - `CcrAgentProxyProfileDeleted object`

    A Claude Code agent proxy profile was deleted, removing its policy from everything it was bound to.

    - `type: optional "ccr_agent_proxy_profile_deleted"`

      default: ccr_agent_proxy_profile_deleted

    - `actor: APIActor or UserActor or UnauthenticatedUserActor or 9 more`

      - `APIActor object`

        - `type: optional "api_actor"`

          default: api_actor

        - `api_key_id: string`

        - `ip_address: string`

        - `user_agent: string`

      - `UserActor object`

        - `type: optional "user_actor"`

          default: user_actor

        - `email_address: string`

          format: email

        - `ip_address: string`

        - `user_agent: string`

        - `user_id: string`

      - `UnauthenticatedUserActor object`

        - `type: optional "unauthenticated_user_actor"`

          default: unauthenticated_user_actor

        - `ip_address: string`

        - `user_agent: string`

        - `unauthenticated_email_address: optional string or null`

          format: email

      - `AnthropicActor object`

        - `type: optional "anthropic_actor"`

          default: anthropic_actor

        - `email_address: optional string or null`

          format: email

      - `SystemActor object`

        Automated background processing performed by Anthropic systems, acting
        without a user or customer credential.

        - `type: optional "system_actor"`

          default: system_actor

        - `service: optional string or null`

          Name of the automated process that performed the action, when known.

      - `AgentActor object`

        An agent acting under its own identity rather than a user's.

        - `type: optional "agent_actor"`

          default: agent_actor

        - `agent_id: string`

          The agent's ID, such as "cagt_01HX...".

      - `AdminAPIKeyActor object`

        - `type: optional "admin_api_key_actor"`

          default: admin_api_key_actor

        - `admin_api_key_id: string`

        - `ip_address: string`

        - `user_agent: string`

      - `ServiceAccountActor object`

        - `type: optional "service_account_actor"`

          default: service_account_actor

        - `ip_address: string`

        - `service_account_id: string`

        - `user_agent: string`

      - `ScimDirectorySyncActor object`

        - `type: optional "scim_directory_sync_actor"`

          default: scim_directory_sync_actor

        - `directory_id: string`

        - `workos_event_id: string`

        - `idp_connection_type: optional string or null`

      - `FederatedIdentityActor object`

        A federated external workload authenticated via a verified OIDC token.

        Carries the verified issuer, subject, and audience claims from the
        presented JWT.

        - `type: optional "federated_identity_actor"`

          default: federated_identity_actor

        - `issuer: string`

        - `subject: string`

        - `audience: optional array of string`

        - `ip_address: optional string or null`

        - `user_agent: optional string or null`

      - `FederatedActor object`

        An external identity asserted by a trusted provider — a cloud-provider
        gateway or a customer-registered federation issuer — acting without an
        Anthropic-provisioned account or service account.

        - `type: optional "federated_actor"`

          default: federated_actor

        - `provider: Aws or Azure or Gcp or Oidc`

          - `Aws object`

            Asserting party: the AWS account the organization is bound to.

            - `type: optional "aws"`

              default: aws

            - `account_id: string`

            - `signed_principal: string`

              The AWS-signed ARN of the IAM principal that requested the token.

          - `Azure object`

            Asserting party: the Azure subscription the organization is bound to.

            - `type: optional "azure"`

              default: azure

            - `subscription_id: string`

          - `Gcp object`

            Asserting party: the GCP project the organization is bound to.

            - `type: optional "gcp"`

              default: gcp

            - `project_number: string`

          - `Oidc object`

            Asserting party: a customer-registered OIDC federation issuer.

            - `type: optional "oidc"`

              default: oidc

            - `issuer: optional string or null`

              The federation issuer's URL. Null when the presented credential failed verification.

        - `ip_address: optional string or null`

        - `subject: optional string or null`

          The provider's verified identifier for the caller; its form depends on the provider.

        - `user_agent: optional string or null`

      - `AttestedDeviceActor object`

        An attested mobile device authenticated via Apple App Attest.

        - `type: optional "attested_device_actor"`

          default: attested_device_actor

        - `external_client_id: string`

        - `kid_hash: string`

        - `ip_address: optional string or null`

        - `user_agent: optional string or null`

    - `deleted_credential_count: number`

      Number of credentials deleted together with the profile — deleting a profile also deletes the credentials attached to it. Each deleted credential additionally emits its own ccr_agent_proxy_credential_deleted activity, at most 100 per profile deletion. Best-effort: when deleted_credentials_unknown is true the count could not be determined and 0 here does not mean the profile had no credentials.

    - `deleted_credentials_unknown: boolean`

      Whether the number of credentials deleted with the profile could not be determined. When true, deleted_credential_count is 0 and no per-credential deletion activities were emitted, even though the deletion may have destroyed credentials.

    - `deleted_destination_count: number`

      Number of destinations deleted together with the profile. Each deleted destination additionally emits its own ccr_agent_proxy_destination_deleted activity with deleted_with_profile set, at most 100 per profile deletion. Best-effort: when deleted_destinations_unknown is true the count could not be determined and 0 here does not mean the profile had no destinations.

    - `deleted_destinations_unknown: boolean`

      Whether the number of destinations deleted with the profile could not be determined. Same semantics as deleted_credentials_unknown.

    - `deleted_rule_count: number`

      Number of rules deleted together with the profile. Each deleted rule additionally emits its own ccr_agent_proxy_rule_deleted activity with deleted_with_profile set, at most 100 per profile deletion. Best-effort: when deleted_rules_unknown is true the count could not be determined and 0 here does not mean the profile had no rules.

    - `deleted_rules_unknown: boolean`

      Whether the number of rules deleted with the profile could not be determined. Same semantics as deleted_credentials_unknown.

    - `profile_id: string`

      The profile that was deleted, e.g. "capp_01HX...".

    - `id: optional string`

      Unique identifier for the activity e.g. 'activity_abcd1234'

    - `created_at: optional string`

      When this activity occurred.

      format: date-time

    - `organization_id: optional string or null`

      Organization ID this activity is associated with

    - `organization_uuid: optional string or null`

      Organization UUID where the activity occurred. Null when the activity is not tied to an organization (for example, login and logout events or calls to the Compliance API).

  - `CcrAgentProxyProfileUnbound object`

    A Claude Code agent proxy profile was unbound from a scope, removing its policy from Claude Code sessions in that scope.

    - `type: optional "ccr_agent_proxy_profile_unbound"`

      default: ccr_agent_proxy_profile_unbound

    - `actor: APIActor or UserActor or UnauthenticatedUserActor or 9 more`

      - `APIActor object`

        - `type: optional "api_actor"`

          default: api_actor

        - `api_key_id: string`

        - `ip_address: string`

        - `user_agent: string`

      - `UserActor object`

        - `type: optional "user_actor"`

          default: user_actor

        - `email_address: string`

          format: email

        - `ip_address: string`

        - `user_agent: string`

        - `user_id: string`

      - `UnauthenticatedUserActor object`

        - `type: optional "unauthenticated_user_actor"`

          default: unauthenticated_user_actor

        - `ip_address: string`

        - `user_agent: string`

        - `unauthenticated_email_address: optional string or null`

          format: email

      - `AnthropicActor object`

        - `type: optional "anthropic_actor"`

          default: anthropic_actor

        - `email_address: optional string or null`

          format: email

      - `SystemActor object`

        Automated background processing performed by Anthropic systems, acting
        without a user or customer credential.

        - `type: optional "system_actor"`

          default: system_actor

        - `service: optional string or null`

          Name of the automated process that performed the action, when known.

      - `AgentActor object`

        An agent acting under its own identity rather than a user's.

        - `type: optional "agent_actor"`

          default: agent_actor

        - `agent_id: string`

          The agent's ID, such as "cagt_01HX...".

      - `AdminAPIKeyActor object`

        - `type: optional "admin_api_key_actor"`

          default: admin_api_key_actor

        - `admin_api_key_id: string`

        - `ip_address: string`

        - `user_agent: string`

      - `ServiceAccountActor object`

        - `type: optional "service_account_actor"`

          default: service_account_actor

        - `ip_address: string`

        - `service_account_id: string`

        - `user_agent: string`

      - `ScimDirectorySyncActor object`

        - `type: optional "scim_directory_sync_actor"`

          default: scim_directory_sync_actor

        - `directory_id: string`

        - `workos_event_id: string`

        - `idp_connection_type: optional string or null`

      - `FederatedIdentityActor object`

        A federated external workload authenticated via a verified OIDC token.

        Carries the verified issuer, subject, and audience claims from the
        presented JWT.

        - `type: optional "federated_identity_actor"`

          default: federated_identity_actor

        - `issuer: string`

        - `subject: string`

        - `audience: optional array of string`

        - `ip_address: optional string or null`

        - `user_agent: optional string or null`

      - `FederatedActor object`

        An external identity asserted by a trusted provider — a cloud-provider
        gateway or a customer-registered federation issuer — acting without an
        Anthropic-provisioned account or service account.

        - `type: optional "federated_actor"`

          default: federated_actor

        - `provider: Aws or Azure or Gcp or Oidc`

          - `Aws object`

            Asserting party: the AWS account the organization is bound to.

            - `type: optional "aws"`

              default: aws

            - `account_id: string`

            - `signed_principal: string`

              The AWS-signed ARN of the IAM principal that requested the token.

          - `Azure object`

            Asserting party: the Azure subscription the organization is bound to.

            - `type: optional "azure"`

              default: azure

            - `subscription_id: string`

          - `Gcp object`

            Asserting party: the GCP project the organization is bound to.

            - `type: optional "gcp"`

              default: gcp

            - `project_number: string`

          - `Oidc object`

            Asserting party: a customer-registered OIDC federation issuer.

            - `type: optional "oidc"`

              default: oidc

            - `issuer: optional string or null`

              The federation issuer's URL. Null when the presented credential failed verification.

        - `ip_address: optional string or null`

        - `subject: optional string or null`

          The provider's verified identifier for the caller; its form depends on the provider.

        - `user_agent: optional string or null`

      - `AttestedDeviceActor object`

        An attested mobile device authenticated via Apple App Attest.

        - `type: optional "attested_device_actor"`

          default: attested_device_actor

        - `external_client_id: string`

        - `kid_hash: string`

        - `ip_address: optional string or null`

        - `user_agent: optional string or null`

    - `profile_id: string`

      The profile that was unbound, e.g. "capp_01HX...".

    - `scope_id: string`

      The identifier of the scope the profile was unbound from.

    - `scope_kind: string`

      The kind of scope the profile was unbound from: "organization", "environment", "account", or "agent".

    - `id: optional string`

      Unique identifier for the activity e.g. 'activity_abcd1234'

    - `created_at: optional string`

      When this activity occurred.

      format: date-time

    - `organization_id: optional string or null`

      Organization ID this activity is associated with

    - `organization_uuid: optional string or null`

      Organization UUID where the activity occurred. Null when the activity is not tied to an organization (for example, login and logout events or calls to the Compliance API).

  - `CcrAgentProxyProfileUpdated object`

    A Claude Code agent proxy profile's configuration was updated.

    - `type: optional "ccr_agent_proxy_profile_updated"`

      default: ccr_agent_proxy_profile_updated

    - `actor: APIActor or UserActor or UnauthenticatedUserActor or 9 more`

      - `APIActor object`

        - `type: optional "api_actor"`

          default: api_actor

        - `api_key_id: string`

        - `ip_address: string`

        - `user_agent: string`

      - `UserActor object`

        - `type: optional "user_actor"`

          default: user_actor

        - `email_address: string`

          format: email

        - `ip_address: string`

        - `user_agent: string`

        - `user_id: string`

      - `UnauthenticatedUserActor object`

        - `type: optional "unauthenticated_user_actor"`

          default: unauthenticated_user_actor

        - `ip_address: string`

        - `user_agent: string`

        - `unauthenticated_email_address: optional string or null`

          format: email

      - `AnthropicActor object`

        - `type: optional "anthropic_actor"`

          default: anthropic_actor

        - `email_address: optional string or null`

          format: email

      - `SystemActor object`

        Automated background processing performed by Anthropic systems, acting
        without a user or customer credential.

        - `type: optional "system_actor"`

          default: system_actor

        - `service: optional string or null`

          Name of the automated process that performed the action, when known.

      - `AgentActor object`

        An agent acting under its own identity rather than a user's.

        - `type: optional "agent_actor"`

          default: agent_actor

        - `agent_id: string`

          The agent's ID, such as "cagt_01HX...".

      - `AdminAPIKeyActor object`

        - `type: optional "admin_api_key_actor"`

          default: admin_api_key_actor

        - `admin_api_key_id: string`

        - `ip_address: string`

        - `user_agent: string`

      - `ServiceAccountActor object`

        - `type: optional "service_account_actor"`

          default: service_account_actor

        - `ip_address: string`

        - `service_account_id: string`

        - `user_agent: string`

      - `ScimDirectorySyncActor object`

        - `type: optional "scim_directory_sync_actor"`

          default: scim_directory_sync_actor

        - `directory_id: string`

        - `workos_event_id: string`

        - `idp_connection_type: optional string or null`

      - `FederatedIdentityActor object`

        A federated external workload authenticated via a verified OIDC token.

        Carries the verified issuer, subject, and audience claims from the
        presented JWT.

        - `type: optional "federated_identity_actor"`

          default: federated_identity_actor

        - `issuer: string`

        - `subject: string`

        - `audience: optional array of string`

        - `ip_address: optional string or null`

        - `user_agent: optional string or null`

      - `FederatedActor object`

        An external identity asserted by a trusted provider — a cloud-provider
        gateway or a customer-registered federation issuer — acting without an
        Anthropic-provisioned account or service account.

        - `type: optional "federated_actor"`

          default: federated_actor

        - `provider: Aws or Azure or Gcp or Oidc`

          - `Aws object`

            Asserting party: the AWS account the organization is bound to.

            - `type: optional "aws"`

              default: aws

            - `account_id: string`

            - `signed_principal: string`

              The AWS-signed ARN of the IAM principal that requested the token.

          - `Azure object`

            Asserting party: the Azure subscription the organization is bound to.

            - `type: optional "azure"`

              default: azure

            - `subscription_id: string`

          - `Gcp object`

            Asserting party: the GCP project the organization is bound to.

            - `type: optional "gcp"`

              default: gcp

            - `project_number: string`

          - `Oidc object`

            Asserting party: a customer-registered OIDC federation issuer.

            - `type: optional "oidc"`

              default: oidc

            - `issuer: optional string or null`

              The federation issuer's URL. Null when the presented credential failed verification.

        - `ip_address: optional string or null`

        - `subject: optional string or null`

          The provider's verified identifier for the caller; its form depends on the provider.

        - `user_agent: optional string or null`

      - `AttestedDeviceActor object`

        An attested mobile device authenticated via Apple App Attest.

        - `type: optional "attested_device_actor"`

          default: attested_device_actor

        - `external_client_id: string`

        - `kid_hash: string`

        - `ip_address: optional string or null`

        - `user_agent: optional string or null`

    - `profile_id: string`

      The profile that was updated, e.g. "capp_01HX...".

    - `id: optional string`

      Unique identifier for the activity e.g. 'activity_abcd1234'

    - `created_at: optional string`

      When this activity occurred.

      format: date-time

    - `github_access_changes: optional array of object`

      How the profile's GitHub repository access changed, one entry per GitHub App installation whose access changed. Empty when the update did not change GitHub access.

      - `access_mode: string`

        How repository access is granted after the change: "none" (no access), "list" (access is restricted to an explicit repository list — repos_added/repos_removed carry this change's delta and repo_count the post-change total), or "all" — a legacy value for policies created before per-repository grants were required; it can no longer be assigned.

      - `github_installation_id: number`

        The GitHub App installation the change applies to.

      - `repo_count: number`

        The total number of repositories the profile can read and write to after the change.

      - `repos_truncated: boolean`

        Whether repos_added or repos_removed was capped and omits some of the changed repositories.

      - `ghe_configuration_id: optional number or null`

        The GitHub host configuration this installation belongs to. Distinguishes installations with the same numeric installation ID across github.com and GitHub Enterprise Server hosts. Absent for github.com installations.

      - `previous_access_mode: optional string or null`

        How repository access was granted before the change. Present only when the access mode changed.

      - `read_only_repo_count: optional number or null`

        The total number of repositories the profile can read but not write to after the change. Not included when there were none before or after the change, or when the number is not known.

      - `read_only_repo_ids_added: optional array of number`

        The numeric GitHub repository IDs that became read-only: the profile can now read them but not write to them. A repository it could write to before is also in repo_ids_removed, unless the access mode was "all". At most 100 IDs are included; read_only_repo_ids_truncated indicates when more changed.

      - `read_only_repo_ids_removed: optional array of number`

        The numeric GitHub repository IDs that are no longer read-only: the profile can now write to them, or can no longer read them. At most 100 IDs are included. Empty when read_only_repo_count is not included.

      - `read_only_repo_ids_truncated: optional boolean or null`

        Whether read_only_repo_ids_added or read_only_repo_ids_removed was capped and omits some of the changed repositories. Not included when read_only_repo_count is not.

      - `repo_ids_added: optional array of number`

        The numeric GitHub repository IDs of the added repositories, in the same order as repos_added (and subject to the same 100-entry cap). These IDs are the authoritative identity of the added repositories — access is enforced against them, not against the display names in repos_added.

      - `repo_ids_removed: optional array of number`

        The numeric GitHub repository IDs of the removed repositories, in the same order as repos_removed (and subject to the same 100-entry cap). These IDs are the authoritative identity of the removed repositories.

      - `repos_added: optional array of string`

        Repository names (owner/name) the profile can now read and write to. Names are display-only labels resolved when the event was recorded and may lag a repository rename; the entries in repo_ids_added are the authoritative identity of the added repositories. A repository whose name is unavailable is listed as its numeric GitHub repository ID instead. At most 100 entries are included; repos_truncated indicates when more were added. Empty when the change involves "all" access, which grants every repository regardless of any explicit list.

      - `repos_removed: optional array of string`

        Repository names (owner/name) the profile can no longer write to. Same rendering, cap, and "all" handling as repos_added; repo_ids_removed carries the authoritative identity of the removed repositories.

    - `organization_id: optional string or null`

      Organization ID this activity is associated with

    - `organization_uuid: optional string or null`

      Organization UUID where the activity occurred. Null when the activity is not tied to an organization (for example, login and logout events or calls to the Compliance API).

    - `plugin_ids_added: optional array of string`

      The plugins the update added to the profile, e.g. "plugin_01HX...", in sorted order. At most 100 entries are included; plugin_ids_incomplete indicates when the list may be incomplete. Empty when the update added no plugin. May also be empty for an organization that uses customer-managed encryption keys, or if that is not known.

    - `plugin_ids_incomplete: optional boolean or null`

      Whether plugin_ids_added or plugin_ids_removed may omit some of the changed plugins: a list was capped, a changed entry was not a plugin identifier, plugins were added automatically when a credential was connected, what changed could not be determined, or both lists were left empty because the organization uses customer-managed encryption keys or that is not known. False when the update did not set the profile's plugins. Events recorded before these fields existed do not include it.

    - `plugin_ids_removed: optional array of string`

      The plugins the update removed from the profile. Same order, cap, and empty cases as plugin_ids_added.

    - `updated_fields: optional array of string`

      Names of the configuration fields included in the update, e.g. "display_name", "github_installation_permissions".

  - `CcrAgentProxyProvisioningCredentialRejected object`

    An organization owner rejected a credential that a teammate submitted via an agent proxy provisioning link: the credential and its disabled rule were deleted and the link was revoked. The actor is the owner; the submitter is recorded for attribution.

    - `type: optional "ccr_agent_proxy_provisioning_credential_rejected"`

      default: ccr_agent_proxy_provisioning_credential_rejected

    - `actor: APIActor or UserActor or UnauthenticatedUserActor or 9 more`

      - `APIActor object`

        - `type: optional "api_actor"`

          default: api_actor

        - `api_key_id: string`

        - `ip_address: string`

        - `user_agent: string`

      - `UserActor object`

        - `type: optional "user_actor"`

          default: user_actor

        - `email_address: string`

          format: email

        - `ip_address: string`

        - `user_agent: string`

        - `user_id: string`

      - `UnauthenticatedUserActor object`

        - `type: optional "unauthenticated_user_actor"`

          default: unauthenticated_user_actor

        - `ip_address: string`

        - `user_agent: string`

        - `unauthenticated_email_address: optional string or null`

          format: email

      - `AnthropicActor object`

        - `type: optional "anthropic_actor"`

          default: anthropic_actor

        - `email_address: optional string or null`

          format: email

      - `SystemActor object`

        Automated background processing performed by Anthropic systems, acting
        without a user or customer credential.

        - `type: optional "system_actor"`

          default: system_actor

        - `service: optional string or null`

          Name of the automated process that performed the action, when known.

      - `AgentActor object`

        An agent acting under its own identity rather than a user's.

        - `type: optional "agent_actor"`

          default: agent_actor

        - `agent_id: string`

          The agent's ID, such as "cagt_01HX...".

      - `AdminAPIKeyActor object`

        - `type: optional "admin_api_key_actor"`

          default: admin_api_key_actor

        - `admin_api_key_id: string`

        - `ip_address: string`

        - `user_agent: string`

      - `ServiceAccountActor object`

        - `type: optional "service_account_actor"`

          default: service_account_actor

        - `ip_address: string`

        - `service_account_id: string`

        - `user_agent: string`

      - `ScimDirectorySyncActor object`

        - `type: optional "scim_directory_sync_actor"`

          default: scim_directory_sync_actor

        - `directory_id: string`

        - `workos_event_id: string`

        - `idp_connection_type: optional string or null`

      - `FederatedIdentityActor object`

        A federated external workload authenticated via a verified OIDC token.

        Carries the verified issuer, subject, and audience claims from the
        presented JWT.

        - `type: optional "federated_identity_actor"`

          default: federated_identity_actor

        - `issuer: string`

        - `subject: string`

        - `audience: optional array of string`

        - `ip_address: optional string or null`

        - `user_agent: optional string or null`

      - `FederatedActor object`

        An external identity asserted by a trusted provider — a cloud-provider
        gateway or a customer-registered federation issuer — acting without an
        Anthropic-provisioned account or service account.

        - `type: optional "federated_actor"`

          default: federated_actor

        - `provider: Aws or Azure or Gcp or Oidc`

          - `Aws object`

            Asserting party: the AWS account the organization is bound to.

            - `type: optional "aws"`

              default: aws

            - `account_id: string`

            - `signed_principal: string`

              The AWS-signed ARN of the IAM principal that requested the token.

          - `Azure object`

            Asserting party: the Azure subscription the organization is bound to.

            - `type: optional "azure"`

              default: azure

            - `subscription_id: string`

          - `Gcp object`

            Asserting party: the GCP project the organization is bound to.

            - `type: optional "gcp"`

              default: gcp

            - `project_number: string`

          - `Oidc object`

            Asserting party: a customer-registered OIDC federation issuer.

            - `type: optional "oidc"`

              default: oidc

            - `issuer: optional string or null`

              The federation issuer's URL. Null when the presented credential failed verification.

        - `ip_address: optional string or null`

        - `subject: optional string or null`

          The provider's verified identifier for the caller; its form depends on the provider.

        - `user_agent: optional string or null`

      - `AttestedDeviceActor object`

        An attested mobile device authenticated via Apple App Attest.

        - `type: optional "attested_device_actor"`

          default: attested_device_actor

        - `external_client_id: string`

        - `kid_hash: string`

        - `ip_address: optional string or null`

        - `user_agent: optional string or null`

    - `credential_id: string`

      The credential the member submitted, e.g. "apc_01HX...".

    - `link_id: string`

      The provisioning link's identifier.

    - `profile_id: string`

      The agent proxy profile the credential lived in, e.g. "capp_01HX...".

    - `rule_id: string`

      The disabled rule that was deleted alongside the credential, e.g. "apr_01HX...".

    - `submitted_by_user_id: string`

      The tagged account ID of the user who originally submitted the credential, e.g. "user_01HX...".

    - `id: optional string`

      Unique identifier for the activity e.g. 'activity_abcd1234'

    - `created_at: optional string`

      When this activity occurred.

      format: date-time

    - `organization_id: optional string or null`

      Organization ID this activity is associated with

    - `organization_uuid: optional string or null`

      Organization UUID where the activity occurred. Null when the activity is not tied to an organization (for example, login and logout events or calls to the Compliance API).

  - `CcrAgentProxyProvisioningLinkEnabled object`

    An organization owner enabled a credential that a teammate submitted via an agent proxy provisioning link: the disabled rule created at submission was switched to enforce, so the credential now takes traffic. The actor is the owner; the submitter is the actor on the prior ccr_agent_proxy_provisioning_link_submitted event.

    - `type: optional "ccr_agent_proxy_provisioning_link_enabled"`

      default: ccr_agent_proxy_provisioning_link_enabled

    - `actor: APIActor or UserActor or UnauthenticatedUserActor or 9 more`

      - `APIActor object`

        - `type: optional "api_actor"`

          default: api_actor

        - `api_key_id: string`

        - `ip_address: string`

        - `user_agent: string`

      - `UserActor object`

        - `type: optional "user_actor"`

          default: user_actor

        - `email_address: string`

          format: email

        - `ip_address: string`

        - `user_agent: string`

        - `user_id: string`

      - `UnauthenticatedUserActor object`

        - `type: optional "unauthenticated_user_actor"`

          default: unauthenticated_user_actor

        - `ip_address: string`

        - `user_agent: string`

        - `unauthenticated_email_address: optional string or null`

          format: email

      - `AnthropicActor object`

        - `type: optional "anthropic_actor"`

          default: anthropic_actor

        - `email_address: optional string or null`

          format: email

      - `SystemActor object`

        Automated background processing performed by Anthropic systems, acting
        without a user or customer credential.

        - `type: optional "system_actor"`

          default: system_actor

        - `service: optional string or null`

          Name of the automated process that performed the action, when known.

      - `AgentActor object`

        An agent acting under its own identity rather than a user's.

        - `type: optional "agent_actor"`

          default: agent_actor

        - `agent_id: string`

          The agent's ID, such as "cagt_01HX...".

      - `AdminAPIKeyActor object`

        - `type: optional "admin_api_key_actor"`

          default: admin_api_key_actor

        - `admin_api_key_id: string`

        - `ip_address: string`

        - `user_agent: string`

      - `ServiceAccountActor object`

        - `type: optional "service_account_actor"`

          default: service_account_actor

        - `ip_address: string`

        - `service_account_id: string`

        - `user_agent: string`

      - `ScimDirectorySyncActor object`

        - `type: optional "scim_directory_sync_actor"`

          default: scim_directory_sync_actor

        - `directory_id: string`

        - `workos_event_id: string`

        - `idp_connection_type: optional string or null`

      - `FederatedIdentityActor object`

        A federated external workload authenticated via a verified OIDC token.

        Carries the verified issuer, subject, and audience claims from the
        presented JWT.

        - `type: optional "federated_identity_actor"`

          default: federated_identity_actor

        - `issuer: string`

        - `subject: string`

        - `audience: optional array of string`

        - `ip_address: optional string or null`

        - `user_agent: optional string or null`

      - `FederatedActor object`

        An external identity asserted by a trusted provider — a cloud-provider
        gateway or a customer-registered federation issuer — acting without an
        Anthropic-provisioned account or service account.

        - `type: optional "federated_actor"`

          default: federated_actor

        - `provider: Aws or Azure or Gcp or Oidc`

          - `Aws object`

            Asserting party: the AWS account the organization is bound to.

            - `type: optional "aws"`

              default: aws

            - `account_id: string`

            - `signed_principal: string`

              The AWS-signed ARN of the IAM principal that requested the token.

          - `Azure object`

            Asserting party: the Azure subscription the organization is bound to.

            - `type: optional "azure"`

              default: azure

            - `subscription_id: string`

          - `Gcp object`

            Asserting party: the GCP project the organization is bound to.

            - `type: optional "gcp"`

              default: gcp

            - `project_number: string`

          - `Oidc object`

            Asserting party: a customer-registered OIDC federation issuer.

            - `type: optional "oidc"`

              default: oidc

            - `issuer: optional string or null`

              The federation issuer's URL. Null when the presented credential failed verification.

        - `ip_address: optional string or null`

        - `subject: optional string or null`

          The provider's verified identifier for the caller; its form depends on the provider.

        - `user_agent: optional string or null`

      - `AttestedDeviceActor object`

        An attested mobile device authenticated via Apple App Attest.

        - `type: optional "attested_device_actor"`

          default: attested_device_actor

        - `external_client_id: string`

        - `kid_hash: string`

        - `ip_address: optional string or null`

        - `user_agent: optional string or null`

    - `credential_id: string`

      The credential the member submitted, e.g. "apc_01HX...".

    - `link_id: string`

      The provisioning link's identifier.

    - `profile_id: string`

      The agent proxy profile the credential lives in, e.g. "capp_01HX...".

    - `rule_id: string`

      The rule that was flipped to enforce, e.g. "apr_01HX...".

    - `id: optional string`

      Unique identifier for the activity e.g. 'activity_abcd1234'

    - `created_at: optional string`

      When this activity occurred.

      format: date-time

    - `organization_id: optional string or null`

      Organization ID this activity is associated with

    - `organization_uuid: optional string or null`

      Organization UUID where the activity occurred. Null when the activity is not tied to an organization (for example, login and logout events or calls to the Compliance API).

  - `CcrAgentProxyProvisioningLinkGenerated object`

    An organization owner generated a one-time agent proxy credential provisioning link so a teammate can submit a credential into the target agent proxy profile without holding the owner role.

    - `type: optional "ccr_agent_proxy_provisioning_link_generated"`

      default: ccr_agent_proxy_provisioning_link_generated

    - `actor: APIActor or UserActor or UnauthenticatedUserActor or 9 more`

      - `APIActor object`

        - `type: optional "api_actor"`

          default: api_actor

        - `api_key_id: string`

        - `ip_address: string`

        - `user_agent: string`

      - `UserActor object`

        - `type: optional "user_actor"`

          default: user_actor

        - `email_address: string`

          format: email

        - `ip_address: string`

        - `user_agent: string`

        - `user_id: string`

      - `UnauthenticatedUserActor object`

        - `type: optional "unauthenticated_user_actor"`

          default: unauthenticated_user_actor

        - `ip_address: string`

        - `user_agent: string`

        - `unauthenticated_email_address: optional string or null`

          format: email

      - `AnthropicActor object`

        - `type: optional "anthropic_actor"`

          default: anthropic_actor

        - `email_address: optional string or null`

          format: email

      - `SystemActor object`

        Automated background processing performed by Anthropic systems, acting
        without a user or customer credential.

        - `type: optional "system_actor"`

          default: system_actor

        - `service: optional string or null`

          Name of the automated process that performed the action, when known.

      - `AgentActor object`

        An agent acting under its own identity rather than a user's.

        - `type: optional "agent_actor"`

          default: agent_actor

        - `agent_id: string`

          The agent's ID, such as "cagt_01HX...".

      - `AdminAPIKeyActor object`

        - `type: optional "admin_api_key_actor"`

          default: admin_api_key_actor

        - `admin_api_key_id: string`

        - `ip_address: string`

        - `user_agent: string`

      - `ServiceAccountActor object`

        - `type: optional "service_account_actor"`

          default: service_account_actor

        - `ip_address: string`

        - `service_account_id: string`

        - `user_agent: string`

      - `ScimDirectorySyncActor object`

        - `type: optional "scim_directory_sync_actor"`

          default: scim_directory_sync_actor

        - `directory_id: string`

        - `workos_event_id: string`

        - `idp_connection_type: optional string or null`

      - `FederatedIdentityActor object`

        A federated external workload authenticated via a verified OIDC token.

        Carries the verified issuer, subject, and audience claims from the
        presented JWT.

        - `type: optional "federated_identity_actor"`

          default: federated_identity_actor

        - `issuer: string`

        - `subject: string`

        - `audience: optional array of string`

        - `ip_address: optional string or null`

        - `user_agent: optional string or null`

      - `FederatedActor object`

        An external identity asserted by a trusted provider — a cloud-provider
        gateway or a customer-registered federation issuer — acting without an
        Anthropic-provisioned account or service account.

        - `type: optional "federated_actor"`

          default: federated_actor

        - `provider: Aws or Azure or Gcp or Oidc`

          - `Aws object`

            Asserting party: the AWS account the organization is bound to.

            - `type: optional "aws"`

              default: aws

            - `account_id: string`

            - `signed_principal: string`

              The AWS-signed ARN of the IAM principal that requested the token.

          - `Azure object`

            Asserting party: the Azure subscription the organization is bound to.

            - `type: optional "azure"`

              default: azure

            - `subscription_id: string`

          - `Gcp object`

            Asserting party: the GCP project the organization is bound to.

            - `type: optional "gcp"`

              default: gcp

            - `project_number: string`

          - `Oidc object`

            Asserting party: a customer-registered OIDC federation issuer.

            - `type: optional "oidc"`

              default: oidc

            - `issuer: optional string or null`

              The federation issuer's URL. Null when the presented credential failed verification.

        - `ip_address: optional string or null`

        - `subject: optional string or null`

          The provider's verified identifier for the caller; its form depends on the provider.

        - `user_agent: optional string or null`

      - `AttestedDeviceActor object`

        An attested mobile device authenticated via Apple App Attest.

        - `type: optional "attested_device_actor"`

          default: attested_device_actor

        - `external_client_id: string`

        - `kid_hash: string`

        - `ip_address: optional string or null`

        - `user_agent: optional string or null`

    - `link_id: string`

      The provisioning link's identifier. Correlation only; redemption requires an org-member session, so this is not a bearer credential.

    - `profile_id: string`

      The agent proxy profile the submitted credential will be created in, e.g. "capp_01HX...".

    - `id: optional string`

      Unique identifier for the activity e.g. 'activity_abcd1234'

    - `created_at: optional string`

      When this activity occurred.

      format: date-time

    - `organization_id: optional string or null`

      Organization ID this activity is associated with

    - `organization_uuid: optional string or null`

      Organization UUID where the activity occurred. Null when the activity is not tied to an organization (for example, login and logout events or calls to the Compliance API).

  - `CcrAgentProxyProvisioningLinkRevoked object`

    An organization owner revoked an unfilled agent proxy provisioning link.

    - `type: optional "ccr_agent_proxy_provisioning_link_revoked"`

      default: ccr_agent_proxy_provisioning_link_revoked

    - `actor: APIActor or UserActor or UnauthenticatedUserActor or 9 more`

      - `APIActor object`

        - `type: optional "api_actor"`

          default: api_actor

        - `api_key_id: string`

        - `ip_address: string`

        - `user_agent: string`

      - `UserActor object`

        - `type: optional "user_actor"`

          default: user_actor

        - `email_address: string`

          format: email

        - `ip_address: string`

        - `user_agent: string`

        - `user_id: string`

      - `UnauthenticatedUserActor object`

        - `type: optional "unauthenticated_user_actor"`

          default: unauthenticated_user_actor

        - `ip_address: string`

        - `user_agent: string`

        - `unauthenticated_email_address: optional string or null`

          format: email

      - `AnthropicActor object`

        - `type: optional "anthropic_actor"`

          default: anthropic_actor

        - `email_address: optional string or null`

          format: email

      - `SystemActor object`

        Automated background processing performed by Anthropic systems, acting
        without a user or customer credential.

        - `type: optional "system_actor"`

          default: system_actor

        - `service: optional string or null`

          Name of the automated process that performed the action, when known.

      - `AgentActor object`

        An agent acting under its own identity rather than a user's.

        - `type: optional "agent_actor"`

          default: agent_actor

        - `agent_id: string`

          The agent's ID, such as "cagt_01HX...".

      - `AdminAPIKeyActor object`

        - `type: optional "admin_api_key_actor"`

          default: admin_api_key_actor

        - `admin_api_key_id: string`

        - `ip_address: string`

        - `user_agent: string`

      - `ServiceAccountActor object`

        - `type: optional "service_account_actor"`

          default: service_account_actor

        - `ip_address: string`

        - `service_account_id: string`

        - `user_agent: string`

      - `ScimDirectorySyncActor object`

        - `type: optional "scim_directory_sync_actor"`

          default: scim_directory_sync_actor

        - `directory_id: string`

        - `workos_event_id: string`

        - `idp_connection_type: optional string or null`

      - `FederatedIdentityActor object`

        A federated external workload authenticated via a verified OIDC token.

        Carries the verified issuer, subject, and audience claims from the
        presented JWT.

        - `type: optional "federated_identity_actor"`

          default: federated_identity_actor

        - `issuer: string`

        - `subject: string`

        - `audience: optional array of string`

        - `ip_address: optional string or null`

        - `user_agent: optional string or null`

      - `FederatedActor object`

        An external identity asserted by a trusted provider — a cloud-provider
        gateway or a customer-registered federation issuer — acting without an
        Anthropic-provisioned account or service account.

        - `type: optional "federated_actor"`

          default: federated_actor

        - `provider: Aws or Azure or Gcp or Oidc`

          - `Aws object`

            Asserting party: the AWS account the organization is bound to.

            - `type: optional "aws"`

              default: aws

            - `account_id: string`

            - `signed_principal: string`

              The AWS-signed ARN of the IAM principal that requested the token.

          - `Azure object`

            Asserting party: the Azure subscription the organization is bound to.

            - `type: optional "azure"`

              default: azure

            - `subscription_id: string`

          - `Gcp object`

            Asserting party: the GCP project the organization is bound to.

            - `type: optional "gcp"`

              default: gcp

            - `project_number: string`

          - `Oidc object`

            Asserting party: a customer-registered OIDC federation issuer.

            - `type: optional "oidc"`

              default: oidc

            - `issuer: optional string or null`

              The federation issuer's URL. Null when the presented credential failed verification.

        - `ip_address: optional string or null`

        - `subject: optional string or null`

          The provider's verified identifier for the caller; its form depends on the provider.

        - `user_agent: optional string or null`

      - `AttestedDeviceActor object`

        An attested mobile device authenticated via Apple App Attest.

        - `type: optional "attested_device_actor"`

          default: attested_device_actor

        - `external_client_id: string`

        - `kid_hash: string`

        - `ip_address: optional string or null`

        - `user_agent: optional string or null`

    - `link_id: string`

      The provisioning link's identifier.

    - `profile_id: string`

      The agent proxy profile the link targeted, e.g. "capp_01HX...".

    - `id: optional string`

      Unique identifier for the activity e.g. 'activity_abcd1234'

    - `created_at: optional string`

      When this activity occurred.

      format: date-time

    - `organization_id: optional string or null`

      Organization ID this activity is associated with

    - `organization_uuid: optional string or null`

      Organization UUID where the activity occurred. Null when the activity is not tied to an organization (for example, login and logout events or calls to the Compliance API).

  - `CcrAgentProxyProvisioningLinkSubmitted object`

    A teammate submitted a credential via an agent proxy provisioning link. The credential and a disabled rule are created; the credential takes traffic only after an organization owner enables the submitted credential. This event records the link-mediated lifecycle; the credential itself additionally emits ccr_agent_proxy_credential_created.

    - `type: optional "ccr_agent_proxy_provisioning_link_submitted"`

      default: ccr_agent_proxy_provisioning_link_submitted

    - `actor: APIActor or UserActor or UnauthenticatedUserActor or 9 more`

      - `APIActor object`

        - `type: optional "api_actor"`

          default: api_actor

        - `api_key_id: string`

        - `ip_address: string`

        - `user_agent: string`

      - `UserActor object`

        - `type: optional "user_actor"`

          default: user_actor

        - `email_address: string`

          format: email

        - `ip_address: string`

        - `user_agent: string`

        - `user_id: string`

      - `UnauthenticatedUserActor object`

        - `type: optional "unauthenticated_user_actor"`

          default: unauthenticated_user_actor

        - `ip_address: string`

        - `user_agent: string`

        - `unauthenticated_email_address: optional string or null`

          format: email

      - `AnthropicActor object`

        - `type: optional "anthropic_actor"`

          default: anthropic_actor

        - `email_address: optional string or null`

          format: email

      - `SystemActor object`

        Automated background processing performed by Anthropic systems, acting
        without a user or customer credential.

        - `type: optional "system_actor"`

          default: system_actor

        - `service: optional string or null`

          Name of the automated process that performed the action, when known.

      - `AgentActor object`

        An agent acting under its own identity rather than a user's.

        - `type: optional "agent_actor"`

          default: agent_actor

        - `agent_id: string`

          The agent's ID, such as "cagt_01HX...".

      - `AdminAPIKeyActor object`

        - `type: optional "admin_api_key_actor"`

          default: admin_api_key_actor

        - `admin_api_key_id: string`

        - `ip_address: string`

        - `user_agent: string`

      - `ServiceAccountActor object`

        - `type: optional "service_account_actor"`

          default: service_account_actor

        - `ip_address: string`

        - `service_account_id: string`

        - `user_agent: string`

      - `ScimDirectorySyncActor object`

        - `type: optional "scim_directory_sync_actor"`

          default: scim_directory_sync_actor

        - `directory_id: string`

        - `workos_event_id: string`

        - `idp_connection_type: optional string or null`

      - `FederatedIdentityActor object`

        A federated external workload authenticated via a verified OIDC token.

        Carries the verified issuer, subject, and audience claims from the
        presented JWT.

        - `type: optional "federated_identity_actor"`

          default: federated_identity_actor

        - `issuer: string`

        - `subject: string`

        - `audience: optional array of string`

        - `ip_address: optional string or null`

        - `user_agent: optional string or null`

      - `FederatedActor object`

        An external identity asserted by a trusted provider — a cloud-provider
        gateway or a customer-registered federation issuer — acting without an
        Anthropic-provisioned account or service account.

        - `type: optional "federated_actor"`

          default: federated_actor

        - `provider: Aws or Azure or Gcp or Oidc`

          - `Aws object`

            Asserting party: the AWS account the organization is bound to.

            - `type: optional "aws"`

              default: aws

            - `account_id: string`

            - `signed_principal: string`

              The AWS-signed ARN of the IAM principal that requested the token.

          - `Azure object`

            Asserting party: the Azure subscription the organization is bound to.

            - `type: optional "azure"`

              default: azure

            - `subscription_id: string`

          - `Gcp object`

            Asserting party: the GCP project the organization is bound to.

            - `type: optional "gcp"`

              default: gcp

            - `project_number: string`

          - `Oidc object`

            Asserting party: a customer-registered OIDC federation issuer.

            - `type: optional "oidc"`

              default: oidc

            - `issuer: optional string or null`

              The federation issuer's URL. Null when the presented credential failed verification.

        - `ip_address: optional string or null`

        - `subject: optional string or null`

          The provider's verified identifier for the caller; its form depends on the provider.

        - `user_agent: optional string or null`

      - `AttestedDeviceActor object`

        An attested mobile device authenticated via Apple App Attest.

        - `type: optional "attested_device_actor"`

          default: attested_device_actor

        - `external_client_id: string`

        - `kid_hash: string`

        - `ip_address: optional string or null`

        - `user_agent: optional string or null`

    - `credential_id: string`

      The credential that was created, e.g. "apc_01HX...".

    - `credential_type: string`

      The kind of credential, e.g. "bearer" or "basic".

    - `link_id: string`

      The provisioning link's identifier.

    - `profile_id: string`

      The agent proxy profile the credential was created in, e.g. "capp_01HX...".

    - `id: optional string`

      Unique identifier for the activity e.g. 'activity_abcd1234'

    - `created_at: optional string`

      When this activity occurred.

      format: date-time

    - `host_constraint: optional array of string`

      The host name patterns the credential may be sent to.

    - `organization_id: optional string or null`

      Organization ID this activity is associated with

    - `organization_uuid: optional string or null`

      Organization UUID where the activity occurred. Null when the activity is not tied to an organization (for example, login and logout events or calls to the Compliance API).

  - `CcrAgentProxyRuleCreated object`

    An agent proxy rule was created. A rule decides what happens to a session's outbound requests that match it.

    - `type: optional "ccr_agent_proxy_rule_created"`

      default: ccr_agent_proxy_rule_created

    - `action: "allow" or "deny" or "require_approval" or "unspecified"`

      What the rule does with a matching request.

      - `"allow"`

      - `"deny"`

      - `"require_approval"`

      - `"unspecified"`

    - `actor: APIActor or UserActor or UnauthenticatedUserActor or 9 more`

      - `APIActor object`

        - `type: optional "api_actor"`

          default: api_actor

        - `api_key_id: string`

        - `ip_address: string`

        - `user_agent: string`

      - `UserActor object`

        - `type: optional "user_actor"`

          default: user_actor

        - `email_address: string`

          format: email

        - `ip_address: string`

        - `user_agent: string`

        - `user_id: string`

      - `UnauthenticatedUserActor object`

        - `type: optional "unauthenticated_user_actor"`

          default: unauthenticated_user_actor

        - `ip_address: string`

        - `user_agent: string`

        - `unauthenticated_email_address: optional string or null`

          format: email

      - `AnthropicActor object`

        - `type: optional "anthropic_actor"`

          default: anthropic_actor

        - `email_address: optional string or null`

          format: email

      - `SystemActor object`

        Automated background processing performed by Anthropic systems, acting
        without a user or customer credential.

        - `type: optional "system_actor"`

          default: system_actor

        - `service: optional string or null`

          Name of the automated process that performed the action, when known.

      - `AgentActor object`

        An agent acting under its own identity rather than a user's.

        - `type: optional "agent_actor"`

          default: agent_actor

        - `agent_id: string`

          The agent's ID, such as "cagt_01HX...".

      - `AdminAPIKeyActor object`

        - `type: optional "admin_api_key_actor"`

          default: admin_api_key_actor

        - `admin_api_key_id: string`

        - `ip_address: string`

        - `user_agent: string`

      - `ServiceAccountActor object`

        - `type: optional "service_account_actor"`

          default: service_account_actor

        - `ip_address: string`

        - `service_account_id: string`

        - `user_agent: string`

      - `ScimDirectorySyncActor object`

        - `type: optional "scim_directory_sync_actor"`

          default: scim_directory_sync_actor

        - `directory_id: string`

        - `workos_event_id: string`

        - `idp_connection_type: optional string or null`

      - `FederatedIdentityActor object`

        A federated external workload authenticated via a verified OIDC token.

        Carries the verified issuer, subject, and audience claims from the
        presented JWT.

        - `type: optional "federated_identity_actor"`

          default: federated_identity_actor

        - `issuer: string`

        - `subject: string`

        - `audience: optional array of string`

        - `ip_address: optional string or null`

        - `user_agent: optional string or null`

      - `FederatedActor object`

        An external identity asserted by a trusted provider — a cloud-provider
        gateway or a customer-registered federation issuer — acting without an
        Anthropic-provisioned account or service account.

        - `type: optional "federated_actor"`

          default: federated_actor

        - `provider: Aws or Azure or Gcp or Oidc`

          - `Aws object`

            Asserting party: the AWS account the organization is bound to.

            - `type: optional "aws"`

              default: aws

            - `account_id: string`

            - `signed_principal: string`

              The AWS-signed ARN of the IAM principal that requested the token.

          - `Azure object`

            Asserting party: the Azure subscription the organization is bound to.

            - `type: optional "azure"`

              default: azure

            - `subscription_id: string`

          - `Gcp object`

            Asserting party: the GCP project the organization is bound to.

            - `type: optional "gcp"`

              default: gcp

            - `project_number: string`

          - `Oidc object`

            Asserting party: a customer-registered OIDC federation issuer.

            - `type: optional "oidc"`

              default: oidc

            - `issuer: optional string or null`

              The federation issuer's URL. Null when the presented credential failed verification.

        - `ip_address: optional string or null`

        - `subject: optional string or null`

          The provider's verified identifier for the caller; its form depends on the provider.

        - `user_agent: optional string or null`

      - `AttestedDeviceActor object`

        An attested mobile device authenticated via Apple App Attest.

        - `type: optional "attested_device_actor"`

          default: attested_device_actor

        - `external_client_id: string`

        - `kid_hash: string`

        - `ip_address: optional string or null`

        - `user_agent: optional string or null`

    - `has_condition: boolean`

      Whether the rule carries a custom condition expression that further narrows the requests it matches beyond the host name patterns, ports, methods and paths.

    - `hosts_truncated: boolean`

      Whether hosts was capped and omits some of the configured host name patterns.

    - `injects_credential: boolean`

      Whether the rule adds a managed credential to the requests it allows.

    - `mode: "disabled" or "enforce" or "shadow" or "unspecified"`

      Whether the rule is enforced, only observed, or switched off.

      - `"disabled"`

      - `"enforce"`

      - `"shadow"`

      - `"unspecified"`

    - `path_pattern_count: number`

      How many request path patterns (prefixes or regular expressions) narrow the requests the rule matches; 0 when the rule matches every path.

    - `ports_truncated: boolean`

      Whether ports was capped and omits some of the configured ports.

    - `priority: number`

      Where the rule is evaluated among the profile's rules: a lower number is evaluated first, and the first matching rule decides the request.

    - `profile_id: string`

      The agent proxy profile the rule belongs to, e.g. "capp_01HX...".

    - `protocol: "http" or "mysql" or "postgres" or 3 more`

      The kind of connection the rule applies to.

      - `"http"`

      - `"mysql"`

      - `"postgres"`

      - `"ssh"`

      - `"tcp"`

      - `"unspecified"`

    - `rule_id: string`

      The rule that was created, e.g. "apr_01HX...".

    - `id: optional string`

      Unique identifier for the activity e.g. 'activity_abcd1234'

    - `created_at: optional string`

      When this activity occurred.

      format: date-time

    - `hosts: optional array of string`

      The host name patterns the rule matches, in canonical form (lowercase, internationalized names in their ASCII encoding), e.g. "api.example.com" or "*.example.com". At most 100 entries are included; hosts_truncated indicates when the configured set is larger.

    - `injected_credential_id: optional string or null`

      The managed credential the rule adds to the requests it allows, e.g. "apc_01HX...". Unset when the rule adds none.

    - `methods: optional array of string`

      The HTTP methods the rule matches, e.g. `GET`. Empty when the rule matches every method.

    - `mutation_kinds: optional array of "inject_credential" or "route_to" or "set_header" or 2 more`

      The kinds of change the rule makes to the requests it allows, each listed once.

      - `"inject_credential"`

      - `"route_to"`

      - `"set_header"`

      - `"strip_header"`

      - `"unspecified"`

    - `organization_id: optional string or null`

      Organization ID this activity is associated with

    - `organization_uuid: optional string or null`

      Organization UUID where the activity occurred. Null when the activity is not tied to an organization (for example, login and logout events or calls to the Compliance API).

    - `ports: optional array of number`

      The TCP ports the rule matches, e.g. 443. At most 100 entries are included; ports_truncated indicates when the configured set is larger.

    - `route_to_destination_id: optional string or null`

      The configured destination the rule sends allowed requests to instead of the host they name, e.g. "apd_01HX...". Unset when the rule reroutes nothing.

  - `CcrAgentProxyRuleDeleted object`

    An agent proxy rule was deleted.

    - `type: optional "ccr_agent_proxy_rule_deleted"`

      default: ccr_agent_proxy_rule_deleted

    - `actor: APIActor or UserActor or UnauthenticatedUserActor or 9 more`

      - `APIActor object`

        - `type: optional "api_actor"`

          default: api_actor

        - `api_key_id: string`

        - `ip_address: string`

        - `user_agent: string`

      - `UserActor object`

        - `type: optional "user_actor"`

          default: user_actor

        - `email_address: string`

          format: email

        - `ip_address: string`

        - `user_agent: string`

        - `user_id: string`

      - `UnauthenticatedUserActor object`

        - `type: optional "unauthenticated_user_actor"`

          default: unauthenticated_user_actor

        - `ip_address: string`

        - `user_agent: string`

        - `unauthenticated_email_address: optional string or null`

          format: email

      - `AnthropicActor object`

        - `type: optional "anthropic_actor"`

          default: anthropic_actor

        - `email_address: optional string or null`

          format: email

      - `SystemActor object`

        Automated background processing performed by Anthropic systems, acting
        without a user or customer credential.

        - `type: optional "system_actor"`

          default: system_actor

        - `service: optional string or null`

          Name of the automated process that performed the action, when known.

      - `AgentActor object`

        An agent acting under its own identity rather than a user's.

        - `type: optional "agent_actor"`

          default: agent_actor

        - `agent_id: string`

          The agent's ID, such as "cagt_01HX...".

      - `AdminAPIKeyActor object`

        - `type: optional "admin_api_key_actor"`

          default: admin_api_key_actor

        - `admin_api_key_id: string`

        - `ip_address: string`

        - `user_agent: string`

      - `ServiceAccountActor object`

        - `type: optional "service_account_actor"`

          default: service_account_actor

        - `ip_address: string`

        - `service_account_id: string`

        - `user_agent: string`

      - `ScimDirectorySyncActor object`

        - `type: optional "scim_directory_sync_actor"`

          default: scim_directory_sync_actor

        - `directory_id: string`

        - `workos_event_id: string`

        - `idp_connection_type: optional string or null`

      - `FederatedIdentityActor object`

        A federated external workload authenticated via a verified OIDC token.

        Carries the verified issuer, subject, and audience claims from the
        presented JWT.

        - `type: optional "federated_identity_actor"`

          default: federated_identity_actor

        - `issuer: string`

        - `subject: string`

        - `audience: optional array of string`

        - `ip_address: optional string or null`

        - `user_agent: optional string or null`

      - `FederatedActor object`

        An external identity asserted by a trusted provider — a cloud-provider
        gateway or a customer-registered federation issuer — acting without an
        Anthropic-provisioned account or service account.

        - `type: optional "federated_actor"`

          default: federated_actor

        - `provider: Aws or Azure or Gcp or Oidc`

          - `Aws object`

            Asserting party: the AWS account the organization is bound to.

            - `type: optional "aws"`

              default: aws

            - `account_id: string`

            - `signed_principal: string`

              The AWS-signed ARN of the IAM principal that requested the token.

          - `Azure object`

            Asserting party: the Azure subscription the organization is bound to.

            - `type: optional "azure"`

              default: azure

            - `subscription_id: string`

          - `Gcp object`

            Asserting party: the GCP project the organization is bound to.

            - `type: optional "gcp"`

              default: gcp

            - `project_number: string`

          - `Oidc object`

            Asserting party: a customer-registered OIDC federation issuer.

            - `type: optional "oidc"`

              default: oidc

            - `issuer: optional string or null`

              The federation issuer's URL. Null when the presented credential failed verification.

        - `ip_address: optional string or null`

        - `subject: optional string or null`

          The provider's verified identifier for the caller; its form depends on the provider.

        - `user_agent: optional string or null`

      - `AttestedDeviceActor object`

        An attested mobile device authenticated via Apple App Attest.

        - `type: optional "attested_device_actor"`

          default: attested_device_actor

        - `external_client_id: string`

        - `kid_hash: string`

        - `ip_address: optional string or null`

        - `user_agent: optional string or null`

    - `deleted_with_profile: boolean`

      True when this deletion happened as part of deleting the whole profile (profile_id names the deleted profile). At most one of deleted_with_profile / cascade_trigger_credential_id is set; both unset means a direct DeleteAgentProxyRule call or a provisioning-link reject (RejectAgentProxyProvisionedCredential) — the reject case also emits CcrAgentProxyProvisioningCredentialRejected with the same rule_id in the same batch.

    - `profile_id: string`

      The agent proxy profile the rule belonged to, e.g. "capp_01HX...".

    - `rule_id: string`

      The rule that was deleted, e.g. "apr_01HX...".

    - `id: optional string`

      Unique identifier for the activity e.g. 'activity_abcd1234'

    - `cascade_trigger_credential_id: optional string or null`

      Set when this deletion was triggered by a cascading DeleteAgentProxyCredential (the rule inject_credential-referenced the deleted credential). Unset for a direct DeleteAgentProxyRule call, for the profile-delete cascade (see deleted_with_profile), and for a provisioning-link reject that removed the provisioned rule.

    - `created_at: optional string`

      When this activity occurred.

      format: date-time

    - `organization_id: optional string or null`

      Organization ID this activity is associated with

    - `organization_uuid: optional string or null`

      Organization UUID where the activity occurred. Null when the activity is not tied to an organization (for example, login and logout events or calls to the Compliance API).

  - `CcrAgentProxyRuleUpdated object`

    An agent proxy rule was updated. An update replaces everything the rule matches and does, so the host name patterns here are the rule's complete set after the update.

    - `type: optional "ccr_agent_proxy_rule_updated"`

      default: ccr_agent_proxy_rule_updated

    - `action: "allow" or "deny" or "require_approval" or "unspecified"`

      What the rule does with a matching request.

      - `"allow"`

      - `"deny"`

      - `"require_approval"`

      - `"unspecified"`

    - `actor: APIActor or UserActor or UnauthenticatedUserActor or 9 more`

      - `APIActor object`

        - `type: optional "api_actor"`

          default: api_actor

        - `api_key_id: string`

        - `ip_address: string`

        - `user_agent: string`

      - `UserActor object`

        - `type: optional "user_actor"`

          default: user_actor

        - `email_address: string`

          format: email

        - `ip_address: string`

        - `user_agent: string`

        - `user_id: string`

      - `UnauthenticatedUserActor object`

        - `type: optional "unauthenticated_user_actor"`

          default: unauthenticated_user_actor

        - `ip_address: string`

        - `user_agent: string`

        - `unauthenticated_email_address: optional string or null`

          format: email

      - `AnthropicActor object`

        - `type: optional "anthropic_actor"`

          default: anthropic_actor

        - `email_address: optional string or null`

          format: email

      - `SystemActor object`

        Automated background processing performed by Anthropic systems, acting
        without a user or customer credential.

        - `type: optional "system_actor"`

          default: system_actor

        - `service: optional string or null`

          Name of the automated process that performed the action, when known.

      - `AgentActor object`

        An agent acting under its own identity rather than a user's.

        - `type: optional "agent_actor"`

          default: agent_actor

        - `agent_id: string`

          The agent's ID, such as "cagt_01HX...".

      - `AdminAPIKeyActor object`

        - `type: optional "admin_api_key_actor"`

          default: admin_api_key_actor

        - `admin_api_key_id: string`

        - `ip_address: string`

        - `user_agent: string`

      - `ServiceAccountActor object`

        - `type: optional "service_account_actor"`

          default: service_account_actor

        - `ip_address: string`

        - `service_account_id: string`

        - `user_agent: string`

      - `ScimDirectorySyncActor object`

        - `type: optional "scim_directory_sync_actor"`

          default: scim_directory_sync_actor

        - `directory_id: string`

        - `workos_event_id: string`

        - `idp_connection_type: optional string or null`

      - `FederatedIdentityActor object`

        A federated external workload authenticated via a verified OIDC token.

        Carries the verified issuer, subject, and audience claims from the
        presented JWT.

        - `type: optional "federated_identity_actor"`

          default: federated_identity_actor

        - `issuer: string`

        - `subject: string`

        - `audience: optional array of string`

        - `ip_address: optional string or null`

        - `user_agent: optional string or null`

      - `FederatedActor object`

        An external identity asserted by a trusted provider — a cloud-provider
        gateway or a customer-registered federation issuer — acting without an
        Anthropic-provisioned account or service account.

        - `type: optional "federated_actor"`

          default: federated_actor

        - `provider: Aws or Azure or Gcp or Oidc`

          - `Aws object`

            Asserting party: the AWS account the organization is bound to.

            - `type: optional "aws"`

              default: aws

            - `account_id: string`

            - `signed_principal: string`

              The AWS-signed ARN of the IAM principal that requested the token.

          - `Azure object`

            Asserting party: the Azure subscription the organization is bound to.

            - `type: optional "azure"`

              default: azure

            - `subscription_id: string`

          - `Gcp object`

            Asserting party: the GCP project the organization is bound to.

            - `type: optional "gcp"`

              default: gcp

            - `project_number: string`

          - `Oidc object`

            Asserting party: a customer-registered OIDC federation issuer.

            - `type: optional "oidc"`

              default: oidc

            - `issuer: optional string or null`

              The federation issuer's URL. Null when the presented credential failed verification.

        - `ip_address: optional string or null`

        - `subject: optional string or null`

          The provider's verified identifier for the caller; its form depends on the provider.

        - `user_agent: optional string or null`

      - `AttestedDeviceActor object`

        An attested mobile device authenticated via Apple App Attest.

        - `type: optional "attested_device_actor"`

          default: attested_device_actor

        - `external_client_id: string`

        - `kid_hash: string`

        - `ip_address: optional string or null`

        - `user_agent: optional string or null`

    - `has_condition: boolean`

      Whether the rule carries a custom condition expression that further narrows the requests it matches beyond the host name patterns, ports, methods and paths.

    - `hosts_truncated: boolean`

      Whether hosts was capped and omits some of the configured host name patterns.

    - `injects_credential: boolean`

      Whether the rule adds a managed credential to the requests it allows.

    - `mode: "disabled" or "enforce" or "shadow" or "unspecified"`

      Whether the rule is enforced, only observed, or switched off.

      - `"disabled"`

      - `"enforce"`

      - `"shadow"`

      - `"unspecified"`

    - `path_pattern_count: number`

      How many request path patterns (prefixes or regular expressions) narrow the requests the rule matches after the update; 0 when the rule matches every path.

    - `ports_truncated: boolean`

      Whether ports was capped and omits some of the configured ports.

    - `priority: number`

      Where the rule is evaluated among the profile's rules: a lower number is evaluated first, and the first matching rule decides the request.

    - `profile_id: string`

      The agent proxy profile the rule belongs to, e.g. "capp_01HX...".

    - `protocol: "http" or "mysql" or "postgres" or 3 more`

      The kind of connection the rule applies to.

      - `"http"`

      - `"mysql"`

      - `"postgres"`

      - `"ssh"`

      - `"tcp"`

      - `"unspecified"`

    - `rule_id: string`

      The rule that was updated, e.g. "apr_01HX...".

    - `version: number`

      The rule's version after the update; it increases by one on every update.

    - `id: optional string`

      Unique identifier for the activity e.g. 'activity_abcd1234'

    - `created_at: optional string`

      When this activity occurred.

      format: date-time

    - `hosts: optional array of string`

      The host name patterns the rule matches after the update, in canonical form (lowercase, internationalized names in their ASCII encoding). At most 100 entries are included; hosts_truncated indicates when the configured set is larger.

    - `injected_credential_id: optional string or null`

      The managed credential the rule adds to the requests it allows, e.g. "apc_01HX...". Unset when the rule adds none.

    - `methods: optional array of string`

      The HTTP methods the rule matches after the update, e.g. `GET`. Empty when the rule matches every method.

    - `mutation_kinds: optional array of "inject_credential" or "route_to" or "set_header" or 2 more`

      The kinds of change the rule makes to the requests it allows after the update, each listed once.

      - `"inject_credential"`

      - `"route_to"`

      - `"set_header"`

      - `"strip_header"`

      - `"unspecified"`

    - `organization_id: optional string or null`

      Organization ID this activity is associated with

    - `organization_uuid: optional string or null`

      Organization UUID where the activity occurred. Null when the activity is not tied to an organization (for example, login and logout events or calls to the Compliance API).

    - `ports: optional array of number`

      The TCP ports the rule matches, e.g. 443. At most 100 entries are included; ports_truncated indicates when the configured set is larger.

    - `route_to_destination_id: optional string or null`

      The configured destination the rule sends allowed requests to instead of the host they name, e.g. "apd_01HX...". Unset when the rule reroutes nothing.

  - `CcrAgentSlackAccessScopeCreated object`

    A Claude Code agent was granted access to read or write in an additional Slack channel beyond the one it is assigned to.

    - `type: optional "ccr_agent_slack_access_scope_created"`

      default: ccr_agent_slack_access_scope_created

    - `actor: APIActor or UserActor or UnauthenticatedUserActor or 9 more`

      - `APIActor object`

        - `type: optional "api_actor"`

          default: api_actor

        - `api_key_id: string`

        - `ip_address: string`

        - `user_agent: string`

      - `UserActor object`

        - `type: optional "user_actor"`

          default: user_actor

        - `email_address: string`

          format: email

        - `ip_address: string`

        - `user_agent: string`

        - `user_id: string`

      - `UnauthenticatedUserActor object`

        - `type: optional "unauthenticated_user_actor"`

          default: unauthenticated_user_actor

        - `ip_address: string`

        - `user_agent: string`

        - `unauthenticated_email_address: optional string or null`

          format: email

      - `AnthropicActor object`

        - `type: optional "anthropic_actor"`

          default: anthropic_actor

        - `email_address: optional string or null`

          format: email

      - `SystemActor object`

        Automated background processing performed by Anthropic systems, acting
        without a user or customer credential.

        - `type: optional "system_actor"`

          default: system_actor

        - `service: optional string or null`

          Name of the automated process that performed the action, when known.

      - `AgentActor object`

        An agent acting under its own identity rather than a user's.

        - `type: optional "agent_actor"`

          default: agent_actor

        - `agent_id: string`

          The agent's ID, such as "cagt_01HX...".

      - `AdminAPIKeyActor object`

        - `type: optional "admin_api_key_actor"`

          default: admin_api_key_actor

        - `admin_api_key_id: string`

        - `ip_address: string`

        - `user_agent: string`

      - `ServiceAccountActor object`

        - `type: optional "service_account_actor"`

          default: service_account_actor

        - `ip_address: string`

        - `service_account_id: string`

        - `user_agent: string`

      - `ScimDirectorySyncActor object`

        - `type: optional "scim_directory_sync_actor"`

          default: scim_directory_sync_actor

        - `directory_id: string`

        - `workos_event_id: string`

        - `idp_connection_type: optional string or null`

      - `FederatedIdentityActor object`

        A federated external workload authenticated via a verified OIDC token.

        Carries the verified issuer, subject, and audience claims from the
        presented JWT.

        - `type: optional "federated_identity_actor"`

          default: federated_identity_actor

        - `issuer: string`

        - `subject: string`

        - `audience: optional array of string`

        - `ip_address: optional string or null`

        - `user_agent: optional string or null`

      - `FederatedActor object`

        An external identity asserted by a trusted provider — a cloud-provider
        gateway or a customer-registered federation issuer — acting without an
        Anthropic-provisioned account or service account.

        - `type: optional "federated_actor"`

          default: federated_actor

        - `provider: Aws or Azure or Gcp or Oidc`

          - `Aws object`

            Asserting party: the AWS account the organization is bound to.

            - `type: optional "aws"`

              default: aws

            - `account_id: string`

            - `signed_principal: string`

              The AWS-signed ARN of the IAM principal that requested the token.

          - `Azure object`

            Asserting party: the Azure subscription the organization is bound to.

            - `type: optional "azure"`

              default: azure

            - `subscription_id: string`

          - `Gcp object`

            Asserting party: the GCP project the organization is bound to.

            - `type: optional "gcp"`

              default: gcp

            - `project_number: string`

          - `Oidc object`

            Asserting party: a customer-registered OIDC federation issuer.

            - `type: optional "oidc"`

              default: oidc

            - `issuer: optional string or null`

              The federation issuer's URL. Null when the presented credential failed verification.

        - `ip_address: optional string or null`

        - `subject: optional string or null`

          The provider's verified identifier for the caller; its form depends on the provider.

        - `user_agent: optional string or null`

      - `AttestedDeviceActor object`

        An attested mobile device authenticated via Apple App Attest.

        - `type: optional "attested_device_actor"`

          default: attested_device_actor

        - `external_client_id: string`

        - `kid_hash: string`

        - `ip_address: optional string or null`

        - `user_agent: optional string or null`

    - `agent_id: string`

      The agent that was granted access, e.g. "cagt_01HX...".

    - `can_write: boolean`

      Whether the grant includes permission to post messages in the channel, in addition to reading it.

    - `slack_channel_id: string`

      The Slack channel the agent was granted access to, e.g. "C01ABC...". Empty when the grant covers the entire workspace.

    - `slack_team_id: string`

      The Slack workspace containing the channel, e.g. "T01ABC...".

    - `id: optional string`

      Unique identifier for the activity e.g. 'activity_abcd1234'

    - `created_at: optional string`

      When this activity occurred.

      format: date-time

    - `organization_id: optional string or null`

      Organization ID this activity is associated with

    - `organization_uuid: optional string or null`

      Organization UUID where the activity occurred. Null when the activity is not tied to an organization (for example, login and logout events or calls to the Compliance API).

  - `CcrAgentSlackAccessScopeDeleted object`

    A Claude Code agent's access to an additional Slack channel was revoked.

    - `type: optional "ccr_agent_slack_access_scope_deleted"`

      default: ccr_agent_slack_access_scope_deleted

    - `actor: APIActor or UserActor or UnauthenticatedUserActor or 9 more`

      - `APIActor object`

        - `type: optional "api_actor"`

          default: api_actor

        - `api_key_id: string`

        - `ip_address: string`

        - `user_agent: string`

      - `UserActor object`

        - `type: optional "user_actor"`

          default: user_actor

        - `email_address: string`

          format: email

        - `ip_address: string`

        - `user_agent: string`

        - `user_id: string`

      - `UnauthenticatedUserActor object`

        - `type: optional "unauthenticated_user_actor"`

          default: unauthenticated_user_actor

        - `ip_address: string`

        - `user_agent: string`

        - `unauthenticated_email_address: optional string or null`

          format: email

      - `AnthropicActor object`

        - `type: optional "anthropic_actor"`

          default: anthropic_actor

        - `email_address: optional string or null`

          format: email

      - `SystemActor object`

        Automated background processing performed by Anthropic systems, acting
        without a user or customer credential.

        - `type: optional "system_actor"`

          default: system_actor

        - `service: optional string or null`

          Name of the automated process that performed the action, when known.

      - `AgentActor object`

        An agent acting under its own identity rather than a user's.

        - `type: optional "agent_actor"`

          default: agent_actor

        - `agent_id: string`

          The agent's ID, such as "cagt_01HX...".

      - `AdminAPIKeyActor object`

        - `type: optional "admin_api_key_actor"`

          default: admin_api_key_actor

        - `admin_api_key_id: string`

        - `ip_address: string`

        - `user_agent: string`

      - `ServiceAccountActor object`

        - `type: optional "service_account_actor"`

          default: service_account_actor

        - `ip_address: string`

        - `service_account_id: string`

        - `user_agent: string`

      - `ScimDirectorySyncActor object`

        - `type: optional "scim_directory_sync_actor"`

          default: scim_directory_sync_actor

        - `directory_id: string`

        - `workos_event_id: string`

        - `idp_connection_type: optional string or null`

      - `FederatedIdentityActor object`

        A federated external workload authenticated via a verified OIDC token.

        Carries the verified issuer, subject, and audience claims from the
        presented JWT.

        - `type: optional "federated_identity_actor"`

          default: federated_identity_actor

        - `issuer: string`

        - `subject: string`

        - `audience: optional array of string`

        - `ip_address: optional string or null`

        - `user_agent: optional string or null`

      - `FederatedActor object`

        An external identity asserted by a trusted provider — a cloud-provider
        gateway or a customer-registered federation issuer — acting without an
        Anthropic-provisioned account or service account.

        - `type: optional "federated_actor"`

          default: federated_actor

        - `provider: Aws or Azure or Gcp or Oidc`

          - `Aws object`

            Asserting party: the AWS account the organization is bound to.

            - `type: optional "aws"`

              default: aws

            - `account_id: string`

            - `signed_principal: string`

              The AWS-signed ARN of the IAM principal that requested the token.

          - `Azure object`

            Asserting party: the Azure subscription the organization is bound to.

            - `type: optional "azure"`

              default: azure

            - `subscription_id: string`

          - `Gcp object`

            Asserting party: the GCP project the organization is bound to.

            - `type: optional "gcp"`

              default: gcp

            - `project_number: string`

          - `Oidc object`

            Asserting party: a customer-registered OIDC federation issuer.

            - `type: optional "oidc"`

              default: oidc

            - `issuer: optional string or null`

              The federation issuer's URL. Null when the presented credential failed verification.

        - `ip_address: optional string or null`

        - `subject: optional string or null`

          The provider's verified identifier for the caller; its form depends on the provider.

        - `user_agent: optional string or null`

      - `AttestedDeviceActor object`

        An attested mobile device authenticated via Apple App Attest.

        - `type: optional "attested_device_actor"`

          default: attested_device_actor

        - `external_client_id: string`

        - `kid_hash: string`

        - `ip_address: optional string or null`

        - `user_agent: optional string or null`

    - `agent_id: string`

      The agent whose access was revoked, e.g. "cagt_01HX...".

    - `slack_channel_id: string`

      The Slack channel the agent's access was revoked from, e.g. "C01ABC...". Empty when the revoked grant covered the entire workspace.

    - `slack_team_id: string`

      The Slack workspace containing the channel, e.g. "T01ABC...".

    - `id: optional string`

      Unique identifier for the activity e.g. 'activity_abcd1234'

    - `created_at: optional string`

      When this activity occurred.

      format: date-time

    - `organization_id: optional string or null`

      Organization ID this activity is associated with

    - `organization_uuid: optional string or null`

      Organization UUID where the activity occurred. Null when the activity is not tied to an organization (for example, login and logout events or calls to the Compliance API).

  - `CcrAgentSlackBindingCreated object`

    A Claude Code agent was assigned to a Slack channel or workspace as its dedicated agent.

    - `type: optional "ccr_agent_slack_binding_created"`

      default: ccr_agent_slack_binding_created

    - `actor: APIActor or UserActor or UnauthenticatedUserActor or 9 more`

      - `APIActor object`

        - `type: optional "api_actor"`

          default: api_actor

        - `api_key_id: string`

        - `ip_address: string`

        - `user_agent: string`

      - `UserActor object`

        - `type: optional "user_actor"`

          default: user_actor

        - `email_address: string`

          format: email

        - `ip_address: string`

        - `user_agent: string`

        - `user_id: string`

      - `UnauthenticatedUserActor object`

        - `type: optional "unauthenticated_user_actor"`

          default: unauthenticated_user_actor

        - `ip_address: string`

        - `user_agent: string`

        - `unauthenticated_email_address: optional string or null`

          format: email

      - `AnthropicActor object`

        - `type: optional "anthropic_actor"`

          default: anthropic_actor

        - `email_address: optional string or null`

          format: email

      - `SystemActor object`

        Automated background processing performed by Anthropic systems, acting
        without a user or customer credential.

        - `type: optional "system_actor"`

          default: system_actor

        - `service: optional string or null`

          Name of the automated process that performed the action, when known.

      - `AgentActor object`

        An agent acting under its own identity rather than a user's.

        - `type: optional "agent_actor"`

          default: agent_actor

        - `agent_id: string`

          The agent's ID, such as "cagt_01HX...".

      - `AdminAPIKeyActor object`

        - `type: optional "admin_api_key_actor"`

          default: admin_api_key_actor

        - `admin_api_key_id: string`

        - `ip_address: string`

        - `user_agent: string`

      - `ServiceAccountActor object`

        - `type: optional "service_account_actor"`

          default: service_account_actor

        - `ip_address: string`

        - `service_account_id: string`

        - `user_agent: string`

      - `ScimDirectorySyncActor object`

        - `type: optional "scim_directory_sync_actor"`

          default: scim_directory_sync_actor

        - `directory_id: string`

        - `workos_event_id: string`

        - `idp_connection_type: optional string or null`

      - `FederatedIdentityActor object`

        A federated external workload authenticated via a verified OIDC token.

        Carries the verified issuer, subject, and audience claims from the
        presented JWT.

        - `type: optional "federated_identity_actor"`

          default: federated_identity_actor

        - `issuer: string`

        - `subject: string`

        - `audience: optional array of string`

        - `ip_address: optional string or null`

        - `user_agent: optional string or null`

      - `FederatedActor object`

        An external identity asserted by a trusted provider — a cloud-provider
        gateway or a customer-registered federation issuer — acting without an
        Anthropic-provisioned account or service account.

        - `type: optional "federated_actor"`

          default: federated_actor

        - `provider: Aws or Azure or Gcp or Oidc`

          - `Aws object`

            Asserting party: the AWS account the organization is bound to.

            - `type: optional "aws"`

              default: aws

            - `account_id: string`

            - `signed_principal: string`

              The AWS-signed ARN of the IAM principal that requested the token.

          - `Azure object`

            Asserting party: the Azure subscription the organization is bound to.

            - `type: optional "azure"`

              default: azure

            - `subscription_id: string`

          - `Gcp object`

            Asserting party: the GCP project the organization is bound to.

            - `type: optional "gcp"`

              default: gcp

            - `project_number: string`

          - `Oidc object`

            Asserting party: a customer-registered OIDC federation issuer.

            - `type: optional "oidc"`

              default: oidc

            - `issuer: optional string or null`

              The federation issuer's URL. Null when the presented credential failed verification.

        - `ip_address: optional string or null`

        - `subject: optional string or null`

          The provider's verified identifier for the caller; its form depends on the provider.

        - `user_agent: optional string or null`

      - `AttestedDeviceActor object`

        An attested mobile device authenticated via Apple App Attest.

        - `type: optional "attested_device_actor"`

          default: attested_device_actor

        - `external_client_id: string`

        - `kid_hash: string`

        - `ip_address: optional string or null`

        - `user_agent: optional string or null`

    - `agent_id: string`

      The agent the binding was created for, e.g. "cagt_01HX...".

    - `slack_channel_id: string`

      The Slack channel the agent was assigned to, e.g. "C01ABC...". Empty when the agent was assigned to the entire workspace.

    - `slack_team_id: string`

      The Slack workspace the agent was assigned to, e.g. "T01ABC...".

    - `id: optional string`

      Unique identifier for the activity e.g. 'activity_abcd1234'

    - `created_at: optional string`

      When this activity occurred.

      format: date-time

    - `organization_id: optional string or null`

      Organization ID this activity is associated with

    - `organization_uuid: optional string or null`

      Organization UUID where the activity occurred. Null when the activity is not tied to an organization (for example, login and logout events or calls to the Compliance API).

  - `CcrAgentSlackBindingDeleted object`

    A Claude Code agent's assignment to a Slack channel or workspace was removed.

    - `type: optional "ccr_agent_slack_binding_deleted"`

      default: ccr_agent_slack_binding_deleted

    - `actor: APIActor or UserActor or UnauthenticatedUserActor or 9 more`

      - `APIActor object`

        - `type: optional "api_actor"`

          default: api_actor

        - `api_key_id: string`

        - `ip_address: string`

        - `user_agent: string`

      - `UserActor object`

        - `type: optional "user_actor"`

          default: user_actor

        - `email_address: string`

          format: email

        - `ip_address: string`

        - `user_agent: string`

        - `user_id: string`

      - `UnauthenticatedUserActor object`

        - `type: optional "unauthenticated_user_actor"`

          default: unauthenticated_user_actor

        - `ip_address: string`

        - `user_agent: string`

        - `unauthenticated_email_address: optional string or null`

          format: email

      - `AnthropicActor object`

        - `type: optional "anthropic_actor"`

          default: anthropic_actor

        - `email_address: optional string or null`

          format: email

      - `SystemActor object`

        Automated background processing performed by Anthropic systems, acting
        without a user or customer credential.

        - `type: optional "system_actor"`

          default: system_actor

        - `service: optional string or null`

          Name of the automated process that performed the action, when known.

      - `AgentActor object`

        An agent acting under its own identity rather than a user's.

        - `type: optional "agent_actor"`

          default: agent_actor

        - `agent_id: string`

          The agent's ID, such as "cagt_01HX...".

      - `AdminAPIKeyActor object`

        - `type: optional "admin_api_key_actor"`

          default: admin_api_key_actor

        - `admin_api_key_id: string`

        - `ip_address: string`

        - `user_agent: string`

      - `ServiceAccountActor object`

        - `type: optional "service_account_actor"`

          default: service_account_actor

        - `ip_address: string`

        - `service_account_id: string`

        - `user_agent: string`

      - `ScimDirectorySyncActor object`

        - `type: optional "scim_directory_sync_actor"`

          default: scim_directory_sync_actor

        - `directory_id: string`

        - `workos_event_id: string`

        - `idp_connection_type: optional string or null`

      - `FederatedIdentityActor object`

        A federated external workload authenticated via a verified OIDC token.

        Carries the verified issuer, subject, and audience claims from the
        presented JWT.

        - `type: optional "federated_identity_actor"`

          default: federated_identity_actor

        - `issuer: string`

        - `subject: string`

        - `audience: optional array of string`

        - `ip_address: optional string or null`

        - `user_agent: optional string or null`

      - `FederatedActor object`

        An external identity asserted by a trusted provider — a cloud-provider
        gateway or a customer-registered federation issuer — acting without an
        Anthropic-provisioned account or service account.

        - `type: optional "federated_actor"`

          default: federated_actor

        - `provider: Aws or Azure or Gcp or Oidc`

          - `Aws object`

            Asserting party: the AWS account the organization is bound to.

            - `type: optional "aws"`

              default: aws

            - `account_id: string`

            - `signed_principal: string`

              The AWS-signed ARN of the IAM principal that requested the token.

          - `Azure object`

            Asserting party: the Azure subscription the organization is bound to.

            - `type: optional "azure"`

              default: azure

            - `subscription_id: string`

          - `Gcp object`

            Asserting party: the GCP project the organization is bound to.

            - `type: optional "gcp"`

              default: gcp

            - `project_number: string`

          - `Oidc object`

            Asserting party: a customer-registered OIDC federation issuer.

            - `type: optional "oidc"`

              default: oidc

            - `issuer: optional string or null`

              The federation issuer's URL. Null when the presented credential failed verification.

        - `ip_address: optional string or null`

        - `subject: optional string or null`

          The provider's verified identifier for the caller; its form depends on the provider.

        - `user_agent: optional string or null`

      - `AttestedDeviceActor object`

        An attested mobile device authenticated via Apple App Attest.

        - `type: optional "attested_device_actor"`

          default: attested_device_actor

        - `external_client_id: string`

        - `kid_hash: string`

        - `ip_address: optional string or null`

        - `user_agent: optional string or null`

    - `agent_id: string`

      The agent the binding was removed from, e.g. "cagt_01HX...".

    - `slack_channel_id: string`

      The Slack channel the agent was unassigned from, e.g. "C01ABC...". Empty when the assignment covered the entire workspace.

    - `slack_team_id: string`

      The Slack workspace the agent was unassigned from, e.g. "T01ABC...".

    - `id: optional string`

      Unique identifier for the activity e.g. 'activity_abcd1234'

    - `created_at: optional string`

      When this activity occurred.

      format: date-time

    - `organization_id: optional string or null`

      Organization ID this activity is associated with

    - `organization_uuid: optional string or null`

      Organization UUID where the activity occurred. Null when the activity is not tied to an organization (for example, login and logout events or calls to the Compliance API).

  - `CcrAgentUpdated object`

    A Claude Code agent's configuration was updated. Also emitted with updated_fields ["is_virtual"] alone when an auto-provisioned agent is promoted to a configured one, whether by an update request targeting it or by binding an agent proxy profile to it.

    - `type: optional "ccr_agent_updated"`

      default: ccr_agent_updated

    - `actor: APIActor or UserActor or UnauthenticatedUserActor or 9 more`

      - `APIActor object`

        - `type: optional "api_actor"`

          default: api_actor

        - `api_key_id: string`

        - `ip_address: string`

        - `user_agent: string`

      - `UserActor object`

        - `type: optional "user_actor"`

          default: user_actor

        - `email_address: string`

          format: email

        - `ip_address: string`

        - `user_agent: string`

        - `user_id: string`

      - `UnauthenticatedUserActor object`

        - `type: optional "unauthenticated_user_actor"`

          default: unauthenticated_user_actor

        - `ip_address: string`

        - `user_agent: string`

        - `unauthenticated_email_address: optional string or null`

          format: email

      - `AnthropicActor object`

        - `type: optional "anthropic_actor"`

          default: anthropic_actor

        - `email_address: optional string or null`

          format: email

      - `SystemActor object`

        Automated background processing performed by Anthropic systems, acting
        without a user or customer credential.

        - `type: optional "system_actor"`

          default: system_actor

        - `service: optional string or null`

          Name of the automated process that performed the action, when known.

      - `AgentActor object`

        An agent acting under its own identity rather than a user's.

        - `type: optional "agent_actor"`

          default: agent_actor

        - `agent_id: string`

          The agent's ID, such as "cagt_01HX...".

      - `AdminAPIKeyActor object`

        - `type: optional "admin_api_key_actor"`

          default: admin_api_key_actor

        - `admin_api_key_id: string`

        - `ip_address: string`

        - `user_agent: string`

      - `ServiceAccountActor object`

        - `type: optional "service_account_actor"`

          default: service_account_actor

        - `ip_address: string`

        - `service_account_id: string`

        - `user_agent: string`

      - `ScimDirectorySyncActor object`

        - `type: optional "scim_directory_sync_actor"`

          default: scim_directory_sync_actor

        - `directory_id: string`

        - `workos_event_id: string`

        - `idp_connection_type: optional string or null`

      - `FederatedIdentityActor object`

        A federated external workload authenticated via a verified OIDC token.

        Carries the verified issuer, subject, and audience claims from the
        presented JWT.

        - `type: optional "federated_identity_actor"`

          default: federated_identity_actor

        - `issuer: string`

        - `subject: string`

        - `audience: optional array of string`

        - `ip_address: optional string or null`

        - `user_agent: optional string or null`

      - `FederatedActor object`

        An external identity asserted by a trusted provider — a cloud-provider
        gateway or a customer-registered federation issuer — acting without an
        Anthropic-provisioned account or service account.

        - `type: optional "federated_actor"`

          default: federated_actor

        - `provider: Aws or Azure or Gcp or Oidc`

          - `Aws object`

            Asserting party: the AWS account the organization is bound to.

            - `type: optional "aws"`

              default: aws

            - `account_id: string`

            - `signed_principal: string`

              The AWS-signed ARN of the IAM principal that requested the token.

          - `Azure object`

            Asserting party: the Azure subscription the organization is bound to.

            - `type: optional "azure"`

              default: azure

            - `subscription_id: string`

          - `Gcp object`

            Asserting party: the GCP project the organization is bound to.

            - `type: optional "gcp"`

              default: gcp

            - `project_number: string`

          - `Oidc object`

            Asserting party: a customer-registered OIDC federation issuer.

            - `type: optional "oidc"`

              default: oidc

            - `issuer: optional string or null`

              The federation issuer's URL. Null when the presented credential failed verification.

        - `ip_address: optional string or null`

        - `subject: optional string or null`

          The provider's verified identifier for the caller; its form depends on the provider.

        - `user_agent: optional string or null`

      - `AttestedDeviceActor object`

        An attested mobile device authenticated via Apple App Attest.

        - `type: optional "attested_device_actor"`

          default: attested_device_actor

        - `external_client_id: string`

        - `kid_hash: string`

        - `ip_address: optional string or null`

        - `user_agent: optional string or null`

    - `agent_id: string`

      The agent that was updated, e.g. "cagt_01HX...".

    - `default_source_urls_truncated: boolean`

      Whether default_source_urls was capped and omits some of the granted repositories.

    - `omitted_source_url_count: number`

      Number of default repository entries that could not be safely rendered as a credential-free URL and were omitted from default_source_urls. A non-zero value with an empty list means repositories were granted but could not be displayed — not that all repositories were removed.

    - `id: optional string`

      Unique identifier for the activity e.g. 'activity_abcd1234'

    - `created_at: optional string`

      When this activity occurred.

      format: date-time

    - `default_source_urls: optional array of string`

      The agent's default repository URLs after the update, reduced to scheme, host, and path — credentials and query parameters are never included. Populated only when the update changed them — "default_source_urls" appears in updated_fields. Empty while listed in updated_fields AND omitted_source_url_count is 0 means all default repositories were removed. At most 100 entries are included; default_source_urls_truncated indicates when more were granted.

    - `delegation_result_policy: optional string or null`

      The agent's review policy for Claude Tag tasks that use a member's personal connectors, after the update: "choice" (each member chooses), "review" (members review every result), "direct" (reviewing every result is not offered), or "default" when the update removed the agent's own value. Owners set it for the whole organization, on the organization-level agent. Takes effect only on the Enterprise plan. Present only when the update included it.

    - `guest_policy: optional string or null`

      The agent's response policy for Slack channels that include guest users and Slack Connect channels shared with other organizations, after the update: "allow", "restrict", "channel" (the agent responds, using only that channel's own content and configuration), or "default" when the update removed the agent-specific policy so the agent inherits the surrounding default. In Slack Connect channels "allow" gives at most "channel" access. Present only when the update changed it.

    - `organization_id: optional string or null`

      Organization ID this activity is associated with

    - `organization_uuid: optional string or null`

      Organization UUID where the activity occurred. Null when the activity is not tied to an organization (for example, login and logout events or calls to the Compliance API).

    - `slack_alias: optional string or null`

      The agent's Slack trigger word after the update. Present only when the update changed it. An empty value means the agent responds to bare "@Claude" mentions.

    - `updated_fields: optional array of string`

      Names of the configuration fields included in the update, e.g. "display_name", "system_prompt_addendum", "guest_policy". Includes "is_virtual" when this update was the first administrator action on an auto-provisioned agent — a durable state change even when no other field was supplied.

  - `CcrChannelManagerAdded object`

    An org owner/admin assigned an organization member to manage the Claude-in-Slack configuration of one Slack channel.

    - `type: optional "ccr_channel_manager_added"`

      default: ccr_channel_manager_added

    - `actor: APIActor or UserActor or UnauthenticatedUserActor or 9 more`

      - `APIActor object`

        - `type: optional "api_actor"`

          default: api_actor

        - `api_key_id: string`

        - `ip_address: string`

        - `user_agent: string`

      - `UserActor object`

        - `type: optional "user_actor"`

          default: user_actor

        - `email_address: string`

          format: email

        - `ip_address: string`

        - `user_agent: string`

        - `user_id: string`

      - `UnauthenticatedUserActor object`

        - `type: optional "unauthenticated_user_actor"`

          default: unauthenticated_user_actor

        - `ip_address: string`

        - `user_agent: string`

        - `unauthenticated_email_address: optional string or null`

          format: email

      - `AnthropicActor object`

        - `type: optional "anthropic_actor"`

          default: anthropic_actor

        - `email_address: optional string or null`

          format: email

      - `SystemActor object`

        Automated background processing performed by Anthropic systems, acting
        without a user or customer credential.

        - `type: optional "system_actor"`

          default: system_actor

        - `service: optional string or null`

          Name of the automated process that performed the action, when known.

      - `AgentActor object`

        An agent acting under its own identity rather than a user's.

        - `type: optional "agent_actor"`

          default: agent_actor

        - `agent_id: string`

          The agent's ID, such as "cagt_01HX...".

      - `AdminAPIKeyActor object`

        - `type: optional "admin_api_key_actor"`

          default: admin_api_key_actor

        - `admin_api_key_id: string`

        - `ip_address: string`

        - `user_agent: string`

      - `ServiceAccountActor object`

        - `type: optional "service_account_actor"`

          default: service_account_actor

        - `ip_address: string`

        - `service_account_id: string`

        - `user_agent: string`

      - `ScimDirectorySyncActor object`

        - `type: optional "scim_directory_sync_actor"`

          default: scim_directory_sync_actor

        - `directory_id: string`

        - `workos_event_id: string`

        - `idp_connection_type: optional string or null`

      - `FederatedIdentityActor object`

        A federated external workload authenticated via a verified OIDC token.

        Carries the verified issuer, subject, and audience claims from the
        presented JWT.

        - `type: optional "federated_identity_actor"`

          default: federated_identity_actor

        - `issuer: string`

        - `subject: string`

        - `audience: optional array of string`

        - `ip_address: optional string or null`

        - `user_agent: optional string or null`

      - `FederatedActor object`

        An external identity asserted by a trusted provider — a cloud-provider
        gateway or a customer-registered federation issuer — acting without an
        Anthropic-provisioned account or service account.

        - `type: optional "federated_actor"`

          default: federated_actor

        - `provider: Aws or Azure or Gcp or Oidc`

          - `Aws object`

            Asserting party: the AWS account the organization is bound to.

            - `type: optional "aws"`

              default: aws

            - `account_id: string`

            - `signed_principal: string`

              The AWS-signed ARN of the IAM principal that requested the token.

          - `Azure object`

            Asserting party: the Azure subscription the organization is bound to.

            - `type: optional "azure"`

              default: azure

            - `subscription_id: string`

          - `Gcp object`

            Asserting party: the GCP project the organization is bound to.

            - `type: optional "gcp"`

              default: gcp

            - `project_number: string`

          - `Oidc object`

            Asserting party: a customer-registered OIDC federation issuer.

            - `type: optional "oidc"`

              default: oidc

            - `issuer: optional string or null`

              The federation issuer's URL. Null when the presented credential failed verification.

        - `ip_address: optional string or null`

        - `subject: optional string or null`

          The provider's verified identifier for the caller; its form depends on the provider.

        - `user_agent: optional string or null`

      - `AttestedDeviceActor object`

        An attested mobile device authenticated via Apple App Attest.

        - `type: optional "attested_device_actor"`

          default: attested_device_actor

        - `external_client_id: string`

        - `kid_hash: string`

        - `ip_address: optional string or null`

        - `user_agent: optional string or null`

    - `agent_id: string`

      The channel's Claude agent (cagt_...) the assignment is recorded against.

    - `slack_channel_id: string`

      The Slack channel the member may now manage, e.g. "C01ABC...".

    - `slack_team_id: string`

      The Slack workspace containing the channel, e.g. "T01ABC...".

    - `user_id: string`

      Tagged ID of the member who was assigned.

    - `id: optional string`

      Unique identifier for the activity e.g. 'activity_abcd1234'

    - `created_at: optional string`

      When this activity occurred.

      format: date-time

    - `organization_id: optional string or null`

      Organization ID this activity is associated with

    - `organization_uuid: optional string or null`

      Organization UUID where the activity occurred. Null when the activity is not tied to an organization (for example, login and logout events or calls to the Compliance API).

  - `CcrChannelManagerRemoved object`

    An org owner/admin removed an organization member's assignment to manage the Claude-in-Slack configuration of one Slack channel.

    - `type: optional "ccr_channel_manager_removed"`

      default: ccr_channel_manager_removed

    - `actor: APIActor or UserActor or UnauthenticatedUserActor or 9 more`

      - `APIActor object`

        - `type: optional "api_actor"`

          default: api_actor

        - `api_key_id: string`

        - `ip_address: string`

        - `user_agent: string`

      - `UserActor object`

        - `type: optional "user_actor"`

          default: user_actor

        - `email_address: string`

          format: email

        - `ip_address: string`

        - `user_agent: string`

        - `user_id: string`

      - `UnauthenticatedUserActor object`

        - `type: optional "unauthenticated_user_actor"`

          default: unauthenticated_user_actor

        - `ip_address: string`

        - `user_agent: string`

        - `unauthenticated_email_address: optional string or null`

          format: email

      - `AnthropicActor object`

        - `type: optional "anthropic_actor"`

          default: anthropic_actor

        - `email_address: optional string or null`

          format: email

      - `SystemActor object`

        Automated background processing performed by Anthropic systems, acting
        without a user or customer credential.

        - `type: optional "system_actor"`

          default: system_actor

        - `service: optional string or null`

          Name of the automated process that performed the action, when known.

      - `AgentActor object`

        An agent acting under its own identity rather than a user's.

        - `type: optional "agent_actor"`

          default: agent_actor

        - `agent_id: string`

          The agent's ID, such as "cagt_01HX...".

      - `AdminAPIKeyActor object`

        - `type: optional "admin_api_key_actor"`

          default: admin_api_key_actor

        - `admin_api_key_id: string`

        - `ip_address: string`

        - `user_agent: string`

      - `ServiceAccountActor object`

        - `type: optional "service_account_actor"`

          default: service_account_actor

        - `ip_address: string`

        - `service_account_id: string`

        - `user_agent: string`

      - `ScimDirectorySyncActor object`

        - `type: optional "scim_directory_sync_actor"`

          default: scim_directory_sync_actor

        - `directory_id: string`

        - `workos_event_id: string`

        - `idp_connection_type: optional string or null`

      - `FederatedIdentityActor object`

        A federated external workload authenticated via a verified OIDC token.

        Carries the verified issuer, subject, and audience claims from the
        presented JWT.

        - `type: optional "federated_identity_actor"`

          default: federated_identity_actor

        - `issuer: string`

        - `subject: string`

        - `audience: optional array of string`

        - `ip_address: optional string or null`

        - `user_agent: optional string or null`

      - `FederatedActor object`

        An external identity asserted by a trusted provider — a cloud-provider
        gateway or a customer-registered federation issuer — acting without an
        Anthropic-provisioned account or service account.

        - `type: optional "federated_actor"`

          default: federated_actor

        - `provider: Aws or Azure or Gcp or Oidc`

          - `Aws object`

            Asserting party: the AWS account the organization is bound to.

            - `type: optional "aws"`

              default: aws

            - `account_id: string`

            - `signed_principal: string`

              The AWS-signed ARN of the IAM principal that requested the token.

          - `Azure object`

            Asserting party: the Azure subscription the organization is bound to.

            - `type: optional "azure"`

              default: azure

            - `subscription_id: string`

          - `Gcp object`

            Asserting party: the GCP project the organization is bound to.

            - `type: optional "gcp"`

              default: gcp

            - `project_number: string`

          - `Oidc object`

            Asserting party: a customer-registered OIDC federation issuer.

            - `type: optional "oidc"`

              default: oidc

            - `issuer: optional string or null`

              The federation issuer's URL. Null when the presented credential failed verification.

        - `ip_address: optional string or null`

        - `subject: optional string or null`

          The provider's verified identifier for the caller; its form depends on the provider.

        - `user_agent: optional string or null`

      - `AttestedDeviceActor object`

        An attested mobile device authenticated via Apple App Attest.

        - `type: optional "attested_device_actor"`

          default: attested_device_actor

        - `external_client_id: string`

        - `kid_hash: string`

        - `ip_address: optional string or null`

        - `user_agent: optional string or null`

    - `agent_id: string`

      The channel's Claude agent (cagt_...) the assignment was recorded against.

    - `slack_channel_id: string`

      The Slack channel the member managed, e.g. "C01ABC...".

    - `slack_team_id: string`

      The Slack workspace containing the channel, e.g. "T01ABC...".

    - `user_id: string`

      Tagged ID of the member whose assignment was removed.

    - `id: optional string`

      Unique identifier for the activity e.g. 'activity_abcd1234'

    - `created_at: optional string`

      When this activity occurred.

      format: date-time

    - `organization_id: optional string or null`

      Organization ID this activity is associated with

    - `organization_uuid: optional string or null`

      Organization UUID where the activity occurred. Null when the activity is not tied to an organization (for example, login and logout events or calls to the Compliance API).

  - `CcrCrossSessionMessageAccepted object`

    A message from one of a user's Claude Code cloud sessions was accepted into another of the same user's sessions that requires a trusted device. A cloud session has no device, so the server checked that the sending session requires a trusted device too. The message text is not recorded.

    - `type: optional "ccr_cross_session_message_accepted"`

      default: ccr_cross_session_message_accepted

    - `actor: APIActor or UserActor or UnauthenticatedUserActor or 9 more`

      - `APIActor object`

        - `type: optional "api_actor"`

          default: api_actor

        - `api_key_id: string`

        - `ip_address: string`

        - `user_agent: string`

      - `UserActor object`

        - `type: optional "user_actor"`

          default: user_actor

        - `email_address: string`

          format: email

        - `ip_address: string`

        - `user_agent: string`

        - `user_id: string`

      - `UnauthenticatedUserActor object`

        - `type: optional "unauthenticated_user_actor"`

          default: unauthenticated_user_actor

        - `ip_address: string`

        - `user_agent: string`

        - `unauthenticated_email_address: optional string or null`

          format: email

      - `AnthropicActor object`

        - `type: optional "anthropic_actor"`

          default: anthropic_actor

        - `email_address: optional string or null`

          format: email

      - `SystemActor object`

        Automated background processing performed by Anthropic systems, acting
        without a user or customer credential.

        - `type: optional "system_actor"`

          default: system_actor

        - `service: optional string or null`

          Name of the automated process that performed the action, when known.

      - `AgentActor object`

        An agent acting under its own identity rather than a user's.

        - `type: optional "agent_actor"`

          default: agent_actor

        - `agent_id: string`

          The agent's ID, such as "cagt_01HX...".

      - `AdminAPIKeyActor object`

        - `type: optional "admin_api_key_actor"`

          default: admin_api_key_actor

        - `admin_api_key_id: string`

        - `ip_address: string`

        - `user_agent: string`

      - `ServiceAccountActor object`

        - `type: optional "service_account_actor"`

          default: service_account_actor

        - `ip_address: string`

        - `service_account_id: string`

        - `user_agent: string`

      - `ScimDirectorySyncActor object`

        - `type: optional "scim_directory_sync_actor"`

          default: scim_directory_sync_actor

        - `directory_id: string`

        - `workos_event_id: string`

        - `idp_connection_type: optional string or null`

      - `FederatedIdentityActor object`

        A federated external workload authenticated via a verified OIDC token.

        Carries the verified issuer, subject, and audience claims from the
        presented JWT.

        - `type: optional "federated_identity_actor"`

          default: federated_identity_actor

        - `issuer: string`

        - `subject: string`

        - `audience: optional array of string`

        - `ip_address: optional string or null`

        - `user_agent: optional string or null`

      - `FederatedActor object`

        An external identity asserted by a trusted provider — a cloud-provider
        gateway or a customer-registered federation issuer — acting without an
        Anthropic-provisioned account or service account.

        - `type: optional "federated_actor"`

          default: federated_actor

        - `provider: Aws or Azure or Gcp or Oidc`

          - `Aws object`

            Asserting party: the AWS account the organization is bound to.

            - `type: optional "aws"`

              default: aws

            - `account_id: string`

            - `signed_principal: string`

              The AWS-signed ARN of the IAM principal that requested the token.

          - `Azure object`

            Asserting party: the Azure subscription the organization is bound to.

            - `type: optional "azure"`

              default: azure

            - `subscription_id: string`

          - `Gcp object`

            Asserting party: the GCP project the organization is bound to.

            - `type: optional "gcp"`

              default: gcp

            - `project_number: string`

          - `Oidc object`

            Asserting party: a customer-registered OIDC federation issuer.

            - `type: optional "oidc"`

              default: oidc

            - `issuer: optional string or null`

              The federation issuer's URL. Null when the presented credential failed verification.

        - `ip_address: optional string or null`

        - `subject: optional string or null`

          The provider's verified identifier for the caller; its form depends on the provider.

        - `user_agent: optional string or null`

      - `AttestedDeviceActor object`

        An attested mobile device authenticated via Apple App Attest.

        - `type: optional "attested_device_actor"`

          default: attested_device_actor

        - `external_client_id: string`

        - `kid_hash: string`

        - `ip_address: optional string or null`

        - `user_agent: optional string or null`

    - `message_id: string`

      The message as it appears in the receiving session's transcript, e.g. "csev_01HX...".

    - `sender_session_id: string`

      The session that sent the message, e.g. "cse_01HX...".

    - `target_session_id: string`

      The session that received the message, e.g. "cse_01HX...".

    - `id: optional string`

      Unique identifier for the activity e.g. 'activity_abcd1234'

    - `created_at: optional string`

      When this activity occurred.

      format: date-time

    - `organization_id: optional string or null`

      Organization ID this activity is associated with

    - `organization_uuid: optional string or null`

      Organization UUID where the activity occurred. Null when the activity is not tied to an organization (for example, login and logout events or calls to the Compliance API).

  - `CcrRoleChannelAssignmentDeleted object`

    CcrRoleChannelAssignmentDeleted is emitted when an org owner/admin removes an RBAC role's channel assignment row (the role reverts to granting zero channels).

    - `type: optional "ccr_role_channel_assignment_deleted"`

      default: ccr_role_channel_assignment_deleted

    - `actor: APIActor or UserActor or UnauthenticatedUserActor or 9 more`

      - `APIActor object`

        - `type: optional "api_actor"`

          default: api_actor

        - `api_key_id: string`

        - `ip_address: string`

        - `user_agent: string`

      - `UserActor object`

        - `type: optional "user_actor"`

          default: user_actor

        - `email_address: string`

          format: email

        - `ip_address: string`

        - `user_agent: string`

        - `user_id: string`

      - `UnauthenticatedUserActor object`

        - `type: optional "unauthenticated_user_actor"`

          default: unauthenticated_user_actor

        - `ip_address: string`

        - `user_agent: string`

        - `unauthenticated_email_address: optional string or null`

          format: email

      - `AnthropicActor object`

        - `type: optional "anthropic_actor"`

          default: anthropic_actor

        - `email_address: optional string or null`

          format: email

      - `SystemActor object`

        Automated background processing performed by Anthropic systems, acting
        without a user or customer credential.

        - `type: optional "system_actor"`

          default: system_actor

        - `service: optional string or null`

          Name of the automated process that performed the action, when known.

      - `AgentActor object`

        An agent acting under its own identity rather than a user's.

        - `type: optional "agent_actor"`

          default: agent_actor

        - `agent_id: string`

          The agent's ID, such as "cagt_01HX...".

      - `AdminAPIKeyActor object`

        - `type: optional "admin_api_key_actor"`

          default: admin_api_key_actor

        - `admin_api_key_id: string`

        - `ip_address: string`

        - `user_agent: string`

      - `ServiceAccountActor object`

        - `type: optional "service_account_actor"`

          default: service_account_actor

        - `ip_address: string`

        - `service_account_id: string`

        - `user_agent: string`

      - `ScimDirectorySyncActor object`

        - `type: optional "scim_directory_sync_actor"`

          default: scim_directory_sync_actor

        - `directory_id: string`

        - `workos_event_id: string`

        - `idp_connection_type: optional string or null`

      - `FederatedIdentityActor object`

        A federated external workload authenticated via a verified OIDC token.

        Carries the verified issuer, subject, and audience claims from the
        presented JWT.

        - `type: optional "federated_identity_actor"`

          default: federated_identity_actor

        - `issuer: string`

        - `subject: string`

        - `audience: optional array of string`

        - `ip_address: optional string or null`

        - `user_agent: optional string or null`

      - `FederatedActor object`

        An external identity asserted by a trusted provider — a cloud-provider
        gateway or a customer-registered federation issuer — acting without an
        Anthropic-provisioned account or service account.

        - `type: optional "federated_actor"`

          default: federated_actor

        - `provider: Aws or Azure or Gcp or Oidc`

          - `Aws object`

            Asserting party: the AWS account the organization is bound to.

            - `type: optional "aws"`

              default: aws

            - `account_id: string`

            - `signed_principal: string`

              The AWS-signed ARN of the IAM principal that requested the token.

          - `Azure object`

            Asserting party: the Azure subscription the organization is bound to.

            - `type: optional "azure"`

              default: azure

            - `subscription_id: string`

          - `Gcp object`

            Asserting party: the GCP project the organization is bound to.

            - `type: optional "gcp"`

              default: gcp

            - `project_number: string`

          - `Oidc object`

            Asserting party: a customer-registered OIDC federation issuer.

            - `type: optional "oidc"`

              default: oidc

            - `issuer: optional string or null`

              The federation issuer's URL. Null when the presented credential failed verification.

        - `ip_address: optional string or null`

        - `subject: optional string or null`

          The provider's verified identifier for the caller; its form depends on the provider.

        - `user_agent: optional string or null`

      - `AttestedDeviceActor object`

        An attested mobile device authenticated via Apple App Attest.

        - `type: optional "attested_device_actor"`

          default: attested_device_actor

        - `external_client_id: string`

        - `kid_hash: string`

        - `ip_address: optional string or null`

        - `user_agent: optional string or null`

    - `previous_channel_count: number`

      Number of (team, channel) pairs the role was assigned before deletion.

    - `role_id: string`

      Tagged ID of the role whose channel assignment was removed.

    - `id: optional string`

      Unique identifier for the activity e.g. 'activity_abcd1234'

    - `created_at: optional string`

      When this activity occurred.

      format: date-time

    - `organization_id: optional string or null`

      Organization ID this activity is associated with

    - `organization_uuid: optional string or null`

      Organization UUID where the activity occurred. Null when the activity is not tied to an organization (for example, login and logout events or calls to the Compliance API).

  - `CcrRoleChannelAssignmentUpdated object`

    CcrRoleChannelAssignmentUpdated is emitted when an org owner/admin sets or replaces the list of Slack channels an RBAC role's holders may configure via the delegated Claude-in-Slack channel-manage surface.

    - `type: optional "ccr_role_channel_assignment_updated"`

      default: ccr_role_channel_assignment_updated

    - `actor: APIActor or UserActor or UnauthenticatedUserActor or 9 more`

      - `APIActor object`

        - `type: optional "api_actor"`

          default: api_actor

        - `api_key_id: string`

        - `ip_address: string`

        - `user_agent: string`

      - `UserActor object`

        - `type: optional "user_actor"`

          default: user_actor

        - `email_address: string`

          format: email

        - `ip_address: string`

        - `user_agent: string`

        - `user_id: string`

      - `UnauthenticatedUserActor object`

        - `type: optional "unauthenticated_user_actor"`

          default: unauthenticated_user_actor

        - `ip_address: string`

        - `user_agent: string`

        - `unauthenticated_email_address: optional string or null`

          format: email

      - `AnthropicActor object`

        - `type: optional "anthropic_actor"`

          default: anthropic_actor

        - `email_address: optional string or null`

          format: email

      - `SystemActor object`

        Automated background processing performed by Anthropic systems, acting
        without a user or customer credential.

        - `type: optional "system_actor"`

          default: system_actor

        - `service: optional string or null`

          Name of the automated process that performed the action, when known.

      - `AgentActor object`

        An agent acting under its own identity rather than a user's.

        - `type: optional "agent_actor"`

          default: agent_actor

        - `agent_id: string`

          The agent's ID, such as "cagt_01HX...".

      - `AdminAPIKeyActor object`

        - `type: optional "admin_api_key_actor"`

          default: admin_api_key_actor

        - `admin_api_key_id: string`

        - `ip_address: string`

        - `user_agent: string`

      - `ServiceAccountActor object`

        - `type: optional "service_account_actor"`

          default: service_account_actor

        - `ip_address: string`

        - `service_account_id: string`

        - `user_agent: string`

      - `ScimDirectorySyncActor object`

        - `type: optional "scim_directory_sync_actor"`

          default: scim_directory_sync_actor

        - `directory_id: string`

        - `workos_event_id: string`

        - `idp_connection_type: optional string or null`

      - `FederatedIdentityActor object`

        A federated external workload authenticated via a verified OIDC token.

        Carries the verified issuer, subject, and audience claims from the
        presented JWT.

        - `type: optional "federated_identity_actor"`

          default: federated_identity_actor

        - `issuer: string`

        - `subject: string`

        - `audience: optional array of string`

        - `ip_address: optional string or null`

        - `user_agent: optional string or null`

      - `FederatedActor object`

        An external identity asserted by a trusted provider — a cloud-provider
        gateway or a customer-registered federation issuer — acting without an
        Anthropic-provisioned account or service account.

        - `type: optional "federated_actor"`

          default: federated_actor

        - `provider: Aws or Azure or Gcp or Oidc`

          - `Aws object`

            Asserting party: the AWS account the organization is bound to.

            - `type: optional "aws"`

              default: aws

            - `account_id: string`

            - `signed_principal: string`

              The AWS-signed ARN of the IAM principal that requested the token.

          - `Azure object`

            Asserting party: the Azure subscription the organization is bound to.

            - `type: optional "azure"`

              default: azure

            - `subscription_id: string`

          - `Gcp object`

            Asserting party: the GCP project the organization is bound to.

            - `type: optional "gcp"`

              default: gcp

            - `project_number: string`

          - `Oidc object`

            Asserting party: a customer-registered OIDC federation issuer.

            - `type: optional "oidc"`

              default: oidc

            - `issuer: optional string or null`

              The federation issuer's URL. Null when the presented credential failed verification.

        - `ip_address: optional string or null`

        - `subject: optional string or null`

          The provider's verified identifier for the caller; its form depends on the provider.

        - `user_agent: optional string or null`

      - `AttestedDeviceActor object`

        An attested mobile device authenticated via Apple App Attest.

        - `type: optional "attested_device_actor"`

          default: attested_device_actor

        - `external_client_id: string`

        - `kid_hash: string`

        - `ip_address: optional string or null`

        - `user_agent: optional string or null`

    - `channel_count: number`

      Number of channels assigned after the write.

    - `previous_channel_count: number`

      Number of channels assigned before the write.

    - `role_id: string`

      Tagged ID of the role whose channel assignment was written.

    - `id: optional string`

      Unique identifier for the activity e.g. 'activity_abcd1234'

    - `agent_ids: optional array of string`

      The channel-silo agents (cagt_...) assigned after the write. Capped at 100 entries; channel_count carries the uncapped total.

    - `created_at: optional string`

      When this activity occurred.

      format: date-time

    - `organization_id: optional string or null`

      Organization ID this activity is associated with

    - `organization_uuid: optional string or null`

      Organization UUID where the activity occurred. Null when the activity is not tied to an organization (for example, login and logout events or calls to the Compliance API).

  - `CcrRoutineTagsUpdated object`

    The tags on a Claude Code routine (also called a scheduled task in the apps) were changed: a value was set or changed for some tag keys, or removed for others.

    - `type: optional "ccr_routine_tags_updated"`

      default: ccr_routine_tags_updated

    - `actor: APIActor or UserActor or UnauthenticatedUserActor or 9 more`

      - `APIActor object`

        - `type: optional "api_actor"`

          default: api_actor

        - `api_key_id: string`

        - `ip_address: string`

        - `user_agent: string`

      - `UserActor object`

        - `type: optional "user_actor"`

          default: user_actor

        - `email_address: string`

          format: email

        - `ip_address: string`

        - `user_agent: string`

        - `user_id: string`

      - `UnauthenticatedUserActor object`

        - `type: optional "unauthenticated_user_actor"`

          default: unauthenticated_user_actor

        - `ip_address: string`

        - `user_agent: string`

        - `unauthenticated_email_address: optional string or null`

          format: email

      - `AnthropicActor object`

        - `type: optional "anthropic_actor"`

          default: anthropic_actor

        - `email_address: optional string or null`

          format: email

      - `SystemActor object`

        Automated background processing performed by Anthropic systems, acting
        without a user or customer credential.

        - `type: optional "system_actor"`

          default: system_actor

        - `service: optional string or null`

          Name of the automated process that performed the action, when known.

      - `AgentActor object`

        An agent acting under its own identity rather than a user's.

        - `type: optional "agent_actor"`

          default: agent_actor

        - `agent_id: string`

          The agent's ID, such as "cagt_01HX...".

      - `AdminAPIKeyActor object`

        - `type: optional "admin_api_key_actor"`

          default: admin_api_key_actor

        - `admin_api_key_id: string`

        - `ip_address: string`

        - `user_agent: string`

      - `ServiceAccountActor object`

        - `type: optional "service_account_actor"`

          default: service_account_actor

        - `ip_address: string`

        - `service_account_id: string`

        - `user_agent: string`

      - `ScimDirectorySyncActor object`

        - `type: optional "scim_directory_sync_actor"`

          default: scim_directory_sync_actor

        - `directory_id: string`

        - `workos_event_id: string`

        - `idp_connection_type: optional string or null`

      - `FederatedIdentityActor object`

        A federated external workload authenticated via a verified OIDC token.

        Carries the verified issuer, subject, and audience claims from the
        presented JWT.

        - `type: optional "federated_identity_actor"`

          default: federated_identity_actor

        - `issuer: string`

        - `subject: string`

        - `audience: optional array of string`

        - `ip_address: optional string or null`

        - `user_agent: optional string or null`

      - `FederatedActor object`

        An external identity asserted by a trusted provider — a cloud-provider
        gateway or a customer-registered federation issuer — acting without an
        Anthropic-provisioned account or service account.

        - `type: optional "federated_actor"`

          default: federated_actor

        - `provider: Aws or Azure or Gcp or Oidc`

          - `Aws object`

            Asserting party: the AWS account the organization is bound to.

            - `type: optional "aws"`

              default: aws

            - `account_id: string`

            - `signed_principal: string`

              The AWS-signed ARN of the IAM principal that requested the token.

          - `Azure object`

            Asserting party: the Azure subscription the organization is bound to.

            - `type: optional "azure"`

              default: azure

            - `subscription_id: string`

          - `Gcp object`

            Asserting party: the GCP project the organization is bound to.

            - `type: optional "gcp"`

              default: gcp

            - `project_number: string`

          - `Oidc object`

            Asserting party: a customer-registered OIDC federation issuer.

            - `type: optional "oidc"`

              default: oidc

            - `issuer: optional string or null`

              The federation issuer's URL. Null when the presented credential failed verification.

        - `ip_address: optional string or null`

        - `subject: optional string or null`

          The provider's verified identifier for the caller; its form depends on the provider.

        - `user_agent: optional string or null`

      - `AttestedDeviceActor object`

        An attested mobile device authenticated via Apple App Attest.

        - `type: optional "attested_device_actor"`

          default: attested_device_actor

        - `external_client_id: string`

        - `kid_hash: string`

        - `ip_address: optional string or null`

        - `user_agent: optional string or null`

    - `scheduled_task_id: string`

      The routine, e.g. "trig_01HX...".

    - `id: optional string`

      Unique identifier for the activity e.g. 'activity_abcd1234'

    - `created_at: optional string`

      When this activity occurred.

      format: date-time

    - `organization_id: optional string or null`

      Organization ID this activity is associated with

    - `organization_uuid: optional string or null`

      Organization UUID where the activity occurred. Null when the activity is not tied to an organization (for example, login and logout events or calls to the Compliance API).

    - `removed_claude_project_tag_key_ids: optional array of string`

      Tagged IDs of the tag keys whose value was removed from the routine.

    - `set_claude_project_tag_key_ids: optional array of string`

      Tagged IDs of the tag keys whose value on the routine was set or changed.

  - `CcrSessionCreated object`

    A Claude Code session was created. A session is one coding interaction with Claude.

    - `type: optional "ccr_session_created"`

      default: ccr_session_created

    - `actor: APIActor or UserActor or UnauthenticatedUserActor or 9 more`

      - `APIActor object`

        - `type: optional "api_actor"`

          default: api_actor

        - `api_key_id: string`

        - `ip_address: string`

        - `user_agent: string`

      - `UserActor object`

        - `type: optional "user_actor"`

          default: user_actor

        - `email_address: string`

          format: email

        - `ip_address: string`

        - `user_agent: string`

        - `user_id: string`

      - `UnauthenticatedUserActor object`

        - `type: optional "unauthenticated_user_actor"`

          default: unauthenticated_user_actor

        - `ip_address: string`

        - `user_agent: string`

        - `unauthenticated_email_address: optional string or null`

          format: email

      - `AnthropicActor object`

        - `type: optional "anthropic_actor"`

          default: anthropic_actor

        - `email_address: optional string or null`

          format: email

      - `SystemActor object`

        Automated background processing performed by Anthropic systems, acting
        without a user or customer credential.

        - `type: optional "system_actor"`

          default: system_actor

        - `service: optional string or null`

          Name of the automated process that performed the action, when known.

      - `AgentActor object`

        An agent acting under its own identity rather than a user's.

        - `type: optional "agent_actor"`

          default: agent_actor

        - `agent_id: string`

          The agent's ID, such as "cagt_01HX...".

      - `AdminAPIKeyActor object`

        - `type: optional "admin_api_key_actor"`

          default: admin_api_key_actor

        - `admin_api_key_id: string`

        - `ip_address: string`

        - `user_agent: string`

      - `ServiceAccountActor object`

        - `type: optional "service_account_actor"`

          default: service_account_actor

        - `ip_address: string`

        - `service_account_id: string`

        - `user_agent: string`

      - `ScimDirectorySyncActor object`

        - `type: optional "scim_directory_sync_actor"`

          default: scim_directory_sync_actor

        - `directory_id: string`

        - `workos_event_id: string`

        - `idp_connection_type: optional string or null`

      - `FederatedIdentityActor object`

        A federated external workload authenticated via a verified OIDC token.

        Carries the verified issuer, subject, and audience claims from the
        presented JWT.

        - `type: optional "federated_identity_actor"`

          default: federated_identity_actor

        - `issuer: string`

        - `subject: string`

        - `audience: optional array of string`

        - `ip_address: optional string or null`

        - `user_agent: optional string or null`

      - `FederatedActor object`

        An external identity asserted by a trusted provider — a cloud-provider
        gateway or a customer-registered federation issuer — acting without an
        Anthropic-provisioned account or service account.

        - `type: optional "federated_actor"`

          default: federated_actor

        - `provider: Aws or Azure or Gcp or Oidc`

          - `Aws object`

            Asserting party: the AWS account the organization is bound to.

            - `type: optional "aws"`

              default: aws

            - `account_id: string`

            - `signed_principal: string`

              The AWS-signed ARN of the IAM principal that requested the token.

          - `Azure object`

            Asserting party: the Azure subscription the organization is bound to.

            - `type: optional "azure"`

              default: azure

            - `subscription_id: string`

          - `Gcp object`

            Asserting party: the GCP project the organization is bound to.

            - `type: optional "gcp"`

              default: gcp

            - `project_number: string`

          - `Oidc object`

            Asserting party: a customer-registered OIDC federation issuer.

            - `type: optional "oidc"`

              default: oidc

            - `issuer: optional string or null`

              The federation issuer's URL. Null when the presented credential failed verification.

        - `ip_address: optional string or null`

        - `subject: optional string or null`

          The provider's verified identifier for the caller; its form depends on the provider.

        - `user_agent: optional string or null`

      - `AttestedDeviceActor object`

        An attested mobile device authenticated via Apple App Attest.

        - `type: optional "attested_device_actor"`

          default: attested_device_actor

        - `external_client_id: string`

        - `kid_hash: string`

        - `ip_address: optional string or null`

        - `user_agent: optional string or null`

    - `session_id: string`

      The session that was created, e.g. "cse_01HX...".

    - `id: optional string`

      Unique identifier for the activity e.g. 'activity_abcd1234'

    - `agent_id: optional string or null`

      The Claude Code agent attached to the session, e.g. "cagt_01HX...". Omitted when the session was created without an agent.

    - `claude_project_id: optional string or null`

      The Claude project named when the session was created, e.g. "claude_proj_01HX...". Omitted when none was named then.

    - `created_at: optional string`

      When this activity occurred.

      format: date-time

    - `organization_id: optional string or null`

      Organization ID this activity is associated with

    - `organization_uuid: optional string or null`

      Organization UUID where the activity occurred. Null when the activity is not tied to an organization (for example, login and logout events or calls to the Compliance API).

    - `runner_pool_id: optional string or null`

      The self-hosted runner pool the session was created on, e.g. "ccpool_01HX...". Null when the session was not created on a self-hosted runner pool, when its pool is not known, and on events recorded before this field was introduced.

  - `CcrSessionDeleted object`

    A Claude Code session was deleted.

    - `type: optional "ccr_session_deleted"`

      default: ccr_session_deleted

    - `actor: APIActor or UserActor or UnauthenticatedUserActor or 9 more`

      - `APIActor object`

        - `type: optional "api_actor"`

          default: api_actor

        - `api_key_id: string`

        - `ip_address: string`

        - `user_agent: string`

      - `UserActor object`

        - `type: optional "user_actor"`

          default: user_actor

        - `email_address: string`

          format: email

        - `ip_address: string`

        - `user_agent: string`

        - `user_id: string`

      - `UnauthenticatedUserActor object`

        - `type: optional "unauthenticated_user_actor"`

          default: unauthenticated_user_actor

        - `ip_address: string`

        - `user_agent: string`

        - `unauthenticated_email_address: optional string or null`

          format: email

      - `AnthropicActor object`

        - `type: optional "anthropic_actor"`

          default: anthropic_actor

        - `email_address: optional string or null`

          format: email

      - `SystemActor object`

        Automated background processing performed by Anthropic systems, acting
        without a user or customer credential.

        - `type: optional "system_actor"`

          default: system_actor

        - `service: optional string or null`

          Name of the automated process that performed the action, when known.

      - `AgentActor object`

        An agent acting under its own identity rather than a user's.

        - `type: optional "agent_actor"`

          default: agent_actor

        - `agent_id: string`

          The agent's ID, such as "cagt_01HX...".

      - `AdminAPIKeyActor object`

        - `type: optional "admin_api_key_actor"`

          default: admin_api_key_actor

        - `admin_api_key_id: string`

        - `ip_address: string`

        - `user_agent: string`

      - `ServiceAccountActor object`

        - `type: optional "service_account_actor"`

          default: service_account_actor

        - `ip_address: string`

        - `service_account_id: string`

        - `user_agent: string`

      - `ScimDirectorySyncActor object`

        - `type: optional "scim_directory_sync_actor"`

          default: scim_directory_sync_actor

        - `directory_id: string`

        - `workos_event_id: string`

        - `idp_connection_type: optional string or null`

      - `FederatedIdentityActor object`

        A federated external workload authenticated via a verified OIDC token.

        Carries the verified issuer, subject, and audience claims from the
        presented JWT.

        - `type: optional "federated_identity_actor"`

          default: federated_identity_actor

        - `issuer: string`

        - `subject: string`

        - `audience: optional array of string`

        - `ip_address: optional string or null`

        - `user_agent: optional string or null`

      - `FederatedActor object`

        An external identity asserted by a trusted provider — a cloud-provider
        gateway or a customer-registered federation issuer — acting without an
        Anthropic-provisioned account or service account.

        - `type: optional "federated_actor"`

          default: federated_actor

        - `provider: Aws or Azure or Gcp or Oidc`

          - `Aws object`

            Asserting party: the AWS account the organization is bound to.

            - `type: optional "aws"`

              default: aws

            - `account_id: string`

            - `signed_principal: string`

              The AWS-signed ARN of the IAM principal that requested the token.

          - `Azure object`

            Asserting party: the Azure subscription the organization is bound to.

            - `type: optional "azure"`

              default: azure

            - `subscription_id: string`

          - `Gcp object`

            Asserting party: the GCP project the organization is bound to.

            - `type: optional "gcp"`

              default: gcp

            - `project_number: string`

          - `Oidc object`

            Asserting party: a customer-registered OIDC federation issuer.

            - `type: optional "oidc"`

              default: oidc

            - `issuer: optional string or null`

              The federation issuer's URL. Null when the presented credential failed verification.

        - `ip_address: optional string or null`

        - `subject: optional string or null`

          The provider's verified identifier for the caller; its form depends on the provider.

        - `user_agent: optional string or null`

      - `AttestedDeviceActor object`

        An attested mobile device authenticated via Apple App Attest.

        - `type: optional "attested_device_actor"`

          default: attested_device_actor

        - `external_client_id: string`

        - `kid_hash: string`

        - `ip_address: optional string or null`

        - `user_agent: optional string or null`

    - `session_id: string`

      The session that was deleted, e.g. "cse_01HX...".

    - `id: optional string`

      Unique identifier for the activity e.g. 'activity_abcd1234'

    - `created_at: optional string`

      When this activity occurred.

      format: date-time

    - `organization_id: optional string or null`

      Organization ID this activity is associated with

    - `organization_uuid: optional string or null`

      Organization UUID where the activity occurred. Null when the activity is not tied to an organization (for example, login and logout events or calls to the Compliance API).

    - `runner_pool_id: optional string or null`

      The self-hosted runner pool the session was on when it was deleted, e.g. "ccpool_01HX...". Null when the session was not on a self-hosted runner pool, when its pool is not known, and on events recorded before this field was introduced.

  - `CcrSessionFeedbackSubmitted object`

    A user sent feedback on a Claude Code session to Anthropic with part of the session's transcript, or with the ID of a model response in it; not every such report produces this activity.

    - `type: optional "ccr_session_feedback_submitted"`

      default: ccr_session_feedback_submitted

    - `actor: APIActor or UserActor or UnauthenticatedUserActor or 9 more`

      - `APIActor object`

        - `type: optional "api_actor"`

          default: api_actor

        - `api_key_id: string`

        - `ip_address: string`

        - `user_agent: string`

      - `UserActor object`

        - `type: optional "user_actor"`

          default: user_actor

        - `email_address: string`

          format: email

        - `ip_address: string`

        - `user_agent: string`

        - `user_id: string`

      - `UnauthenticatedUserActor object`

        - `type: optional "unauthenticated_user_actor"`

          default: unauthenticated_user_actor

        - `ip_address: string`

        - `user_agent: string`

        - `unauthenticated_email_address: optional string or null`

          format: email

      - `AnthropicActor object`

        - `type: optional "anthropic_actor"`

          default: anthropic_actor

        - `email_address: optional string or null`

          format: email

      - `SystemActor object`

        Automated background processing performed by Anthropic systems, acting
        without a user or customer credential.

        - `type: optional "system_actor"`

          default: system_actor

        - `service: optional string or null`

          Name of the automated process that performed the action, when known.

      - `AgentActor object`

        An agent acting under its own identity rather than a user's.

        - `type: optional "agent_actor"`

          default: agent_actor

        - `agent_id: string`

          The agent's ID, such as "cagt_01HX...".

      - `AdminAPIKeyActor object`

        - `type: optional "admin_api_key_actor"`

          default: admin_api_key_actor

        - `admin_api_key_id: string`

        - `ip_address: string`

        - `user_agent: string`

      - `ServiceAccountActor object`

        - `type: optional "service_account_actor"`

          default: service_account_actor

        - `ip_address: string`

        - `service_account_id: string`

        - `user_agent: string`

      - `ScimDirectorySyncActor object`

        - `type: optional "scim_directory_sync_actor"`

          default: scim_directory_sync_actor

        - `directory_id: string`

        - `workos_event_id: string`

        - `idp_connection_type: optional string or null`

      - `FederatedIdentityActor object`

        A federated external workload authenticated via a verified OIDC token.

        Carries the verified issuer, subject, and audience claims from the
        presented JWT.

        - `type: optional "federated_identity_actor"`

          default: federated_identity_actor

        - `issuer: string`

        - `subject: string`

        - `audience: optional array of string`

        - `ip_address: optional string or null`

        - `user_agent: optional string or null`

      - `FederatedActor object`

        An external identity asserted by a trusted provider — a cloud-provider
        gateway or a customer-registered federation issuer — acting without an
        Anthropic-provisioned account or service account.

        - `type: optional "federated_actor"`

          default: federated_actor

        - `provider: Aws or Azure or Gcp or Oidc`

          - `Aws object`

            Asserting party: the AWS account the organization is bound to.

            - `type: optional "aws"`

              default: aws

            - `account_id: string`

            - `signed_principal: string`

              The AWS-signed ARN of the IAM principal that requested the token.

          - `Azure object`

            Asserting party: the Azure subscription the organization is bound to.

            - `type: optional "azure"`

              default: azure

            - `subscription_id: string`

          - `Gcp object`

            Asserting party: the GCP project the organization is bound to.

            - `type: optional "gcp"`

              default: gcp

            - `project_number: string`

          - `Oidc object`

            Asserting party: a customer-registered OIDC federation issuer.

            - `type: optional "oidc"`

              default: oidc

            - `issuer: optional string or null`

              The federation issuer's URL. Null when the presented credential failed verification.

        - `ip_address: optional string or null`

        - `subject: optional string or null`

          The provider's verified identifier for the caller; its form depends on the provider.

        - `user_agent: optional string or null`

      - `AttestedDeviceActor object`

        An attested mobile device authenticated via Apple App Attest.

        - `type: optional "attested_device_actor"`

          default: attested_device_actor

        - `external_client_id: string`

        - `kid_hash: string`

        - `ip_address: optional string or null`

        - `user_agent: optional string or null`

    - `session_id: string`

      The session that the feedback is about, e.g. "cse_01HX...".

    - `id: optional string`

      Unique identifier for the activity e.g. 'activity_abcd1234'

    - `created_at: optional string`

      When this activity occurred.

      format: date-time

    - `organization_id: optional string or null`

      Organization ID this activity is associated with

    - `organization_uuid: optional string or null`

      Organization UUID where the activity occurred. Null when the activity is not tied to an organization (for example, login and logout events or calls to the Compliance API).

  - `CcrSessionFileAdded object`

    A user added a file to a Claude Code session; not every file added to a session produces this activity.

    - `type: optional "ccr_session_file_added"`

      default: ccr_session_file_added

    - `actor: APIActor or UserActor or UnauthenticatedUserActor or 9 more`

      - `APIActor object`

        - `type: optional "api_actor"`

          default: api_actor

        - `api_key_id: string`

        - `ip_address: string`

        - `user_agent: string`

      - `UserActor object`

        - `type: optional "user_actor"`

          default: user_actor

        - `email_address: string`

          format: email

        - `ip_address: string`

        - `user_agent: string`

        - `user_id: string`

      - `UnauthenticatedUserActor object`

        - `type: optional "unauthenticated_user_actor"`

          default: unauthenticated_user_actor

        - `ip_address: string`

        - `user_agent: string`

        - `unauthenticated_email_address: optional string or null`

          format: email

      - `AnthropicActor object`

        - `type: optional "anthropic_actor"`

          default: anthropic_actor

        - `email_address: optional string or null`

          format: email

      - `SystemActor object`

        Automated background processing performed by Anthropic systems, acting
        without a user or customer credential.

        - `type: optional "system_actor"`

          default: system_actor

        - `service: optional string or null`

          Name of the automated process that performed the action, when known.

      - `AgentActor object`

        An agent acting under its own identity rather than a user's.

        - `type: optional "agent_actor"`

          default: agent_actor

        - `agent_id: string`

          The agent's ID, such as "cagt_01HX...".

      - `AdminAPIKeyActor object`

        - `type: optional "admin_api_key_actor"`

          default: admin_api_key_actor

        - `admin_api_key_id: string`

        - `ip_address: string`

        - `user_agent: string`

      - `ServiceAccountActor object`

        - `type: optional "service_account_actor"`

          default: service_account_actor

        - `ip_address: string`

        - `service_account_id: string`

        - `user_agent: string`

      - `ScimDirectorySyncActor object`

        - `type: optional "scim_directory_sync_actor"`

          default: scim_directory_sync_actor

        - `directory_id: string`

        - `workos_event_id: string`

        - `idp_connection_type: optional string or null`

      - `FederatedIdentityActor object`

        A federated external workload authenticated via a verified OIDC token.

        Carries the verified issuer, subject, and audience claims from the
        presented JWT.

        - `type: optional "federated_identity_actor"`

          default: federated_identity_actor

        - `issuer: string`

        - `subject: string`

        - `audience: optional array of string`

        - `ip_address: optional string or null`

        - `user_agent: optional string or null`

      - `FederatedActor object`

        An external identity asserted by a trusted provider — a cloud-provider
        gateway or a customer-registered federation issuer — acting without an
        Anthropic-provisioned account or service account.

        - `type: optional "federated_actor"`

          default: federated_actor

        - `provider: Aws or Azure or Gcp or Oidc`

          - `Aws object`

            Asserting party: the AWS account the organization is bound to.

            - `type: optional "aws"`

              default: aws

            - `account_id: string`

            - `signed_principal: string`

              The AWS-signed ARN of the IAM principal that requested the token.

          - `Azure object`

            Asserting party: the Azure subscription the organization is bound to.

            - `type: optional "azure"`

              default: azure

            - `subscription_id: string`

          - `Gcp object`

            Asserting party: the GCP project the organization is bound to.

            - `type: optional "gcp"`

              default: gcp

            - `project_number: string`

          - `Oidc object`

            Asserting party: a customer-registered OIDC federation issuer.

            - `type: optional "oidc"`

              default: oidc

            - `issuer: optional string or null`

              The federation issuer's URL. Null when the presented credential failed verification.

        - `ip_address: optional string or null`

        - `subject: optional string or null`

          The provider's verified identifier for the caller; its form depends on the provider.

        - `user_agent: optional string or null`

      - `AttestedDeviceActor object`

        An attested mobile device authenticated via Apple App Attest.

        - `type: optional "attested_device_actor"`

          default: attested_device_actor

        - `external_client_id: string`

        - `kid_hash: string`

        - `ip_address: optional string or null`

        - `user_agent: optional string or null`

    - `session_id: string`

      The session that the file was added to, e.g. "cse_01HX...".

    - `id: optional string`

      Unique identifier for the activity e.g. 'activity_abcd1234'

    - `created_at: optional string`

      When this activity occurred.

      format: date-time

    - `file_id: optional string or null`

      The Files API file that was added, e.g. "file_01HX...". The platform_file_uploaded activity for this file carries the same ID. Omitted when the file was not uploaded through the Files API.

    - `organization_id: optional string or null`

      Organization ID this activity is associated with

    - `organization_uuid: optional string or null`

      Organization UUID where the activity occurred. Null when the activity is not tied to an organization (for example, login and logout events or calls to the Compliance API).

    - `size_bytes: optional number or null`

      Size of the file in bytes. Omitted if it is not known.

  - `CcrSessionTagsUpdated object`

    The tags on a Claude Code session were changed: a value was set or changed for some tag keys, or removed for others.

    - `type: optional "ccr_session_tags_updated"`

      default: ccr_session_tags_updated

    - `actor: APIActor or UserActor or UnauthenticatedUserActor or 9 more`

      - `APIActor object`

        - `type: optional "api_actor"`

          default: api_actor

        - `api_key_id: string`

        - `ip_address: string`

        - `user_agent: string`

      - `UserActor object`

        - `type: optional "user_actor"`

          default: user_actor

        - `email_address: string`

          format: email

        - `ip_address: string`

        - `user_agent: string`

        - `user_id: string`

      - `UnauthenticatedUserActor object`

        - `type: optional "unauthenticated_user_actor"`

          default: unauthenticated_user_actor

        - `ip_address: string`

        - `user_agent: string`

        - `unauthenticated_email_address: optional string or null`

          format: email

      - `AnthropicActor object`

        - `type: optional "anthropic_actor"`

          default: anthropic_actor

        - `email_address: optional string or null`

          format: email

      - `SystemActor object`

        Automated background processing performed by Anthropic systems, acting
        without a user or customer credential.

        - `type: optional "system_actor"`

          default: system_actor

        - `service: optional string or null`

          Name of the automated process that performed the action, when known.

      - `AgentActor object`

        An agent acting under its own identity rather than a user's.

        - `type: optional "agent_actor"`

          default: agent_actor

        - `agent_id: string`

          The agent's ID, such as "cagt_01HX...".

      - `AdminAPIKeyActor object`

        - `type: optional "admin_api_key_actor"`

          default: admin_api_key_actor

        - `admin_api_key_id: string`

        - `ip_address: string`

        - `user_agent: string`

      - `ServiceAccountActor object`

        - `type: optional "service_account_actor"`

          default: service_account_actor

        - `ip_address: string`

        - `service_account_id: string`

        - `user_agent: string`

      - `ScimDirectorySyncActor object`

        - `type: optional "scim_directory_sync_actor"`

          default: scim_directory_sync_actor

        - `directory_id: string`

        - `workos_event_id: string`

        - `idp_connection_type: optional string or null`

      - `FederatedIdentityActor object`

        A federated external workload authenticated via a verified OIDC token.

        Carries the verified issuer, subject, and audience claims from the
        presented JWT.

        - `type: optional "federated_identity_actor"`

          default: federated_identity_actor

        - `issuer: string`

        - `subject: string`

        - `audience: optional array of string`

        - `ip_address: optional string or null`

        - `user_agent: optional string or null`

      - `FederatedActor object`

        An external identity asserted by a trusted provider — a cloud-provider
        gateway or a customer-registered federation issuer — acting without an
        Anthropic-provisioned account or service account.

        - `type: optional "federated_actor"`

          default: federated_actor

        - `provider: Aws or Azure or Gcp or Oidc`

          - `Aws object`

            Asserting party: the AWS account the organization is bound to.

            - `type: optional "aws"`

              default: aws

            - `account_id: string`

            - `signed_principal: string`

              The AWS-signed ARN of the IAM principal that requested the token.

          - `Azure object`

            Asserting party: the Azure subscription the organization is bound to.

            - `type: optional "azure"`

              default: azure

            - `subscription_id: string`

          - `Gcp object`

            Asserting party: the GCP project the organization is bound to.

            - `type: optional "gcp"`

              default: gcp

            - `project_number: string`

          - `Oidc object`

            Asserting party: a customer-registered OIDC federation issuer.

            - `type: optional "oidc"`

              default: oidc

            - `issuer: optional string or null`

              The federation issuer's URL. Null when the presented credential failed verification.

        - `ip_address: optional string or null`

        - `subject: optional string or null`

          The provider's verified identifier for the caller; its form depends on the provider.

        - `user_agent: optional string or null`

      - `AttestedDeviceActor object`

        An attested mobile device authenticated via Apple App Attest.

        - `type: optional "attested_device_actor"`

          default: attested_device_actor

        - `external_client_id: string`

        - `kid_hash: string`

        - `ip_address: optional string or null`

        - `user_agent: optional string or null`

    - `session_id: string`

      The session, e.g. "cse_01HX...".

    - `id: optional string`

      Unique identifier for the activity e.g. 'activity_abcd1234'

    - `created_at: optional string`

      When this activity occurred.

      format: date-time

    - `organization_id: optional string or null`

      Organization ID this activity is associated with

    - `organization_uuid: optional string or null`

      Organization UUID where the activity occurred. Null when the activity is not tied to an organization (for example, login and logout events or calls to the Compliance API).

    - `removed_claude_project_tag_key_ids: optional array of string`

      Tagged IDs of the tag keys whose value was removed from the session.

    - `set_claude_project_tag_key_ids: optional array of string`

      Tagged IDs of the tag keys whose value on the session was set or changed.

  - `CcrSessionUpdated object`

    A Claude Code session's settings were updated.

    - `type: optional "ccr_session_updated"`

      default: ccr_session_updated

    - `actor: APIActor or UserActor or UnauthenticatedUserActor or 9 more`

      - `APIActor object`

        - `type: optional "api_actor"`

          default: api_actor

        - `api_key_id: string`

        - `ip_address: string`

        - `user_agent: string`

      - `UserActor object`

        - `type: optional "user_actor"`

          default: user_actor

        - `email_address: string`

          format: email

        - `ip_address: string`

        - `user_agent: string`

        - `user_id: string`

      - `UnauthenticatedUserActor object`

        - `type: optional "unauthenticated_user_actor"`

          default: unauthenticated_user_actor

        - `ip_address: string`

        - `user_agent: string`

        - `unauthenticated_email_address: optional string or null`

          format: email

      - `AnthropicActor object`

        - `type: optional "anthropic_actor"`

          default: anthropic_actor

        - `email_address: optional string or null`

          format: email

      - `SystemActor object`

        Automated background processing performed by Anthropic systems, acting
        without a user or customer credential.

        - `type: optional "system_actor"`

          default: system_actor

        - `service: optional string or null`

          Name of the automated process that performed the action, when known.

      - `AgentActor object`

        An agent acting under its own identity rather than a user's.

        - `type: optional "agent_actor"`

          default: agent_actor

        - `agent_id: string`

          The agent's ID, such as "cagt_01HX...".

      - `AdminAPIKeyActor object`

        - `type: optional "admin_api_key_actor"`

          default: admin_api_key_actor

        - `admin_api_key_id: string`

        - `ip_address: string`

        - `user_agent: string`

      - `ServiceAccountActor object`

        - `type: optional "service_account_actor"`

          default: service_account_actor

        - `ip_address: string`

        - `service_account_id: string`

        - `user_agent: string`

      - `ScimDirectorySyncActor object`

        - `type: optional "scim_directory_sync_actor"`

          default: scim_directory_sync_actor

        - `directory_id: string`

        - `workos_event_id: string`

        - `idp_connection_type: optional string or null`

      - `FederatedIdentityActor object`

        A federated external workload authenticated via a verified OIDC token.

        Carries the verified issuer, subject, and audience claims from the
        presented JWT.

        - `type: optional "federated_identity_actor"`

          default: federated_identity_actor

        - `issuer: string`

        - `subject: string`

        - `audience: optional array of string`

        - `ip_address: optional string or null`

        - `user_agent: optional string or null`

      - `FederatedActor object`

        An external identity asserted by a trusted provider — a cloud-provider
        gateway or a customer-registered federation issuer — acting without an
        Anthropic-provisioned account or service account.

        - `type: optional "federated_actor"`

          default: federated_actor

        - `provider: Aws or Azure or Gcp or Oidc`

          - `Aws object`

            Asserting party: the AWS account the organization is bound to.

            - `type: optional "aws"`

              default: aws

            - `account_id: string`

            - `signed_principal: string`

              The AWS-signed ARN of the IAM principal that requested the token.

          - `Azure object`

            Asserting party: the Azure subscription the organization is bound to.

            - `type: optional "azure"`

              default: azure

            - `subscription_id: string`

          - `Gcp object`

            Asserting party: the GCP project the organization is bound to.

            - `type: optional "gcp"`

              default: gcp

            - `project_number: string`

          - `Oidc object`

            Asserting party: a customer-registered OIDC federation issuer.

            - `type: optional "oidc"`

              default: oidc

            - `issuer: optional string or null`

              The federation issuer's URL. Null when the presented credential failed verification.

        - `ip_address: optional string or null`

        - `subject: optional string or null`

          The provider's verified identifier for the caller; its form depends on the provider.

        - `user_agent: optional string or null`

      - `AttestedDeviceActor object`

        An attested mobile device authenticated via Apple App Attest.

        - `type: optional "attested_device_actor"`

          default: attested_device_actor

        - `external_client_id: string`

        - `kid_hash: string`

        - `ip_address: optional string or null`

        - `user_agent: optional string or null`

    - `session_id: string`

      The session that was updated, e.g. "cse_01HX...".

    - `id: optional string`

      Unique identifier for the activity e.g. 'activity_abcd1234'

    - `created_at: optional string`

      When this activity occurred.

      format: date-time

    - `organization_id: optional string or null`

      Organization ID this activity is associated with

    - `organization_uuid: optional string or null`

      Organization UUID where the activity occurred. Null when the activity is not tied to an organization (for example, login and logout events or calls to the Compliance API).

    - `runner_pool_id: optional string or null`

      The self-hosted runner pool the session was on when it was updated, e.g. "ccpool_01HX...". Null when the session was not on a self-hosted runner pool, when its pool is not known, and on events recorded before this field was introduced.

    - `updated_fields: optional array of string`

      Names of the fields included in the update, e.g. "add_tags", "remove_tags".

  - `CcrSlackChannelJoined object`

    Claude's Slack app joined a public Slack channel at an organization administrator's request.

    - `type: optional "ccr_slack_channel_joined"`

      default: ccr_slack_channel_joined

    - `actor: APIActor or UserActor or UnauthenticatedUserActor or 9 more`

      - `APIActor object`

        - `type: optional "api_actor"`

          default: api_actor

        - `api_key_id: string`

        - `ip_address: string`

        - `user_agent: string`

      - `UserActor object`

        - `type: optional "user_actor"`

          default: user_actor

        - `email_address: string`

          format: email

        - `ip_address: string`

        - `user_agent: string`

        - `user_id: string`

      - `UnauthenticatedUserActor object`

        - `type: optional "unauthenticated_user_actor"`

          default: unauthenticated_user_actor

        - `ip_address: string`

        - `user_agent: string`

        - `unauthenticated_email_address: optional string or null`

          format: email

      - `AnthropicActor object`

        - `type: optional "anthropic_actor"`

          default: anthropic_actor

        - `email_address: optional string or null`

          format: email

      - `SystemActor object`

        Automated background processing performed by Anthropic systems, acting
        without a user or customer credential.

        - `type: optional "system_actor"`

          default: system_actor

        - `service: optional string or null`

          Name of the automated process that performed the action, when known.

      - `AgentActor object`

        An agent acting under its own identity rather than a user's.

        - `type: optional "agent_actor"`

          default: agent_actor

        - `agent_id: string`

          The agent's ID, such as "cagt_01HX...".

      - `AdminAPIKeyActor object`

        - `type: optional "admin_api_key_actor"`

          default: admin_api_key_actor

        - `admin_api_key_id: string`

        - `ip_address: string`

        - `user_agent: string`

      - `ServiceAccountActor object`

        - `type: optional "service_account_actor"`

          default: service_account_actor

        - `ip_address: string`

        - `service_account_id: string`

        - `user_agent: string`

      - `ScimDirectorySyncActor object`

        - `type: optional "scim_directory_sync_actor"`

          default: scim_directory_sync_actor

        - `directory_id: string`

        - `workos_event_id: string`

        - `idp_connection_type: optional string or null`

      - `FederatedIdentityActor object`

        A federated external workload authenticated via a verified OIDC token.

        Carries the verified issuer, subject, and audience claims from the
        presented JWT.

        - `type: optional "federated_identity_actor"`

          default: federated_identity_actor

        - `issuer: string`

        - `subject: string`

        - `audience: optional array of string`

        - `ip_address: optional string or null`

        - `user_agent: optional string or null`

      - `FederatedActor object`

        An external identity asserted by a trusted provider — a cloud-provider
        gateway or a customer-registered federation issuer — acting without an
        Anthropic-provisioned account or service account.

        - `type: optional "federated_actor"`

          default: federated_actor

        - `provider: Aws or Azure or Gcp or Oidc`

          - `Aws object`

            Asserting party: the AWS account the organization is bound to.

            - `type: optional "aws"`

              default: aws

            - `account_id: string`

            - `signed_principal: string`

              The AWS-signed ARN of the IAM principal that requested the token.

          - `Azure object`

            Asserting party: the Azure subscription the organization is bound to.

            - `type: optional "azure"`

              default: azure

            - `subscription_id: string`

          - `Gcp object`

            Asserting party: the GCP project the organization is bound to.

            - `type: optional "gcp"`

              default: gcp

            - `project_number: string`

          - `Oidc object`

            Asserting party: a customer-registered OIDC federation issuer.

            - `type: optional "oidc"`

              default: oidc

            - `issuer: optional string or null`

              The federation issuer's URL. Null when the presented credential failed verification.

        - `ip_address: optional string or null`

        - `subject: optional string or null`

          The provider's verified identifier for the caller; its form depends on the provider.

        - `user_agent: optional string or null`

      - `AttestedDeviceActor object`

        An attested mobile device authenticated via Apple App Attest.

        - `type: optional "attested_device_actor"`

          default: attested_device_actor

        - `external_client_id: string`

        - `kid_hash: string`

        - `ip_address: optional string or null`

        - `user_agent: optional string or null`

    - `slack_channel_id: string`

      The Slack channel the app joined, e.g. "C01ABC...".

    - `slack_team_id: string`

      The Slack workspace containing the channel, e.g. "T01ABC...".

    - `id: optional string`

      Unique identifier for the activity e.g. 'activity_abcd1234'

    - `created_at: optional string`

      When this activity occurred.

      format: date-time

    - `organization_id: optional string or null`

      Organization ID this activity is associated with

    - `organization_uuid: optional string or null`

      Organization UUID where the activity occurred. Null when the activity is not tied to an organization (for example, login and logout events or calls to the Compliance API).

  - `ClaudeChatSettingsUpdated object`

    User updated the settings for a conversation.

    - `type: optional "claude_chat_settings_updated"`

      default: claude_chat_settings_updated

    - `actor: APIActor or UserActor or UnauthenticatedUserActor or 9 more`

      - `APIActor object`

        - `type: optional "api_actor"`

          default: api_actor

        - `api_key_id: string`

        - `ip_address: string`

        - `user_agent: string`

      - `UserActor object`

        - `type: optional "user_actor"`

          default: user_actor

        - `email_address: string`

          format: email

        - `ip_address: string`

        - `user_agent: string`

        - `user_id: string`

      - `UnauthenticatedUserActor object`

        - `type: optional "unauthenticated_user_actor"`

          default: unauthenticated_user_actor

        - `ip_address: string`

        - `user_agent: string`

        - `unauthenticated_email_address: optional string or null`

          format: email

      - `AnthropicActor object`

        - `type: optional "anthropic_actor"`

          default: anthropic_actor

        - `email_address: optional string or null`

          format: email

      - `SystemActor object`

        Automated background processing performed by Anthropic systems, acting
        without a user or customer credential.

        - `type: optional "system_actor"`

          default: system_actor

        - `service: optional string or null`

          Name of the automated process that performed the action, when known.

      - `AgentActor object`

        An agent acting under its own identity rather than a user's.

        - `type: optional "agent_actor"`

          default: agent_actor

        - `agent_id: string`

          The agent's ID, such as "cagt_01HX...".

      - `AdminAPIKeyActor object`

        - `type: optional "admin_api_key_actor"`

          default: admin_api_key_actor

        - `admin_api_key_id: string`

        - `ip_address: string`

        - `user_agent: string`

      - `ServiceAccountActor object`

        - `type: optional "service_account_actor"`

          default: service_account_actor

        - `ip_address: string`

        - `service_account_id: string`

        - `user_agent: string`

      - `ScimDirectorySyncActor object`

        - `type: optional "scim_directory_sync_actor"`

          default: scim_directory_sync_actor

        - `directory_id: string`

        - `workos_event_id: string`

        - `idp_connection_type: optional string or null`

      - `FederatedIdentityActor object`

        A federated external workload authenticated via a verified OIDC token.

        Carries the verified issuer, subject, and audience claims from the
        presented JWT.

        - `type: optional "federated_identity_actor"`

          default: federated_identity_actor

        - `issuer: string`

        - `subject: string`

        - `audience: optional array of string`

        - `ip_address: optional string or null`

        - `user_agent: optional string or null`

      - `FederatedActor object`

        An external identity asserted by a trusted provider — a cloud-provider
        gateway or a customer-registered federation issuer — acting without an
        Anthropic-provisioned account or service account.

        - `type: optional "federated_actor"`

          default: federated_actor

        - `provider: Aws or Azure or Gcp or Oidc`

          - `Aws object`

            Asserting party: the AWS account the organization is bound to.

            - `type: optional "aws"`

              default: aws

            - `account_id: string`

            - `signed_principal: string`

              The AWS-signed ARN of the IAM principal that requested the token.

          - `Azure object`

            Asserting party: the Azure subscription the organization is bound to.

            - `type: optional "azure"`

              default: azure

            - `subscription_id: string`

          - `Gcp object`

            Asserting party: the GCP project the organization is bound to.

            - `type: optional "gcp"`

              default: gcp

            - `project_number: string`

          - `Oidc object`

            Asserting party: a customer-registered OIDC federation issuer.

            - `type: optional "oidc"`

              default: oidc

            - `issuer: optional string or null`

              The federation issuer's URL. Null when the presented credential failed verification.

        - `ip_address: optional string or null`

        - `subject: optional string or null`

          The provider's verified identifier for the caller; its form depends on the provider.

        - `user_agent: optional string or null`

      - `AttestedDeviceActor object`

        An attested mobile device authenticated via Apple App Attest.

        - `type: optional "attested_device_actor"`

          default: attested_device_actor

        - `external_client_id: string`

        - `kid_hash: string`

        - `ip_address: optional string or null`

        - `user_agent: optional string or null`

    - `claude_chat_id: string`

      Tagged ID of the conversation whose settings were updated, e.g. "claude_chat_01HX...".

    - `id: optional string`

      Unique identifier for the activity e.g. 'activity_abcd1234'

    - `claude_project_id: optional string or null`

      Project ID this chat belongs to, if any

    - `created_at: optional string`

      When this activity occurred.

      format: date-time

    - `organization_id: optional string or null`

      Organization ID this activity is associated with

    - `organization_uuid: optional string or null`

      Organization UUID where the activity occurred. Null when the activity is not tied to an organization (for example, login and logout events or calls to the Compliance API).

  - `ClaudeChatSnapshotCreated object`

    User created/shared a chat snapshot.

    - `type: optional "claude_chat_snapshot_created"`

      default: claude_chat_snapshot_created

    - `actor: APIActor or UserActor or UnauthenticatedUserActor or 9 more`

      - `APIActor object`

        - `type: optional "api_actor"`

          default: api_actor

        - `api_key_id: string`

        - `ip_address: string`

        - `user_agent: string`

      - `UserActor object`

        - `type: optional "user_actor"`

          default: user_actor

        - `email_address: string`

          format: email

        - `ip_address: string`

        - `user_agent: string`

        - `user_id: string`

      - `UnauthenticatedUserActor object`

        - `type: optional "unauthenticated_user_actor"`

          default: unauthenticated_user_actor

        - `ip_address: string`

        - `user_agent: string`

        - `unauthenticated_email_address: optional string or null`

          format: email

      - `AnthropicActor object`

        - `type: optional "anthropic_actor"`

          default: anthropic_actor

        - `email_address: optional string or null`

          format: email

      - `SystemActor object`

        Automated background processing performed by Anthropic systems, acting
        without a user or customer credential.

        - `type: optional "system_actor"`

          default: system_actor

        - `service: optional string or null`

          Name of the automated process that performed the action, when known.

      - `AgentActor object`

        An agent acting under its own identity rather than a user's.

        - `type: optional "agent_actor"`

          default: agent_actor

        - `agent_id: string`

          The agent's ID, such as "cagt_01HX...".

      - `AdminAPIKeyActor object`

        - `type: optional "admin_api_key_actor"`

          default: admin_api_key_actor

        - `admin_api_key_id: string`

        - `ip_address: string`

        - `user_agent: string`

      - `ServiceAccountActor object`

        - `type: optional "service_account_actor"`

          default: service_account_actor

        - `ip_address: string`

        - `service_account_id: string`

        - `user_agent: string`

      - `ScimDirectorySyncActor object`

        - `type: optional "scim_directory_sync_actor"`

          default: scim_directory_sync_actor

        - `directory_id: string`

        - `workos_event_id: string`

        - `idp_connection_type: optional string or null`

      - `FederatedIdentityActor object`

        A federated external workload authenticated via a verified OIDC token.

        Carries the verified issuer, subject, and audience claims from the
        presented JWT.

        - `type: optional "federated_identity_actor"`

          default: federated_identity_actor

        - `issuer: string`

        - `subject: string`

        - `audience: optional array of string`

        - `ip_address: optional string or null`

        - `user_agent: optional string or null`

      - `FederatedActor object`

        An external identity asserted by a trusted provider — a cloud-provider
        gateway or a customer-registered federation issuer — acting without an
        Anthropic-provisioned account or service account.

        - `type: optional "federated_actor"`

          default: federated_actor

        - `provider: Aws or Azure or Gcp or Oidc`

          - `Aws object`

            Asserting party: the AWS account the organization is bound to.

            - `type: optional "aws"`

              default: aws

            - `account_id: string`

            - `signed_principal: string`

              The AWS-signed ARN of the IAM principal that requested the token.

          - `Azure object`

            Asserting party: the Azure subscription the organization is bound to.

            - `type: optional "azure"`

              default: azure

            - `subscription_id: string`

          - `Gcp object`

            Asserting party: the GCP project the organization is bound to.

            - `type: optional "gcp"`

              default: gcp

            - `project_number: string`

          - `Oidc object`

            Asserting party: a customer-registered OIDC federation issuer.

            - `type: optional "oidc"`

              default: oidc

            - `issuer: optional string or null`

              The federation issuer's URL. Null when the presented credential failed verification.

        - `ip_address: optional string or null`

        - `subject: optional string or null`

          The provider's verified identifier for the caller; its form depends on the provider.

        - `user_agent: optional string or null`

      - `AttestedDeviceActor object`

        An attested mobile device authenticated via Apple App Attest.

        - `type: optional "attested_device_actor"`

          default: attested_device_actor

        - `external_client_id: string`

        - `kid_hash: string`

        - `ip_address: optional string or null`

        - `user_agent: optional string or null`

    - `claude_chat_id: string`

    - `claude_chat_snapshot_id: string`

    - `id: optional string`

      Unique identifier for the activity e.g. 'activity_abcd1234'

    - `created_at: optional string`

      When this activity occurred.

      format: date-time

    - `organization_id: optional string or null`

      Organization ID this activity is associated with

    - `organization_uuid: optional string or null`

      Organization UUID where the activity occurred. Null when the activity is not tied to an organization (for example, login and logout events or calls to the Compliance API).

  - `ClaudeChatSnapshotDeleted object`

    User deleted/unshared a chat snapshot.

    - `type: optional "claude_chat_snapshot_deleted"`

      default: claude_chat_snapshot_deleted

    - `actor: APIActor or UserActor or UnauthenticatedUserActor or 9 more`

      - `APIActor object`

        - `type: optional "api_actor"`

          default: api_actor

        - `api_key_id: string`

        - `ip_address: string`

        - `user_agent: string`

      - `UserActor object`

        - `type: optional "user_actor"`

          default: user_actor

        - `email_address: string`

          format: email

        - `ip_address: string`

        - `user_agent: string`

        - `user_id: string`

      - `UnauthenticatedUserActor object`

        - `type: optional "unauthenticated_user_actor"`

          default: unauthenticated_user_actor

        - `ip_address: string`

        - `user_agent: string`

        - `unauthenticated_email_address: optional string or null`

          format: email

      - `AnthropicActor object`

        - `type: optional "anthropic_actor"`

          default: anthropic_actor

        - `email_address: optional string or null`

          format: email

      - `SystemActor object`

        Automated background processing performed by Anthropic systems, acting
        without a user or customer credential.

        - `type: optional "system_actor"`

          default: system_actor

        - `service: optional string or null`

          Name of the automated process that performed the action, when known.

      - `AgentActor object`

        An agent acting under its own identity rather than a user's.

        - `type: optional "agent_actor"`

          default: agent_actor

        - `agent_id: string`

          The agent's ID, such as "cagt_01HX...".

      - `AdminAPIKeyActor object`

        - `type: optional "admin_api_key_actor"`

          default: admin_api_key_actor

        - `admin_api_key_id: string`

        - `ip_address: string`

        - `user_agent: string`

      - `ServiceAccountActor object`

        - `type: optional "service_account_actor"`

          default: service_account_actor

        - `ip_address: string`

        - `service_account_id: string`

        - `user_agent: string`

      - `ScimDirectorySyncActor object`

        - `type: optional "scim_directory_sync_actor"`

          default: scim_directory_sync_actor

        - `directory_id: string`

        - `workos_event_id: string`

        - `idp_connection_type: optional string or null`

      - `FederatedIdentityActor object`

        A federated external workload authenticated via a verified OIDC token.

        Carries the verified issuer, subject, and audience claims from the
        presented JWT.

        - `type: optional "federated_identity_actor"`

          default: federated_identity_actor

        - `issuer: string`

        - `subject: string`

        - `audience: optional array of string`

        - `ip_address: optional string or null`

        - `user_agent: optional string or null`

      - `FederatedActor object`

        An external identity asserted by a trusted provider — a cloud-provider
        gateway or a customer-registered federation issuer — acting without an
        Anthropic-provisioned account or service account.

        - `type: optional "federated_actor"`

          default: federated_actor

        - `provider: Aws or Azure or Gcp or Oidc`

          - `Aws object`

            Asserting party: the AWS account the organization is bound to.

            - `type: optional "aws"`

              default: aws

            - `account_id: string`

            - `signed_principal: string`

              The AWS-signed ARN of the IAM principal that requested the token.

          - `Azure object`

            Asserting party: the Azure subscription the organization is bound to.

            - `type: optional "azure"`

              default: azure

            - `subscription_id: string`

          - `Gcp object`

            Asserting party: the GCP project the organization is bound to.

            - `type: optional "gcp"`

              default: gcp

            - `project_number: string`

          - `Oidc object`

            Asserting party: a customer-registered OIDC federation issuer.

            - `type: optional "oidc"`

              default: oidc

            - `issuer: optional string or null`

              The federation issuer's URL. Null when the presented credential failed verification.

        - `ip_address: optional string or null`

        - `subject: optional string or null`

          The provider's verified identifier for the caller; its form depends on the provider.

        - `user_agent: optional string or null`

      - `AttestedDeviceActor object`

        An attested mobile device authenticated via Apple App Attest.

        - `type: optional "attested_device_actor"`

          default: attested_device_actor

        - `external_client_id: string`

        - `kid_hash: string`

        - `ip_address: optional string or null`

        - `user_agent: optional string or null`

    - `claude_chat_snapshot_id: string`

    - `id: optional string`

      Unique identifier for the activity e.g. 'activity_abcd1234'

    - `claude_chat_id: optional string or null`

    - `created_at: optional string`

      When this activity occurred.

      format: date-time

    - `organization_id: optional string or null`

      Organization ID this activity is associated with

    - `organization_uuid: optional string or null`

      Organization UUID where the activity occurred. Null when the activity is not tied to an organization (for example, login and logout events or calls to the Compliance API).

  - `ClaudeChatSnapshotViewed object`

    User viewed a chat snapshot (authenticated or public/unauthenticated).

    - `type: optional "claude_chat_snapshot_viewed"`

      default: claude_chat_snapshot_viewed

    - `actor: APIActor or UserActor or UnauthenticatedUserActor or 9 more`

      - `APIActor object`

        - `type: optional "api_actor"`

          default: api_actor

        - `api_key_id: string`

        - `ip_address: string`

        - `user_agent: string`

      - `UserActor object`

        - `type: optional "user_actor"`

          default: user_actor

        - `email_address: string`

          format: email

        - `ip_address: string`

        - `user_agent: string`

        - `user_id: string`

      - `UnauthenticatedUserActor object`

        - `type: optional "unauthenticated_user_actor"`

          default: unauthenticated_user_actor

        - `ip_address: string`

        - `user_agent: string`

        - `unauthenticated_email_address: optional string or null`

          format: email

      - `AnthropicActor object`

        - `type: optional "anthropic_actor"`

          default: anthropic_actor

        - `email_address: optional string or null`

          format: email

      - `SystemActor object`

        Automated background processing performed by Anthropic systems, acting
        without a user or customer credential.

        - `type: optional "system_actor"`

          default: system_actor

        - `service: optional string or null`

          Name of the automated process that performed the action, when known.

      - `AgentActor object`

        An agent acting under its own identity rather than a user's.

        - `type: optional "agent_actor"`

          default: agent_actor

        - `agent_id: string`

          The agent's ID, such as "cagt_01HX...".

      - `AdminAPIKeyActor object`

        - `type: optional "admin_api_key_actor"`

          default: admin_api_key_actor

        - `admin_api_key_id: string`

        - `ip_address: string`

        - `user_agent: string`

      - `ServiceAccountActor object`

        - `type: optional "service_account_actor"`

          default: service_account_actor

        - `ip_address: string`

        - `service_account_id: string`

        - `user_agent: string`

      - `ScimDirectorySyncActor object`

        - `type: optional "scim_directory_sync_actor"`

          default: scim_directory_sync_actor

        - `directory_id: string`

        - `workos_event_id: string`

        - `idp_connection_type: optional string or null`

      - `FederatedIdentityActor object`

        A federated external workload authenticated via a verified OIDC token.

        Carries the verified issuer, subject, and audience claims from the
        presented JWT.

        - `type: optional "federated_identity_actor"`

          default: federated_identity_actor

        - `issuer: string`

        - `subject: string`

        - `audience: optional array of string`

        - `ip_address: optional string or null`

        - `user_agent: optional string or null`

      - `FederatedActor object`

        An external identity asserted by a trusted provider — a cloud-provider
        gateway or a customer-registered federation issuer — acting without an
        Anthropic-provisioned account or service account.

        - `type: optional "federated_actor"`

          default: federated_actor

        - `provider: Aws or Azure or Gcp or Oidc`

          - `Aws object`

            Asserting party: the AWS account the organization is bound to.

            - `type: optional "aws"`

              default: aws

            - `account_id: string`

            - `signed_principal: string`

              The AWS-signed ARN of the IAM principal that requested the token.

          - `Azure object`

            Asserting party: the Azure subscription the organization is bound to.

            - `type: optional "azure"`

              default: azure

            - `subscription_id: string`

          - `Gcp object`

            Asserting party: the GCP project the organization is bound to.

            - `type: optional "gcp"`

              default: gcp

            - `project_number: string`

          - `Oidc object`

            Asserting party: a customer-registered OIDC federation issuer.

            - `type: optional "oidc"`

              default: oidc

            - `issuer: optional string or null`

              The federation issuer's URL. Null when the presented credential failed verification.

        - `ip_address: optional string or null`

        - `subject: optional string or null`

          The provider's verified identifier for the caller; its form depends on the provider.

        - `user_agent: optional string or null`

      - `AttestedDeviceActor object`

        An attested mobile device authenticated via Apple App Attest.

        - `type: optional "attested_device_actor"`

          default: attested_device_actor

        - `external_client_id: string`

        - `kid_hash: string`

        - `ip_address: optional string or null`

        - `user_agent: optional string or null`

    - `claude_chat_snapshot_id: string`

    - `id: optional string`

      Unique identifier for the activity e.g. 'activity_abcd1234'

    - `claude_chat_id: optional string or null`

    - `created_at: optional string`

      When this activity occurred.

      format: date-time

    - `organization_id: optional string or null`

      Organization ID this activity is associated with

    - `organization_uuid: optional string or null`

      Organization UUID where the activity occurred. Null when the activity is not tied to an organization (for example, login and logout events or calls to the Compliance API).

  - `ClaudeArtifactConnectorShareCreated object`

    A member turned on Live sharing for one of their connectors on an artifact. The calls they approved run with their access when other people view the artifact, as the organization's sharing settings allow. Results can be saved in the artifact.

    - `type: optional "claude_artifact_connector_share_created"`

      default: claude_artifact_connector_share_created

    - `action: "created" or "replaced" or "unspecified"`

      Whether this share was new (`created`) or took the place of the member's earlier share of this connector on this artifact, with a new set of approved calls (`replaced`). Values may be added over time; treat an unrecognized value as `created`. `unspecified` is never emitted.

      - `"created"`

      - `"replaced"`

      - `"unspecified"`

    - `actor: APIActor or UserActor or UnauthenticatedUserActor or 9 more`

      - `APIActor object`

        - `type: optional "api_actor"`

          default: api_actor

        - `api_key_id: string`

        - `ip_address: string`

        - `user_agent: string`

      - `UserActor object`

        - `type: optional "user_actor"`

          default: user_actor

        - `email_address: string`

          format: email

        - `ip_address: string`

        - `user_agent: string`

        - `user_id: string`

      - `UnauthenticatedUserActor object`

        - `type: optional "unauthenticated_user_actor"`

          default: unauthenticated_user_actor

        - `ip_address: string`

        - `user_agent: string`

        - `unauthenticated_email_address: optional string or null`

          format: email

      - `AnthropicActor object`

        - `type: optional "anthropic_actor"`

          default: anthropic_actor

        - `email_address: optional string or null`

          format: email

      - `SystemActor object`

        Automated background processing performed by Anthropic systems, acting
        without a user or customer credential.

        - `type: optional "system_actor"`

          default: system_actor

        - `service: optional string or null`

          Name of the automated process that performed the action, when known.

      - `AgentActor object`

        An agent acting under its own identity rather than a user's.

        - `type: optional "agent_actor"`

          default: agent_actor

        - `agent_id: string`

          The agent's ID, such as "cagt_01HX...".

      - `AdminAPIKeyActor object`

        - `type: optional "admin_api_key_actor"`

          default: admin_api_key_actor

        - `admin_api_key_id: string`

        - `ip_address: string`

        - `user_agent: string`

      - `ServiceAccountActor object`

        - `type: optional "service_account_actor"`

          default: service_account_actor

        - `ip_address: string`

        - `service_account_id: string`

        - `user_agent: string`

      - `ScimDirectorySyncActor object`

        - `type: optional "scim_directory_sync_actor"`

          default: scim_directory_sync_actor

        - `directory_id: string`

        - `workos_event_id: string`

        - `idp_connection_type: optional string or null`

      - `FederatedIdentityActor object`

        A federated external workload authenticated via a verified OIDC token.

        Carries the verified issuer, subject, and audience claims from the
        presented JWT.

        - `type: optional "federated_identity_actor"`

          default: federated_identity_actor

        - `issuer: string`

        - `subject: string`

        - `audience: optional array of string`

        - `ip_address: optional string or null`

        - `user_agent: optional string or null`

      - `FederatedActor object`

        An external identity asserted by a trusted provider — a cloud-provider
        gateway or a customer-registered federation issuer — acting without an
        Anthropic-provisioned account or service account.

        - `type: optional "federated_actor"`

          default: federated_actor

        - `provider: Aws or Azure or Gcp or Oidc`

          - `Aws object`

            Asserting party: the AWS account the organization is bound to.

            - `type: optional "aws"`

              default: aws

            - `account_id: string`

            - `signed_principal: string`

              The AWS-signed ARN of the IAM principal that requested the token.

          - `Azure object`

            Asserting party: the Azure subscription the organization is bound to.

            - `type: optional "azure"`

              default: azure

            - `subscription_id: string`

          - `Gcp object`

            Asserting party: the GCP project the organization is bound to.

            - `type: optional "gcp"`

              default: gcp

            - `project_number: string`

          - `Oidc object`

            Asserting party: a customer-registered OIDC federation issuer.

            - `type: optional "oidc"`

              default: oidc

            - `issuer: optional string or null`

              The federation issuer's URL. Null when the presented credential failed verification.

        - `ip_address: optional string or null`

        - `subject: optional string or null`

          The provider's verified identifier for the caller; its form depends on the provider.

        - `user_agent: optional string or null`

      - `AttestedDeviceActor object`

        An attested mobile device authenticated via Apple App Attest.

        - `type: optional "attested_device_actor"`

          default: attested_device_actor

        - `external_client_id: string`

        - `kid_hash: string`

        - `ip_address: optional string or null`

        - `user_agent: optional string or null`

    - `approved_call_count: number`

      The number of distinct connector calls the member approved in this share; the calls themselves are not part of this record.

    - `claude_artifact_id: string`

      Tagged ID of the artifact the connector was shared on.

    - `mcp_server_id: string`

      Tagged ID of the member's connector (MCP server) that was shared.

    - `id: optional string`

      Unique identifier for the activity e.g. 'activity_abcd1234'

    - `created_at: optional string`

      When this activity occurred.

      format: date-time

    - `organization_id: optional string or null`

      Organization ID this activity is associated with

    - `organization_uuid: optional string or null`

      Organization UUID where the activity occurred. Null when the activity is not tied to an organization (for example, login and logout events or calls to the Compliance API).

  - `ClaudeArtifactConnectorShareRevoked object`

    A member's share of a connector (MCP server) on an artifact was revoked, so the artifact no longer runs that connector's calls with the member's access; the actor is whoever revoked it, or the system when the sharing member was found to have view access only. A share can also stop working, for a time or for good, with no such record: for example when the artifact is deleted (see claude_published_artifact_deleted), when the member removes the connector or their account is removed, when the sharing member has not opened the artifact for a long time, when the sharing member no longer has direct access to the artifact, or when an administrator turns Live sharing off.

    - `type: optional "claude_artifact_connector_share_revoked"`

      default: claude_artifact_connector_share_revoked

    - `actor: APIActor or UserActor or UnauthenticatedUserActor or 9 more`

      - `APIActor object`

        - `type: optional "api_actor"`

          default: api_actor

        - `api_key_id: string`

        - `ip_address: string`

        - `user_agent: string`

      - `UserActor object`

        - `type: optional "user_actor"`

          default: user_actor

        - `email_address: string`

          format: email

        - `ip_address: string`

        - `user_agent: string`

        - `user_id: string`

      - `UnauthenticatedUserActor object`

        - `type: optional "unauthenticated_user_actor"`

          default: unauthenticated_user_actor

        - `ip_address: string`

        - `user_agent: string`

        - `unauthenticated_email_address: optional string or null`

          format: email

      - `AnthropicActor object`

        - `type: optional "anthropic_actor"`

          default: anthropic_actor

        - `email_address: optional string or null`

          format: email

      - `SystemActor object`

        Automated background processing performed by Anthropic systems, acting
        without a user or customer credential.

        - `type: optional "system_actor"`

          default: system_actor

        - `service: optional string or null`

          Name of the automated process that performed the action, when known.

      - `AgentActor object`

        An agent acting under its own identity rather than a user's.

        - `type: optional "agent_actor"`

          default: agent_actor

        - `agent_id: string`

          The agent's ID, such as "cagt_01HX...".

      - `AdminAPIKeyActor object`

        - `type: optional "admin_api_key_actor"`

          default: admin_api_key_actor

        - `admin_api_key_id: string`

        - `ip_address: string`

        - `user_agent: string`

      - `ServiceAccountActor object`

        - `type: optional "service_account_actor"`

          default: service_account_actor

        - `ip_address: string`

        - `service_account_id: string`

        - `user_agent: string`

      - `ScimDirectorySyncActor object`

        - `type: optional "scim_directory_sync_actor"`

          default: scim_directory_sync_actor

        - `directory_id: string`

        - `workos_event_id: string`

        - `idp_connection_type: optional string or null`

      - `FederatedIdentityActor object`

        A federated external workload authenticated via a verified OIDC token.

        Carries the verified issuer, subject, and audience claims from the
        presented JWT.

        - `type: optional "federated_identity_actor"`

          default: federated_identity_actor

        - `issuer: string`

        - `subject: string`

        - `audience: optional array of string`

        - `ip_address: optional string or null`

        - `user_agent: optional string or null`

      - `FederatedActor object`

        An external identity asserted by a trusted provider — a cloud-provider
        gateway or a customer-registered federation issuer — acting without an
        Anthropic-provisioned account or service account.

        - `type: optional "federated_actor"`

          default: federated_actor

        - `provider: Aws or Azure or Gcp or Oidc`

          - `Aws object`

            Asserting party: the AWS account the organization is bound to.

            - `type: optional "aws"`

              default: aws

            - `account_id: string`

            - `signed_principal: string`

              The AWS-signed ARN of the IAM principal that requested the token.

          - `Azure object`

            Asserting party: the Azure subscription the organization is bound to.

            - `type: optional "azure"`

              default: azure

            - `subscription_id: string`

          - `Gcp object`

            Asserting party: the GCP project the organization is bound to.

            - `type: optional "gcp"`

              default: gcp

            - `project_number: string`

          - `Oidc object`

            Asserting party: a customer-registered OIDC federation issuer.

            - `type: optional "oidc"`

              default: oidc

            - `issuer: optional string or null`

              The federation issuer's URL. Null when the presented credential failed verification.

        - `ip_address: optional string or null`

        - `subject: optional string or null`

          The provider's verified identifier for the caller; its form depends on the provider.

        - `user_agent: optional string or null`

      - `AttestedDeviceActor object`

        An attested mobile device authenticated via Apple App Attest.

        - `type: optional "attested_device_actor"`

          default: attested_device_actor

        - `external_client_id: string`

        - `kid_hash: string`

        - `ip_address: optional string or null`

        - `user_agent: optional string or null`

    - `claude_artifact_id: string`

      Tagged ID of the artifact the connector had been shared on.

    - `mcp_server_id: string`

      Tagged ID of the connector (MCP server) whose share was revoked.

    - `reason: "replaced" or "sharer_lost_edit_access" or "unspecified" or "withdrawn"`

      Why the share was revoked: `withdrawn` (someone who could edit the artifact, or the sharing member, withdrew it), `replaced` (a newer share of a connector of the same name on this artifact took its place, from another member or from the same member after connecting the connector again) or `sharer_lost_edit_access` (the sharing member could still view the artifact but no longer edit it; recorded when the artifact is next opened, which can be later than the change). Values may be added over time; treat an unrecognized value as `withdrawn`. `unspecified` is never emitted.

      - `"replaced"`

      - `"sharer_lost_edit_access"`

      - `"unspecified"`

      - `"withdrawn"`

    - `shared_by_user_id: string`

      Tagged ID of the member whose share it was; the actor is who or what revoked it.

    - `id: optional string`

      Unique identifier for the activity e.g. 'activity_abcd1234'

    - `created_at: optional string`

      When this activity occurred.

      format: date-time

    - `organization_id: optional string or null`

      Organization ID this activity is associated with

    - `organization_uuid: optional string or null`

      Organization UUID where the activity occurred. Null when the activity is not tied to an organization (for example, login and logout events or calls to the Compliance API).

  - `ClaudeArtifactDuplicated object`

    A user duplicated an artifact they could view into a new artifact that they own. The actor is the user who created the copy; the source artifact is not modified.

    - `type: optional "claude_artifact_duplicated"`

      default: claude_artifact_duplicated

    - `actor: APIActor or UserActor or UnauthenticatedUserActor or 9 more`

      - `APIActor object`

        - `type: optional "api_actor"`

          default: api_actor

        - `api_key_id: string`

        - `ip_address: string`

        - `user_agent: string`

      - `UserActor object`

        - `type: optional "user_actor"`

          default: user_actor

        - `email_address: string`

          format: email

        - `ip_address: string`

        - `user_agent: string`

        - `user_id: string`

      - `UnauthenticatedUserActor object`

        - `type: optional "unauthenticated_user_actor"`

          default: unauthenticated_user_actor

        - `ip_address: string`

        - `user_agent: string`

        - `unauthenticated_email_address: optional string or null`

          format: email

      - `AnthropicActor object`

        - `type: optional "anthropic_actor"`

          default: anthropic_actor

        - `email_address: optional string or null`

          format: email

      - `SystemActor object`

        Automated background processing performed by Anthropic systems, acting
        without a user or customer credential.

        - `type: optional "system_actor"`

          default: system_actor

        - `service: optional string or null`

          Name of the automated process that performed the action, when known.

      - `AgentActor object`

        An agent acting under its own identity rather than a user's.

        - `type: optional "agent_actor"`

          default: agent_actor

        - `agent_id: string`

          The agent's ID, such as "cagt_01HX...".

      - `AdminAPIKeyActor object`

        - `type: optional "admin_api_key_actor"`

          default: admin_api_key_actor

        - `admin_api_key_id: string`

        - `ip_address: string`

        - `user_agent: string`

      - `ServiceAccountActor object`

        - `type: optional "service_account_actor"`

          default: service_account_actor

        - `ip_address: string`

        - `service_account_id: string`

        - `user_agent: string`

      - `ScimDirectorySyncActor object`

        - `type: optional "scim_directory_sync_actor"`

          default: scim_directory_sync_actor

        - `directory_id: string`

        - `workos_event_id: string`

        - `idp_connection_type: optional string or null`

      - `FederatedIdentityActor object`

        A federated external workload authenticated via a verified OIDC token.

        Carries the verified issuer, subject, and audience claims from the
        presented JWT.

        - `type: optional "federated_identity_actor"`

          default: federated_identity_actor

        - `issuer: string`

        - `subject: string`

        - `audience: optional array of string`

        - `ip_address: optional string or null`

        - `user_agent: optional string or null`

      - `FederatedActor object`

        An external identity asserted by a trusted provider — a cloud-provider
        gateway or a customer-registered federation issuer — acting without an
        Anthropic-provisioned account or service account.

        - `type: optional "federated_actor"`

          default: federated_actor

        - `provider: Aws or Azure or Gcp or Oidc`

          - `Aws object`

            Asserting party: the AWS account the organization is bound to.

            - `type: optional "aws"`

              default: aws

            - `account_id: string`

            - `signed_principal: string`

              The AWS-signed ARN of the IAM principal that requested the token.

          - `Azure object`

            Asserting party: the Azure subscription the organization is bound to.

            - `type: optional "azure"`

              default: azure

            - `subscription_id: string`

          - `Gcp object`

            Asserting party: the GCP project the organization is bound to.

            - `type: optional "gcp"`

              default: gcp

            - `project_number: string`

          - `Oidc object`

            Asserting party: a customer-registered OIDC federation issuer.

            - `type: optional "oidc"`

              default: oidc

            - `issuer: optional string or null`

              The federation issuer's URL. Null when the presented credential failed verification.

        - `ip_address: optional string or null`

        - `subject: optional string or null`

          The provider's verified identifier for the caller; its form depends on the provider.

        - `user_agent: optional string or null`

      - `AttestedDeviceActor object`

        An attested mobile device authenticated via Apple App Attest.

        - `type: optional "attested_device_actor"`

          default: attested_device_actor

        - `external_client_id: string`

        - `kid_hash: string`

        - `ip_address: optional string or null`

        - `user_agent: optional string or null`

    - `claude_artifact_id: string`

      Tagged ID of the new artifact created by the duplication. It is owned by the actor and is independent of the source artifact.

    - `source_claude_artifact_id: string`

      Tagged ID of the artifact that was copied.

    - `id: optional string`

      Unique identifier for the activity e.g. 'activity_abcd1234'

    - `created_at: optional string`

      When this activity occurred.

      format: date-time

    - `organization_id: optional string or null`

      Organization ID this activity is associated with

    - `organization_uuid: optional string or null`

      Organization UUID where the activity occurred. Null when the activity is not tied to an organization (for example, login and logout events or calls to the Compliance API).

    - `source_claude_artifact_version_id: optional string or null`

      The version of the source artifact that was copied into the new artifact.

  - `ClaudeArtifactExported object`

    A person exported a Claude Docs document from its page on claude.ai, saved a file from an artifact's page, or sent a Claude Docs, Sheets or Slides file to Google Drive, or Claude or an artifact's code exported a document through the Claude Docs connector; one export can record more than one activity, and some exports by an artifact's code are not recorded.

    - `type: optional "claude_artifact_exported"`

      default: claude_artifact_exported

    - `actor: APIActor or UserActor or UnauthenticatedUserActor or 9 more`

      - `APIActor object`

        - `type: optional "api_actor"`

          default: api_actor

        - `api_key_id: string`

        - `ip_address: string`

        - `user_agent: string`

      - `UserActor object`

        - `type: optional "user_actor"`

          default: user_actor

        - `email_address: string`

          format: email

        - `ip_address: string`

        - `user_agent: string`

        - `user_id: string`

      - `UnauthenticatedUserActor object`

        - `type: optional "unauthenticated_user_actor"`

          default: unauthenticated_user_actor

        - `ip_address: string`

        - `user_agent: string`

        - `unauthenticated_email_address: optional string or null`

          format: email

      - `AnthropicActor object`

        - `type: optional "anthropic_actor"`

          default: anthropic_actor

        - `email_address: optional string or null`

          format: email

      - `SystemActor object`

        Automated background processing performed by Anthropic systems, acting
        without a user or customer credential.

        - `type: optional "system_actor"`

          default: system_actor

        - `service: optional string or null`

          Name of the automated process that performed the action, when known.

      - `AgentActor object`

        An agent acting under its own identity rather than a user's.

        - `type: optional "agent_actor"`

          default: agent_actor

        - `agent_id: string`

          The agent's ID, such as "cagt_01HX...".

      - `AdminAPIKeyActor object`

        - `type: optional "admin_api_key_actor"`

          default: admin_api_key_actor

        - `admin_api_key_id: string`

        - `ip_address: string`

        - `user_agent: string`

      - `ServiceAccountActor object`

        - `type: optional "service_account_actor"`

          default: service_account_actor

        - `ip_address: string`

        - `service_account_id: string`

        - `user_agent: string`

      - `ScimDirectorySyncActor object`

        - `type: optional "scim_directory_sync_actor"`

          default: scim_directory_sync_actor

        - `directory_id: string`

        - `workos_event_id: string`

        - `idp_connection_type: optional string or null`

      - `FederatedIdentityActor object`

        A federated external workload authenticated via a verified OIDC token.

        Carries the verified issuer, subject, and audience claims from the
        presented JWT.

        - `type: optional "federated_identity_actor"`

          default: federated_identity_actor

        - `issuer: string`

        - `subject: string`

        - `audience: optional array of string`

        - `ip_address: optional string or null`

        - `user_agent: optional string or null`

      - `FederatedActor object`

        An external identity asserted by a trusted provider — a cloud-provider
        gateway or a customer-registered federation issuer — acting without an
        Anthropic-provisioned account or service account.

        - `type: optional "federated_actor"`

          default: federated_actor

        - `provider: Aws or Azure or Gcp or Oidc`

          - `Aws object`

            Asserting party: the AWS account the organization is bound to.

            - `type: optional "aws"`

              default: aws

            - `account_id: string`

            - `signed_principal: string`

              The AWS-signed ARN of the IAM principal that requested the token.

          - `Azure object`

            Asserting party: the Azure subscription the organization is bound to.

            - `type: optional "azure"`

              default: azure

            - `subscription_id: string`

          - `Gcp object`

            Asserting party: the GCP project the organization is bound to.

            - `type: optional "gcp"`

              default: gcp

            - `project_number: string`

          - `Oidc object`

            Asserting party: a customer-registered OIDC federation issuer.

            - `type: optional "oidc"`

              default: oidc

            - `issuer: optional string or null`

              The federation issuer's URL. Null when the presented credential failed verification.

        - `ip_address: optional string or null`

        - `subject: optional string or null`

          The provider's verified identifier for the caller; its form depends on the provider.

        - `user_agent: optional string or null`

      - `AttestedDeviceActor object`

        An attested mobile device authenticated via Apple App Attest.

        - `type: optional "attested_device_actor"`

          default: attested_device_actor

        - `external_client_id: string`

        - `kid_hash: string`

        - `ip_address: optional string or null`

        - `user_agent: optional string or null`

    - `claude_artifact_id: string`

      Tagged ID of the artifact. The title, the file name and the contents are not recorded.

    - `export_format: "csv" or "docx" or "html" or 9 more`

      The format of the export. "unspecified" is any other format. Values may be added over time.

      - `"csv"`

      - `"docx"`

      - `"html"`

      - `"image"`

      - `"markdown"`

      - `"pdf"`

      - `"pptx"`

      - `"text"`

      - `"unspecified"`

      - `"video"`

      - `"xlsx"`

      - `"zip"`

    - `id: optional string`

      Unique identifier for the activity e.g. 'activity_abcd1234'

    - `acted_through: optional "claude_tool" or "unspecified" or null`

      The value is `claude_tool` if Claude made the export. In that case, `actor` identifies the person Claude acted for or the agent Claude acted as. The value is null if the export came from an artifact's page or code. This field is always present. Values may be added over time.

      - `"claude_tool"`

      - `"unspecified"`

    - `actor_outside_organization: optional boolean or null`

      True when the person, such as someone invited to the artifact by email, belongs to a different organization than the artifact owner's organization, where this activity is recorded. Always present.

    - `created_at: optional string`

      When this activity occurred.

      format: date-time

    - `export_destination: optional "device" or "google_drive" or "notion" or "unspecified" or null`

      Where the export went. "unspecified" is a Claude Docs document that was served as a file or as Markdown to copy, which may never have been saved. Always present. Values may be added over time.

      - `"device"`

      - `"google_drive"`

      - `"notion"`

      - `"unspecified"`

    - `organization_id: optional string or null`

      Organization ID this activity is associated with

    - `organization_uuid: optional string or null`

      Organization UUID where the activity occurred. Null when the activity is not tied to an organization (for example, login and logout events or calls to the Compliance API).

    - `size_bytes: optional number or null`

      The size of the exported file in bytes, or null when it is not known.

  - `ClaudeArtifactExternalSharingPermissionUpdated object`

    An organization admin allowed one artifact to be shared outside the organization by link while the organization-wide external sharing setting was off, or revoked that permission.

    - `type: optional "claude_artifact_external_sharing_permission_updated"`

      default: claude_artifact_external_sharing_permission_updated

    - `action: "allowed" or "revoked" or "unspecified"`

      Whether the permission was allowed or revoked.

      - `"allowed"`

      - `"revoked"`

      - `"unspecified"`

    - `actor: APIActor or UserActor or UnauthenticatedUserActor or 9 more`

      - `APIActor object`

        - `type: optional "api_actor"`

          default: api_actor

        - `api_key_id: string`

        - `ip_address: string`

        - `user_agent: string`

      - `UserActor object`

        - `type: optional "user_actor"`

          default: user_actor

        - `email_address: string`

          format: email

        - `ip_address: string`

        - `user_agent: string`

        - `user_id: string`

      - `UnauthenticatedUserActor object`

        - `type: optional "unauthenticated_user_actor"`

          default: unauthenticated_user_actor

        - `ip_address: string`

        - `user_agent: string`

        - `unauthenticated_email_address: optional string or null`

          format: email

      - `AnthropicActor object`

        - `type: optional "anthropic_actor"`

          default: anthropic_actor

        - `email_address: optional string or null`

          format: email

      - `SystemActor object`

        Automated background processing performed by Anthropic systems, acting
        without a user or customer credential.

        - `type: optional "system_actor"`

          default: system_actor

        - `service: optional string or null`

          Name of the automated process that performed the action, when known.

      - `AgentActor object`

        An agent acting under its own identity rather than a user's.

        - `type: optional "agent_actor"`

          default: agent_actor

        - `agent_id: string`

          The agent's ID, such as "cagt_01HX...".

      - `AdminAPIKeyActor object`

        - `type: optional "admin_api_key_actor"`

          default: admin_api_key_actor

        - `admin_api_key_id: string`

        - `ip_address: string`

        - `user_agent: string`

      - `ServiceAccountActor object`

        - `type: optional "service_account_actor"`

          default: service_account_actor

        - `ip_address: string`

        - `service_account_id: string`

        - `user_agent: string`

      - `ScimDirectorySyncActor object`

        - `type: optional "scim_directory_sync_actor"`

          default: scim_directory_sync_actor

        - `directory_id: string`

        - `workos_event_id: string`

        - `idp_connection_type: optional string or null`

      - `FederatedIdentityActor object`

        A federated external workload authenticated via a verified OIDC token.

        Carries the verified issuer, subject, and audience claims from the
        presented JWT.

        - `type: optional "federated_identity_actor"`

          default: federated_identity_actor

        - `issuer: string`

        - `subject: string`

        - `audience: optional array of string`

        - `ip_address: optional string or null`

        - `user_agent: optional string or null`

      - `FederatedActor object`

        An external identity asserted by a trusted provider — a cloud-provider
        gateway or a customer-registered federation issuer — acting without an
        Anthropic-provisioned account or service account.

        - `type: optional "federated_actor"`

          default: federated_actor

        - `provider: Aws or Azure or Gcp or Oidc`

          - `Aws object`

            Asserting party: the AWS account the organization is bound to.

            - `type: optional "aws"`

              default: aws

            - `account_id: string`

            - `signed_principal: string`

              The AWS-signed ARN of the IAM principal that requested the token.

          - `Azure object`

            Asserting party: the Azure subscription the organization is bound to.

            - `type: optional "azure"`

              default: azure

            - `subscription_id: string`

          - `Gcp object`

            Asserting party: the GCP project the organization is bound to.

            - `type: optional "gcp"`

              default: gcp

            - `project_number: string`

          - `Oidc object`

            Asserting party: a customer-registered OIDC federation issuer.

            - `type: optional "oidc"`

              default: oidc

            - `issuer: optional string or null`

              The federation issuer's URL. Null when the presented credential failed verification.

        - `ip_address: optional string or null`

        - `subject: optional string or null`

          The provider's verified identifier for the caller; its form depends on the provider.

        - `user_agent: optional string or null`

      - `AttestedDeviceActor object`

        An attested mobile device authenticated via Apple App Attest.

        - `type: optional "attested_device_actor"`

          default: attested_device_actor

        - `external_client_id: string`

        - `kid_hash: string`

        - `ip_address: optional string or null`

        - `user_agent: optional string or null`

    - `claude_artifact_id: string`

      Tagged ID of the artifact.

    - `id: optional string`

      Unique identifier for the activity e.g. 'activity_abcd1234'

    - `created_at: optional string`

      When this activity occurred.

      format: date-time

    - `organization_id: optional string or null`

      Organization ID this activity is associated with

    - `organization_uuid: optional string or null`

      Organization UUID where the activity occurred. Null when the activity is not tied to an organization (for example, login and logout events or calls to the Compliance API).

  - `ClaudeArtifactFolderCreated object`

    A folder for artifacts was created, inside another folder or in none.

    - `type: optional "claude_artifact_folder_created"`

      default: claude_artifact_folder_created

    - `actor: APIActor or UserActor or UnauthenticatedUserActor or 9 more`

      - `APIActor object`

        - `type: optional "api_actor"`

          default: api_actor

        - `api_key_id: string`

        - `ip_address: string`

        - `user_agent: string`

      - `UserActor object`

        - `type: optional "user_actor"`

          default: user_actor

        - `email_address: string`

          format: email

        - `ip_address: string`

        - `user_agent: string`

        - `user_id: string`

      - `UnauthenticatedUserActor object`

        - `type: optional "unauthenticated_user_actor"`

          default: unauthenticated_user_actor

        - `ip_address: string`

        - `user_agent: string`

        - `unauthenticated_email_address: optional string or null`

          format: email

      - `AnthropicActor object`

        - `type: optional "anthropic_actor"`

          default: anthropic_actor

        - `email_address: optional string or null`

          format: email

      - `SystemActor object`

        Automated background processing performed by Anthropic systems, acting
        without a user or customer credential.

        - `type: optional "system_actor"`

          default: system_actor

        - `service: optional string or null`

          Name of the automated process that performed the action, when known.

      - `AgentActor object`

        An agent acting under its own identity rather than a user's.

        - `type: optional "agent_actor"`

          default: agent_actor

        - `agent_id: string`

          The agent's ID, such as "cagt_01HX...".

      - `AdminAPIKeyActor object`

        - `type: optional "admin_api_key_actor"`

          default: admin_api_key_actor

        - `admin_api_key_id: string`

        - `ip_address: string`

        - `user_agent: string`

      - `ServiceAccountActor object`

        - `type: optional "service_account_actor"`

          default: service_account_actor

        - `ip_address: string`

        - `service_account_id: string`

        - `user_agent: string`

      - `ScimDirectorySyncActor object`

        - `type: optional "scim_directory_sync_actor"`

          default: scim_directory_sync_actor

        - `directory_id: string`

        - `workos_event_id: string`

        - `idp_connection_type: optional string or null`

      - `FederatedIdentityActor object`

        A federated external workload authenticated via a verified OIDC token.

        Carries the verified issuer, subject, and audience claims from the
        presented JWT.

        - `type: optional "federated_identity_actor"`

          default: federated_identity_actor

        - `issuer: string`

        - `subject: string`

        - `audience: optional array of string`

        - `ip_address: optional string or null`

        - `user_agent: optional string or null`

      - `FederatedActor object`

        An external identity asserted by a trusted provider — a cloud-provider
        gateway or a customer-registered federation issuer — acting without an
        Anthropic-provisioned account or service account.

        - `type: optional "federated_actor"`

          default: federated_actor

        - `provider: Aws or Azure or Gcp or Oidc`

          - `Aws object`

            Asserting party: the AWS account the organization is bound to.

            - `type: optional "aws"`

              default: aws

            - `account_id: string`

            - `signed_principal: string`

              The AWS-signed ARN of the IAM principal that requested the token.

          - `Azure object`

            Asserting party: the Azure subscription the organization is bound to.

            - `type: optional "azure"`

              default: azure

            - `subscription_id: string`

          - `Gcp object`

            Asserting party: the GCP project the organization is bound to.

            - `type: optional "gcp"`

              default: gcp

            - `project_number: string`

          - `Oidc object`

            Asserting party: a customer-registered OIDC federation issuer.

            - `type: optional "oidc"`

              default: oidc

            - `issuer: optional string or null`

              The federation issuer's URL. Null when the presented credential failed verification.

        - `ip_address: optional string or null`

        - `subject: optional string or null`

          The provider's verified identifier for the caller; its form depends on the provider.

        - `user_agent: optional string or null`

      - `AttestedDeviceActor object`

        An attested mobile device authenticated via Apple App Attest.

        - `type: optional "attested_device_actor"`

          default: attested_device_actor

        - `external_client_id: string`

        - `kid_hash: string`

        - `ip_address: optional string or null`

        - `user_agent: optional string or null`

    - `claude_artifact_folder_id: string`

      Tagged ID ("cfld_...") of the folder that was created.

    - `id: optional string`

      Unique identifier for the activity e.g. 'activity_abcd1234'

    - `created_at: optional string`

      When this activity occurred.

      format: date-time

    - `organization_id: optional string or null`

      Organization ID this activity is associated with

    - `organization_uuid: optional string or null`

      Organization UUID where the activity occurred. Null when the activity is not tied to an organization (for example, login and logout events or calls to the Compliance API).

    - `parent_claude_artifact_folder_id: optional string or null`

      Tagged ID ("cfld_...") of the folder that the new folder was created directly inside; absent when it was created in no other folder.

  - `ClaudeArtifactFolderMoved object`

    A folder for artifacts was moved into, out of or between other folders, by its owner or by someone else, whether or not a folder is shared; the artifacts and folders inside it moved with it and were not recorded as moves of their own.

    - `type: optional "claude_artifact_folder_moved"`

      default: claude_artifact_folder_moved

    - `actor: APIActor or UserActor or UnauthenticatedUserActor or 9 more`

      - `APIActor object`

        - `type: optional "api_actor"`

          default: api_actor

        - `api_key_id: string`

        - `ip_address: string`

        - `user_agent: string`

      - `UserActor object`

        - `type: optional "user_actor"`

          default: user_actor

        - `email_address: string`

          format: email

        - `ip_address: string`

        - `user_agent: string`

        - `user_id: string`

      - `UnauthenticatedUserActor object`

        - `type: optional "unauthenticated_user_actor"`

          default: unauthenticated_user_actor

        - `ip_address: string`

        - `user_agent: string`

        - `unauthenticated_email_address: optional string or null`

          format: email

      - `AnthropicActor object`

        - `type: optional "anthropic_actor"`

          default: anthropic_actor

        - `email_address: optional string or null`

          format: email

      - `SystemActor object`

        Automated background processing performed by Anthropic systems, acting
        without a user or customer credential.

        - `type: optional "system_actor"`

          default: system_actor

        - `service: optional string or null`

          Name of the automated process that performed the action, when known.

      - `AgentActor object`

        An agent acting under its own identity rather than a user's.

        - `type: optional "agent_actor"`

          default: agent_actor

        - `agent_id: string`

          The agent's ID, such as "cagt_01HX...".

      - `AdminAPIKeyActor object`

        - `type: optional "admin_api_key_actor"`

          default: admin_api_key_actor

        - `admin_api_key_id: string`

        - `ip_address: string`

        - `user_agent: string`

      - `ServiceAccountActor object`

        - `type: optional "service_account_actor"`

          default: service_account_actor

        - `ip_address: string`

        - `service_account_id: string`

        - `user_agent: string`

      - `ScimDirectorySyncActor object`

        - `type: optional "scim_directory_sync_actor"`

          default: scim_directory_sync_actor

        - `directory_id: string`

        - `workos_event_id: string`

        - `idp_connection_type: optional string or null`

      - `FederatedIdentityActor object`

        A federated external workload authenticated via a verified OIDC token.

        Carries the verified issuer, subject, and audience claims from the
        presented JWT.

        - `type: optional "federated_identity_actor"`

          default: federated_identity_actor

        - `issuer: string`

        - `subject: string`

        - `audience: optional array of string`

        - `ip_address: optional string or null`

        - `user_agent: optional string or null`

      - `FederatedActor object`

        An external identity asserted by a trusted provider — a cloud-provider
        gateway or a customer-registered federation issuer — acting without an
        Anthropic-provisioned account or service account.

        - `type: optional "federated_actor"`

          default: federated_actor

        - `provider: Aws or Azure or Gcp or Oidc`

          - `Aws object`

            Asserting party: the AWS account the organization is bound to.

            - `type: optional "aws"`

              default: aws

            - `account_id: string`

            - `signed_principal: string`

              The AWS-signed ARN of the IAM principal that requested the token.

          - `Azure object`

            Asserting party: the Azure subscription the organization is bound to.

            - `type: optional "azure"`

              default: azure

            - `subscription_id: string`

          - `Gcp object`

            Asserting party: the GCP project the organization is bound to.

            - `type: optional "gcp"`

              default: gcp

            - `project_number: string`

          - `Oidc object`

            Asserting party: a customer-registered OIDC federation issuer.

            - `type: optional "oidc"`

              default: oidc

            - `issuer: optional string or null`

              The federation issuer's URL. Null when the presented credential failed verification.

        - `ip_address: optional string or null`

        - `subject: optional string or null`

          The provider's verified identifier for the caller; its form depends on the provider.

        - `user_agent: optional string or null`

      - `AttestedDeviceActor object`

        An attested mobile device authenticated via Apple App Attest.

        - `type: optional "attested_device_actor"`

          default: attested_device_actor

        - `external_client_id: string`

        - `kid_hash: string`

        - `ip_address: optional string or null`

        - `user_agent: optional string or null`

    - `claude_artifact_folder_id: string`

      Tagged ID ("cfld_...") of the folder that was moved.

    - `id: optional string`

      Unique identifier for the activity e.g. 'activity_abcd1234'

    - `created_at: optional string`

      When this activity occurred.

      format: date-time

    - `member_gained_count: optional number or null`

      The number of people with whom a folder containing the moved folder, directly or through other folders, was individually shared after the move and none was before; people who gained access only another way, such as through a group or organization-wide sharing, are not counted, so zero does not mean that nobody gained access, and those counted can already have had access another way, for example through the moved folder's own sharing; absent when it could not be determined.

    - `member_lost_count: optional number or null`

      The number of people with whom a folder containing the moved folder, directly or through other folders, was individually shared before the move and none was after; people who had access only another way, such as through a group or organization-wide sharing, are not counted, so zero does not mean that nobody lost access, and those counted can still have access another way, for example through the moved folder's own sharing; absent when it could not be determined.

    - `member_lowered_count: optional number or null`

      The number of people with whom a folder containing the moved folder, directly or through other folders, was individually shared both before and after the move, at a lower access level after than before; a person's level is the highest that any of those folders gave them, and the moved folder's own sharing is not compared; absent when it could not be determined.

    - `member_raised_count: optional number or null`

      The number of people with whom a folder containing the moved folder, directly or through other folders, was individually shared both before and after the move, at a higher access level after than before; a person's level is the highest that any of those folders gave them, and the moved folder's own sharing is not compared; absent when it could not be determined.

    - `moved_by_owner: optional boolean or null`

      True when the person who moved the folder was its owner, false when it was someone else.

    - `organization_id: optional string or null`

      Organization ID this activity is associated with

    - `organization_sharing_change: optional "gained" or "lost" or "lowered" or 3 more or null`

      How the move changed the sharing with the whole organization of the folders containing the moved folder, directly or through other folders, by the highest access level that any of them gave the whole organization before and after the move: `gained` when none gave any before and one did after, `lost` when one did before and none did after, `raised` or `lowered` when that level was higher or lower after the move, `unchanged` when it was the same or none gave any; this follows the sharing saved on those folders, which can differ from who can open them, for example while sharing with the whole organization is turned off; the moved folder's own sharing is not compared; absent when it could not be determined.

      - `"gained"`

      - `"lost"`

      - `"lowered"`

      - `"raised"`

      - `"unchanged"`

      - `"unspecified"`

    - `organization_uuid: optional string or null`

      Organization UUID where the activity occurred. Null when the activity is not tied to an organization (for example, login and logout events or calls to the Compliance API).

    - `parent_claude_artifact_folder_id: optional string or null`

      Tagged ID ("cfld_...") of the folder that directly contained the moved folder after the move; absent when the moved folder was left in no other folder.

    - `previous_parent_claude_artifact_folder_id: optional string or null`

      Tagged ID ("cfld_...") of the folder that directly contained the moved folder before the move; absent when the moved folder was in no other folder, or when that could not be determined.

  - `ClaudeArtifactInviteAccepted object`

    Someone outside the organization signed in with a verified account and accepted an invitation to an artifact, and can now open it; recorded in the artifact owner's organization. The person who accepted is identified by `invitee_user_id`.

    - `type: optional "claude_artifact_invite_accepted"`

      default: claude_artifact_invite_accepted

    - `actor: APIActor or UserActor or UnauthenticatedUserActor or 9 more`

      - `APIActor object`

        - `type: optional "api_actor"`

          default: api_actor

        - `api_key_id: string`

        - `ip_address: string`

        - `user_agent: string`

      - `UserActor object`

        - `type: optional "user_actor"`

          default: user_actor

        - `email_address: string`

          format: email

        - `ip_address: string`

        - `user_agent: string`

        - `user_id: string`

      - `UnauthenticatedUserActor object`

        - `type: optional "unauthenticated_user_actor"`

          default: unauthenticated_user_actor

        - `ip_address: string`

        - `user_agent: string`

        - `unauthenticated_email_address: optional string or null`

          format: email

      - `AnthropicActor object`

        - `type: optional "anthropic_actor"`

          default: anthropic_actor

        - `email_address: optional string or null`

          format: email

      - `SystemActor object`

        Automated background processing performed by Anthropic systems, acting
        without a user or customer credential.

        - `type: optional "system_actor"`

          default: system_actor

        - `service: optional string or null`

          Name of the automated process that performed the action, when known.

      - `AgentActor object`

        An agent acting under its own identity rather than a user's.

        - `type: optional "agent_actor"`

          default: agent_actor

        - `agent_id: string`

          The agent's ID, such as "cagt_01HX...".

      - `AdminAPIKeyActor object`

        - `type: optional "admin_api_key_actor"`

          default: admin_api_key_actor

        - `admin_api_key_id: string`

        - `ip_address: string`

        - `user_agent: string`

      - `ServiceAccountActor object`

        - `type: optional "service_account_actor"`

          default: service_account_actor

        - `ip_address: string`

        - `service_account_id: string`

        - `user_agent: string`

      - `ScimDirectorySyncActor object`

        - `type: optional "scim_directory_sync_actor"`

          default: scim_directory_sync_actor

        - `directory_id: string`

        - `workos_event_id: string`

        - `idp_connection_type: optional string or null`

      - `FederatedIdentityActor object`

        A federated external workload authenticated via a verified OIDC token.

        Carries the verified issuer, subject, and audience claims from the
        presented JWT.

        - `type: optional "federated_identity_actor"`

          default: federated_identity_actor

        - `issuer: string`

        - `subject: string`

        - `audience: optional array of string`

        - `ip_address: optional string or null`

        - `user_agent: optional string or null`

      - `FederatedActor object`

        An external identity asserted by a trusted provider — a cloud-provider
        gateway or a customer-registered federation issuer — acting without an
        Anthropic-provisioned account or service account.

        - `type: optional "federated_actor"`

          default: federated_actor

        - `provider: Aws or Azure or Gcp or Oidc`

          - `Aws object`

            Asserting party: the AWS account the organization is bound to.

            - `type: optional "aws"`

              default: aws

            - `account_id: string`

            - `signed_principal: string`

              The AWS-signed ARN of the IAM principal that requested the token.

          - `Azure object`

            Asserting party: the Azure subscription the organization is bound to.

            - `type: optional "azure"`

              default: azure

            - `subscription_id: string`

          - `Gcp object`

            Asserting party: the GCP project the organization is bound to.

            - `type: optional "gcp"`

              default: gcp

            - `project_number: string`

          - `Oidc object`

            Asserting party: a customer-registered OIDC federation issuer.

            - `type: optional "oidc"`

              default: oidc

            - `issuer: optional string or null`

              The federation issuer's URL. Null when the presented credential failed verification.

        - `ip_address: optional string or null`

        - `subject: optional string or null`

          The provider's verified identifier for the caller; its form depends on the provider.

        - `user_agent: optional string or null`

      - `AttestedDeviceActor object`

        An attested mobile device authenticated via Apple App Attest.

        - `type: optional "attested_device_actor"`

          default: attested_device_actor

        - `external_client_id: string`

        - `kid_hash: string`

        - `ip_address: optional string or null`

        - `user_agent: optional string or null`

    - `claude_artifact_id: string`

      Tagged ID of the artifact the invitation is for.

    - `claude_artifact_invite_id: string`

      Tagged ID of the invitation that was accepted.

    - `invitee_email: string`

      Email address the invitation was sent to. If it was accepted with an account that has a different address, this is a placeholder ending in `@accepted-by-link.invalid`, and the created activity with the same invitation ID has the address.

    - `invitee_user_id: string`

      Tagged user ID of the account outside the organization that accepted the invitation.

    - `role: string`

      The access level the invitation grants, for example `reader`.

    - `id: optional string`

      Unique identifier for the activity e.g. 'activity_abcd1234'

    - `created_at: optional string`

      When this activity occurred.

      format: date-time

    - `organization_id: optional string or null`

      Organization ID this activity is associated with

    - `organization_uuid: optional string or null`

      Organization UUID where the activity occurred. Null when the activity is not tied to an organization (for example, login and logout events or calls to the Compliance API).

  - `ClaudeArtifactInviteCreated object`

    A member invited (or re-invited) an email address outside the organization to an artifact; recorded in the artifact owner's organization with the inviting member as the actor.

    - `type: optional "claude_artifact_invite_created"`

      default: claude_artifact_invite_created

    - `actor: APIActor or UserActor or UnauthenticatedUserActor or 9 more`

      - `APIActor object`

        - `type: optional "api_actor"`

          default: api_actor

        - `api_key_id: string`

        - `ip_address: string`

        - `user_agent: string`

      - `UserActor object`

        - `type: optional "user_actor"`

          default: user_actor

        - `email_address: string`

          format: email

        - `ip_address: string`

        - `user_agent: string`

        - `user_id: string`

      - `UnauthenticatedUserActor object`

        - `type: optional "unauthenticated_user_actor"`

          default: unauthenticated_user_actor

        - `ip_address: string`

        - `user_agent: string`

        - `unauthenticated_email_address: optional string or null`

          format: email

      - `AnthropicActor object`

        - `type: optional "anthropic_actor"`

          default: anthropic_actor

        - `email_address: optional string or null`

          format: email

      - `SystemActor object`

        Automated background processing performed by Anthropic systems, acting
        without a user or customer credential.

        - `type: optional "system_actor"`

          default: system_actor

        - `service: optional string or null`

          Name of the automated process that performed the action, when known.

      - `AgentActor object`

        An agent acting under its own identity rather than a user's.

        - `type: optional "agent_actor"`

          default: agent_actor

        - `agent_id: string`

          The agent's ID, such as "cagt_01HX...".

      - `AdminAPIKeyActor object`

        - `type: optional "admin_api_key_actor"`

          default: admin_api_key_actor

        - `admin_api_key_id: string`

        - `ip_address: string`

        - `user_agent: string`

      - `ServiceAccountActor object`

        - `type: optional "service_account_actor"`

          default: service_account_actor

        - `ip_address: string`

        - `service_account_id: string`

        - `user_agent: string`

      - `ScimDirectorySyncActor object`

        - `type: optional "scim_directory_sync_actor"`

          default: scim_directory_sync_actor

        - `directory_id: string`

        - `workos_event_id: string`

        - `idp_connection_type: optional string or null`

      - `FederatedIdentityActor object`

        A federated external workload authenticated via a verified OIDC token.

        Carries the verified issuer, subject, and audience claims from the
        presented JWT.

        - `type: optional "federated_identity_actor"`

          default: federated_identity_actor

        - `issuer: string`

        - `subject: string`

        - `audience: optional array of string`

        - `ip_address: optional string or null`

        - `user_agent: optional string or null`

      - `FederatedActor object`

        An external identity asserted by a trusted provider — a cloud-provider
        gateway or a customer-registered federation issuer — acting without an
        Anthropic-provisioned account or service account.

        - `type: optional "federated_actor"`

          default: federated_actor

        - `provider: Aws or Azure or Gcp or Oidc`

          - `Aws object`

            Asserting party: the AWS account the organization is bound to.

            - `type: optional "aws"`

              default: aws

            - `account_id: string`

            - `signed_principal: string`

              The AWS-signed ARN of the IAM principal that requested the token.

          - `Azure object`

            Asserting party: the Azure subscription the organization is bound to.

            - `type: optional "azure"`

              default: azure

            - `subscription_id: string`

          - `Gcp object`

            Asserting party: the GCP project the organization is bound to.

            - `type: optional "gcp"`

              default: gcp

            - `project_number: string`

          - `Oidc object`

            Asserting party: a customer-registered OIDC federation issuer.

            - `type: optional "oidc"`

              default: oidc

            - `issuer: optional string or null`

              The federation issuer's URL. Null when the presented credential failed verification.

        - `ip_address: optional string or null`

        - `subject: optional string or null`

          The provider's verified identifier for the caller; its form depends on the provider.

        - `user_agent: optional string or null`

      - `AttestedDeviceActor object`

        An attested mobile device authenticated via Apple App Attest.

        - `type: optional "attested_device_actor"`

          default: attested_device_actor

        - `external_client_id: string`

        - `kid_hash: string`

        - `ip_address: optional string or null`

        - `user_agent: optional string or null`

    - `claude_artifact_id: string`

      Tagged ID of the artifact the invitation is for.

    - `claude_artifact_invite_id: string`

      Tagged ID of the invitation; the same ID appears on the accepted, role-updated and revoked activities for this invitation, including a later re-invitation of the same address, unless it was accepted with an account that has a different address.

    - `invitee_email: string`

      Email address the invitation was sent to.

    - `role: string`

      The access level the invitation grants, for example `reader`.

    - `id: optional string`

      Unique identifier for the activity e.g. 'activity_abcd1234'

    - `created_at: optional string`

      When this activity occurred.

      format: date-time

    - `organization_id: optional string or null`

      Organization ID this activity is associated with

    - `organization_uuid: optional string or null`

      Organization UUID where the activity occurred. Null when the activity is not tied to an organization (for example, login and logout events or calls to the Compliance API).

  - `ClaudeArtifactInviteRevoked object`

    A member withdrew an invitation to an artifact for someone outside the organization, removing any access that invitation had granted; recorded in the artifact owner's organization with that member as the actor.

    - `type: optional "claude_artifact_invite_revoked"`

      default: claude_artifact_invite_revoked

    - `actor: APIActor or UserActor or UnauthenticatedUserActor or 9 more`

      - `APIActor object`

        - `type: optional "api_actor"`

          default: api_actor

        - `api_key_id: string`

        - `ip_address: string`

        - `user_agent: string`

      - `UserActor object`

        - `type: optional "user_actor"`

          default: user_actor

        - `email_address: string`

          format: email

        - `ip_address: string`

        - `user_agent: string`

        - `user_id: string`

      - `UnauthenticatedUserActor object`

        - `type: optional "unauthenticated_user_actor"`

          default: unauthenticated_user_actor

        - `ip_address: string`

        - `user_agent: string`

        - `unauthenticated_email_address: optional string or null`

          format: email

      - `AnthropicActor object`

        - `type: optional "anthropic_actor"`

          default: anthropic_actor

        - `email_address: optional string or null`

          format: email

      - `SystemActor object`

        Automated background processing performed by Anthropic systems, acting
        without a user or customer credential.

        - `type: optional "system_actor"`

          default: system_actor

        - `service: optional string or null`

          Name of the automated process that performed the action, when known.

      - `AgentActor object`

        An agent acting under its own identity rather than a user's.

        - `type: optional "agent_actor"`

          default: agent_actor

        - `agent_id: string`

          The agent's ID, such as "cagt_01HX...".

      - `AdminAPIKeyActor object`

        - `type: optional "admin_api_key_actor"`

          default: admin_api_key_actor

        - `admin_api_key_id: string`

        - `ip_address: string`

        - `user_agent: string`

      - `ServiceAccountActor object`

        - `type: optional "service_account_actor"`

          default: service_account_actor

        - `ip_address: string`

        - `service_account_id: string`

        - `user_agent: string`

      - `ScimDirectorySyncActor object`

        - `type: optional "scim_directory_sync_actor"`

          default: scim_directory_sync_actor

        - `directory_id: string`

        - `workos_event_id: string`

        - `idp_connection_type: optional string or null`

      - `FederatedIdentityActor object`

        A federated external workload authenticated via a verified OIDC token.

        Carries the verified issuer, subject, and audience claims from the
        presented JWT.

        - `type: optional "federated_identity_actor"`

          default: federated_identity_actor

        - `issuer: string`

        - `subject: string`

        - `audience: optional array of string`

        - `ip_address: optional string or null`

        - `user_agent: optional string or null`

      - `FederatedActor object`

        An external identity asserted by a trusted provider — a cloud-provider
        gateway or a customer-registered federation issuer — acting without an
        Anthropic-provisioned account or service account.

        - `type: optional "federated_actor"`

          default: federated_actor

        - `provider: Aws or Azure or Gcp or Oidc`

          - `Aws object`

            Asserting party: the AWS account the organization is bound to.

            - `type: optional "aws"`

              default: aws

            - `account_id: string`

            - `signed_principal: string`

              The AWS-signed ARN of the IAM principal that requested the token.

          - `Azure object`

            Asserting party: the Azure subscription the organization is bound to.

            - `type: optional "azure"`

              default: azure

            - `subscription_id: string`

          - `Gcp object`

            Asserting party: the GCP project the organization is bound to.

            - `type: optional "gcp"`

              default: gcp

            - `project_number: string`

          - `Oidc object`

            Asserting party: a customer-registered OIDC federation issuer.

            - `type: optional "oidc"`

              default: oidc

            - `issuer: optional string or null`

              The federation issuer's URL. Null when the presented credential failed verification.

        - `ip_address: optional string or null`

        - `subject: optional string or null`

          The provider's verified identifier for the caller; its form depends on the provider.

        - `user_agent: optional string or null`

      - `AttestedDeviceActor object`

        An attested mobile device authenticated via Apple App Attest.

        - `type: optional "attested_device_actor"`

          default: attested_device_actor

        - `external_client_id: string`

        - `kid_hash: string`

        - `ip_address: optional string or null`

        - `user_agent: optional string or null`

    - `claude_artifact_id: string`

      Tagged ID of the artifact the invitation was for.

    - `claude_artifact_invite_id: string`

      Tagged ID of the invitation that was withdrawn.

    - `invitee_email: string`

      Email address the invitation was sent to. If it was accepted with an account that has a different address, this is a placeholder ending in `@accepted-by-link.invalid`, and the created activity with the same invitation ID has the address.

    - `role: string`

      The access level the invitation granted, for example `reader`.

    - `id: optional string`

      Unique identifier for the activity e.g. 'activity_abcd1234'

    - `created_at: optional string`

      When this activity occurred.

      format: date-time

    - `invitee_user_id: optional string or null`

      Tagged user ID of the account outside the organization that had accepted the invitation; absent when it was withdrawn before anyone accepted.

    - `organization_id: optional string or null`

      Organization ID this activity is associated with

    - `organization_uuid: optional string or null`

      Organization UUID where the activity occurred. Null when the activity is not tied to an organization (for example, login and logout events or calls to the Compliance API).

  - `ClaudeArtifactInviteRoleUpdated object`

    A member changed the access level of an email invitation to an artifact for someone outside the organization, whether the invitation was still pending or had been accepted; recorded in the artifact owner's organization with that member as the actor.

    - `type: optional "claude_artifact_invite_role_updated"`

      default: claude_artifact_invite_role_updated

    - `actor: APIActor or UserActor or UnauthenticatedUserActor or 9 more`

      - `APIActor object`

        - `type: optional "api_actor"`

          default: api_actor

        - `api_key_id: string`

        - `ip_address: string`

        - `user_agent: string`

      - `UserActor object`

        - `type: optional "user_actor"`

          default: user_actor

        - `email_address: string`

          format: email

        - `ip_address: string`

        - `user_agent: string`

        - `user_id: string`

      - `UnauthenticatedUserActor object`

        - `type: optional "unauthenticated_user_actor"`

          default: unauthenticated_user_actor

        - `ip_address: string`

        - `user_agent: string`

        - `unauthenticated_email_address: optional string or null`

          format: email

      - `AnthropicActor object`

        - `type: optional "anthropic_actor"`

          default: anthropic_actor

        - `email_address: optional string or null`

          format: email

      - `SystemActor object`

        Automated background processing performed by Anthropic systems, acting
        without a user or customer credential.

        - `type: optional "system_actor"`

          default: system_actor

        - `service: optional string or null`

          Name of the automated process that performed the action, when known.

      - `AgentActor object`

        An agent acting under its own identity rather than a user's.

        - `type: optional "agent_actor"`

          default: agent_actor

        - `agent_id: string`

          The agent's ID, such as "cagt_01HX...".

      - `AdminAPIKeyActor object`

        - `type: optional "admin_api_key_actor"`

          default: admin_api_key_actor

        - `admin_api_key_id: string`

        - `ip_address: string`

        - `user_agent: string`

      - `ServiceAccountActor object`

        - `type: optional "service_account_actor"`

          default: service_account_actor

        - `ip_address: string`

        - `service_account_id: string`

        - `user_agent: string`

      - `ScimDirectorySyncActor object`

        - `type: optional "scim_directory_sync_actor"`

          default: scim_directory_sync_actor

        - `directory_id: string`

        - `workos_event_id: string`

        - `idp_connection_type: optional string or null`

      - `FederatedIdentityActor object`

        A federated external workload authenticated via a verified OIDC token.

        Carries the verified issuer, subject, and audience claims from the
        presented JWT.

        - `type: optional "federated_identity_actor"`

          default: federated_identity_actor

        - `issuer: string`

        - `subject: string`

        - `audience: optional array of string`

        - `ip_address: optional string or null`

        - `user_agent: optional string or null`

      - `FederatedActor object`

        An external identity asserted by a trusted provider — a cloud-provider
        gateway or a customer-registered federation issuer — acting without an
        Anthropic-provisioned account or service account.

        - `type: optional "federated_actor"`

          default: federated_actor

        - `provider: Aws or Azure or Gcp or Oidc`

          - `Aws object`

            Asserting party: the AWS account the organization is bound to.

            - `type: optional "aws"`

              default: aws

            - `account_id: string`

            - `signed_principal: string`

              The AWS-signed ARN of the IAM principal that requested the token.

          - `Azure object`

            Asserting party: the Azure subscription the organization is bound to.

            - `type: optional "azure"`

              default: azure

            - `subscription_id: string`

          - `Gcp object`

            Asserting party: the GCP project the organization is bound to.

            - `type: optional "gcp"`

              default: gcp

            - `project_number: string`

          - `Oidc object`

            Asserting party: a customer-registered OIDC federation issuer.

            - `type: optional "oidc"`

              default: oidc

            - `issuer: optional string or null`

              The federation issuer's URL. Null when the presented credential failed verification.

        - `ip_address: optional string or null`

        - `subject: optional string or null`

          The provider's verified identifier for the caller; its form depends on the provider.

        - `user_agent: optional string or null`

      - `AttestedDeviceActor object`

        An attested mobile device authenticated via Apple App Attest.

        - `type: optional "attested_device_actor"`

          default: attested_device_actor

        - `external_client_id: string`

        - `kid_hash: string`

        - `ip_address: optional string or null`

        - `user_agent: optional string or null`

    - `claude_artifact_id: string`

      Tagged ID of the artifact the invitation is for.

    - `claude_artifact_invite_id: string`

      Tagged ID of the invitation whose access level was changed.

    - `invitee_email: string`

      Email address the invitation was sent to. If it was accepted with an account that has a different address, this is a placeholder ending in `@accepted-by-link.invalid`, and the created activity with the same invitation ID has the address.

    - `role: string`

      The access level the invitation grants after the change, for example `reader`.

    - `id: optional string`

      Unique identifier for the activity e.g. 'activity_abcd1234'

    - `created_at: optional string`

      When this activity occurred.

      format: date-time

    - `invitee_user_id: optional string or null`

      Tagged user ID of the account outside the organization that had accepted the invitation; absent while the invitation is pending.

    - `organization_id: optional string or null`

      Organization ID this activity is associated with

    - `organization_uuid: optional string or null`

      Organization UUID where the activity occurred. Null when the activity is not tied to an organization (for example, login and logout events or calls to the Compliance API).

    - `previous_role: optional string or null`

      The access level the invitation granted before the change, for example `commenter`.

  - `ClaudeArtifactListingLockUpdated object`

    An organization admin locked an artifact as unlisted, so that its owner cannot list it again, or removed the lock. A lock does not change who can open the artifact.

    - `type: optional "claude_artifact_listing_lock_updated"`

      default: claude_artifact_listing_lock_updated

    - `action: "locked" or "unlocked" or "unspecified"`

      Whether the artifact was locked or unlocked.

      - `"locked"`

      - `"unlocked"`

      - `"unspecified"`

    - `actor: APIActor or UserActor or UnauthenticatedUserActor or 9 more`

      - `APIActor object`

        - `type: optional "api_actor"`

          default: api_actor

        - `api_key_id: string`

        - `ip_address: string`

        - `user_agent: string`

      - `UserActor object`

        - `type: optional "user_actor"`

          default: user_actor

        - `email_address: string`

          format: email

        - `ip_address: string`

        - `user_agent: string`

        - `user_id: string`

      - `UnauthenticatedUserActor object`

        - `type: optional "unauthenticated_user_actor"`

          default: unauthenticated_user_actor

        - `ip_address: string`

        - `user_agent: string`

        - `unauthenticated_email_address: optional string or null`

          format: email

      - `AnthropicActor object`

        - `type: optional "anthropic_actor"`

          default: anthropic_actor

        - `email_address: optional string or null`

          format: email

      - `SystemActor object`

        Automated background processing performed by Anthropic systems, acting
        without a user or customer credential.

        - `type: optional "system_actor"`

          default: system_actor

        - `service: optional string or null`

          Name of the automated process that performed the action, when known.

      - `AgentActor object`

        An agent acting under its own identity rather than a user's.

        - `type: optional "agent_actor"`

          default: agent_actor

        - `agent_id: string`

          The agent's ID, such as "cagt_01HX...".

      - `AdminAPIKeyActor object`

        - `type: optional "admin_api_key_actor"`

          default: admin_api_key_actor

        - `admin_api_key_id: string`

        - `ip_address: string`

        - `user_agent: string`

      - `ServiceAccountActor object`

        - `type: optional "service_account_actor"`

          default: service_account_actor

        - `ip_address: string`

        - `service_account_id: string`

        - `user_agent: string`

      - `ScimDirectorySyncActor object`

        - `type: optional "scim_directory_sync_actor"`

          default: scim_directory_sync_actor

        - `directory_id: string`

        - `workos_event_id: string`

        - `idp_connection_type: optional string or null`

      - `FederatedIdentityActor object`

        A federated external workload authenticated via a verified OIDC token.

        Carries the verified issuer, subject, and audience claims from the
        presented JWT.

        - `type: optional "federated_identity_actor"`

          default: federated_identity_actor

        - `issuer: string`

        - `subject: string`

        - `audience: optional array of string`

        - `ip_address: optional string or null`

        - `user_agent: optional string or null`

      - `FederatedActor object`

        An external identity asserted by a trusted provider — a cloud-provider
        gateway or a customer-registered federation issuer — acting without an
        Anthropic-provisioned account or service account.

        - `type: optional "federated_actor"`

          default: federated_actor

        - `provider: Aws or Azure or Gcp or Oidc`

          - `Aws object`

            Asserting party: the AWS account the organization is bound to.

            - `type: optional "aws"`

              default: aws

            - `account_id: string`

            - `signed_principal: string`

              The AWS-signed ARN of the IAM principal that requested the token.

          - `Azure object`

            Asserting party: the Azure subscription the organization is bound to.

            - `type: optional "azure"`

              default: azure

            - `subscription_id: string`

          - `Gcp object`

            Asserting party: the GCP project the organization is bound to.

            - `type: optional "gcp"`

              default: gcp

            - `project_number: string`

          - `Oidc object`

            Asserting party: a customer-registered OIDC federation issuer.

            - `type: optional "oidc"`

              default: oidc

            - `issuer: optional string or null`

              The federation issuer's URL. Null when the presented credential failed verification.

        - `ip_address: optional string or null`

        - `subject: optional string or null`

          The provider's verified identifier for the caller; its form depends on the provider.

        - `user_agent: optional string or null`

      - `AttestedDeviceActor object`

        An attested mobile device authenticated via Apple App Attest.

        - `type: optional "attested_device_actor"`

          default: attested_device_actor

        - `external_client_id: string`

        - `kid_hash: string`

        - `ip_address: optional string or null`

        - `user_agent: optional string or null`

    - `claude_artifact_id: string`

      Tagged ID of the artifact that was locked or unlocked.

    - `id: optional string`

      Unique identifier for the activity e.g. 'activity_abcd1234'

    - `created_at: optional string`

      When this activity occurred.

      format: date-time

    - `organization_id: optional string or null`

      Organization ID this activity is associated with

    - `organization_uuid: optional string or null`

      Organization UUID where the activity occurred. Null when the activity is not tied to an organization (for example, login and logout events or calls to the Compliance API).

  - `ClaudeArtifactMoved object`

    An artifact was moved into, out of or between folders, by its owner or by someone else, whether or not a folder is shared; an artifact that leaves its folder as part of another event, such as its own deletion or the erasure of an account, might not be recorded as a move.

    - `type: optional "claude_artifact_moved"`

      default: claude_artifact_moved

    - `actor: APIActor or UserActor or UnauthenticatedUserActor or 9 more`

      - `APIActor object`

        - `type: optional "api_actor"`

          default: api_actor

        - `api_key_id: string`

        - `ip_address: string`

        - `user_agent: string`

      - `UserActor object`

        - `type: optional "user_actor"`

          default: user_actor

        - `email_address: string`

          format: email

        - `ip_address: string`

        - `user_agent: string`

        - `user_id: string`

      - `UnauthenticatedUserActor object`

        - `type: optional "unauthenticated_user_actor"`

          default: unauthenticated_user_actor

        - `ip_address: string`

        - `user_agent: string`

        - `unauthenticated_email_address: optional string or null`

          format: email

      - `AnthropicActor object`

        - `type: optional "anthropic_actor"`

          default: anthropic_actor

        - `email_address: optional string or null`

          format: email

      - `SystemActor object`

        Automated background processing performed by Anthropic systems, acting
        without a user or customer credential.

        - `type: optional "system_actor"`

          default: system_actor

        - `service: optional string or null`

          Name of the automated process that performed the action, when known.

      - `AgentActor object`

        An agent acting under its own identity rather than a user's.

        - `type: optional "agent_actor"`

          default: agent_actor

        - `agent_id: string`

          The agent's ID, such as "cagt_01HX...".

      - `AdminAPIKeyActor object`

        - `type: optional "admin_api_key_actor"`

          default: admin_api_key_actor

        - `admin_api_key_id: string`

        - `ip_address: string`

        - `user_agent: string`

      - `ServiceAccountActor object`

        - `type: optional "service_account_actor"`

          default: service_account_actor

        - `ip_address: string`

        - `service_account_id: string`

        - `user_agent: string`

      - `ScimDirectorySyncActor object`

        - `type: optional "scim_directory_sync_actor"`

          default: scim_directory_sync_actor

        - `directory_id: string`

        - `workos_event_id: string`

        - `idp_connection_type: optional string or null`

      - `FederatedIdentityActor object`

        A federated external workload authenticated via a verified OIDC token.

        Carries the verified issuer, subject, and audience claims from the
        presented JWT.

        - `type: optional "federated_identity_actor"`

          default: federated_identity_actor

        - `issuer: string`

        - `subject: string`

        - `audience: optional array of string`

        - `ip_address: optional string or null`

        - `user_agent: optional string or null`

      - `FederatedActor object`

        An external identity asserted by a trusted provider — a cloud-provider
        gateway or a customer-registered federation issuer — acting without an
        Anthropic-provisioned account or service account.

        - `type: optional "federated_actor"`

          default: federated_actor

        - `provider: Aws or Azure or Gcp or Oidc`

          - `Aws object`

            Asserting party: the AWS account the organization is bound to.

            - `type: optional "aws"`

              default: aws

            - `account_id: string`

            - `signed_principal: string`

              The AWS-signed ARN of the IAM principal that requested the token.

          - `Azure object`

            Asserting party: the Azure subscription the organization is bound to.

            - `type: optional "azure"`

              default: azure

            - `subscription_id: string`

          - `Gcp object`

            Asserting party: the GCP project the organization is bound to.

            - `type: optional "gcp"`

              default: gcp

            - `project_number: string`

          - `Oidc object`

            Asserting party: a customer-registered OIDC federation issuer.

            - `type: optional "oidc"`

              default: oidc

            - `issuer: optional string or null`

              The federation issuer's URL. Null when the presented credential failed verification.

        - `ip_address: optional string or null`

        - `subject: optional string or null`

          The provider's verified identifier for the caller; its form depends on the provider.

        - `user_agent: optional string or null`

      - `AttestedDeviceActor object`

        An attested mobile device authenticated via Apple App Attest.

        - `type: optional "attested_device_actor"`

          default: attested_device_actor

        - `external_client_id: string`

        - `kid_hash: string`

        - `ip_address: optional string or null`

        - `user_agent: optional string or null`

    - `claude_artifact_id: string`

      Tagged ID of the artifact that was moved.

    - `id: optional string`

      Unique identifier for the activity e.g. 'activity_abcd1234'

    - `created_at: optional string`

      When this activity occurred.

      format: date-time

    - `member_gained_count: optional number or null`

      The number of people with whom the folder holding the artifact, or a folder containing that folder, was individually shared after the move and none was before; people reached only through a group or organization-wide sharing are not counted, so zero does not mean that nobody gained access, and all four counts are absent when they could not be determined.

    - `member_lost_count: optional number or null`

      The number of people with whom the folder holding the artifact, or a folder containing that folder, was individually shared before the move and none was after; people who had access only through a group or organization-wide sharing are not counted, so zero does not mean that nobody lost access, and those counted may still have access to the artifact another way.

    - `member_lowered_count: optional number or null`

      The number of people whose individually shared access level, through the folder holding the artifact and the folders containing that folder, was lower after the move than before.

    - `member_raised_count: optional number or null`

      The number of people whose individually shared access level, through the folder holding the artifact and the folders containing that folder, was higher after the move than before.

    - `moved_by_owner: optional boolean or null`

      True when the person who moved the artifact was its owner, false when it was someone else.

    - `organization_id: optional string or null`

      Organization ID this activity is associated with

    - `organization_uuid: optional string or null`

      Organization UUID where the activity occurred. Null when the activity is not tied to an organization (for example, login and logout events or calls to the Compliance API).

    - `parent_claude_artifact_folder_id: optional string or null`

      Tagged ID ("cfld_...") of the folder the artifact was in after the move; absent when it was left in no folder.

    - `previous_parent_claude_artifact_folder_id: optional string or null`

      Tagged ID ("cfld_...") of the folder the artifact was in before the move; absent when it was in no folder, or when that could not be determined.

  - `ClaudeArtifactOrganizationPinUpdated object`

    An artifact was pinned so that members see it first among the organization's shared artifacts, or the pin was removed. Pinning does not change who can open the artifact.

    - `type: optional "claude_artifact_organization_pin_updated"`

      default: claude_artifact_organization_pin_updated

    - `action: "pinned" or "unpinned" or "unspecified"`

      Whether the artifact was pinned or unpinned.

      - `"pinned"`

      - `"unpinned"`

      - `"unspecified"`

    - `actor: APIActor or UserActor or UnauthenticatedUserActor or 9 more`

      - `APIActor object`

        - `type: optional "api_actor"`

          default: api_actor

        - `api_key_id: string`

        - `ip_address: string`

        - `user_agent: string`

      - `UserActor object`

        - `type: optional "user_actor"`

          default: user_actor

        - `email_address: string`

          format: email

        - `ip_address: string`

        - `user_agent: string`

        - `user_id: string`

      - `UnauthenticatedUserActor object`

        - `type: optional "unauthenticated_user_actor"`

          default: unauthenticated_user_actor

        - `ip_address: string`

        - `user_agent: string`

        - `unauthenticated_email_address: optional string or null`

          format: email

      - `AnthropicActor object`

        - `type: optional "anthropic_actor"`

          default: anthropic_actor

        - `email_address: optional string or null`

          format: email

      - `SystemActor object`

        Automated background processing performed by Anthropic systems, acting
        without a user or customer credential.

        - `type: optional "system_actor"`

          default: system_actor

        - `service: optional string or null`

          Name of the automated process that performed the action, when known.

      - `AgentActor object`

        An agent acting under its own identity rather than a user's.

        - `type: optional "agent_actor"`

          default: agent_actor

        - `agent_id: string`

          The agent's ID, such as "cagt_01HX...".

      - `AdminAPIKeyActor object`

        - `type: optional "admin_api_key_actor"`

          default: admin_api_key_actor

        - `admin_api_key_id: string`

        - `ip_address: string`

        - `user_agent: string`

      - `ServiceAccountActor object`

        - `type: optional "service_account_actor"`

          default: service_account_actor

        - `ip_address: string`

        - `service_account_id: string`

        - `user_agent: string`

      - `ScimDirectorySyncActor object`

        - `type: optional "scim_directory_sync_actor"`

          default: scim_directory_sync_actor

        - `directory_id: string`

        - `workos_event_id: string`

        - `idp_connection_type: optional string or null`

      - `FederatedIdentityActor object`

        A federated external workload authenticated via a verified OIDC token.

        Carries the verified issuer, subject, and audience claims from the
        presented JWT.

        - `type: optional "federated_identity_actor"`

          default: federated_identity_actor

        - `issuer: string`

        - `subject: string`

        - `audience: optional array of string`

        - `ip_address: optional string or null`

        - `user_agent: optional string or null`

      - `FederatedActor object`

        An external identity asserted by a trusted provider — a cloud-provider
        gateway or a customer-registered federation issuer — acting without an
        Anthropic-provisioned account or service account.

        - `type: optional "federated_actor"`

          default: federated_actor

        - `provider: Aws or Azure or Gcp or Oidc`

          - `Aws object`

            Asserting party: the AWS account the organization is bound to.

            - `type: optional "aws"`

              default: aws

            - `account_id: string`

            - `signed_principal: string`

              The AWS-signed ARN of the IAM principal that requested the token.

          - `Azure object`

            Asserting party: the Azure subscription the organization is bound to.

            - `type: optional "azure"`

              default: azure

            - `subscription_id: string`

          - `Gcp object`

            Asserting party: the GCP project the organization is bound to.

            - `type: optional "gcp"`

              default: gcp

            - `project_number: string`

          - `Oidc object`

            Asserting party: a customer-registered OIDC federation issuer.

            - `type: optional "oidc"`

              default: oidc

            - `issuer: optional string or null`

              The federation issuer's URL. Null when the presented credential failed verification.

        - `ip_address: optional string or null`

        - `subject: optional string or null`

          The provider's verified identifier for the caller; its form depends on the provider.

        - `user_agent: optional string or null`

      - `AttestedDeviceActor object`

        An attested mobile device authenticated via Apple App Attest.

        - `type: optional "attested_device_actor"`

          default: attested_device_actor

        - `external_client_id: string`

        - `kid_hash: string`

        - `ip_address: optional string or null`

        - `user_agent: optional string or null`

    - `claude_artifact_id: string`

      Tagged ID of the artifact that was pinned or unpinned.

    - `id: optional string`

      Unique identifier for the activity e.g. 'activity_abcd1234'

    - `created_at: optional string`

      When this activity occurred.

      format: date-time

    - `group_id: optional string or null`

      Tagged ID of the group the pin is for; absent when it is for the whole organization.

    - `organization_id: optional string or null`

      Organization ID this activity is associated with

    - `organization_uuid: optional string or null`

      Organization UUID where the activity occurred. Null when the activity is not tied to an organization (for example, login and logout events or calls to the Compliance API).

  - `ClaudeArtifactPartnerSendRequested object`

    A member used "Send to" on an artifact to ask Claude to make a copy in a partner application, whether or not Claude made it; the member's Claude app reports these requests, and some may not be recorded.

    - `type: optional "claude_artifact_partner_send_requested"`

      default: claude_artifact_partner_send_requested

    - `actor: APIActor or UserActor or UnauthenticatedUserActor or 9 more`

      - `APIActor object`

        - `type: optional "api_actor"`

          default: api_actor

        - `api_key_id: string`

        - `ip_address: string`

        - `user_agent: string`

      - `UserActor object`

        - `type: optional "user_actor"`

          default: user_actor

        - `email_address: string`

          format: email

        - `ip_address: string`

        - `user_agent: string`

        - `user_id: string`

      - `UnauthenticatedUserActor object`

        - `type: optional "unauthenticated_user_actor"`

          default: unauthenticated_user_actor

        - `ip_address: string`

        - `user_agent: string`

        - `unauthenticated_email_address: optional string or null`

          format: email

      - `AnthropicActor object`

        - `type: optional "anthropic_actor"`

          default: anthropic_actor

        - `email_address: optional string or null`

          format: email

      - `SystemActor object`

        Automated background processing performed by Anthropic systems, acting
        without a user or customer credential.

        - `type: optional "system_actor"`

          default: system_actor

        - `service: optional string or null`

          Name of the automated process that performed the action, when known.

      - `AgentActor object`

        An agent acting under its own identity rather than a user's.

        - `type: optional "agent_actor"`

          default: agent_actor

        - `agent_id: string`

          The agent's ID, such as "cagt_01HX...".

      - `AdminAPIKeyActor object`

        - `type: optional "admin_api_key_actor"`

          default: admin_api_key_actor

        - `admin_api_key_id: string`

        - `ip_address: string`

        - `user_agent: string`

      - `ServiceAccountActor object`

        - `type: optional "service_account_actor"`

          default: service_account_actor

        - `ip_address: string`

        - `service_account_id: string`

        - `user_agent: string`

      - `ScimDirectorySyncActor object`

        - `type: optional "scim_directory_sync_actor"`

          default: scim_directory_sync_actor

        - `directory_id: string`

        - `workos_event_id: string`

        - `idp_connection_type: optional string or null`

      - `FederatedIdentityActor object`

        A federated external workload authenticated via a verified OIDC token.

        Carries the verified issuer, subject, and audience claims from the
        presented JWT.

        - `type: optional "federated_identity_actor"`

          default: federated_identity_actor

        - `issuer: string`

        - `subject: string`

        - `audience: optional array of string`

        - `ip_address: optional string or null`

        - `user_agent: optional string or null`

      - `FederatedActor object`

        An external identity asserted by a trusted provider — a cloud-provider
        gateway or a customer-registered federation issuer — acting without an
        Anthropic-provisioned account or service account.

        - `type: optional "federated_actor"`

          default: federated_actor

        - `provider: Aws or Azure or Gcp or Oidc`

          - `Aws object`

            Asserting party: the AWS account the organization is bound to.

            - `type: optional "aws"`

              default: aws

            - `account_id: string`

            - `signed_principal: string`

              The AWS-signed ARN of the IAM principal that requested the token.

          - `Azure object`

            Asserting party: the Azure subscription the organization is bound to.

            - `type: optional "azure"`

              default: azure

            - `subscription_id: string`

          - `Gcp object`

            Asserting party: the GCP project the organization is bound to.

            - `type: optional "gcp"`

              default: gcp

            - `project_number: string`

          - `Oidc object`

            Asserting party: a customer-registered OIDC federation issuer.

            - `type: optional "oidc"`

              default: oidc

            - `issuer: optional string or null`

              The federation issuer's URL. Null when the presented credential failed verification.

        - `ip_address: optional string or null`

        - `subject: optional string or null`

          The provider's verified identifier for the caller; its form depends on the provider.

        - `user_agent: optional string or null`

      - `AttestedDeviceActor object`

        An attested mobile device authenticated via Apple App Attest.

        - `type: optional "attested_device_actor"`

          default: attested_device_actor

        - `external_client_id: string`

        - `kid_hash: string`

        - `ip_address: optional string or null`

        - `user_agent: optional string or null`

    - `claude_artifact_id: string`

      Tagged ID of the artifact.

    - `partner_mcp_directory_server_id: string`

      Tagged ID of the partner's MCP directory listing (the listing's public ID), as reported by the member's Claude app. It is not independently verified.

    - `id: optional string`

      Unique identifier for the activity e.g. 'activity_abcd1234'

    - `created_at: optional string`

      When this activity occurred.

      format: date-time

    - `organization_id: optional string or null`

      Organization ID this activity is associated with

    - `organization_uuid: optional string or null`

      Organization UUID where the activity occurred. Null when the activity is not tied to an organization (for example, login and logout events or calls to the Compliance API).

  - `ClaudeArtifactSentToPartner object`

    A member sent an export of an artifact to a partner application ("Send to …" on the artifact; a partner is a third-party application listed in Claude's connector directory): a file exported from the artifact was made available over a temporary link for the chosen partner to fetch. One activity is recorded per send, in the artifact owner's organization with the sending member as actor, whether or not the partner then retrieved the file; the partner's own import of the file is not part of this record. The file's name and contents are not recorded.

    - `type: optional "claude_artifact_sent_to_partner"`

      default: claude_artifact_sent_to_partner

    - `actor: APIActor or UserActor or UnauthenticatedUserActor or 9 more`

      - `APIActor object`

        - `type: optional "api_actor"`

          default: api_actor

        - `api_key_id: string`

        - `ip_address: string`

        - `user_agent: string`

      - `UserActor object`

        - `type: optional "user_actor"`

          default: user_actor

        - `email_address: string`

          format: email

        - `ip_address: string`

        - `user_agent: string`

        - `user_id: string`

      - `UnauthenticatedUserActor object`

        - `type: optional "unauthenticated_user_actor"`

          default: unauthenticated_user_actor

        - `ip_address: string`

        - `user_agent: string`

        - `unauthenticated_email_address: optional string or null`

          format: email

      - `AnthropicActor object`

        - `type: optional "anthropic_actor"`

          default: anthropic_actor

        - `email_address: optional string or null`

          format: email

      - `SystemActor object`

        Automated background processing performed by Anthropic systems, acting
        without a user or customer credential.

        - `type: optional "system_actor"`

          default: system_actor

        - `service: optional string or null`

          Name of the automated process that performed the action, when known.

      - `AgentActor object`

        An agent acting under its own identity rather than a user's.

        - `type: optional "agent_actor"`

          default: agent_actor

        - `agent_id: string`

          The agent's ID, such as "cagt_01HX...".

      - `AdminAPIKeyActor object`

        - `type: optional "admin_api_key_actor"`

          default: admin_api_key_actor

        - `admin_api_key_id: string`

        - `ip_address: string`

        - `user_agent: string`

      - `ServiceAccountActor object`

        - `type: optional "service_account_actor"`

          default: service_account_actor

        - `ip_address: string`

        - `service_account_id: string`

        - `user_agent: string`

      - `ScimDirectorySyncActor object`

        - `type: optional "scim_directory_sync_actor"`

          default: scim_directory_sync_actor

        - `directory_id: string`

        - `workos_event_id: string`

        - `idp_connection_type: optional string or null`

      - `FederatedIdentityActor object`

        A federated external workload authenticated via a verified OIDC token.

        Carries the verified issuer, subject, and audience claims from the
        presented JWT.

        - `type: optional "federated_identity_actor"`

          default: federated_identity_actor

        - `issuer: string`

        - `subject: string`

        - `audience: optional array of string`

        - `ip_address: optional string or null`

        - `user_agent: optional string or null`

      - `FederatedActor object`

        An external identity asserted by a trusted provider — a cloud-provider
        gateway or a customer-registered federation issuer — acting without an
        Anthropic-provisioned account or service account.

        - `type: optional "federated_actor"`

          default: federated_actor

        - `provider: Aws or Azure or Gcp or Oidc`

          - `Aws object`

            Asserting party: the AWS account the organization is bound to.

            - `type: optional "aws"`

              default: aws

            - `account_id: string`

            - `signed_principal: string`

              The AWS-signed ARN of the IAM principal that requested the token.

          - `Azure object`

            Asserting party: the Azure subscription the organization is bound to.

            - `type: optional "azure"`

              default: azure

            - `subscription_id: string`

          - `Gcp object`

            Asserting party: the GCP project the organization is bound to.

            - `type: optional "gcp"`

              default: gcp

            - `project_number: string`

          - `Oidc object`

            Asserting party: a customer-registered OIDC federation issuer.

            - `type: optional "oidc"`

              default: oidc

            - `issuer: optional string or null`

              The federation issuer's URL. Null when the presented credential failed verification.

        - `ip_address: optional string or null`

        - `subject: optional string or null`

          The provider's verified identifier for the caller; its form depends on the provider.

        - `user_agent: optional string or null`

      - `AttestedDeviceActor object`

        An attested mobile device authenticated via Apple App Attest.

        - `type: optional "attested_device_actor"`

          default: attested_device_actor

        - `external_client_id: string`

        - `kid_hash: string`

        - `ip_address: optional string or null`

        - `user_agent: optional string or null`

    - `claude_artifact_id: string`

      Tagged ID of the artifact the file was exported from.

    - `claude_artifact_send_id: string`

      Tagged ID of this send; a new one for every link created, so two sends of the same artifact to the same partner are distinct.

    - `claude_artifact_version_id: string`

      The version of the artifact served to the member when they sent it.

    - `mime_type: string`

      MIME type of the exported file, for example `text/html`.

    - `size_bytes: number`

      Size of the exported file in bytes.

    - `id: optional string`

      Unique identifier for the activity e.g. 'activity_abcd1234'

    - `created_at: optional string`

      When this activity occurred.

      format: date-time

    - `organization_id: optional string or null`

      Organization ID this activity is associated with

    - `organization_uuid: optional string or null`

      Organization UUID where the activity occurred. Null when the activity is not tied to an organization (for example, login and logout events or calls to the Compliance API).

    - `partner_mcp_directory_server_id: optional string or null`

      Tagged ID of the partner's MCP directory listing (the listing's public ID), as reported by the member's Claude app when it sent the file. It is not independently verified, and is absent when the app did not report a valid listing ID.

  - `ClaudeArtifactTypeDefaultUpdated object`

    An organization's default artifact for an artifact type (for example, its default design system) was set or cleared. Neither artifact named is itself modified.

    - `type: optional "claude_artifact_type_default_updated"`

      default: claude_artifact_type_default_updated

    - `action: "cleared" or "set" or "unspecified"`

      Whether the default was set or cleared.

      - `"cleared"`

      - `"set"`

      - `"unspecified"`

    - `actor: APIActor or UserActor or UnauthenticatedUserActor or 9 more`

      - `APIActor object`

        - `type: optional "api_actor"`

          default: api_actor

        - `api_key_id: string`

        - `ip_address: string`

        - `user_agent: string`

      - `UserActor object`

        - `type: optional "user_actor"`

          default: user_actor

        - `email_address: string`

          format: email

        - `ip_address: string`

        - `user_agent: string`

        - `user_id: string`

      - `UnauthenticatedUserActor object`

        - `type: optional "unauthenticated_user_actor"`

          default: unauthenticated_user_actor

        - `ip_address: string`

        - `user_agent: string`

        - `unauthenticated_email_address: optional string or null`

          format: email

      - `AnthropicActor object`

        - `type: optional "anthropic_actor"`

          default: anthropic_actor

        - `email_address: optional string or null`

          format: email

      - `SystemActor object`

        Automated background processing performed by Anthropic systems, acting
        without a user or customer credential.

        - `type: optional "system_actor"`

          default: system_actor

        - `service: optional string or null`

          Name of the automated process that performed the action, when known.

      - `AgentActor object`

        An agent acting under its own identity rather than a user's.

        - `type: optional "agent_actor"`

          default: agent_actor

        - `agent_id: string`

          The agent's ID, such as "cagt_01HX...".

      - `AdminAPIKeyActor object`

        - `type: optional "admin_api_key_actor"`

          default: admin_api_key_actor

        - `admin_api_key_id: string`

        - `ip_address: string`

        - `user_agent: string`

      - `ServiceAccountActor object`

        - `type: optional "service_account_actor"`

          default: service_account_actor

        - `ip_address: string`

        - `service_account_id: string`

        - `user_agent: string`

      - `ScimDirectorySyncActor object`

        - `type: optional "scim_directory_sync_actor"`

          default: scim_directory_sync_actor

        - `directory_id: string`

        - `workos_event_id: string`

        - `idp_connection_type: optional string or null`

      - `FederatedIdentityActor object`

        A federated external workload authenticated via a verified OIDC token.

        Carries the verified issuer, subject, and audience claims from the
        presented JWT.

        - `type: optional "federated_identity_actor"`

          default: federated_identity_actor

        - `issuer: string`

        - `subject: string`

        - `audience: optional array of string`

        - `ip_address: optional string or null`

        - `user_agent: optional string or null`

      - `FederatedActor object`

        An external identity asserted by a trusted provider — a cloud-provider
        gateway or a customer-registered federation issuer — acting without an
        Anthropic-provisioned account or service account.

        - `type: optional "federated_actor"`

          default: federated_actor

        - `provider: Aws or Azure or Gcp or Oidc`

          - `Aws object`

            Asserting party: the AWS account the organization is bound to.

            - `type: optional "aws"`

              default: aws

            - `account_id: string`

            - `signed_principal: string`

              The AWS-signed ARN of the IAM principal that requested the token.

          - `Azure object`

            Asserting party: the Azure subscription the organization is bound to.

            - `type: optional "azure"`

              default: azure

            - `subscription_id: string`

          - `Gcp object`

            Asserting party: the GCP project the organization is bound to.

            - `type: optional "gcp"`

              default: gcp

            - `project_number: string`

          - `Oidc object`

            Asserting party: a customer-registered OIDC federation issuer.

            - `type: optional "oidc"`

              default: oidc

            - `issuer: optional string or null`

              The federation issuer's URL. Null when the presented credential failed verification.

        - `ip_address: optional string or null`

        - `subject: optional string or null`

          The provider's verified identifier for the caller; its form depends on the provider.

        - `user_agent: optional string or null`

      - `AttestedDeviceActor object`

        An attested mobile device authenticated via Apple App Attest.

        - `type: optional "attested_device_actor"`

          default: attested_device_actor

        - `external_client_id: string`

        - `kid_hash: string`

        - `ip_address: optional string or null`

        - `user_agent: optional string or null`

    - `claude_artifact_id: string`

      Tagged ID of the artifact that was made the default, or of the artifact that was the default until it was cleared.

    - `scope: "org" or "unspecified"`

      Whose default changed.

      - `"org"`

      - `"unspecified"`

    - `type_claude_artifact_id: string`

      Tagged ID of the published artifact that defines the template (for example, the design-system template) whose default changed.

    - `id: optional string`

      Unique identifier for the activity e.g. 'activity_abcd1234'

    - `created_at: optional string`

      When this activity occurred.

      format: date-time

    - `organization_id: optional string or null`

      Organization ID this activity is associated with

    - `organization_uuid: optional string or null`

      Organization UUID where the activity occurred. Null when the activity is not tied to an organization (for example, login and logout events or calls to the Compliance API).

  - `ClaudeArtifactTypePinUpdated object`

    An artifact was pinned or unpinned for an artifact type (for example, a design system was pinned so every member sees it in their picker). Neither artifact named is itself modified, and pinning does not change who can open it.

    - `type: optional "claude_artifact_type_pin_updated"`

      default: claude_artifact_type_pin_updated

    - `action: "pinned" or "unpinned" or "unspecified"`

      Whether the artifact was pinned or unpinned.

      - `"pinned"`

      - `"unpinned"`

      - `"unspecified"`

    - `actor: APIActor or UserActor or UnauthenticatedUserActor or 9 more`

      - `APIActor object`

        - `type: optional "api_actor"`

          default: api_actor

        - `api_key_id: string`

        - `ip_address: string`

        - `user_agent: string`

      - `UserActor object`

        - `type: optional "user_actor"`

          default: user_actor

        - `email_address: string`

          format: email

        - `ip_address: string`

        - `user_agent: string`

        - `user_id: string`

      - `UnauthenticatedUserActor object`

        - `type: optional "unauthenticated_user_actor"`

          default: unauthenticated_user_actor

        - `ip_address: string`

        - `user_agent: string`

        - `unauthenticated_email_address: optional string or null`

          format: email

      - `AnthropicActor object`

        - `type: optional "anthropic_actor"`

          default: anthropic_actor

        - `email_address: optional string or null`

          format: email

      - `SystemActor object`

        Automated background processing performed by Anthropic systems, acting
        without a user or customer credential.

        - `type: optional "system_actor"`

          default: system_actor

        - `service: optional string or null`

          Name of the automated process that performed the action, when known.

      - `AgentActor object`

        An agent acting under its own identity rather than a user's.

        - `type: optional "agent_actor"`

          default: agent_actor

        - `agent_id: string`

          The agent's ID, such as "cagt_01HX...".

      - `AdminAPIKeyActor object`

        - `type: optional "admin_api_key_actor"`

          default: admin_api_key_actor

        - `admin_api_key_id: string`

        - `ip_address: string`

        - `user_agent: string`

      - `ServiceAccountActor object`

        - `type: optional "service_account_actor"`

          default: service_account_actor

        - `ip_address: string`

        - `service_account_id: string`

        - `user_agent: string`

      - `ScimDirectorySyncActor object`

        - `type: optional "scim_directory_sync_actor"`

          default: scim_directory_sync_actor

        - `directory_id: string`

        - `workos_event_id: string`

        - `idp_connection_type: optional string or null`

      - `FederatedIdentityActor object`

        A federated external workload authenticated via a verified OIDC token.

        Carries the verified issuer, subject, and audience claims from the
        presented JWT.

        - `type: optional "federated_identity_actor"`

          default: federated_identity_actor

        - `issuer: string`

        - `subject: string`

        - `audience: optional array of string`

        - `ip_address: optional string or null`

        - `user_agent: optional string or null`

      - `FederatedActor object`

        An external identity asserted by a trusted provider — a cloud-provider
        gateway or a customer-registered federation issuer — acting without an
        Anthropic-provisioned account or service account.

        - `type: optional "federated_actor"`

          default: federated_actor

        - `provider: Aws or Azure or Gcp or Oidc`

          - `Aws object`

            Asserting party: the AWS account the organization is bound to.

            - `type: optional "aws"`

              default: aws

            - `account_id: string`

            - `signed_principal: string`

              The AWS-signed ARN of the IAM principal that requested the token.

          - `Azure object`

            Asserting party: the Azure subscription the organization is bound to.

            - `type: optional "azure"`

              default: azure

            - `subscription_id: string`

          - `Gcp object`

            Asserting party: the GCP project the organization is bound to.

            - `type: optional "gcp"`

              default: gcp

            - `project_number: string`

          - `Oidc object`

            Asserting party: a customer-registered OIDC federation issuer.

            - `type: optional "oidc"`

              default: oidc

            - `issuer: optional string or null`

              The federation issuer's URL. Null when the presented credential failed verification.

        - `ip_address: optional string or null`

        - `subject: optional string or null`

          The provider's verified identifier for the caller; its form depends on the provider.

        - `user_agent: optional string or null`

      - `AttestedDeviceActor object`

        An attested mobile device authenticated via Apple App Attest.

        - `type: optional "attested_device_actor"`

          default: attested_device_actor

        - `external_client_id: string`

        - `kid_hash: string`

        - `ip_address: optional string or null`

        - `user_agent: optional string or null`

    - `claude_artifact_id: string`

      Tagged ID of the artifact that was pinned or unpinned.

    - `type_claude_artifact_id: string`

      Tagged ID of the published artifact that defines the template (for example, the design-system template) the pin belongs to.

    - `id: optional string`

      Unique identifier for the activity e.g. 'activity_abcd1234'

    - `created_at: optional string`

      When this activity occurred.

      format: date-time

    - `organization_id: optional string or null`

      Organization ID this activity is associated with

    - `organization_uuid: optional string or null`

      Organization UUID where the activity occurred. Null when the activity is not tied to an organization (for example, login and logout events or calls to the Compliance API).

  - `ClaudeChatAccessFailed object`

    A user was denied access to a Claude.ai chat conversation.

    - `type: optional "claude_chat_access_failed"`

      default: claude_chat_access_failed

    - `actor: APIActor or UserActor or UnauthenticatedUserActor or 9 more`

      - `APIActor object`

        - `type: optional "api_actor"`

          default: api_actor

        - `api_key_id: string`

        - `ip_address: string`

        - `user_agent: string`

      - `UserActor object`

        - `type: optional "user_actor"`

          default: user_actor

        - `email_address: string`

          format: email

        - `ip_address: string`

        - `user_agent: string`

        - `user_id: string`

      - `UnauthenticatedUserActor object`

        - `type: optional "unauthenticated_user_actor"`

          default: unauthenticated_user_actor

        - `ip_address: string`

        - `user_agent: string`

        - `unauthenticated_email_address: optional string or null`

          format: email

      - `AnthropicActor object`

        - `type: optional "anthropic_actor"`

          default: anthropic_actor

        - `email_address: optional string or null`

          format: email

      - `SystemActor object`

        Automated background processing performed by Anthropic systems, acting
        without a user or customer credential.

        - `type: optional "system_actor"`

          default: system_actor

        - `service: optional string or null`

          Name of the automated process that performed the action, when known.

      - `AgentActor object`

        An agent acting under its own identity rather than a user's.

        - `type: optional "agent_actor"`

          default: agent_actor

        - `agent_id: string`

          The agent's ID, such as "cagt_01HX...".

      - `AdminAPIKeyActor object`

        - `type: optional "admin_api_key_actor"`

          default: admin_api_key_actor

        - `admin_api_key_id: string`

        - `ip_address: string`

        - `user_agent: string`

      - `ServiceAccountActor object`

        - `type: optional "service_account_actor"`

          default: service_account_actor

        - `ip_address: string`

        - `service_account_id: string`

        - `user_agent: string`

      - `ScimDirectorySyncActor object`

        - `type: optional "scim_directory_sync_actor"`

          default: scim_directory_sync_actor

        - `directory_id: string`

        - `workos_event_id: string`

        - `idp_connection_type: optional string or null`

      - `FederatedIdentityActor object`

        A federated external workload authenticated via a verified OIDC token.

        Carries the verified issuer, subject, and audience claims from the
        presented JWT.

        - `type: optional "federated_identity_actor"`

          default: federated_identity_actor

        - `issuer: string`

        - `subject: string`

        - `audience: optional array of string`

        - `ip_address: optional string or null`

        - `user_agent: optional string or null`

      - `FederatedActor object`

        An external identity asserted by a trusted provider — a cloud-provider
        gateway or a customer-registered federation issuer — acting without an
        Anthropic-provisioned account or service account.

        - `type: optional "federated_actor"`

          default: federated_actor

        - `provider: Aws or Azure or Gcp or Oidc`

          - `Aws object`

            Asserting party: the AWS account the organization is bound to.

            - `type: optional "aws"`

              default: aws

            - `account_id: string`

            - `signed_principal: string`

              The AWS-signed ARN of the IAM principal that requested the token.

          - `Azure object`

            Asserting party: the Azure subscription the organization is bound to.

            - `type: optional "azure"`

              default: azure

            - `subscription_id: string`

          - `Gcp object`

            Asserting party: the GCP project the organization is bound to.

            - `type: optional "gcp"`

              default: gcp

            - `project_number: string`

          - `Oidc object`

            Asserting party: a customer-registered OIDC federation issuer.

            - `type: optional "oidc"`

              default: oidc

            - `issuer: optional string or null`

              The federation issuer's URL. Null when the presented credential failed verification.

        - `ip_address: optional string or null`

        - `subject: optional string or null`

          The provider's verified identifier for the caller; its form depends on the provider.

        - `user_agent: optional string or null`

      - `AttestedDeviceActor object`

        An attested mobile device authenticated via Apple App Attest.

        - `type: optional "attested_device_actor"`

          default: attested_device_actor

        - `external_client_id: string`

        - `kid_hash: string`

        - `ip_address: optional string or null`

        - `user_agent: optional string or null`

    - `claude_chat_id: string`

      The chat conversation the user was denied access to, e.g. "claude_chat_01Ab...".

    - `id: optional string`

      Unique identifier for the activity e.g. 'activity_abcd1234'

    - `created_at: optional string`

      When this activity occurred.

      format: date-time

    - `organization_id: optional string or null`

      Organization ID this activity is associated with

    - `organization_uuid: optional string or null`

      Organization UUID where the activity occurred. Null when the activity is not tied to an organization (for example, login and logout events or calls to the Compliance API).

  - `ClaudeChatCreated object`

    User created a chat.

    - `type: optional "claude_chat_created"`

      default: claude_chat_created

    - `actor: APIActor or UserActor or UnauthenticatedUserActor or 9 more`

      - `APIActor object`

        - `type: optional "api_actor"`

          default: api_actor

        - `api_key_id: string`

        - `ip_address: string`

        - `user_agent: string`

      - `UserActor object`

        - `type: optional "user_actor"`

          default: user_actor

        - `email_address: string`

          format: email

        - `ip_address: string`

        - `user_agent: string`

        - `user_id: string`

      - `UnauthenticatedUserActor object`

        - `type: optional "unauthenticated_user_actor"`

          default: unauthenticated_user_actor

        - `ip_address: string`

        - `user_agent: string`

        - `unauthenticated_email_address: optional string or null`

          format: email

      - `AnthropicActor object`

        - `type: optional "anthropic_actor"`

          default: anthropic_actor

        - `email_address: optional string or null`

          format: email

      - `SystemActor object`

        Automated background processing performed by Anthropic systems, acting
        without a user or customer credential.

        - `type: optional "system_actor"`

          default: system_actor

        - `service: optional string or null`

          Name of the automated process that performed the action, when known.

      - `AgentActor object`

        An agent acting under its own identity rather than a user's.

        - `type: optional "agent_actor"`

          default: agent_actor

        - `agent_id: string`

          The agent's ID, such as "cagt_01HX...".

      - `AdminAPIKeyActor object`

        - `type: optional "admin_api_key_actor"`

          default: admin_api_key_actor

        - `admin_api_key_id: string`

        - `ip_address: string`

        - `user_agent: string`

      - `ServiceAccountActor object`

        - `type: optional "service_account_actor"`

          default: service_account_actor

        - `ip_address: string`

        - `service_account_id: string`

        - `user_agent: string`

      - `ScimDirectorySyncActor object`

        - `type: optional "scim_directory_sync_actor"`

          default: scim_directory_sync_actor

        - `directory_id: string`

        - `workos_event_id: string`

        - `idp_connection_type: optional string or null`

      - `FederatedIdentityActor object`

        A federated external workload authenticated via a verified OIDC token.

        Carries the verified issuer, subject, and audience claims from the
        presented JWT.

        - `type: optional "federated_identity_actor"`

          default: federated_identity_actor

        - `issuer: string`

        - `subject: string`

        - `audience: optional array of string`

        - `ip_address: optional string or null`

        - `user_agent: optional string or null`

      - `FederatedActor object`

        An external identity asserted by a trusted provider — a cloud-provider
        gateway or a customer-registered federation issuer — acting without an
        Anthropic-provisioned account or service account.

        - `type: optional "federated_actor"`

          default: federated_actor

        - `provider: Aws or Azure or Gcp or Oidc`

          - `Aws object`

            Asserting party: the AWS account the organization is bound to.

            - `type: optional "aws"`

              default: aws

            - `account_id: string`

            - `signed_principal: string`

              The AWS-signed ARN of the IAM principal that requested the token.

          - `Azure object`

            Asserting party: the Azure subscription the organization is bound to.

            - `type: optional "azure"`

              default: azure

            - `subscription_id: string`

          - `Gcp object`

            Asserting party: the GCP project the organization is bound to.

            - `type: optional "gcp"`

              default: gcp

            - `project_number: string`

          - `Oidc object`

            Asserting party: a customer-registered OIDC federation issuer.

            - `type: optional "oidc"`

              default: oidc

            - `issuer: optional string or null`

              The federation issuer's URL. Null when the presented credential failed verification.

        - `ip_address: optional string or null`

        - `subject: optional string or null`

          The provider's verified identifier for the caller; its form depends on the provider.

        - `user_agent: optional string or null`

      - `AttestedDeviceActor object`

        An attested mobile device authenticated via Apple App Attest.

        - `type: optional "attested_device_actor"`

          default: attested_device_actor

        - `external_client_id: string`

        - `kid_hash: string`

        - `ip_address: optional string or null`

        - `user_agent: optional string or null`

    - `claude_chat_id: string`

      Tagged ID of the created conversation, e.g. "claude_chat_01HX...".

    - `id: optional string`

      Unique identifier for the activity e.g. 'activity_abcd1234'

    - `claude_project_id: optional string or null`

      Tagged ID of the project the chat was created in, if any, e.g. "claude_proj_01HX...".

    - `created_at: optional string`

      When this activity occurred.

      format: date-time

    - `organization_id: optional string or null`

      Organization ID this activity is associated with

    - `organization_uuid: optional string or null`

      Organization UUID where the activity occurred. Null when the activity is not tied to an organization (for example, login and logout events or calls to the Compliance API).

  - `ClaudeChatDeleted object`

    A Claude.ai chat conversation was deleted.

    - `type: optional "claude_chat_deleted"`

      default: claude_chat_deleted

    - `actor: APIActor or UserActor or UnauthenticatedUserActor or 9 more`

      - `APIActor object`

        - `type: optional "api_actor"`

          default: api_actor

        - `api_key_id: string`

        - `ip_address: string`

        - `user_agent: string`

      - `UserActor object`

        - `type: optional "user_actor"`

          default: user_actor

        - `email_address: string`

          format: email

        - `ip_address: string`

        - `user_agent: string`

        - `user_id: string`

      - `UnauthenticatedUserActor object`

        - `type: optional "unauthenticated_user_actor"`

          default: unauthenticated_user_actor

        - `ip_address: string`

        - `user_agent: string`

        - `unauthenticated_email_address: optional string or null`

          format: email

      - `AnthropicActor object`

        - `type: optional "anthropic_actor"`

          default: anthropic_actor

        - `email_address: optional string or null`

          format: email

      - `SystemActor object`

        Automated background processing performed by Anthropic systems, acting
        without a user or customer credential.

        - `type: optional "system_actor"`

          default: system_actor

        - `service: optional string or null`

          Name of the automated process that performed the action, when known.

      - `AgentActor object`

        An agent acting under its own identity rather than a user's.

        - `type: optional "agent_actor"`

          default: agent_actor

        - `agent_id: string`

          The agent's ID, such as "cagt_01HX...".

      - `AdminAPIKeyActor object`

        - `type: optional "admin_api_key_actor"`

          default: admin_api_key_actor

        - `admin_api_key_id: string`

        - `ip_address: string`

        - `user_agent: string`

      - `ServiceAccountActor object`

        - `type: optional "service_account_actor"`

          default: service_account_actor

        - `ip_address: string`

        - `service_account_id: string`

        - `user_agent: string`

      - `ScimDirectorySyncActor object`

        - `type: optional "scim_directory_sync_actor"`

          default: scim_directory_sync_actor

        - `directory_id: string`

        - `workos_event_id: string`

        - `idp_connection_type: optional string or null`

      - `FederatedIdentityActor object`

        A federated external workload authenticated via a verified OIDC token.

        Carries the verified issuer, subject, and audience claims from the
        presented JWT.

        - `type: optional "federated_identity_actor"`

          default: federated_identity_actor

        - `issuer: string`

        - `subject: string`

        - `audience: optional array of string`

        - `ip_address: optional string or null`

        - `user_agent: optional string or null`

      - `FederatedActor object`

        An external identity asserted by a trusted provider — a cloud-provider
        gateway or a customer-registered federation issuer — acting without an
        Anthropic-provisioned account or service account.

        - `type: optional "federated_actor"`

          default: federated_actor

        - `provider: Aws or Azure or Gcp or Oidc`

          - `Aws object`

            Asserting party: the AWS account the organization is bound to.

            - `type: optional "aws"`

              default: aws

            - `account_id: string`

            - `signed_principal: string`

              The AWS-signed ARN of the IAM principal that requested the token.

          - `Azure object`

            Asserting party: the Azure subscription the organization is bound to.

            - `type: optional "azure"`

              default: azure

            - `subscription_id: string`

          - `Gcp object`

            Asserting party: the GCP project the organization is bound to.

            - `type: optional "gcp"`

              default: gcp

            - `project_number: string`

          - `Oidc object`

            Asserting party: a customer-registered OIDC federation issuer.

            - `type: optional "oidc"`

              default: oidc

            - `issuer: optional string or null`

              The federation issuer's URL. Null when the presented credential failed verification.

        - `ip_address: optional string or null`

        - `subject: optional string or null`

          The provider's verified identifier for the caller; its form depends on the provider.

        - `user_agent: optional string or null`

      - `AttestedDeviceActor object`

        An attested mobile device authenticated via Apple App Attest.

        - `type: optional "attested_device_actor"`

          default: attested_device_actor

        - `external_client_id: string`

        - `kid_hash: string`

        - `ip_address: optional string or null`

        - `user_agent: optional string or null`

    - `claude_chat_id: string`

      The chat conversation that was deleted, e.g. "claude_chat_01HX...".

    - `id: optional string`

      Unique identifier for the activity e.g. 'activity_abcd1234'

    - `claude_project_id: optional string or null`

      The project the chat belonged to, if any, e.g. "claude_proj_01HX...".

    - `created_at: optional string`

      When this activity occurred.

      format: date-time

    - `organization_id: optional string or null`

      Organization ID this activity is associated with

    - `organization_uuid: optional string or null`

      Organization UUID where the activity occurred. Null when the activity is not tied to an organization (for example, login and logout events or calls to the Compliance API).

  - `ClaudeChatDeletionFailed object`

    A request to delete a Claude.ai chat conversation failed.

    - `type: optional "claude_chat_deletion_failed"`

      default: claude_chat_deletion_failed

    - `actor: APIActor or UserActor or UnauthenticatedUserActor or 9 more`

      - `APIActor object`

        - `type: optional "api_actor"`

          default: api_actor

        - `api_key_id: string`

        - `ip_address: string`

        - `user_agent: string`

      - `UserActor object`

        - `type: optional "user_actor"`

          default: user_actor

        - `email_address: string`

          format: email

        - `ip_address: string`

        - `user_agent: string`

        - `user_id: string`

      - `UnauthenticatedUserActor object`

        - `type: optional "unauthenticated_user_actor"`

          default: unauthenticated_user_actor

        - `ip_address: string`

        - `user_agent: string`

        - `unauthenticated_email_address: optional string or null`

          format: email

      - `AnthropicActor object`

        - `type: optional "anthropic_actor"`

          default: anthropic_actor

        - `email_address: optional string or null`

          format: email

      - `SystemActor object`

        Automated background processing performed by Anthropic systems, acting
        without a user or customer credential.

        - `type: optional "system_actor"`

          default: system_actor

        - `service: optional string or null`

          Name of the automated process that performed the action, when known.

      - `AgentActor object`

        An agent acting under its own identity rather than a user's.

        - `type: optional "agent_actor"`

          default: agent_actor

        - `agent_id: string`

          The agent's ID, such as "cagt_01HX...".

      - `AdminAPIKeyActor object`

        - `type: optional "admin_api_key_actor"`

          default: admin_api_key_actor

        - `admin_api_key_id: string`

        - `ip_address: string`

        - `user_agent: string`

      - `ServiceAccountActor object`

        - `type: optional "service_account_actor"`

          default: service_account_actor

        - `ip_address: string`

        - `service_account_id: string`

        - `user_agent: string`

      - `ScimDirectorySyncActor object`

        - `type: optional "scim_directory_sync_actor"`

          default: scim_directory_sync_actor

        - `directory_id: string`

        - `workos_event_id: string`

        - `idp_connection_type: optional string or null`

      - `FederatedIdentityActor object`

        A federated external workload authenticated via a verified OIDC token.

        Carries the verified issuer, subject, and audience claims from the
        presented JWT.

        - `type: optional "federated_identity_actor"`

          default: federated_identity_actor

        - `issuer: string`

        - `subject: string`

        - `audience: optional array of string`

        - `ip_address: optional string or null`

        - `user_agent: optional string or null`

      - `FederatedActor object`

        An external identity asserted by a trusted provider — a cloud-provider
        gateway or a customer-registered federation issuer — acting without an
        Anthropic-provisioned account or service account.

        - `type: optional "federated_actor"`

          default: federated_actor

        - `provider: Aws or Azure or Gcp or Oidc`

          - `Aws object`

            Asserting party: the AWS account the organization is bound to.

            - `type: optional "aws"`

              default: aws

            - `account_id: string`

            - `signed_principal: string`

              The AWS-signed ARN of the IAM principal that requested the token.

          - `Azure object`

            Asserting party: the Azure subscription the organization is bound to.

            - `type: optional "azure"`

              default: azure

            - `subscription_id: string`

          - `Gcp object`

            Asserting party: the GCP project the organization is bound to.

            - `type: optional "gcp"`

              default: gcp

            - `project_number: string`

          - `Oidc object`

            Asserting party: a customer-registered OIDC federation issuer.

            - `type: optional "oidc"`

              default: oidc

            - `issuer: optional string or null`

              The federation issuer's URL. Null when the presented credential failed verification.

        - `ip_address: optional string or null`

        - `subject: optional string or null`

          The provider's verified identifier for the caller; its form depends on the provider.

        - `user_agent: optional string or null`

      - `AttestedDeviceActor object`

        An attested mobile device authenticated via Apple App Attest.

        - `type: optional "attested_device_actor"`

          default: attested_device_actor

        - `external_client_id: string`

        - `kid_hash: string`

        - `ip_address: optional string or null`

        - `user_agent: optional string or null`

    - `claude_chat_id: string`

      The chat conversation the deletion targeted, e.g. "claude_chat_01HX...".

    - `id: optional string`

      Unique identifier for the activity e.g. 'activity_abcd1234'

    - `created_at: optional string`

      When this activity occurred.

      format: date-time

    - `organization_id: optional string or null`

      Organization ID this activity is associated with

    - `organization_uuid: optional string or null`

      Organization UUID where the activity occurred. Null when the activity is not tied to an organization (for example, login and logout events or calls to the Compliance API).

  - `ClaudeChatSyncSourceCreated object`

    A sync source was connected for syncing external content into Claude chats.

    - `type: optional "claude_chat_sync_source_created"`

      default: claude_chat_sync_source_created

    - `actor: APIActor or UserActor or UnauthenticatedUserActor or 9 more`

      - `APIActor object`

        - `type: optional "api_actor"`

          default: api_actor

        - `api_key_id: string`

        - `ip_address: string`

        - `user_agent: string`

      - `UserActor object`

        - `type: optional "user_actor"`

          default: user_actor

        - `email_address: string`

          format: email

        - `ip_address: string`

        - `user_agent: string`

        - `user_id: string`

      - `UnauthenticatedUserActor object`

        - `type: optional "unauthenticated_user_actor"`

          default: unauthenticated_user_actor

        - `ip_address: string`

        - `user_agent: string`

        - `unauthenticated_email_address: optional string or null`

          format: email

      - `AnthropicActor object`

        - `type: optional "anthropic_actor"`

          default: anthropic_actor

        - `email_address: optional string or null`

          format: email

      - `SystemActor object`

        Automated background processing performed by Anthropic systems, acting
        without a user or customer credential.

        - `type: optional "system_actor"`

          default: system_actor

        - `service: optional string or null`

          Name of the automated process that performed the action, when known.

      - `AgentActor object`

        An agent acting under its own identity rather than a user's.

        - `type: optional "agent_actor"`

          default: agent_actor

        - `agent_id: string`

          The agent's ID, such as "cagt_01HX...".

      - `AdminAPIKeyActor object`

        - `type: optional "admin_api_key_actor"`

          default: admin_api_key_actor

        - `admin_api_key_id: string`

        - `ip_address: string`

        - `user_agent: string`

      - `ServiceAccountActor object`

        - `type: optional "service_account_actor"`

          default: service_account_actor

        - `ip_address: string`

        - `service_account_id: string`

        - `user_agent: string`

      - `ScimDirectorySyncActor object`

        - `type: optional "scim_directory_sync_actor"`

          default: scim_directory_sync_actor

        - `directory_id: string`

        - `workos_event_id: string`

        - `idp_connection_type: optional string or null`

      - `FederatedIdentityActor object`

        A federated external workload authenticated via a verified OIDC token.

        Carries the verified issuer, subject, and audience claims from the
        presented JWT.

        - `type: optional "federated_identity_actor"`

          default: federated_identity_actor

        - `issuer: string`

        - `subject: string`

        - `audience: optional array of string`

        - `ip_address: optional string or null`

        - `user_agent: optional string or null`

      - `FederatedActor object`

        An external identity asserted by a trusted provider — a cloud-provider
        gateway or a customer-registered federation issuer — acting without an
        Anthropic-provisioned account or service account.

        - `type: optional "federated_actor"`

          default: federated_actor

        - `provider: Aws or Azure or Gcp or Oidc`

          - `Aws object`

            Asserting party: the AWS account the organization is bound to.

            - `type: optional "aws"`

              default: aws

            - `account_id: string`

            - `signed_principal: string`

              The AWS-signed ARN of the IAM principal that requested the token.

          - `Azure object`

            Asserting party: the Azure subscription the organization is bound to.

            - `type: optional "azure"`

              default: azure

            - `subscription_id: string`

          - `Gcp object`

            Asserting party: the GCP project the organization is bound to.

            - `type: optional "gcp"`

              default: gcp

            - `project_number: string`

          - `Oidc object`

            Asserting party: a customer-registered OIDC federation issuer.

            - `type: optional "oidc"`

              default: oidc

            - `issuer: optional string or null`

              The federation issuer's URL. Null when the presented credential failed verification.

        - `ip_address: optional string or null`

        - `subject: optional string or null`

          The provider's verified identifier for the caller; its form depends on the provider.

        - `user_agent: optional string or null`

      - `AttestedDeviceActor object`

        An attested mobile device authenticated via Apple App Attest.

        - `type: optional "attested_device_actor"`

          default: attested_device_actor

        - `external_client_id: string`

        - `kid_hash: string`

        - `ip_address: optional string or null`

        - `user_agent: optional string or null`

    - `claude_chat_sync_source_id: string`

      Tagged ID of the chat-scoped sync source that was created.

    - `provider: string`

      The external provider backing the sync source, e.g. `github`, `google_drive`, `outline`, `slack`, `salesforce`, `google_calendar`, `gmail`, `asana`, or `mcp_resources`.

    - `id: optional string`

      Unique identifier for the activity e.g. 'activity_abcd1234'

    - `created_at: optional string`

      When this activity occurred.

      format: date-time

    - `organization_id: optional string or null`

      Organization ID this activity is associated with

    - `organization_uuid: optional string or null`

      Organization UUID where the activity occurred. Null when the activity is not tied to an organization (for example, login and logout events or calls to the Compliance API).

    - `resource_descriptor: optional string or null`

      A short provider-specific identifier for the external resource that was connected, e.g. `owner/repo` for GitHub or a file ID for Google Drive.

  - `ClaudeChatSyncSourceDeleted object`

    A sync source was disconnected from Claude chats.

    - `type: optional "claude_chat_sync_source_deleted"`

      default: claude_chat_sync_source_deleted

    - `actor: APIActor or UserActor or UnauthenticatedUserActor or 9 more`

      - `APIActor object`

        - `type: optional "api_actor"`

          default: api_actor

        - `api_key_id: string`

        - `ip_address: string`

        - `user_agent: string`

      - `UserActor object`

        - `type: optional "user_actor"`

          default: user_actor

        - `email_address: string`

          format: email

        - `ip_address: string`

        - `user_agent: string`

        - `user_id: string`

      - `UnauthenticatedUserActor object`

        - `type: optional "unauthenticated_user_actor"`

          default: unauthenticated_user_actor

        - `ip_address: string`

        - `user_agent: string`

        - `unauthenticated_email_address: optional string or null`

          format: email

      - `AnthropicActor object`

        - `type: optional "anthropic_actor"`

          default: anthropic_actor

        - `email_address: optional string or null`

          format: email

      - `SystemActor object`

        Automated background processing performed by Anthropic systems, acting
        without a user or customer credential.

        - `type: optional "system_actor"`

          default: system_actor

        - `service: optional string or null`

          Name of the automated process that performed the action, when known.

      - `AgentActor object`

        An agent acting under its own identity rather than a user's.

        - `type: optional "agent_actor"`

          default: agent_actor

        - `agent_id: string`

          The agent's ID, such as "cagt_01HX...".

      - `AdminAPIKeyActor object`

        - `type: optional "admin_api_key_actor"`

          default: admin_api_key_actor

        - `admin_api_key_id: string`

        - `ip_address: string`

        - `user_agent: string`

      - `ServiceAccountActor object`

        - `type: optional "service_account_actor"`

          default: service_account_actor

        - `ip_address: string`

        - `service_account_id: string`

        - `user_agent: string`

      - `ScimDirectorySyncActor object`

        - `type: optional "scim_directory_sync_actor"`

          default: scim_directory_sync_actor

        - `directory_id: string`

        - `workos_event_id: string`

        - `idp_connection_type: optional string or null`

      - `FederatedIdentityActor object`

        A federated external workload authenticated via a verified OIDC token.

        Carries the verified issuer, subject, and audience claims from the
        presented JWT.

        - `type: optional "federated_identity_actor"`

          default: federated_identity_actor

        - `issuer: string`

        - `subject: string`

        - `audience: optional array of string`

        - `ip_address: optional string or null`

        - `user_agent: optional string or null`

      - `FederatedActor object`

        An external identity asserted by a trusted provider — a cloud-provider
        gateway or a customer-registered federation issuer — acting without an
        Anthropic-provisioned account or service account.

        - `type: optional "federated_actor"`

          default: federated_actor

        - `provider: Aws or Azure or Gcp or Oidc`

          - `Aws object`

            Asserting party: the AWS account the organization is bound to.

            - `type: optional "aws"`

              default: aws

            - `account_id: string`

            - `signed_principal: string`

              The AWS-signed ARN of the IAM principal that requested the token.

          - `Azure object`

            Asserting party: the Azure subscription the organization is bound to.

            - `type: optional "azure"`

              default: azure

            - `subscription_id: string`

          - `Gcp object`

            Asserting party: the GCP project the organization is bound to.

            - `type: optional "gcp"`

              default: gcp

            - `project_number: string`

          - `Oidc object`

            Asserting party: a customer-registered OIDC federation issuer.

            - `type: optional "oidc"`

              default: oidc

            - `issuer: optional string or null`

              The federation issuer's URL. Null when the presented credential failed verification.

        - `ip_address: optional string or null`

        - `subject: optional string or null`

          The provider's verified identifier for the caller; its form depends on the provider.

        - `user_agent: optional string or null`

      - `AttestedDeviceActor object`

        An attested mobile device authenticated via Apple App Attest.

        - `type: optional "attested_device_actor"`

          default: attested_device_actor

        - `external_client_id: string`

        - `kid_hash: string`

        - `ip_address: optional string or null`

        - `user_agent: optional string or null`

    - `claude_chat_sync_source_id: string`

      Tagged ID of the chat-scoped sync source that was deleted.

    - `provider: string`

      The external provider backing the sync source. Always `unspecified` for deletion events.

    - `id: optional string`

      Unique identifier for the activity e.g. 'activity_abcd1234'

    - `created_at: optional string`

      When this activity occurred.

      format: date-time

    - `organization_id: optional string or null`

      Organization ID this activity is associated with

    - `organization_uuid: optional string or null`

      Organization UUID where the activity occurred. Null when the activity is not tied to an organization (for example, login and logout events or calls to the Compliance API).

  - `ClaudeChatSyncSourceUpdated object`

    A Claude chat sync source's configuration was updated.

    - `type: optional "claude_chat_sync_source_updated"`

      default: claude_chat_sync_source_updated

    - `actor: APIActor or UserActor or UnauthenticatedUserActor or 9 more`

      - `APIActor object`

        - `type: optional "api_actor"`

          default: api_actor

        - `api_key_id: string`

        - `ip_address: string`

        - `user_agent: string`

      - `UserActor object`

        - `type: optional "user_actor"`

          default: user_actor

        - `email_address: string`

          format: email

        - `ip_address: string`

        - `user_agent: string`

        - `user_id: string`

      - `UnauthenticatedUserActor object`

        - `type: optional "unauthenticated_user_actor"`

          default: unauthenticated_user_actor

        - `ip_address: string`

        - `user_agent: string`

        - `unauthenticated_email_address: optional string or null`

          format: email

      - `AnthropicActor object`

        - `type: optional "anthropic_actor"`

          default: anthropic_actor

        - `email_address: optional string or null`

          format: email

      - `SystemActor object`

        Automated background processing performed by Anthropic systems, acting
        without a user or customer credential.

        - `type: optional "system_actor"`

          default: system_actor

        - `service: optional string or null`

          Name of the automated process that performed the action, when known.

      - `AgentActor object`

        An agent acting under its own identity rather than a user's.

        - `type: optional "agent_actor"`

          default: agent_actor

        - `agent_id: string`

          The agent's ID, such as "cagt_01HX...".

      - `AdminAPIKeyActor object`

        - `type: optional "admin_api_key_actor"`

          default: admin_api_key_actor

        - `admin_api_key_id: string`

        - `ip_address: string`

        - `user_agent: string`

      - `ServiceAccountActor object`

        - `type: optional "service_account_actor"`

          default: service_account_actor

        - `ip_address: string`

        - `service_account_id: string`

        - `user_agent: string`

      - `ScimDirectorySyncActor object`

        - `type: optional "scim_directory_sync_actor"`

          default: scim_directory_sync_actor

        - `directory_id: string`

        - `workos_event_id: string`

        - `idp_connection_type: optional string or null`

      - `FederatedIdentityActor object`

        A federated external workload authenticated via a verified OIDC token.

        Carries the verified issuer, subject, and audience claims from the
        presented JWT.

        - `type: optional "federated_identity_actor"`

          default: federated_identity_actor

        - `issuer: string`

        - `subject: string`

        - `audience: optional array of string`

        - `ip_address: optional string or null`

        - `user_agent: optional string or null`

      - `FederatedActor object`

        An external identity asserted by a trusted provider — a cloud-provider
        gateway or a customer-registered federation issuer — acting without an
        Anthropic-provisioned account or service account.

        - `type: optional "federated_actor"`

          default: federated_actor

        - `provider: Aws or Azure or Gcp or Oidc`

          - `Aws object`

            Asserting party: the AWS account the organization is bound to.

            - `type: optional "aws"`

              default: aws

            - `account_id: string`

            - `signed_principal: string`

              The AWS-signed ARN of the IAM principal that requested the token.

          - `Azure object`

            Asserting party: the Azure subscription the organization is bound to.

            - `type: optional "azure"`

              default: azure

            - `subscription_id: string`

          - `Gcp object`

            Asserting party: the GCP project the organization is bound to.

            - `type: optional "gcp"`

              default: gcp

            - `project_number: string`

          - `Oidc object`

            Asserting party: a customer-registered OIDC federation issuer.

            - `type: optional "oidc"`

              default: oidc

            - `issuer: optional string or null`

              The federation issuer's URL. Null when the presented credential failed verification.

        - `ip_address: optional string or null`

        - `subject: optional string or null`

          The provider's verified identifier for the caller; its form depends on the provider.

        - `user_agent: optional string or null`

      - `AttestedDeviceActor object`

        An attested mobile device authenticated via Apple App Attest.

        - `type: optional "attested_device_actor"`

          default: attested_device_actor

        - `external_client_id: string`

        - `kid_hash: string`

        - `ip_address: optional string or null`

        - `user_agent: optional string or null`

    - `claude_chat_sync_source_id: string`

      Tagged ID of the chat-scoped sync source that was updated.

    - `provider: string`

      The external provider backing the sync source, e.g. `github`, `google_drive`, `outline`, `slack`, `salesforce`, `google_calendar`, `gmail`, `asana`, or `mcp_resources`.

    - `id: optional string`

      Unique identifier for the activity e.g. 'activity_abcd1234'

    - `config_changed: optional boolean or null`

      Whether the update changed the stored sync-source configuration, including sync settings such as path filters. False for a re-sync or a metadata-only refresh of the same resource.

    - `created_at: optional string`

      When this activity occurred.

      format: date-time

    - `organization_id: optional string or null`

      Organization ID this activity is associated with

    - `organization_uuid: optional string or null`

      Organization UUID where the activity occurred. Null when the activity is not tied to an organization (for example, login and logout events or calls to the Compliance API).

    - `resource_descriptor: optional string or null`

      A short provider-specific identifier for the external resource after the update, e.g. `owner/repo` for GitHub or a file ID for Google Drive.

  - `ClaudeChatTagsUpdated object`

    The tags on a chat were changed: a value was set or changed for some tag keys, or removed for others.

    - `type: optional "claude_chat_tags_updated"`

      default: claude_chat_tags_updated

    - `actor: APIActor or UserActor or UnauthenticatedUserActor or 9 more`

      - `APIActor object`

        - `type: optional "api_actor"`

          default: api_actor

        - `api_key_id: string`

        - `ip_address: string`

        - `user_agent: string`

      - `UserActor object`

        - `type: optional "user_actor"`

          default: user_actor

        - `email_address: string`

          format: email

        - `ip_address: string`

        - `user_agent: string`

        - `user_id: string`

      - `UnauthenticatedUserActor object`

        - `type: optional "unauthenticated_user_actor"`

          default: unauthenticated_user_actor

        - `ip_address: string`

        - `user_agent: string`

        - `unauthenticated_email_address: optional string or null`

          format: email

      - `AnthropicActor object`

        - `type: optional "anthropic_actor"`

          default: anthropic_actor

        - `email_address: optional string or null`

          format: email

      - `SystemActor object`

        Automated background processing performed by Anthropic systems, acting
        without a user or customer credential.

        - `type: optional "system_actor"`

          default: system_actor

        - `service: optional string or null`

          Name of the automated process that performed the action, when known.

      - `AgentActor object`

        An agent acting under its own identity rather than a user's.

        - `type: optional "agent_actor"`

          default: agent_actor

        - `agent_id: string`

          The agent's ID, such as "cagt_01HX...".

      - `AdminAPIKeyActor object`

        - `type: optional "admin_api_key_actor"`

          default: admin_api_key_actor

        - `admin_api_key_id: string`

        - `ip_address: string`

        - `user_agent: string`

      - `ServiceAccountActor object`

        - `type: optional "service_account_actor"`

          default: service_account_actor

        - `ip_address: string`

        - `service_account_id: string`

        - `user_agent: string`

      - `ScimDirectorySyncActor object`

        - `type: optional "scim_directory_sync_actor"`

          default: scim_directory_sync_actor

        - `directory_id: string`

        - `workos_event_id: string`

        - `idp_connection_type: optional string or null`

      - `FederatedIdentityActor object`

        A federated external workload authenticated via a verified OIDC token.

        Carries the verified issuer, subject, and audience claims from the
        presented JWT.

        - `type: optional "federated_identity_actor"`

          default: federated_identity_actor

        - `issuer: string`

        - `subject: string`

        - `audience: optional array of string`

        - `ip_address: optional string or null`

        - `user_agent: optional string or null`

      - `FederatedActor object`

        An external identity asserted by a trusted provider — a cloud-provider
        gateway or a customer-registered federation issuer — acting without an
        Anthropic-provisioned account or service account.

        - `type: optional "federated_actor"`

          default: federated_actor

        - `provider: Aws or Azure or Gcp or Oidc`

          - `Aws object`

            Asserting party: the AWS account the organization is bound to.

            - `type: optional "aws"`

              default: aws

            - `account_id: string`

            - `signed_principal: string`

              The AWS-signed ARN of the IAM principal that requested the token.

          - `Azure object`

            Asserting party: the Azure subscription the organization is bound to.

            - `type: optional "azure"`

              default: azure

            - `subscription_id: string`

          - `Gcp object`

            Asserting party: the GCP project the organization is bound to.

            - `type: optional "gcp"`

              default: gcp

            - `project_number: string`

          - `Oidc object`

            Asserting party: a customer-registered OIDC federation issuer.

            - `type: optional "oidc"`

              default: oidc

            - `issuer: optional string or null`

              The federation issuer's URL. Null when the presented credential failed verification.

        - `ip_address: optional string or null`

        - `subject: optional string or null`

          The provider's verified identifier for the caller; its form depends on the provider.

        - `user_agent: optional string or null`

      - `AttestedDeviceActor object`

        An attested mobile device authenticated via Apple App Attest.

        - `type: optional "attested_device_actor"`

          default: attested_device_actor

        - `external_client_id: string`

        - `kid_hash: string`

        - `ip_address: optional string or null`

        - `user_agent: optional string or null`

    - `claude_chat_id: string`

      Tagged ID of the chat, e.g. "claude_chat_01HX...".

    - `id: optional string`

      Unique identifier for the activity e.g. 'activity_abcd1234'

    - `created_at: optional string`

      When this activity occurred.

      format: date-time

    - `organization_id: optional string or null`

      Organization ID this activity is associated with

    - `organization_uuid: optional string or null`

      Organization UUID where the activity occurred. Null when the activity is not tied to an organization (for example, login and logout events or calls to the Compliance API).

    - `removed_claude_project_tag_key_ids: optional array of string`

      Tagged IDs of the tag keys whose value was removed from the chat.

    - `set_claude_project_tag_key_ids: optional array of string`

      Tagged IDs of the tag keys whose value on the chat was set or changed.

  - `ClaudeChatUpdated object`

    A chat's metadata, such as its name or model, was updated.

    - `type: optional "claude_chat_updated"`

      default: claude_chat_updated

    - `actor: APIActor or UserActor or UnauthenticatedUserActor or 9 more`

      - `APIActor object`

        - `type: optional "api_actor"`

          default: api_actor

        - `api_key_id: string`

        - `ip_address: string`

        - `user_agent: string`

      - `UserActor object`

        - `type: optional "user_actor"`

          default: user_actor

        - `email_address: string`

          format: email

        - `ip_address: string`

        - `user_agent: string`

        - `user_id: string`

      - `UnauthenticatedUserActor object`

        - `type: optional "unauthenticated_user_actor"`

          default: unauthenticated_user_actor

        - `ip_address: string`

        - `user_agent: string`

        - `unauthenticated_email_address: optional string or null`

          format: email

      - `AnthropicActor object`

        - `type: optional "anthropic_actor"`

          default: anthropic_actor

        - `email_address: optional string or null`

          format: email

      - `SystemActor object`

        Automated background processing performed by Anthropic systems, acting
        without a user or customer credential.

        - `type: optional "system_actor"`

          default: system_actor

        - `service: optional string or null`

          Name of the automated process that performed the action, when known.

      - `AgentActor object`

        An agent acting under its own identity rather than a user's.

        - `type: optional "agent_actor"`

          default: agent_actor

        - `agent_id: string`

          The agent's ID, such as "cagt_01HX...".

      - `AdminAPIKeyActor object`

        - `type: optional "admin_api_key_actor"`

          default: admin_api_key_actor

        - `admin_api_key_id: string`

        - `ip_address: string`

        - `user_agent: string`

      - `ServiceAccountActor object`

        - `type: optional "service_account_actor"`

          default: service_account_actor

        - `ip_address: string`

        - `service_account_id: string`

        - `user_agent: string`

      - `ScimDirectorySyncActor object`

        - `type: optional "scim_directory_sync_actor"`

          default: scim_directory_sync_actor

        - `directory_id: string`

        - `workos_event_id: string`

        - `idp_connection_type: optional string or null`

      - `FederatedIdentityActor object`

        A federated external workload authenticated via a verified OIDC token.

        Carries the verified issuer, subject, and audience claims from the
        presented JWT.

        - `type: optional "federated_identity_actor"`

          default: federated_identity_actor

        - `issuer: string`

        - `subject: string`

        - `audience: optional array of string`

        - `ip_address: optional string or null`

        - `user_agent: optional string or null`

      - `FederatedActor object`

        An external identity asserted by a trusted provider — a cloud-provider
        gateway or a customer-registered federation issuer — acting without an
        Anthropic-provisioned account or service account.

        - `type: optional "federated_actor"`

          default: federated_actor

        - `provider: Aws or Azure or Gcp or Oidc`

          - `Aws object`

            Asserting party: the AWS account the organization is bound to.

            - `type: optional "aws"`

              default: aws

            - `account_id: string`

            - `signed_principal: string`

              The AWS-signed ARN of the IAM principal that requested the token.

          - `Azure object`

            Asserting party: the Azure subscription the organization is bound to.

            - `type: optional "azure"`

              default: azure

            - `subscription_id: string`

          - `Gcp object`

            Asserting party: the GCP project the organization is bound to.

            - `type: optional "gcp"`

              default: gcp

            - `project_number: string`

          - `Oidc object`

            Asserting party: a customer-registered OIDC federation issuer.

            - `type: optional "oidc"`

              default: oidc

            - `issuer: optional string or null`

              The federation issuer's URL. Null when the presented credential failed verification.

        - `ip_address: optional string or null`

        - `subject: optional string or null`

          The provider's verified identifier for the caller; its form depends on the provider.

        - `user_agent: optional string or null`

      - `AttestedDeviceActor object`

        An attested mobile device authenticated via Apple App Attest.

        - `type: optional "attested_device_actor"`

          default: attested_device_actor

        - `external_client_id: string`

        - `kid_hash: string`

        - `ip_address: optional string or null`

        - `user_agent: optional string or null`

    - `claude_chat_id: string`

      Tagged ID of the updated conversation, e.g. "claude_chat_01HX...".

    - `id: optional string`

      Unique identifier for the activity e.g. 'activity_abcd1234'

    - `acted_through: optional "claude_tool" or "unspecified" or null`

      The software known to have made the update on the actor's behalf. `claude_tool`: the chat was renamed through Claude's built-in tool for renaming chats. The actor is then the chat's owner, and the IP address and user agent are placeholders (`0.0.0.0` and `UNKNOWN`). The value does not show whether the owner asked for the new name or approved it. Omitted otherwise; its absence does not show that a person made the update. Values may be added over time.

      - `"claude_tool"`

      - `"unspecified"`

    - `claude_project_id: optional string or null`

      Tagged ID of the project the chat belongs to, if any, e.g. "claude_proj_01HX...".

    - `created_at: optional string`

      When this activity occurred.

      format: date-time

    - `organization_id: optional string or null`

      Organization ID this activity is associated with

    - `organization_uuid: optional string or null`

      Organization UUID where the activity occurred. Null when the activity is not tied to an organization (for example, login and logout events or calls to the Compliance API).

  - `ClaudeChatViewed object`

    A user viewed a Claude.ai chat conversation.

    - `type: optional "claude_chat_viewed"`

      default: claude_chat_viewed

    - `actor: APIActor or UserActor or UnauthenticatedUserActor or 9 more`

      - `APIActor object`

        - `type: optional "api_actor"`

          default: api_actor

        - `api_key_id: string`

        - `ip_address: string`

        - `user_agent: string`

      - `UserActor object`

        - `type: optional "user_actor"`

          default: user_actor

        - `email_address: string`

          format: email

        - `ip_address: string`

        - `user_agent: string`

        - `user_id: string`

      - `UnauthenticatedUserActor object`

        - `type: optional "unauthenticated_user_actor"`

          default: unauthenticated_user_actor

        - `ip_address: string`

        - `user_agent: string`

        - `unauthenticated_email_address: optional string or null`

          format: email

      - `AnthropicActor object`

        - `type: optional "anthropic_actor"`

          default: anthropic_actor

        - `email_address: optional string or null`

          format: email

      - `SystemActor object`

        Automated background processing performed by Anthropic systems, acting
        without a user or customer credential.

        - `type: optional "system_actor"`

          default: system_actor

        - `service: optional string or null`

          Name of the automated process that performed the action, when known.

      - `AgentActor object`

        An agent acting under its own identity rather than a user's.

        - `type: optional "agent_actor"`

          default: agent_actor

        - `agent_id: string`

          The agent's ID, such as "cagt_01HX...".

      - `AdminAPIKeyActor object`

        - `type: optional "admin_api_key_actor"`

          default: admin_api_key_actor

        - `admin_api_key_id: string`

        - `ip_address: string`

        - `user_agent: string`

      - `ServiceAccountActor object`

        - `type: optional "service_account_actor"`

          default: service_account_actor

        - `ip_address: string`

        - `service_account_id: string`

        - `user_agent: string`

      - `ScimDirectorySyncActor object`

        - `type: optional "scim_directory_sync_actor"`

          default: scim_directory_sync_actor

        - `directory_id: string`

        - `workos_event_id: string`

        - `idp_connection_type: optional string or null`

      - `FederatedIdentityActor object`

        A federated external workload authenticated via a verified OIDC token.

        Carries the verified issuer, subject, and audience claims from the
        presented JWT.

        - `type: optional "federated_identity_actor"`

          default: federated_identity_actor

        - `issuer: string`

        - `subject: string`

        - `audience: optional array of string`

        - `ip_address: optional string or null`

        - `user_agent: optional string or null`

      - `FederatedActor object`

        An external identity asserted by a trusted provider — a cloud-provider
        gateway or a customer-registered federation issuer — acting without an
        Anthropic-provisioned account or service account.

        - `type: optional "federated_actor"`

          default: federated_actor

        - `provider: Aws or Azure or Gcp or Oidc`

          - `Aws object`

            Asserting party: the AWS account the organization is bound to.

            - `type: optional "aws"`

              default: aws

            - `account_id: string`

            - `signed_principal: string`

              The AWS-signed ARN of the IAM principal that requested the token.

          - `Azure object`

            Asserting party: the Azure subscription the organization is bound to.

            - `type: optional "azure"`

              default: azure

            - `subscription_id: string`

          - `Gcp object`

            Asserting party: the GCP project the organization is bound to.

            - `type: optional "gcp"`

              default: gcp

            - `project_number: string`

          - `Oidc object`

            Asserting party: a customer-registered OIDC federation issuer.

            - `type: optional "oidc"`

              default: oidc

            - `issuer: optional string or null`

              The federation issuer's URL. Null when the presented credential failed verification.

        - `ip_address: optional string or null`

        - `subject: optional string or null`

          The provider's verified identifier for the caller; its form depends on the provider.

        - `user_agent: optional string or null`

      - `AttestedDeviceActor object`

        An attested mobile device authenticated via Apple App Attest.

        - `type: optional "attested_device_actor"`

          default: attested_device_actor

        - `external_client_id: string`

        - `kid_hash: string`

        - `ip_address: optional string or null`

        - `user_agent: optional string or null`

    - `claude_chat_id: string`

      The chat conversation that was viewed, e.g. "claude_chat_01Ab...".

    - `id: optional string`

      Unique identifier for the activity e.g. 'activity_abcd1234'

    - `claude_project_id: optional string or null`

      The project the chat belongs to, if any, e.g. "claude_proj_01Ab...".

    - `created_at: optional string`

      When this activity occurred.

      format: date-time

    - `organization_id: optional string or null`

      Organization ID this activity is associated with

    - `organization_uuid: optional string or null`

      Organization UUID where the activity occurred. Null when the activity is not tied to an organization (for example, login and logout events or calls to the Compliance API).

  - `ClaudeCodeApprovalsOrgPolicyUpdated object`

    An admin changed the organization policy setting of Claude Approvals for one GitHub organization: whether its policy applies, or which repository holds it.

    - `type: optional "claude_code_approvals_org_policy_updated"`

      default: claude_code_approvals_org_policy_updated

    - `actor: APIActor or UserActor or UnauthenticatedUserActor or 9 more`

      - `APIActor object`

        - `type: optional "api_actor"`

          default: api_actor

        - `api_key_id: string`

        - `ip_address: string`

        - `user_agent: string`

      - `UserActor object`

        - `type: optional "user_actor"`

          default: user_actor

        - `email_address: string`

          format: email

        - `ip_address: string`

        - `user_agent: string`

        - `user_id: string`

      - `UnauthenticatedUserActor object`

        - `type: optional "unauthenticated_user_actor"`

          default: unauthenticated_user_actor

        - `ip_address: string`

        - `user_agent: string`

        - `unauthenticated_email_address: optional string or null`

          format: email

      - `AnthropicActor object`

        - `type: optional "anthropic_actor"`

          default: anthropic_actor

        - `email_address: optional string or null`

          format: email

      - `SystemActor object`

        Automated background processing performed by Anthropic systems, acting
        without a user or customer credential.

        - `type: optional "system_actor"`

          default: system_actor

        - `service: optional string or null`

          Name of the automated process that performed the action, when known.

      - `AgentActor object`

        An agent acting under its own identity rather than a user's.

        - `type: optional "agent_actor"`

          default: agent_actor

        - `agent_id: string`

          The agent's ID, such as "cagt_01HX...".

      - `AdminAPIKeyActor object`

        - `type: optional "admin_api_key_actor"`

          default: admin_api_key_actor

        - `admin_api_key_id: string`

        - `ip_address: string`

        - `user_agent: string`

      - `ServiceAccountActor object`

        - `type: optional "service_account_actor"`

          default: service_account_actor

        - `ip_address: string`

        - `service_account_id: string`

        - `user_agent: string`

      - `ScimDirectorySyncActor object`

        - `type: optional "scim_directory_sync_actor"`

          default: scim_directory_sync_actor

        - `directory_id: string`

        - `workos_event_id: string`

        - `idp_connection_type: optional string or null`

      - `FederatedIdentityActor object`

        A federated external workload authenticated via a verified OIDC token.

        Carries the verified issuer, subject, and audience claims from the
        presented JWT.

        - `type: optional "federated_identity_actor"`

          default: federated_identity_actor

        - `issuer: string`

        - `subject: string`

        - `audience: optional array of string`

        - `ip_address: optional string or null`

        - `user_agent: optional string or null`

      - `FederatedActor object`

        An external identity asserted by a trusted provider — a cloud-provider
        gateway or a customer-registered federation issuer — acting without an
        Anthropic-provisioned account or service account.

        - `type: optional "federated_actor"`

          default: federated_actor

        - `provider: Aws or Azure or Gcp or Oidc`

          - `Aws object`

            Asserting party: the AWS account the organization is bound to.

            - `type: optional "aws"`

              default: aws

            - `account_id: string`

            - `signed_principal: string`

              The AWS-signed ARN of the IAM principal that requested the token.

          - `Azure object`

            Asserting party: the Azure subscription the organization is bound to.

            - `type: optional "azure"`

              default: azure

            - `subscription_id: string`

          - `Gcp object`

            Asserting party: the GCP project the organization is bound to.

            - `type: optional "gcp"`

              default: gcp

            - `project_number: string`

          - `Oidc object`

            Asserting party: a customer-registered OIDC federation issuer.

            - `type: optional "oidc"`

              default: oidc

            - `issuer: optional string or null`

              The federation issuer's URL. Null when the presented credential failed verification.

        - `ip_address: optional string or null`

        - `subject: optional string or null`

          The provider's verified identifier for the caller; its form depends on the provider.

        - `user_agent: optional string or null`

      - `AttestedDeviceActor object`

        An attested mobile device authenticated via Apple App Attest.

        - `type: optional "attested_device_actor"`

          default: attested_device_actor

        - `external_client_id: string`

        - `kid_hash: string`

        - `ip_address: optional string or null`

        - `user_agent: optional string or null`

    - `enabled: boolean`

      Whether the policy applies after the update.

    - `github_account_id: number`

      Numeric GitHub ID of the GitHub organization that the policy applies to.

    - `id: optional string`

      Unique identifier for the activity e.g. 'activity_abcd1234'

    - `created_at: optional string`

      When this activity occurred.

      format: date-time

    - `ghe_configuration_id: optional number or null`

      ID of the GitHub Enterprise Server configuration that the GitHub organization is on. Null for github.com.

    - `github_repository_id: optional number or null`

      Numeric GitHub ID of the repository that holds the policy after the update. Null for the GitHub organization's own `claude-config`.

    - `organization_id: optional string or null`

      Organization ID this activity is associated with

    - `organization_uuid: optional string or null`

      Organization UUID where the activity occurred. Null when the activity is not tied to an organization (for example, login and logout events or calls to the Compliance API).

    - `repository_ghe_configuration_id: optional number or null`

      ID of the GitHub Enterprise Server configuration that the repository is on. Null for github.com, and where `github_repository_id` is null.

  - `ClaudeCodeApprovalsOrgSettingsUpdated object`

    Claude Approvals was set to on or off for the whole Claude organization. When the actor is a person, that person set it in the organization's settings. With a `system_actor`, a policy file in one of the organization's repositories turned it on. With an `anthropic_actor`, Anthropic staff turned it off. These last two happen only where the organization had no saved value.

    - `type: optional "claude_code_approvals_org_settings_updated"`

      default: claude_code_approvals_org_settings_updated

    - `actor: APIActor or UserActor or UnauthenticatedUserActor or 9 more`

      - `APIActor object`

        - `type: optional "api_actor"`

          default: api_actor

        - `api_key_id: string`

        - `ip_address: string`

        - `user_agent: string`

      - `UserActor object`

        - `type: optional "user_actor"`

          default: user_actor

        - `email_address: string`

          format: email

        - `ip_address: string`

        - `user_agent: string`

        - `user_id: string`

      - `UnauthenticatedUserActor object`

        - `type: optional "unauthenticated_user_actor"`

          default: unauthenticated_user_actor

        - `ip_address: string`

        - `user_agent: string`

        - `unauthenticated_email_address: optional string or null`

          format: email

      - `AnthropicActor object`

        - `type: optional "anthropic_actor"`

          default: anthropic_actor

        - `email_address: optional string or null`

          format: email

      - `SystemActor object`

        Automated background processing performed by Anthropic systems, acting
        without a user or customer credential.

        - `type: optional "system_actor"`

          default: system_actor

        - `service: optional string or null`

          Name of the automated process that performed the action, when known.

      - `AgentActor object`

        An agent acting under its own identity rather than a user's.

        - `type: optional "agent_actor"`

          default: agent_actor

        - `agent_id: string`

          The agent's ID, such as "cagt_01HX...".

      - `AdminAPIKeyActor object`

        - `type: optional "admin_api_key_actor"`

          default: admin_api_key_actor

        - `admin_api_key_id: string`

        - `ip_address: string`

        - `user_agent: string`

      - `ServiceAccountActor object`

        - `type: optional "service_account_actor"`

          default: service_account_actor

        - `ip_address: string`

        - `service_account_id: string`

        - `user_agent: string`

      - `ScimDirectorySyncActor object`

        - `type: optional "scim_directory_sync_actor"`

          default: scim_directory_sync_actor

        - `directory_id: string`

        - `workos_event_id: string`

        - `idp_connection_type: optional string or null`

      - `FederatedIdentityActor object`

        A federated external workload authenticated via a verified OIDC token.

        Carries the verified issuer, subject, and audience claims from the
        presented JWT.

        - `type: optional "federated_identity_actor"`

          default: federated_identity_actor

        - `issuer: string`

        - `subject: string`

        - `audience: optional array of string`

        - `ip_address: optional string or null`

        - `user_agent: optional string or null`

      - `FederatedActor object`

        An external identity asserted by a trusted provider — a cloud-provider
        gateway or a customer-registered federation issuer — acting without an
        Anthropic-provisioned account or service account.

        - `type: optional "federated_actor"`

          default: federated_actor

        - `provider: Aws or Azure or Gcp or Oidc`

          - `Aws object`

            Asserting party: the AWS account the organization is bound to.

            - `type: optional "aws"`

              default: aws

            - `account_id: string`

            - `signed_principal: string`

              The AWS-signed ARN of the IAM principal that requested the token.

          - `Azure object`

            Asserting party: the Azure subscription the organization is bound to.

            - `type: optional "azure"`

              default: azure

            - `subscription_id: string`

          - `Gcp object`

            Asserting party: the GCP project the organization is bound to.

            - `type: optional "gcp"`

              default: gcp

            - `project_number: string`

          - `Oidc object`

            Asserting party: a customer-registered OIDC federation issuer.

            - `type: optional "oidc"`

              default: oidc

            - `issuer: optional string or null`

              The federation issuer's URL. Null when the presented credential failed verification.

        - `ip_address: optional string or null`

        - `subject: optional string or null`

          The provider's verified identifier for the caller; its form depends on the provider.

        - `user_agent: optional string or null`

      - `AttestedDeviceActor object`

        An attested mobile device authenticated via Apple App Attest.

        - `type: optional "attested_device_actor"`

          default: attested_device_actor

        - `external_client_id: string`

        - `kid_hash: string`

        - `ip_address: optional string or null`

        - `user_agent: optional string or null`

    - `enabled: boolean`

      True when the organization allows Claude Approvals: it can run in repositories that have a policy file, unless it is turned off for the repository or its GitHub organization. False when it is blocked for the whole Claude organization; a policy file merged later doesn't turn it on.

    - `id: optional string`

      Unique identifier for the activity e.g. 'activity_abcd1234'

    - `created_at: optional string`

      When this activity occurred.

      format: date-time

    - `organization_id: optional string or null`

      Organization ID this activity is associated with

    - `organization_uuid: optional string or null`

      Organization UUID where the activity occurred. Null when the activity is not tied to an organization (for example, login and logout events or calls to the Compliance API).

  - `ClaudeCodeCredentialRevoked object`

    A Claude Code credential (runner pool key, agent proxy key, runner token, or session token) was revoked. The credential itself is never recorded.

    - `type: optional "claude_code_credential_revoked"`

      default: claude_code_credential_revoked

    - `actor: APIActor or UserActor or UnauthenticatedUserActor or 9 more`

      - `APIActor object`

        - `type: optional "api_actor"`

          default: api_actor

        - `api_key_id: string`

        - `ip_address: string`

        - `user_agent: string`

      - `UserActor object`

        - `type: optional "user_actor"`

          default: user_actor

        - `email_address: string`

          format: email

        - `ip_address: string`

        - `user_agent: string`

        - `user_id: string`

      - `UnauthenticatedUserActor object`

        - `type: optional "unauthenticated_user_actor"`

          default: unauthenticated_user_actor

        - `ip_address: string`

        - `user_agent: string`

        - `unauthenticated_email_address: optional string or null`

          format: email

      - `AnthropicActor object`

        - `type: optional "anthropic_actor"`

          default: anthropic_actor

        - `email_address: optional string or null`

          format: email

      - `SystemActor object`

        Automated background processing performed by Anthropic systems, acting
        without a user or customer credential.

        - `type: optional "system_actor"`

          default: system_actor

        - `service: optional string or null`

          Name of the automated process that performed the action, when known.

      - `AgentActor object`

        An agent acting under its own identity rather than a user's.

        - `type: optional "agent_actor"`

          default: agent_actor

        - `agent_id: string`

          The agent's ID, such as "cagt_01HX...".

      - `AdminAPIKeyActor object`

        - `type: optional "admin_api_key_actor"`

          default: admin_api_key_actor

        - `admin_api_key_id: string`

        - `ip_address: string`

        - `user_agent: string`

      - `ServiceAccountActor object`

        - `type: optional "service_account_actor"`

          default: service_account_actor

        - `ip_address: string`

        - `service_account_id: string`

        - `user_agent: string`

      - `ScimDirectorySyncActor object`

        - `type: optional "scim_directory_sync_actor"`

          default: scim_directory_sync_actor

        - `directory_id: string`

        - `workos_event_id: string`

        - `idp_connection_type: optional string or null`

      - `FederatedIdentityActor object`

        A federated external workload authenticated via a verified OIDC token.

        Carries the verified issuer, subject, and audience claims from the
        presented JWT.

        - `type: optional "federated_identity_actor"`

          default: federated_identity_actor

        - `issuer: string`

        - `subject: string`

        - `audience: optional array of string`

        - `ip_address: optional string or null`

        - `user_agent: optional string or null`

      - `FederatedActor object`

        An external identity asserted by a trusted provider — a cloud-provider
        gateway or a customer-registered federation issuer — acting without an
        Anthropic-provisioned account or service account.

        - `type: optional "federated_actor"`

          default: federated_actor

        - `provider: Aws or Azure or Gcp or Oidc`

          - `Aws object`

            Asserting party: the AWS account the organization is bound to.

            - `type: optional "aws"`

              default: aws

            - `account_id: string`

            - `signed_principal: string`

              The AWS-signed ARN of the IAM principal that requested the token.

          - `Azure object`

            Asserting party: the Azure subscription the organization is bound to.

            - `type: optional "azure"`

              default: azure

            - `subscription_id: string`

          - `Gcp object`

            Asserting party: the GCP project the organization is bound to.

            - `type: optional "gcp"`

              default: gcp

            - `project_number: string`

          - `Oidc object`

            Asserting party: a customer-registered OIDC federation issuer.

            - `type: optional "oidc"`

              default: oidc

            - `issuer: optional string or null`

              The federation issuer's URL. Null when the presented credential failed verification.

        - `ip_address: optional string or null`

        - `subject: optional string or null`

          The provider's verified identifier for the caller; its form depends on the provider.

        - `user_agent: optional string or null`

      - `AttestedDeviceActor object`

        An attested mobile device authenticated via Apple App Attest.

        - `type: optional "attested_device_actor"`

          default: attested_device_actor

        - `external_client_id: string`

        - `kid_hash: string`

        - `ip_address: optional string or null`

        - `user_agent: optional string or null`

    - `credential_type: "agent_proxy_key" or "runner_pool_key" or "runner_token" or 2 more`

      The kind of credential the revoked target identifies, when known. Subject-targeted revocations cascade to every credential delegated from the target regardless of kind; this field describes the target itself, not the full set of credentials the cascade reached. For a revocation submitted as a pasted credential the kind is best-effort and may be inaccurate; the recorded jti and the revocation itself are unaffected.

      - `"agent_proxy_key"`

      - `"runner_pool_key"`

      - `"runner_token"`

      - `"session_token"`

      - `"unspecified"`

    - `id: optional string`

      Unique identifier for the activity e.g. 'activity_abcd1234'

    - `agent_id: optional string or null`

      The agent identity whose Claude Code credentials were revoked, when revocation targeted every session created by an agent identity, e.g. "cagt_01HX...".

    - `created_at: optional string`

      When this activity occurred.

      format: date-time

    - `delegating_jti: optional string or null`

      The credential identifier whose delegated credentials were revoked (a chain revoke): every credential delegated from this one was revoked, but the credential itself was not. Distinct from `jti`, which records a revocation of the credential itself and its delegates.

    - `jti: optional string or null`

      The unique identifier of the revoked credential, recorded in its canonical form. Revoking a runner pool key also revokes every runner and session token delegated from it. A revocation submitted as a pasted credential is recorded by that credential's identifier.

    - `organization_id: optional string or null`

      Organization ID this activity is associated with

    - `organization_uuid: optional string or null`

      Organization UUID where the activity occurred. Null when the activity is not tied to an organization (for example, login and logout events or calls to the Compliance API).

    - `runner_id: optional string or null`

      The runner whose credentials were revoked, when revocation targeted every credential delegated from the runner, e.g. "ccrunner_01HX...".

    - `runner_pool_id: optional string or null`

      The runner pool whose credentials were revoked, when revocation targeted every credential delegated from the pool, e.g. "ccpool_01HX...".

    - `session_id: optional string or null`

      The session whose credentials were revoked, when revocation targeted every credential delegated from the session, e.g. "cse_01HX...".

    - `user_id: optional string or null`

      The user whose Claude Code credentials were revoked, when revocation targeted every credential minted for a user. Carries the user's tagged account ID, e.g. "user_01HX..." — the only form the revocation API accepts, so the field joins against other activities' account identifiers and never carries an email.

  - `ClaudeCodeReviewConfigUpdated object`

    Claude Code Review configuration was enabled/disabled for an org.

    - `type: optional "claude_code_review_config_updated"`

      default: claude_code_review_config_updated

    - `actor: APIActor or UserActor or UnauthenticatedUserActor or 9 more`

      - `APIActor object`

        - `type: optional "api_actor"`

          default: api_actor

        - `api_key_id: string`

        - `ip_address: string`

        - `user_agent: string`

      - `UserActor object`

        - `type: optional "user_actor"`

          default: user_actor

        - `email_address: string`

          format: email

        - `ip_address: string`

        - `user_agent: string`

        - `user_id: string`

      - `UnauthenticatedUserActor object`

        - `type: optional "unauthenticated_user_actor"`

          default: unauthenticated_user_actor

        - `ip_address: string`

        - `user_agent: string`

        - `unauthenticated_email_address: optional string or null`

          format: email

      - `AnthropicActor object`

        - `type: optional "anthropic_actor"`

          default: anthropic_actor

        - `email_address: optional string or null`

          format: email

      - `SystemActor object`

        Automated background processing performed by Anthropic systems, acting
        without a user or customer credential.

        - `type: optional "system_actor"`

          default: system_actor

        - `service: optional string or null`

          Name of the automated process that performed the action, when known.

      - `AgentActor object`

        An agent acting under its own identity rather than a user's.

        - `type: optional "agent_actor"`

          default: agent_actor

        - `agent_id: string`

          The agent's ID, such as "cagt_01HX...".

      - `AdminAPIKeyActor object`

        - `type: optional "admin_api_key_actor"`

          default: admin_api_key_actor

        - `admin_api_key_id: string`

        - `ip_address: string`

        - `user_agent: string`

      - `ServiceAccountActor object`

        - `type: optional "service_account_actor"`

          default: service_account_actor

        - `ip_address: string`

        - `service_account_id: string`

        - `user_agent: string`

      - `ScimDirectorySyncActor object`

        - `type: optional "scim_directory_sync_actor"`

          default: scim_directory_sync_actor

        - `directory_id: string`

        - `workos_event_id: string`

        - `idp_connection_type: optional string or null`

      - `FederatedIdentityActor object`

        A federated external workload authenticated via a verified OIDC token.

        Carries the verified issuer, subject, and audience claims from the
        presented JWT.

        - `type: optional "federated_identity_actor"`

          default: federated_identity_actor

        - `issuer: string`

        - `subject: string`

        - `audience: optional array of string`

        - `ip_address: optional string or null`

        - `user_agent: optional string or null`

      - `FederatedActor object`

        An external identity asserted by a trusted provider — a cloud-provider
        gateway or a customer-registered federation issuer — acting without an
        Anthropic-provisioned account or service account.

        - `type: optional "federated_actor"`

          default: federated_actor

        - `provider: Aws or Azure or Gcp or Oidc`

          - `Aws object`

            Asserting party: the AWS account the organization is bound to.

            - `type: optional "aws"`

              default: aws

            - `account_id: string`

            - `signed_principal: string`

              The AWS-signed ARN of the IAM principal that requested the token.

          - `Azure object`

            Asserting party: the Azure subscription the organization is bound to.

            - `type: optional "azure"`

              default: azure

            - `subscription_id: string`

          - `Gcp object`

            Asserting party: the GCP project the organization is bound to.

            - `type: optional "gcp"`

              default: gcp

            - `project_number: string`

          - `Oidc object`

            Asserting party: a customer-registered OIDC federation issuer.

            - `type: optional "oidc"`

              default: oidc

            - `issuer: optional string or null`

              The federation issuer's URL. Null when the presented credential failed verification.

        - `ip_address: optional string or null`

        - `subject: optional string or null`

          The provider's verified identifier for the caller; its form depends on the provider.

        - `user_agent: optional string or null`

      - `AttestedDeviceActor object`

        An attested mobile device authenticated via Apple App Attest.

        - `type: optional "attested_device_actor"`

          default: attested_device_actor

        - `external_client_id: string`

        - `kid_hash: string`

        - `ip_address: optional string or null`

        - `user_agent: optional string or null`

    - `enabled: boolean`

      Whether code review is now enabled

    - `id: optional string`

      Unique identifier for the activity e.g. 'activity_abcd1234'

    - `created_at: optional string`

      When this activity occurred.

      format: date-time

    - `environment_id: optional string or null`

      Environment used for code review

    - `model: optional string or null`

      Model configured for code review

    - `organization_id: optional string or null`

      Organization ID this activity is associated with

    - `organization_uuid: optional string or null`

      Organization UUID where the activity occurred. Null when the activity is not tied to an organization (for example, login and logout events or calls to the Compliance API).

    - `per_review_limit_usd: optional string or null`

      Per-review spend limit in USD

    - `previous_enabled: optional boolean or null`

      Whether code review was enabled before the change. Absent when no configuration existed before this update.

    - `previous_environment_id: optional string or null`

      Environment used for code review before the change. Absent when no configuration existed before this update or no environment was set.

    - `previous_model: optional string or null`

      Model configured for code review before the change. Absent when no configuration existed before this update or no model was set.

    - `previous_per_review_limit_usd: optional string or null`

      Per-review spend limit in USD before the change. Absent when no configuration existed before this update or no limit was set.

    - `previous_repo_monthly_limit_usd_cents: optional number or null`

      Default monthly Code Review spend limit before the change, in US cents. It applied to each repository that didn't have its own limit. Absent when a default wasn't set.

    - `previous_review_level: optional string or null`

      Review level set for the organization's code reviews before the change: "low" (Quick), "medium" (Standard) or "high" (Deep). Absent when no configuration existed before this update or no level was set.

    - `previous_show_tips: optional boolean or null`

      Whether tip-style pull-request comments were enabled before the change. Absent when no configuration existed before this update.

    - `previous_verification_enabled: optional boolean or null`

      Whether the verification stage of code review was enabled for the organization before the change. Absent when no configuration existed before this update or no preference was set.

    - `repo_monthly_limit_usd_cents: optional number or null`

      Default monthly Code Review spend limit after the change, in US cents. It applies to each repository that doesn't have its own limit. Absent when a default isn't set.

    - `review_level: optional string or null`

      Review level now set for the organization's code reviews: "low" (Quick), "medium" (Standard) or "high" (Deep). Repositories without their own level use this one. Absent when no level is set; the default level, Standard, then applies.

    - `show_tips: optional boolean or null`

      Whether tip-style pull-request comments are now enabled

    - `verification_enabled: optional boolean or null`

      Whether the verification stage of code review is now enabled for the organization. Absent when the organization has not set a preference and the default applies.

  - `ClaudeCodeReviewPromoEnrolled object`

    An organization admin enrolled the organization in a Claude Code Review promotion, for example by claiming promotional credits.

    - `type: optional "claude_code_review_promo_enrolled"`

      default: claude_code_review_promo_enrolled

    - `actor: APIActor or UserActor or UnauthenticatedUserActor or 9 more`

      - `APIActor object`

        - `type: optional "api_actor"`

          default: api_actor

        - `api_key_id: string`

        - `ip_address: string`

        - `user_agent: string`

      - `UserActor object`

        - `type: optional "user_actor"`

          default: user_actor

        - `email_address: string`

          format: email

        - `ip_address: string`

        - `user_agent: string`

        - `user_id: string`

      - `UnauthenticatedUserActor object`

        - `type: optional "unauthenticated_user_actor"`

          default: unauthenticated_user_actor

        - `ip_address: string`

        - `user_agent: string`

        - `unauthenticated_email_address: optional string or null`

          format: email

      - `AnthropicActor object`

        - `type: optional "anthropic_actor"`

          default: anthropic_actor

        - `email_address: optional string or null`

          format: email

      - `SystemActor object`

        Automated background processing performed by Anthropic systems, acting
        without a user or customer credential.

        - `type: optional "system_actor"`

          default: system_actor

        - `service: optional string or null`

          Name of the automated process that performed the action, when known.

      - `AgentActor object`

        An agent acting under its own identity rather than a user's.

        - `type: optional "agent_actor"`

          default: agent_actor

        - `agent_id: string`

          The agent's ID, such as "cagt_01HX...".

      - `AdminAPIKeyActor object`

        - `type: optional "admin_api_key_actor"`

          default: admin_api_key_actor

        - `admin_api_key_id: string`

        - `ip_address: string`

        - `user_agent: string`

      - `ServiceAccountActor object`

        - `type: optional "service_account_actor"`

          default: service_account_actor

        - `ip_address: string`

        - `service_account_id: string`

        - `user_agent: string`

      - `ScimDirectorySyncActor object`

        - `type: optional "scim_directory_sync_actor"`

          default: scim_directory_sync_actor

        - `directory_id: string`

        - `workos_event_id: string`

        - `idp_connection_type: optional string or null`

      - `FederatedIdentityActor object`

        A federated external workload authenticated via a verified OIDC token.

        Carries the verified issuer, subject, and audience claims from the
        presented JWT.

        - `type: optional "federated_identity_actor"`

          default: federated_identity_actor

        - `issuer: string`

        - `subject: string`

        - `audience: optional array of string`

        - `ip_address: optional string or null`

        - `user_agent: optional string or null`

      - `FederatedActor object`

        An external identity asserted by a trusted provider — a cloud-provider
        gateway or a customer-registered federation issuer — acting without an
        Anthropic-provisioned account or service account.

        - `type: optional "federated_actor"`

          default: federated_actor

        - `provider: Aws or Azure or Gcp or Oidc`

          - `Aws object`

            Asserting party: the AWS account the organization is bound to.

            - `type: optional "aws"`

              default: aws

            - `account_id: string`

            - `signed_principal: string`

              The AWS-signed ARN of the IAM principal that requested the token.

          - `Azure object`

            Asserting party: the Azure subscription the organization is bound to.

            - `type: optional "azure"`

              default: azure

            - `subscription_id: string`

          - `Gcp object`

            Asserting party: the GCP project the organization is bound to.

            - `type: optional "gcp"`

              default: gcp

            - `project_number: string`

          - `Oidc object`

            Asserting party: a customer-registered OIDC federation issuer.

            - `type: optional "oidc"`

              default: oidc

            - `issuer: optional string or null`

              The federation issuer's URL. Null when the presented credential failed verification.

        - `ip_address: optional string or null`

        - `subject: optional string or null`

          The provider's verified identifier for the caller; its form depends on the provider.

        - `user_agent: optional string or null`

      - `AttestedDeviceActor object`

        An attested mobile device authenticated via Apple App Attest.

        - `type: optional "attested_device_actor"`

          default: attested_device_actor

        - `external_client_id: string`

        - `kid_hash: string`

        - `ip_address: optional string or null`

        - `user_agent: optional string or null`

    - `promo_id: string`

      Identifier of the promotion the organization enrolled in.

    - `id: optional string`

      Unique identifier for the activity e.g. 'activity_abcd1234'

    - `created_at: optional string`

      When this activity occurred.

      format: date-time

    - `expires_at: optional string or null`

      When the organization's promotional access or credits expire.

      format: date-time

    - `organization_id: optional string or null`

      Organization ID this activity is associated with

    - `organization_uuid: optional string or null`

      Organization UUID where the activity occurred. Null when the activity is not tied to an organization (for example, login and logout events or calls to the Compliance API).

  - `ClaudeCodeReviewRepositoryAdded object`

    A repository was added to org-level Claude Code Review configuration.

    - `type: optional "claude_code_review_repository_added"`

      default: claude_code_review_repository_added

    - `actor: APIActor or UserActor or UnauthenticatedUserActor or 9 more`

      - `APIActor object`

        - `type: optional "api_actor"`

          default: api_actor

        - `api_key_id: string`

        - `ip_address: string`

        - `user_agent: string`

      - `UserActor object`

        - `type: optional "user_actor"`

          default: user_actor

        - `email_address: string`

          format: email

        - `ip_address: string`

        - `user_agent: string`

        - `user_id: string`

      - `UnauthenticatedUserActor object`

        - `type: optional "unauthenticated_user_actor"`

          default: unauthenticated_user_actor

        - `ip_address: string`

        - `user_agent: string`

        - `unauthenticated_email_address: optional string or null`

          format: email

      - `AnthropicActor object`

        - `type: optional "anthropic_actor"`

          default: anthropic_actor

        - `email_address: optional string or null`

          format: email

      - `SystemActor object`

        Automated background processing performed by Anthropic systems, acting
        without a user or customer credential.

        - `type: optional "system_actor"`

          default: system_actor

        - `service: optional string or null`

          Name of the automated process that performed the action, when known.

      - `AgentActor object`

        An agent acting under its own identity rather than a user's.

        - `type: optional "agent_actor"`

          default: agent_actor

        - `agent_id: string`

          The agent's ID, such as "cagt_01HX...".

      - `AdminAPIKeyActor object`

        - `type: optional "admin_api_key_actor"`

          default: admin_api_key_actor

        - `admin_api_key_id: string`

        - `ip_address: string`

        - `user_agent: string`

      - `ServiceAccountActor object`

        - `type: optional "service_account_actor"`

          default: service_account_actor

        - `ip_address: string`

        - `service_account_id: string`

        - `user_agent: string`

      - `ScimDirectorySyncActor object`

        - `type: optional "scim_directory_sync_actor"`

          default: scim_directory_sync_actor

        - `directory_id: string`

        - `workos_event_id: string`

        - `idp_connection_type: optional string or null`

      - `FederatedIdentityActor object`

        A federated external workload authenticated via a verified OIDC token.

        Carries the verified issuer, subject, and audience claims from the
        presented JWT.

        - `type: optional "federated_identity_actor"`

          default: federated_identity_actor

        - `issuer: string`

        - `subject: string`

        - `audience: optional array of string`

        - `ip_address: optional string or null`

        - `user_agent: optional string or null`

      - `FederatedActor object`

        An external identity asserted by a trusted provider — a cloud-provider
        gateway or a customer-registered federation issuer — acting without an
        Anthropic-provisioned account or service account.

        - `type: optional "federated_actor"`

          default: federated_actor

        - `provider: Aws or Azure or Gcp or Oidc`

          - `Aws object`

            Asserting party: the AWS account the organization is bound to.

            - `type: optional "aws"`

              default: aws

            - `account_id: string`

            - `signed_principal: string`

              The AWS-signed ARN of the IAM principal that requested the token.

          - `Azure object`

            Asserting party: the Azure subscription the organization is bound to.

            - `type: optional "azure"`

              default: azure

            - `subscription_id: string`

          - `Gcp object`

            Asserting party: the GCP project the organization is bound to.

            - `type: optional "gcp"`

              default: gcp

            - `project_number: string`

          - `Oidc object`

            Asserting party: a customer-registered OIDC federation issuer.

            - `type: optional "oidc"`

              default: oidc

            - `issuer: optional string or null`

              The federation issuer's URL. Null when the presented credential failed verification.

        - `ip_address: optional string or null`

        - `subject: optional string or null`

          The provider's verified identifier for the caller; its form depends on the provider.

        - `user_agent: optional string or null`

      - `AttestedDeviceActor object`

        An attested mobile device authenticated via Apple App Attest.

        - `type: optional "attested_device_actor"`

          default: attested_device_actor

        - `external_client_id: string`

        - `kid_hash: string`

        - `ip_address: optional string or null`

        - `user_agent: optional string or null`

    - `config_id: string`

      ID of the repository configuration

    - `repo_name: string`

      Repository name

    - `repo_owner: string`

      Repository owner (GitHub org/user)

    - `trigger_mode: string`

      When code review is triggered

    - `id: optional string`

      Unique identifier for the activity e.g. 'activity_abcd1234'

    - `created_at: optional string`

      When this activity occurred.

      format: date-time

    - `organization_id: optional string or null`

      Organization ID this activity is associated with

    - `organization_uuid: optional string or null`

      Organization UUID where the activity occurred. Null when the activity is not tied to an organization (for example, login and logout events or calls to the Compliance API).

  - `ClaudeCodeReviewRepositoryRemoved object`

    A repository was removed from org-level Claude Code Review configuration.

    - `type: optional "claude_code_review_repository_removed"`

      default: claude_code_review_repository_removed

    - `actor: APIActor or UserActor or UnauthenticatedUserActor or 9 more`

      - `APIActor object`

        - `type: optional "api_actor"`

          default: api_actor

        - `api_key_id: string`

        - `ip_address: string`

        - `user_agent: string`

      - `UserActor object`

        - `type: optional "user_actor"`

          default: user_actor

        - `email_address: string`

          format: email

        - `ip_address: string`

        - `user_agent: string`

        - `user_id: string`

      - `UnauthenticatedUserActor object`

        - `type: optional "unauthenticated_user_actor"`

          default: unauthenticated_user_actor

        - `ip_address: string`

        - `user_agent: string`

        - `unauthenticated_email_address: optional string or null`

          format: email

      - `AnthropicActor object`

        - `type: optional "anthropic_actor"`

          default: anthropic_actor

        - `email_address: optional string or null`

          format: email

      - `SystemActor object`

        Automated background processing performed by Anthropic systems, acting
        without a user or customer credential.

        - `type: optional "system_actor"`

          default: system_actor

        - `service: optional string or null`

          Name of the automated process that performed the action, when known.

      - `AgentActor object`

        An agent acting under its own identity rather than a user's.

        - `type: optional "agent_actor"`

          default: agent_actor

        - `agent_id: string`

          The agent's ID, such as "cagt_01HX...".

      - `AdminAPIKeyActor object`

        - `type: optional "admin_api_key_actor"`

          default: admin_api_key_actor

        - `admin_api_key_id: string`

        - `ip_address: string`

        - `user_agent: string`

      - `ServiceAccountActor object`

        - `type: optional "service_account_actor"`

          default: service_account_actor

        - `ip_address: string`

        - `service_account_id: string`

        - `user_agent: string`

      - `ScimDirectorySyncActor object`

        - `type: optional "scim_directory_sync_actor"`

          default: scim_directory_sync_actor

        - `directory_id: string`

        - `workos_event_id: string`

        - `idp_connection_type: optional string or null`

      - `FederatedIdentityActor object`

        A federated external workload authenticated via a verified OIDC token.

        Carries the verified issuer, subject, and audience claims from the
        presented JWT.

        - `type: optional "federated_identity_actor"`

          default: federated_identity_actor

        - `issuer: string`

        - `subject: string`

        - `audience: optional array of string`

        - `ip_address: optional string or null`

        - `user_agent: optional string or null`

      - `FederatedActor object`

        An external identity asserted by a trusted provider — a cloud-provider
        gateway or a customer-registered federation issuer — acting without an
        Anthropic-provisioned account or service account.

        - `type: optional "federated_actor"`

          default: federated_actor

        - `provider: Aws or Azure or Gcp or Oidc`

          - `Aws object`

            Asserting party: the AWS account the organization is bound to.

            - `type: optional "aws"`

              default: aws

            - `account_id: string`

            - `signed_principal: string`

              The AWS-signed ARN of the IAM principal that requested the token.

          - `Azure object`

            Asserting party: the Azure subscription the organization is bound to.

            - `type: optional "azure"`

              default: azure

            - `subscription_id: string`

          - `Gcp object`

            Asserting party: the GCP project the organization is bound to.

            - `type: optional "gcp"`

              default: gcp

            - `project_number: string`

          - `Oidc object`

            Asserting party: a customer-registered OIDC federation issuer.

            - `type: optional "oidc"`

              default: oidc

            - `issuer: optional string or null`

              The federation issuer's URL. Null when the presented credential failed verification.

        - `ip_address: optional string or null`

        - `subject: optional string or null`

          The provider's verified identifier for the caller; its form depends on the provider.

        - `user_agent: optional string or null`

      - `AttestedDeviceActor object`

        An attested mobile device authenticated via Apple App Attest.

        - `type: optional "attested_device_actor"`

          default: attested_device_actor

        - `external_client_id: string`

        - `kid_hash: string`

        - `ip_address: optional string or null`

        - `user_agent: optional string or null`

    - `config_id: string`

      ID of the deleted repository configuration

    - `repo_name: string`

      Repository name at deletion time

    - `repo_owner: string`

      Repository owner at deletion time

    - `id: optional string`

      Unique identifier for the activity e.g. 'activity_abcd1234'

    - `created_at: optional string`

      When this activity occurred.

      format: date-time

    - `organization_id: optional string or null`

      Organization ID this activity is associated with

    - `organization_uuid: optional string or null`

      Organization UUID where the activity occurred. Null when the activity is not tied to an organization (for example, login and logout events or calls to the Compliance API).

  - `ClaudeCodeReviewRepositoryUpdated object`

    A Claude Code Review repository configuration was updated.

    - `type: optional "claude_code_review_repository_updated"`

      default: claude_code_review_repository_updated

    - `actor: APIActor or UserActor or UnauthenticatedUserActor or 9 more`

      - `APIActor object`

        - `type: optional "api_actor"`

          default: api_actor

        - `api_key_id: string`

        - `ip_address: string`

        - `user_agent: string`

      - `UserActor object`

        - `type: optional "user_actor"`

          default: user_actor

        - `email_address: string`

          format: email

        - `ip_address: string`

        - `user_agent: string`

        - `user_id: string`

      - `UnauthenticatedUserActor object`

        - `type: optional "unauthenticated_user_actor"`

          default: unauthenticated_user_actor

        - `ip_address: string`

        - `user_agent: string`

        - `unauthenticated_email_address: optional string or null`

          format: email

      - `AnthropicActor object`

        - `type: optional "anthropic_actor"`

          default: anthropic_actor

        - `email_address: optional string or null`

          format: email

      - `SystemActor object`

        Automated background processing performed by Anthropic systems, acting
        without a user or customer credential.

        - `type: optional "system_actor"`

          default: system_actor

        - `service: optional string or null`

          Name of the automated process that performed the action, when known.

      - `AgentActor object`

        An agent acting under its own identity rather than a user's.

        - `type: optional "agent_actor"`

          default: agent_actor

        - `agent_id: string`

          The agent's ID, such as "cagt_01HX...".

      - `AdminAPIKeyActor object`

        - `type: optional "admin_api_key_actor"`

          default: admin_api_key_actor

        - `admin_api_key_id: string`

        - `ip_address: string`

        - `user_agent: string`

      - `ServiceAccountActor object`

        - `type: optional "service_account_actor"`

          default: service_account_actor

        - `ip_address: string`

        - `service_account_id: string`

        - `user_agent: string`

      - `ScimDirectorySyncActor object`

        - `type: optional "scim_directory_sync_actor"`

          default: scim_directory_sync_actor

        - `directory_id: string`

        - `workos_event_id: string`

        - `idp_connection_type: optional string or null`

      - `FederatedIdentityActor object`

        A federated external workload authenticated via a verified OIDC token.

        Carries the verified issuer, subject, and audience claims from the
        presented JWT.

        - `type: optional "federated_identity_actor"`

          default: federated_identity_actor

        - `issuer: string`

        - `subject: string`

        - `audience: optional array of string`

        - `ip_address: optional string or null`

        - `user_agent: optional string or null`

      - `FederatedActor object`

        An external identity asserted by a trusted provider — a cloud-provider
        gateway or a customer-registered federation issuer — acting without an
        Anthropic-provisioned account or service account.

        - `type: optional "federated_actor"`

          default: federated_actor

        - `provider: Aws or Azure or Gcp or Oidc`

          - `Aws object`

            Asserting party: the AWS account the organization is bound to.

            - `type: optional "aws"`

              default: aws

            - `account_id: string`

            - `signed_principal: string`

              The AWS-signed ARN of the IAM principal that requested the token.

          - `Azure object`

            Asserting party: the Azure subscription the organization is bound to.

            - `type: optional "azure"`

              default: azure

            - `subscription_id: string`

          - `Gcp object`

            Asserting party: the GCP project the organization is bound to.

            - `type: optional "gcp"`

              default: gcp

            - `project_number: string`

          - `Oidc object`

            Asserting party: a customer-registered OIDC federation issuer.

            - `type: optional "oidc"`

              default: oidc

            - `issuer: optional string or null`

              The federation issuer's URL. Null when the presented credential failed verification.

        - `ip_address: optional string or null`

        - `subject: optional string or null`

          The provider's verified identifier for the caller; its form depends on the provider.

        - `user_agent: optional string or null`

      - `AttestedDeviceActor object`

        An attested mobile device authenticated via Apple App Attest.

        - `type: optional "attested_device_actor"`

          default: attested_device_actor

        - `external_client_id: string`

        - `kid_hash: string`

        - `ip_address: optional string or null`

        - `user_agent: optional string or null`

    - `config_id: string`

      ID of the repository configuration

    - `repo_name: string`

      Repository name

    - `repo_owner: string`

      Repository owner

    - `id: optional string`

      Unique identifier for the activity e.g. 'activity_abcd1234'

    - `approvals_enabled: optional boolean or null`

      Whether Claude Approvals is turned on after the change, for this repository or, when repo_name is "*", for all repositories of the GitHub organization. True doesn't override an off saved at another level: the repository, its GitHub organization or the whole Claude organization. Absent when no value is saved, which isn't an off (a repository then follows its GitHub organization's value), or when it was off before and after the change.

    - `created_at: optional string`

      When this activity occurred.

      format: date-time

    - `monthly_limit_usd_cents: optional number or null`

      This repository's monthly Code Review spend limit after the change, in US cents. Absent when the repository doesn't have its own limit. In that case, the organization's default (repo_monthly_limit_usd_cents on claude_code_review_config_updated) applies if one is set.

    - `organization_id: optional string or null`

      Organization ID this activity is associated with

    - `organization_uuid: optional string or null`

      Organization UUID where the activity occurred. Null when the activity is not tied to an organization (for example, login and logout events or calls to the Compliance API).

    - `previous_approvals_enabled: optional boolean or null`

      Whether Claude Approvals was turned on before the change. Absent when no value was saved (a repository then followed its GitHub organization's value), or when it was off before and after the change.

    - `previous_monthly_limit_usd_cents: optional number or null`

      Monthly Code Review spend limit, in US cents, set for this repository before the change. Absent when none was set.

    - `previous_review_level: optional string or null`

      Review level set for this repository's code reviews before the change: "low" (Quick), "medium" (Standard) or "high" (Deep). Absent when no level was set.

    - `review_level: optional string or null`

      Review level now set for this repository's code reviews: "low" (Quick), "medium" (Standard) or "high" (Deep). Absent when no level is set; the repository then uses the organization-wide level (review_level on claude_code_review_config_updated), or Standard if none is set.

    - `status: optional string or null`

      Status of the repository configuration after the change: "active" or "disabled". Absent when the change did not set a status.

    - `trigger_mode: optional string or null`

      Updated trigger mode

  - `ClaudeCodeRunnerDeleted object`

    A self-hosted runner was forcibly removed from its pool. Sessions assigned to the runner were returned to the pool queue, unless a session had already been requeued repeatedly, in which case it was marked stuck instead of being requeued again.

    - `type: optional "claude_code_runner_deleted"`

      default: claude_code_runner_deleted

    - `actor: APIActor or UserActor or UnauthenticatedUserActor or 9 more`

      - `APIActor object`

        - `type: optional "api_actor"`

          default: api_actor

        - `api_key_id: string`

        - `ip_address: string`

        - `user_agent: string`

      - `UserActor object`

        - `type: optional "user_actor"`

          default: user_actor

        - `email_address: string`

          format: email

        - `ip_address: string`

        - `user_agent: string`

        - `user_id: string`

      - `UnauthenticatedUserActor object`

        - `type: optional "unauthenticated_user_actor"`

          default: unauthenticated_user_actor

        - `ip_address: string`

        - `user_agent: string`

        - `unauthenticated_email_address: optional string or null`

          format: email

      - `AnthropicActor object`

        - `type: optional "anthropic_actor"`

          default: anthropic_actor

        - `email_address: optional string or null`

          format: email

      - `SystemActor object`

        Automated background processing performed by Anthropic systems, acting
        without a user or customer credential.

        - `type: optional "system_actor"`

          default: system_actor

        - `service: optional string or null`

          Name of the automated process that performed the action, when known.

      - `AgentActor object`

        An agent acting under its own identity rather than a user's.

        - `type: optional "agent_actor"`

          default: agent_actor

        - `agent_id: string`

          The agent's ID, such as "cagt_01HX...".

      - `AdminAPIKeyActor object`

        - `type: optional "admin_api_key_actor"`

          default: admin_api_key_actor

        - `admin_api_key_id: string`

        - `ip_address: string`

        - `user_agent: string`

      - `ServiceAccountActor object`

        - `type: optional "service_account_actor"`

          default: service_account_actor

        - `ip_address: string`

        - `service_account_id: string`

        - `user_agent: string`

      - `ScimDirectorySyncActor object`

        - `type: optional "scim_directory_sync_actor"`

          default: scim_directory_sync_actor

        - `directory_id: string`

        - `workos_event_id: string`

        - `idp_connection_type: optional string or null`

      - `FederatedIdentityActor object`

        A federated external workload authenticated via a verified OIDC token.

        Carries the verified issuer, subject, and audience claims from the
        presented JWT.

        - `type: optional "federated_identity_actor"`

          default: federated_identity_actor

        - `issuer: string`

        - `subject: string`

        - `audience: optional array of string`

        - `ip_address: optional string or null`

        - `user_agent: optional string or null`

      - `FederatedActor object`

        An external identity asserted by a trusted provider — a cloud-provider
        gateway or a customer-registered federation issuer — acting without an
        Anthropic-provisioned account or service account.

        - `type: optional "federated_actor"`

          default: federated_actor

        - `provider: Aws or Azure or Gcp or Oidc`

          - `Aws object`

            Asserting party: the AWS account the organization is bound to.

            - `type: optional "aws"`

              default: aws

            - `account_id: string`

            - `signed_principal: string`

              The AWS-signed ARN of the IAM principal that requested the token.

          - `Azure object`

            Asserting party: the Azure subscription the organization is bound to.

            - `type: optional "azure"`

              default: azure

            - `subscription_id: string`

          - `Gcp object`

            Asserting party: the GCP project the organization is bound to.

            - `type: optional "gcp"`

              default: gcp

            - `project_number: string`

          - `Oidc object`

            Asserting party: a customer-registered OIDC federation issuer.

            - `type: optional "oidc"`

              default: oidc

            - `issuer: optional string or null`

              The federation issuer's URL. Null when the presented credential failed verification.

        - `ip_address: optional string or null`

        - `subject: optional string or null`

          The provider's verified identifier for the caller; its form depends on the provider.

        - `user_agent: optional string or null`

      - `AttestedDeviceActor object`

        An attested mobile device authenticated via Apple App Attest.

        - `type: optional "attested_device_actor"`

          default: attested_device_actor

        - `external_client_id: string`

        - `kid_hash: string`

        - `ip_address: optional string or null`

        - `user_agent: optional string or null`

    - `runner_id: string`

      The runner that was removed, e.g. "ccrunner_01HX...".

    - `id: optional string`

      Unique identifier for the activity e.g. 'activity_abcd1234'

    - `created_at: optional string`

      When this activity occurred.

      format: date-time

    - `organization_id: optional string or null`

      Organization ID this activity is associated with

    - `organization_uuid: optional string or null`

      Organization UUID where the activity occurred. Null when the activity is not tied to an organization (for example, login and logout events or calls to the Compliance API).

    - `runner_pool_id: optional string or null`

      The pool the runner was removed from, e.g. "ccpool_01HX...".

  - `ClaudeCodeRunnerPoolCreated object`

    A self-hosted runner pool for Claude Code was created.

    - `type: optional "claude_code_runner_pool_created"`

      default: claude_code_runner_pool_created

    - `actor: APIActor or UserActor or UnauthenticatedUserActor or 9 more`

      - `APIActor object`

        - `type: optional "api_actor"`

          default: api_actor

        - `api_key_id: string`

        - `ip_address: string`

        - `user_agent: string`

      - `UserActor object`

        - `type: optional "user_actor"`

          default: user_actor

        - `email_address: string`

          format: email

        - `ip_address: string`

        - `user_agent: string`

        - `user_id: string`

      - `UnauthenticatedUserActor object`

        - `type: optional "unauthenticated_user_actor"`

          default: unauthenticated_user_actor

        - `ip_address: string`

        - `user_agent: string`

        - `unauthenticated_email_address: optional string or null`

          format: email

      - `AnthropicActor object`

        - `type: optional "anthropic_actor"`

          default: anthropic_actor

        - `email_address: optional string or null`

          format: email

      - `SystemActor object`

        Automated background processing performed by Anthropic systems, acting
        without a user or customer credential.

        - `type: optional "system_actor"`

          default: system_actor

        - `service: optional string or null`

          Name of the automated process that performed the action, when known.

      - `AgentActor object`

        An agent acting under its own identity rather than a user's.

        - `type: optional "agent_actor"`

          default: agent_actor

        - `agent_id: string`

          The agent's ID, such as "cagt_01HX...".

      - `AdminAPIKeyActor object`

        - `type: optional "admin_api_key_actor"`

          default: admin_api_key_actor

        - `admin_api_key_id: string`

        - `ip_address: string`

        - `user_agent: string`

      - `ServiceAccountActor object`

        - `type: optional "service_account_actor"`

          default: service_account_actor

        - `ip_address: string`

        - `service_account_id: string`

        - `user_agent: string`

      - `ScimDirectorySyncActor object`

        - `type: optional "scim_directory_sync_actor"`

          default: scim_directory_sync_actor

        - `directory_id: string`

        - `workos_event_id: string`

        - `idp_connection_type: optional string or null`

      - `FederatedIdentityActor object`

        A federated external workload authenticated via a verified OIDC token.

        Carries the verified issuer, subject, and audience claims from the
        presented JWT.

        - `type: optional "federated_identity_actor"`

          default: federated_identity_actor

        - `issuer: string`

        - `subject: string`

        - `audience: optional array of string`

        - `ip_address: optional string or null`

        - `user_agent: optional string or null`

      - `FederatedActor object`

        An external identity asserted by a trusted provider — a cloud-provider
        gateway or a customer-registered federation issuer — acting without an
        Anthropic-provisioned account or service account.

        - `type: optional "federated_actor"`

          default: federated_actor

        - `provider: Aws or Azure or Gcp or Oidc`

          - `Aws object`

            Asserting party: the AWS account the organization is bound to.

            - `type: optional "aws"`

              default: aws

            - `account_id: string`

            - `signed_principal: string`

              The AWS-signed ARN of the IAM principal that requested the token.

          - `Azure object`

            Asserting party: the Azure subscription the organization is bound to.

            - `type: optional "azure"`

              default: azure

            - `subscription_id: string`

          - `Gcp object`

            Asserting party: the GCP project the organization is bound to.

            - `type: optional "gcp"`

              default: gcp

            - `project_number: string`

          - `Oidc object`

            Asserting party: a customer-registered OIDC federation issuer.

            - `type: optional "oidc"`

              default: oidc

            - `issuer: optional string or null`

              The federation issuer's URL. Null when the presented credential failed verification.

        - `ip_address: optional string or null`

        - `subject: optional string or null`

          The provider's verified identifier for the caller; its form depends on the provider.

        - `user_agent: optional string or null`

      - `AttestedDeviceActor object`

        An attested mobile device authenticated via Apple App Attest.

        - `type: optional "attested_device_actor"`

          default: attested_device_actor

        - `external_client_id: string`

        - `kid_hash: string`

        - `ip_address: optional string or null`

        - `user_agent: optional string or null`

    - `display_name: string`

      The display name the pool was created with.

    - `runner_pool_id: string`

      The runner pool that was created, e.g. "ccpool_01HX...".

    - `id: optional string`

      Unique identifier for the activity e.g. 'activity_abcd1234'

    - `created_at: optional string`

      When this activity occurred.

      format: date-time

    - `organization_id: optional string or null`

      Organization ID this activity is associated with

    - `organization_uuid: optional string or null`

      Organization UUID where the activity occurred. Null when the activity is not tied to an organization (for example, login and logout events or calls to the Compliance API).

  - `ClaudeCodeRunnerPoolDeleted object`

    A self-hosted runner pool was deleted.

    - `type: optional "claude_code_runner_pool_deleted"`

      default: claude_code_runner_pool_deleted

    - `actor: APIActor or UserActor or UnauthenticatedUserActor or 9 more`

      - `APIActor object`

        - `type: optional "api_actor"`

          default: api_actor

        - `api_key_id: string`

        - `ip_address: string`

        - `user_agent: string`

      - `UserActor object`

        - `type: optional "user_actor"`

          default: user_actor

        - `email_address: string`

          format: email

        - `ip_address: string`

        - `user_agent: string`

        - `user_id: string`

      - `UnauthenticatedUserActor object`

        - `type: optional "unauthenticated_user_actor"`

          default: unauthenticated_user_actor

        - `ip_address: string`

        - `user_agent: string`

        - `unauthenticated_email_address: optional string or null`

          format: email

      - `AnthropicActor object`

        - `type: optional "anthropic_actor"`

          default: anthropic_actor

        - `email_address: optional string or null`

          format: email

      - `SystemActor object`

        Automated background processing performed by Anthropic systems, acting
        without a user or customer credential.

        - `type: optional "system_actor"`

          default: system_actor

        - `service: optional string or null`

          Name of the automated process that performed the action, when known.

      - `AgentActor object`

        An agent acting under its own identity rather than a user's.

        - `type: optional "agent_actor"`

          default: agent_actor

        - `agent_id: string`

          The agent's ID, such as "cagt_01HX...".

      - `AdminAPIKeyActor object`

        - `type: optional "admin_api_key_actor"`

          default: admin_api_key_actor

        - `admin_api_key_id: string`

        - `ip_address: string`

        - `user_agent: string`

      - `ServiceAccountActor object`

        - `type: optional "service_account_actor"`

          default: service_account_actor

        - `ip_address: string`

        - `service_account_id: string`

        - `user_agent: string`

      - `ScimDirectorySyncActor object`

        - `type: optional "scim_directory_sync_actor"`

          default: scim_directory_sync_actor

        - `directory_id: string`

        - `workos_event_id: string`

        - `idp_connection_type: optional string or null`

      - `FederatedIdentityActor object`

        A federated external workload authenticated via a verified OIDC token.

        Carries the verified issuer, subject, and audience claims from the
        presented JWT.

        - `type: optional "federated_identity_actor"`

          default: federated_identity_actor

        - `issuer: string`

        - `subject: string`

        - `audience: optional array of string`

        - `ip_address: optional string or null`

        - `user_agent: optional string or null`

      - `FederatedActor object`

        An external identity asserted by a trusted provider — a cloud-provider
        gateway or a customer-registered federation issuer — acting without an
        Anthropic-provisioned account or service account.

        - `type: optional "federated_actor"`

          default: federated_actor

        - `provider: Aws or Azure or Gcp or Oidc`

          - `Aws object`

            Asserting party: the AWS account the organization is bound to.

            - `type: optional "aws"`

              default: aws

            - `account_id: string`

            - `signed_principal: string`

              The AWS-signed ARN of the IAM principal that requested the token.

          - `Azure object`

            Asserting party: the Azure subscription the organization is bound to.

            - `type: optional "azure"`

              default: azure

            - `subscription_id: string`

          - `Gcp object`

            Asserting party: the GCP project the organization is bound to.

            - `type: optional "gcp"`

              default: gcp

            - `project_number: string`

          - `Oidc object`

            Asserting party: a customer-registered OIDC federation issuer.

            - `type: optional "oidc"`

              default: oidc

            - `issuer: optional string or null`

              The federation issuer's URL. Null when the presented credential failed verification.

        - `ip_address: optional string or null`

        - `subject: optional string or null`

          The provider's verified identifier for the caller; its form depends on the provider.

        - `user_agent: optional string or null`

      - `AttestedDeviceActor object`

        An attested mobile device authenticated via Apple App Attest.

        - `type: optional "attested_device_actor"`

          default: attested_device_actor

        - `external_client_id: string`

        - `kid_hash: string`

        - `ip_address: optional string or null`

        - `user_agent: optional string or null`

    - `runner_pool_id: string`

      The runner pool that was deleted, e.g. "ccpool_01HX...".

    - `id: optional string`

      Unique identifier for the activity e.g. 'activity_abcd1234'

    - `created_at: optional string`

      When this activity occurred.

      format: date-time

    - `display_name: optional string or null`

      The pool's display name at deletion time.

    - `organization_id: optional string or null`

      Organization ID this activity is associated with

    - `organization_uuid: optional string or null`

      Organization UUID where the activity occurred. Null when the activity is not tied to an organization (for example, login and logout events or calls to the Compliance API).

  - `ClaudeCodeRunnerPoolProxyKeyMinted object`

    An administrator minted an agent proxy key for a self-hosted runner pool: a key a customer-run agent proxy trades for short-lived proxy tokens. It cannot register runners. The key itself is never recorded.

    - `type: optional "claude_code_runner_pool_proxy_key_minted"`

      default: claude_code_runner_pool_proxy_key_minted

    - `actor: APIActor or UserActor or UnauthenticatedUserActor or 9 more`

      - `APIActor object`

        - `type: optional "api_actor"`

          default: api_actor

        - `api_key_id: string`

        - `ip_address: string`

        - `user_agent: string`

      - `UserActor object`

        - `type: optional "user_actor"`

          default: user_actor

        - `email_address: string`

          format: email

        - `ip_address: string`

        - `user_agent: string`

        - `user_id: string`

      - `UnauthenticatedUserActor object`

        - `type: optional "unauthenticated_user_actor"`

          default: unauthenticated_user_actor

        - `ip_address: string`

        - `user_agent: string`

        - `unauthenticated_email_address: optional string or null`

          format: email

      - `AnthropicActor object`

        - `type: optional "anthropic_actor"`

          default: anthropic_actor

        - `email_address: optional string or null`

          format: email

      - `SystemActor object`

        Automated background processing performed by Anthropic systems, acting
        without a user or customer credential.

        - `type: optional "system_actor"`

          default: system_actor

        - `service: optional string or null`

          Name of the automated process that performed the action, when known.

      - `AgentActor object`

        An agent acting under its own identity rather than a user's.

        - `type: optional "agent_actor"`

          default: agent_actor

        - `agent_id: string`

          The agent's ID, such as "cagt_01HX...".

      - `AdminAPIKeyActor object`

        - `type: optional "admin_api_key_actor"`

          default: admin_api_key_actor

        - `admin_api_key_id: string`

        - `ip_address: string`

        - `user_agent: string`

      - `ServiceAccountActor object`

        - `type: optional "service_account_actor"`

          default: service_account_actor

        - `ip_address: string`

        - `service_account_id: string`

        - `user_agent: string`

      - `ScimDirectorySyncActor object`

        - `type: optional "scim_directory_sync_actor"`

          default: scim_directory_sync_actor

        - `directory_id: string`

        - `workos_event_id: string`

        - `idp_connection_type: optional string or null`

      - `FederatedIdentityActor object`

        A federated external workload authenticated via a verified OIDC token.

        Carries the verified issuer, subject, and audience claims from the
        presented JWT.

        - `type: optional "federated_identity_actor"`

          default: federated_identity_actor

        - `issuer: string`

        - `subject: string`

        - `audience: optional array of string`

        - `ip_address: optional string or null`

        - `user_agent: optional string or null`

      - `FederatedActor object`

        An external identity asserted by a trusted provider — a cloud-provider
        gateway or a customer-registered federation issuer — acting without an
        Anthropic-provisioned account or service account.

        - `type: optional "federated_actor"`

          default: federated_actor

        - `provider: Aws or Azure or Gcp or Oidc`

          - `Aws object`

            Asserting party: the AWS account the organization is bound to.

            - `type: optional "aws"`

              default: aws

            - `account_id: string`

            - `signed_principal: string`

              The AWS-signed ARN of the IAM principal that requested the token.

          - `Azure object`

            Asserting party: the Azure subscription the organization is bound to.

            - `type: optional "azure"`

              default: azure

            - `subscription_id: string`

          - `Gcp object`

            Asserting party: the GCP project the organization is bound to.

            - `type: optional "gcp"`

              default: gcp

            - `project_number: string`

          - `Oidc object`

            Asserting party: a customer-registered OIDC federation issuer.

            - `type: optional "oidc"`

              default: oidc

            - `issuer: optional string or null`

              The federation issuer's URL. Null when the presented credential failed verification.

        - `ip_address: optional string or null`

        - `subject: optional string or null`

          The provider's verified identifier for the caller; its form depends on the provider.

        - `user_agent: optional string or null`

      - `AttestedDeviceActor object`

        An attested mobile device authenticated via Apple App Attest.

        - `type: optional "attested_device_actor"`

          default: attested_device_actor

        - `external_client_id: string`

        - `kid_hash: string`

        - `ip_address: optional string or null`

        - `user_agent: optional string or null`

    - `jti: string`

      The minted key's unique identifier (its JWT `jti` claim), usable to revoke that key later.

    - `runner_pool_id: string`

      The runner pool the key was minted for, e.g. "ccpool_01HX...".

    - `id: optional string`

      Unique identifier for the activity e.g. 'activity_abcd1234'

    - `created_at: optional string`

      When this activity occurred.

      format: date-time

    - `expires_at: optional string or null`

      When the minted key expires.

      format: date-time

    - `organization_id: optional string or null`

      Organization ID this activity is associated with

    - `organization_uuid: optional string or null`

      Organization UUID where the activity occurred. Null when the activity is not tied to an organization (for example, login and logout events or calls to the Compliance API).

  - `ClaudeCodeRunnerPoolSecretMinted object`

    A registration key for a self-hosted runner pool was minted. Runners present this key to join the pool. The key itself is never recorded.

    - `type: optional "claude_code_runner_pool_secret_minted"`

      default: claude_code_runner_pool_secret_minted

    - `actor: APIActor or UserActor or UnauthenticatedUserActor or 9 more`

      - `APIActor object`

        - `type: optional "api_actor"`

          default: api_actor

        - `api_key_id: string`

        - `ip_address: string`

        - `user_agent: string`

      - `UserActor object`

        - `type: optional "user_actor"`

          default: user_actor

        - `email_address: string`

          format: email

        - `ip_address: string`

        - `user_agent: string`

        - `user_id: string`

      - `UnauthenticatedUserActor object`

        - `type: optional "unauthenticated_user_actor"`

          default: unauthenticated_user_actor

        - `ip_address: string`

        - `user_agent: string`

        - `unauthenticated_email_address: optional string or null`

          format: email

      - `AnthropicActor object`

        - `type: optional "anthropic_actor"`

          default: anthropic_actor

        - `email_address: optional string or null`

          format: email

      - `SystemActor object`

        Automated background processing performed by Anthropic systems, acting
        without a user or customer credential.

        - `type: optional "system_actor"`

          default: system_actor

        - `service: optional string or null`

          Name of the automated process that performed the action, when known.

      - `AgentActor object`

        An agent acting under its own identity rather than a user's.

        - `type: optional "agent_actor"`

          default: agent_actor

        - `agent_id: string`

          The agent's ID, such as "cagt_01HX...".

      - `AdminAPIKeyActor object`

        - `type: optional "admin_api_key_actor"`

          default: admin_api_key_actor

        - `admin_api_key_id: string`

        - `ip_address: string`

        - `user_agent: string`

      - `ServiceAccountActor object`

        - `type: optional "service_account_actor"`

          default: service_account_actor

        - `ip_address: string`

        - `service_account_id: string`

        - `user_agent: string`

      - `ScimDirectorySyncActor object`

        - `type: optional "scim_directory_sync_actor"`

          default: scim_directory_sync_actor

        - `directory_id: string`

        - `workos_event_id: string`

        - `idp_connection_type: optional string or null`

      - `FederatedIdentityActor object`

        A federated external workload authenticated via a verified OIDC token.

        Carries the verified issuer, subject, and audience claims from the
        presented JWT.

        - `type: optional "federated_identity_actor"`

          default: federated_identity_actor

        - `issuer: string`

        - `subject: string`

        - `audience: optional array of string`

        - `ip_address: optional string or null`

        - `user_agent: optional string or null`

      - `FederatedActor object`

        An external identity asserted by a trusted provider — a cloud-provider
        gateway or a customer-registered federation issuer — acting without an
        Anthropic-provisioned account or service account.

        - `type: optional "federated_actor"`

          default: federated_actor

        - `provider: Aws or Azure or Gcp or Oidc`

          - `Aws object`

            Asserting party: the AWS account the organization is bound to.

            - `type: optional "aws"`

              default: aws

            - `account_id: string`

            - `signed_principal: string`

              The AWS-signed ARN of the IAM principal that requested the token.

          - `Azure object`

            Asserting party: the Azure subscription the organization is bound to.

            - `type: optional "azure"`

              default: azure

            - `subscription_id: string`

          - `Gcp object`

            Asserting party: the GCP project the organization is bound to.

            - `type: optional "gcp"`

              default: gcp

            - `project_number: string`

          - `Oidc object`

            Asserting party: a customer-registered OIDC federation issuer.

            - `type: optional "oidc"`

              default: oidc

            - `issuer: optional string or null`

              The federation issuer's URL. Null when the presented credential failed verification.

        - `ip_address: optional string or null`

        - `subject: optional string or null`

          The provider's verified identifier for the caller; its form depends on the provider.

        - `user_agent: optional string or null`

      - `AttestedDeviceActor object`

        An attested mobile device authenticated via Apple App Attest.

        - `type: optional "attested_device_actor"`

          default: attested_device_actor

        - `external_client_id: string`

        - `kid_hash: string`

        - `ip_address: optional string or null`

        - `user_agent: optional string or null`

    - `jti: string`

      The minted key's unique identifier (its JWT `jti` claim), usable to revoke that key later.

    - `runner_pool_id: string`

      The runner pool the key was minted for, e.g. "ccpool_01HX...".

    - `id: optional string`

      Unique identifier for the activity e.g. 'activity_abcd1234'

    - `created_at: optional string`

      When this activity occurred.

      format: date-time

    - `expires_at: optional string or null`

      When the minted key expires.

      format: date-time

    - `label: optional string or null`

      The label the key was minted with. The key minted automatically when a pool is created carries the label "Initial key".

    - `organization_id: optional string or null`

      Organization ID this activity is associated with

    - `organization_uuid: optional string or null`

      Organization UUID where the activity occurred. Null when the activity is not tied to an organization (for example, login and logout events or calls to the Compliance API).

  - `ClaudeCodeRunnerPoolSessionQueueUpdated object`

    An admin changed a session's position in its self-hosted runner pool's queue: requeued it onto a different runner, dismissed it from the queue, or re-admitted it for another runner provisioning attempt.

    - `type: optional "claude_code_runner_pool_session_queue_updated"`

      default: claude_code_runner_pool_session_queue_updated

    - `action: "dismissed" or "provisioning_retried" or "requeued" or "unspecified"`

      What changed about the session's queue state.

      - `"dismissed"`

      - `"provisioning_retried"`

      - `"requeued"`

      - `"unspecified"`

    - `actor: APIActor or UserActor or UnauthenticatedUserActor or 9 more`

      - `APIActor object`

        - `type: optional "api_actor"`

          default: api_actor

        - `api_key_id: string`

        - `ip_address: string`

        - `user_agent: string`

      - `UserActor object`

        - `type: optional "user_actor"`

          default: user_actor

        - `email_address: string`

          format: email

        - `ip_address: string`

        - `user_agent: string`

        - `user_id: string`

      - `UnauthenticatedUserActor object`

        - `type: optional "unauthenticated_user_actor"`

          default: unauthenticated_user_actor

        - `ip_address: string`

        - `user_agent: string`

        - `unauthenticated_email_address: optional string or null`

          format: email

      - `AnthropicActor object`

        - `type: optional "anthropic_actor"`

          default: anthropic_actor

        - `email_address: optional string or null`

          format: email

      - `SystemActor object`

        Automated background processing performed by Anthropic systems, acting
        without a user or customer credential.

        - `type: optional "system_actor"`

          default: system_actor

        - `service: optional string or null`

          Name of the automated process that performed the action, when known.

      - `AgentActor object`

        An agent acting under its own identity rather than a user's.

        - `type: optional "agent_actor"`

          default: agent_actor

        - `agent_id: string`

          The agent's ID, such as "cagt_01HX...".

      - `AdminAPIKeyActor object`

        - `type: optional "admin_api_key_actor"`

          default: admin_api_key_actor

        - `admin_api_key_id: string`

        - `ip_address: string`

        - `user_agent: string`

      - `ServiceAccountActor object`

        - `type: optional "service_account_actor"`

          default: service_account_actor

        - `ip_address: string`

        - `service_account_id: string`

        - `user_agent: string`

      - `ScimDirectorySyncActor object`

        - `type: optional "scim_directory_sync_actor"`

          default: scim_directory_sync_actor

        - `directory_id: string`

        - `workos_event_id: string`

        - `idp_connection_type: optional string or null`

      - `FederatedIdentityActor object`

        A federated external workload authenticated via a verified OIDC token.

        Carries the verified issuer, subject, and audience claims from the
        presented JWT.

        - `type: optional "federated_identity_actor"`

          default: federated_identity_actor

        - `issuer: string`

        - `subject: string`

        - `audience: optional array of string`

        - `ip_address: optional string or null`

        - `user_agent: optional string or null`

      - `FederatedActor object`

        An external identity asserted by a trusted provider — a cloud-provider
        gateway or a customer-registered federation issuer — acting without an
        Anthropic-provisioned account or service account.

        - `type: optional "federated_actor"`

          default: federated_actor

        - `provider: Aws or Azure or Gcp or Oidc`

          - `Aws object`

            Asserting party: the AWS account the organization is bound to.

            - `type: optional "aws"`

              default: aws

            - `account_id: string`

            - `signed_principal: string`

              The AWS-signed ARN of the IAM principal that requested the token.

          - `Azure object`

            Asserting party: the Azure subscription the organization is bound to.

            - `type: optional "azure"`

              default: azure

            - `subscription_id: string`

          - `Gcp object`

            Asserting party: the GCP project the organization is bound to.

            - `type: optional "gcp"`

              default: gcp

            - `project_number: string`

          - `Oidc object`

            Asserting party: a customer-registered OIDC federation issuer.

            - `type: optional "oidc"`

              default: oidc

            - `issuer: optional string or null`

              The federation issuer's URL. Null when the presented credential failed verification.

        - `ip_address: optional string or null`

        - `subject: optional string or null`

          The provider's verified identifier for the caller; its form depends on the provider.

        - `user_agent: optional string or null`

      - `AttestedDeviceActor object`

        An attested mobile device authenticated via Apple App Attest.

        - `type: optional "attested_device_actor"`

          default: attested_device_actor

        - `external_client_id: string`

        - `kid_hash: string`

        - `ip_address: optional string or null`

        - `user_agent: optional string or null`

    - `session_id: string`

      The session whose queue state changed, e.g. "cse_01HX...".

    - `id: optional string`

      Unique identifier for the activity e.g. 'activity_abcd1234'

    - `created_at: optional string`

      When this activity occurred.

      format: date-time

    - `excluded_runner_id: optional string or null`

      The runner the session was moved off, when action is "requeued", e.g. "ccrunner_01HX...".

    - `organization_id: optional string or null`

      Organization ID this activity is associated with

    - `organization_uuid: optional string or null`

      Organization UUID where the activity occurred. Null when the activity is not tied to an organization (for example, login and logout events or calls to the Compliance API).

    - `runner_pool_id: optional string or null`

      The runner pool whose queue the session is in, when known, e.g. "ccpool_01HX...".

  - `ClaudeCodeRunnerPoolUpdated object`

    A self-hosted runner pool's settings were updated.

    - `type: optional "claude_code_runner_pool_updated"`

      default: claude_code_runner_pool_updated

    - `actor: APIActor or UserActor or UnauthenticatedUserActor or 9 more`

      - `APIActor object`

        - `type: optional "api_actor"`

          default: api_actor

        - `api_key_id: string`

        - `ip_address: string`

        - `user_agent: string`

      - `UserActor object`

        - `type: optional "user_actor"`

          default: user_actor

        - `email_address: string`

          format: email

        - `ip_address: string`

        - `user_agent: string`

        - `user_id: string`

      - `UnauthenticatedUserActor object`

        - `type: optional "unauthenticated_user_actor"`

          default: unauthenticated_user_actor

        - `ip_address: string`

        - `user_agent: string`

        - `unauthenticated_email_address: optional string or null`

          format: email

      - `AnthropicActor object`

        - `type: optional "anthropic_actor"`

          default: anthropic_actor

        - `email_address: optional string or null`

          format: email

      - `SystemActor object`

        Automated background processing performed by Anthropic systems, acting
        without a user or customer credential.

        - `type: optional "system_actor"`

          default: system_actor

        - `service: optional string or null`

          Name of the automated process that performed the action, when known.

      - `AgentActor object`

        An agent acting under its own identity rather than a user's.

        - `type: optional "agent_actor"`

          default: agent_actor

        - `agent_id: string`

          The agent's ID, such as "cagt_01HX...".

      - `AdminAPIKeyActor object`

        - `type: optional "admin_api_key_actor"`

          default: admin_api_key_actor

        - `admin_api_key_id: string`

        - `ip_address: string`

        - `user_agent: string`

      - `ServiceAccountActor object`

        - `type: optional "service_account_actor"`

          default: service_account_actor

        - `ip_address: string`

        - `service_account_id: string`

        - `user_agent: string`

      - `ScimDirectorySyncActor object`

        - `type: optional "scim_directory_sync_actor"`

          default: scim_directory_sync_actor

        - `directory_id: string`

        - `workos_event_id: string`

        - `idp_connection_type: optional string or null`

      - `FederatedIdentityActor object`

        A federated external workload authenticated via a verified OIDC token.

        Carries the verified issuer, subject, and audience claims from the
        presented JWT.

        - `type: optional "federated_identity_actor"`

          default: federated_identity_actor

        - `issuer: string`

        - `subject: string`

        - `audience: optional array of string`

        - `ip_address: optional string or null`

        - `user_agent: optional string or null`

      - `FederatedActor object`

        An external identity asserted by a trusted provider — a cloud-provider
        gateway or a customer-registered federation issuer — acting without an
        Anthropic-provisioned account or service account.

        - `type: optional "federated_actor"`

          default: federated_actor

        - `provider: Aws or Azure or Gcp or Oidc`

          - `Aws object`

            Asserting party: the AWS account the organization is bound to.

            - `type: optional "aws"`

              default: aws

            - `account_id: string`

            - `signed_principal: string`

              The AWS-signed ARN of the IAM principal that requested the token.

          - `Azure object`

            Asserting party: the Azure subscription the organization is bound to.

            - `type: optional "azure"`

              default: azure

            - `subscription_id: string`

          - `Gcp object`

            Asserting party: the GCP project the organization is bound to.

            - `type: optional "gcp"`

              default: gcp

            - `project_number: string`

          - `Oidc object`

            Asserting party: a customer-registered OIDC federation issuer.

            - `type: optional "oidc"`

              default: oidc

            - `issuer: optional string or null`

              The federation issuer's URL. Null when the presented credential failed verification.

        - `ip_address: optional string or null`

        - `subject: optional string or null`

          The provider's verified identifier for the caller; its form depends on the provider.

        - `user_agent: optional string or null`

      - `AttestedDeviceActor object`

        An attested mobile device authenticated via Apple App Attest.

        - `type: optional "attested_device_actor"`

          default: attested_device_actor

        - `external_client_id: string`

        - `kid_hash: string`

        - `ip_address: optional string or null`

        - `user_agent: optional string or null`

    - `display_name: string`

      The pool's display name after the update.

    - `runner_pool_id: string`

      The runner pool that was updated, e.g. "ccpool_01HX...".

    - `id: optional string`

      Unique identifier for the activity e.g. 'activity_abcd1234'

    - `created_at: optional string`

      When this activity occurred.

      format: date-time

    - `organization_id: optional string or null`

      Organization ID this activity is associated with

    - `organization_uuid: optional string or null`

      Organization UUID where the activity occurred. Null when the activity is not tied to an organization (for example, login and logout events or calls to the Compliance API).

    - `previous_display_name: optional string or null`

      The pool's display name before the update. Absent when the name was unchanged or the previous value was unavailable.

  - `ClaudeCodeSecurityCenterConfigUpdated object`

    Claude Code Security Center scanning was enabled/disabled for an org.

    - `type: optional "claude_code_security_center_config_updated"`

      default: claude_code_security_center_config_updated

    - `actor: APIActor or UserActor or UnauthenticatedUserActor or 9 more`

      - `APIActor object`

        - `type: optional "api_actor"`

          default: api_actor

        - `api_key_id: string`

        - `ip_address: string`

        - `user_agent: string`

      - `UserActor object`

        - `type: optional "user_actor"`

          default: user_actor

        - `email_address: string`

          format: email

        - `ip_address: string`

        - `user_agent: string`

        - `user_id: string`

      - `UnauthenticatedUserActor object`

        - `type: optional "unauthenticated_user_actor"`

          default: unauthenticated_user_actor

        - `ip_address: string`

        - `user_agent: string`

        - `unauthenticated_email_address: optional string or null`

          format: email

      - `AnthropicActor object`

        - `type: optional "anthropic_actor"`

          default: anthropic_actor

        - `email_address: optional string or null`

          format: email

      - `SystemActor object`

        Automated background processing performed by Anthropic systems, acting
        without a user or customer credential.

        - `type: optional "system_actor"`

          default: system_actor

        - `service: optional string or null`

          Name of the automated process that performed the action, when known.

      - `AgentActor object`

        An agent acting under its own identity rather than a user's.

        - `type: optional "agent_actor"`

          default: agent_actor

        - `agent_id: string`

          The agent's ID, such as "cagt_01HX...".

      - `AdminAPIKeyActor object`

        - `type: optional "admin_api_key_actor"`

          default: admin_api_key_actor

        - `admin_api_key_id: string`

        - `ip_address: string`

        - `user_agent: string`

      - `ServiceAccountActor object`

        - `type: optional "service_account_actor"`

          default: service_account_actor

        - `ip_address: string`

        - `service_account_id: string`

        - `user_agent: string`

      - `ScimDirectorySyncActor object`

        - `type: optional "scim_directory_sync_actor"`

          default: scim_directory_sync_actor

        - `directory_id: string`

        - `workos_event_id: string`

        - `idp_connection_type: optional string or null`

      - `FederatedIdentityActor object`

        A federated external workload authenticated via a verified OIDC token.

        Carries the verified issuer, subject, and audience claims from the
        presented JWT.

        - `type: optional "federated_identity_actor"`

          default: federated_identity_actor

        - `issuer: string`

        - `subject: string`

        - `audience: optional array of string`

        - `ip_address: optional string or null`

        - `user_agent: optional string or null`

      - `FederatedActor object`

        An external identity asserted by a trusted provider — a cloud-provider
        gateway or a customer-registered federation issuer — acting without an
        Anthropic-provisioned account or service account.

        - `type: optional "federated_actor"`

          default: federated_actor

        - `provider: Aws or Azure or Gcp or Oidc`

          - `Aws object`

            Asserting party: the AWS account the organization is bound to.

            - `type: optional "aws"`

              default: aws

            - `account_id: string`

            - `signed_principal: string`

              The AWS-signed ARN of the IAM principal that requested the token.

          - `Azure object`

            Asserting party: the Azure subscription the organization is bound to.

            - `type: optional "azure"`

              default: azure

            - `subscription_id: string`

          - `Gcp object`

            Asserting party: the GCP project the organization is bound to.

            - `type: optional "gcp"`

              default: gcp

            - `project_number: string`

          - `Oidc object`

            Asserting party: a customer-registered OIDC federation issuer.

            - `type: optional "oidc"`

              default: oidc

            - `issuer: optional string or null`

              The federation issuer's URL. Null when the presented credential failed verification.

        - `ip_address: optional string or null`

        - `subject: optional string or null`

          The provider's verified identifier for the caller; its form depends on the provider.

        - `user_agent: optional string or null`

      - `AttestedDeviceActor object`

        An attested mobile device authenticated via Apple App Attest.

        - `type: optional "attested_device_actor"`

          default: attested_device_actor

        - `external_client_id: string`

        - `kid_hash: string`

        - `ip_address: optional string or null`

        - `user_agent: optional string or null`

    - `enabled: boolean`

      Whether Security Center is now enabled

    - `id: optional string`

      Unique identifier for the activity e.g. 'activity_abcd1234'

    - `created_at: optional string`

      When this activity occurred.

      format: date-time

    - `environment_id: optional string or null`

      Environment used for security scanning

    - `organization_id: optional string or null`

      Organization ID this activity is associated with

    - `organization_uuid: optional string or null`

      Organization UUID where the activity occurred. Null when the activity is not tied to an organization (for example, login and logout events or calls to the Compliance API).

  - `ClaudeCodeSecurityScanCancelled object`

    In-flight Claude Code Security scans were cancelled for a project.

    - `type: optional "claude_code_security_scan_cancelled"`

      default: claude_code_security_scan_cancelled

    - `actor: APIActor or UserActor or UnauthenticatedUserActor or 9 more`

      - `APIActor object`

        - `type: optional "api_actor"`

          default: api_actor

        - `api_key_id: string`

        - `ip_address: string`

        - `user_agent: string`

      - `UserActor object`

        - `type: optional "user_actor"`

          default: user_actor

        - `email_address: string`

          format: email

        - `ip_address: string`

        - `user_agent: string`

        - `user_id: string`

      - `UnauthenticatedUserActor object`

        - `type: optional "unauthenticated_user_actor"`

          default: unauthenticated_user_actor

        - `ip_address: string`

        - `user_agent: string`

        - `unauthenticated_email_address: optional string or null`

          format: email

      - `AnthropicActor object`

        - `type: optional "anthropic_actor"`

          default: anthropic_actor

        - `email_address: optional string or null`

          format: email

      - `SystemActor object`

        Automated background processing performed by Anthropic systems, acting
        without a user or customer credential.

        - `type: optional "system_actor"`

          default: system_actor

        - `service: optional string or null`

          Name of the automated process that performed the action, when known.

      - `AgentActor object`

        An agent acting under its own identity rather than a user's.

        - `type: optional "agent_actor"`

          default: agent_actor

        - `agent_id: string`

          The agent's ID, such as "cagt_01HX...".

      - `AdminAPIKeyActor object`

        - `type: optional "admin_api_key_actor"`

          default: admin_api_key_actor

        - `admin_api_key_id: string`

        - `ip_address: string`

        - `user_agent: string`

      - `ServiceAccountActor object`

        - `type: optional "service_account_actor"`

          default: service_account_actor

        - `ip_address: string`

        - `service_account_id: string`

        - `user_agent: string`

      - `ScimDirectorySyncActor object`

        - `type: optional "scim_directory_sync_actor"`

          default: scim_directory_sync_actor

        - `directory_id: string`

        - `workos_event_id: string`

        - `idp_connection_type: optional string or null`

      - `FederatedIdentityActor object`

        A federated external workload authenticated via a verified OIDC token.

        Carries the verified issuer, subject, and audience claims from the
        presented JWT.

        - `type: optional "federated_identity_actor"`

          default: federated_identity_actor

        - `issuer: string`

        - `subject: string`

        - `audience: optional array of string`

        - `ip_address: optional string or null`

        - `user_agent: optional string or null`

      - `FederatedActor object`

        An external identity asserted by a trusted provider — a cloud-provider
        gateway or a customer-registered federation issuer — acting without an
        Anthropic-provisioned account or service account.

        - `type: optional "federated_actor"`

          default: federated_actor

        - `provider: Aws or Azure or Gcp or Oidc`

          - `Aws object`

            Asserting party: the AWS account the organization is bound to.

            - `type: optional "aws"`

              default: aws

            - `account_id: string`

            - `signed_principal: string`

              The AWS-signed ARN of the IAM principal that requested the token.

          - `Azure object`

            Asserting party: the Azure subscription the organization is bound to.

            - `type: optional "azure"`

              default: azure

            - `subscription_id: string`

          - `Gcp object`

            Asserting party: the GCP project the organization is bound to.

            - `type: optional "gcp"`

              default: gcp

            - `project_number: string`

          - `Oidc object`

            Asserting party: a customer-registered OIDC federation issuer.

            - `type: optional "oidc"`

              default: oidc

            - `issuer: optional string or null`

              The federation issuer's URL. Null when the presented credential failed verification.

        - `ip_address: optional string or null`

        - `subject: optional string or null`

          The provider's verified identifier for the caller; its form depends on the provider.

        - `user_agent: optional string or null`

      - `AttestedDeviceActor object`

        An attested mobile device authenticated via Apple App Attest.

        - `type: optional "attested_device_actor"`

          default: attested_device_actor

        - `external_client_id: string`

        - `kid_hash: string`

        - `ip_address: optional string or null`

        - `user_agent: optional string or null`

    - `scan_project_id: string`

      Tagged ID of the scan project

    - `scans_cancelled: number`

    - `id: optional string`

      Unique identifier for the activity e.g. 'activity_abcd1234'

    - `created_at: optional string`

      When this activity occurred.

      format: date-time

    - `organization_id: optional string or null`

      Organization ID this activity is associated with

    - `organization_uuid: optional string or null`

      Organization UUID where the activity occurred. Null when the activity is not tied to an organization (for example, login and logout events or calls to the Compliance API).

  - `ClaudeCodeSecurityScanCreated object`

    A Claude Code Security scan was started.

    - `type: optional "claude_code_security_scan_created"`

      default: claude_code_security_scan_created

    - `actor: APIActor or UserActor or UnauthenticatedUserActor or 9 more`

      - `APIActor object`

        - `type: optional "api_actor"`

          default: api_actor

        - `api_key_id: string`

        - `ip_address: string`

        - `user_agent: string`

      - `UserActor object`

        - `type: optional "user_actor"`

          default: user_actor

        - `email_address: string`

          format: email

        - `ip_address: string`

        - `user_agent: string`

        - `user_id: string`

      - `UnauthenticatedUserActor object`

        - `type: optional "unauthenticated_user_actor"`

          default: unauthenticated_user_actor

        - `ip_address: string`

        - `user_agent: string`

        - `unauthenticated_email_address: optional string or null`

          format: email

      - `AnthropicActor object`

        - `type: optional "anthropic_actor"`

          default: anthropic_actor

        - `email_address: optional string or null`

          format: email

      - `SystemActor object`

        Automated background processing performed by Anthropic systems, acting
        without a user or customer credential.

        - `type: optional "system_actor"`

          default: system_actor

        - `service: optional string or null`

          Name of the automated process that performed the action, when known.

      - `AgentActor object`

        An agent acting under its own identity rather than a user's.

        - `type: optional "agent_actor"`

          default: agent_actor

        - `agent_id: string`

          The agent's ID, such as "cagt_01HX...".

      - `AdminAPIKeyActor object`

        - `type: optional "admin_api_key_actor"`

          default: admin_api_key_actor

        - `admin_api_key_id: string`

        - `ip_address: string`

        - `user_agent: string`

      - `ServiceAccountActor object`

        - `type: optional "service_account_actor"`

          default: service_account_actor

        - `ip_address: string`

        - `service_account_id: string`

        - `user_agent: string`

      - `ScimDirectorySyncActor object`

        - `type: optional "scim_directory_sync_actor"`

          default: scim_directory_sync_actor

        - `directory_id: string`

        - `workos_event_id: string`

        - `idp_connection_type: optional string or null`

      - `FederatedIdentityActor object`

        A federated external workload authenticated via a verified OIDC token.

        Carries the verified issuer, subject, and audience claims from the
        presented JWT.

        - `type: optional "federated_identity_actor"`

          default: federated_identity_actor

        - `issuer: string`

        - `subject: string`

        - `audience: optional array of string`

        - `ip_address: optional string or null`

        - `user_agent: optional string or null`

      - `FederatedActor object`

        An external identity asserted by a trusted provider — a cloud-provider
        gateway or a customer-registered federation issuer — acting without an
        Anthropic-provisioned account or service account.

        - `type: optional "federated_actor"`

          default: federated_actor

        - `provider: Aws or Azure or Gcp or Oidc`

          - `Aws object`

            Asserting party: the AWS account the organization is bound to.

            - `type: optional "aws"`

              default: aws

            - `account_id: string`

            - `signed_principal: string`

              The AWS-signed ARN of the IAM principal that requested the token.

          - `Azure object`

            Asserting party: the Azure subscription the organization is bound to.

            - `type: optional "azure"`

              default: azure

            - `subscription_id: string`

          - `Gcp object`

            Asserting party: the GCP project the organization is bound to.

            - `type: optional "gcp"`

              default: gcp

            - `project_number: string`

          - `Oidc object`

            Asserting party: a customer-registered OIDC federation issuer.

            - `type: optional "oidc"`

              default: oidc

            - `issuer: optional string or null`

              The federation issuer's URL. Null when the presented credential failed verification.

        - `ip_address: optional string or null`

        - `subject: optional string or null`

          The provider's verified identifier for the caller; its form depends on the provider.

        - `user_agent: optional string or null`

      - `AttestedDeviceActor object`

        An attested mobile device authenticated via Apple App Attest.

        - `type: optional "attested_device_actor"`

          default: attested_device_actor

        - `external_client_id: string`

        - `kid_hash: string`

        - `ip_address: optional string or null`

        - `user_agent: optional string or null`

    - `scan_id: string`

      Tagged ID of the created scan

    - `scan_project_id: string`

      Tagged ID of the scan project the scan belongs to

    - `id: optional string`

      Unique identifier for the activity e.g. 'activity_abcd1234'

    - `created_at: optional string`

      When this activity occurred.

      format: date-time

    - `organization_id: optional string or null`

      Organization ID this activity is associated with

    - `organization_uuid: optional string or null`

      Organization UUID where the activity occurred. Null when the activity is not tied to an organization (for example, login and logout events or calls to the Compliance API).

  - `ClaudeCodeSecurityScanProjectMemberUpdated object`

    A person's access to a Claude Code Security scan project was granted, changed, or revoked.

    - `type: optional "claude_code_security_scan_project_member_updated"`

      default: claude_code_security_scan_project_member_updated

    - `action: "member_added" or "member_removed" or "member_role_changed" or "unspecified"`

      Whether the member was granted access, had their role changed, or was revoked. A member who becomes the scan project's owner, as recorded by a claude_security_scan_project_ownership_transferred entry, is also recorded as "member_removed"; they keep access as the owner.

      - `"member_added"`

      - `"member_removed"`

      - `"member_role_changed"`

      - `"unspecified"`

    - `actor: APIActor or UserActor or UnauthenticatedUserActor or 9 more`

      - `APIActor object`

        - `type: optional "api_actor"`

          default: api_actor

        - `api_key_id: string`

        - `ip_address: string`

        - `user_agent: string`

      - `UserActor object`

        - `type: optional "user_actor"`

          default: user_actor

        - `email_address: string`

          format: email

        - `ip_address: string`

        - `user_agent: string`

        - `user_id: string`

      - `UnauthenticatedUserActor object`

        - `type: optional "unauthenticated_user_actor"`

          default: unauthenticated_user_actor

        - `ip_address: string`

        - `user_agent: string`

        - `unauthenticated_email_address: optional string or null`

          format: email

      - `AnthropicActor object`

        - `type: optional "anthropic_actor"`

          default: anthropic_actor

        - `email_address: optional string or null`

          format: email

      - `SystemActor object`

        Automated background processing performed by Anthropic systems, acting
        without a user or customer credential.

        - `type: optional "system_actor"`

          default: system_actor

        - `service: optional string or null`

          Name of the automated process that performed the action, when known.

      - `AgentActor object`

        An agent acting under its own identity rather than a user's.

        - `type: optional "agent_actor"`

          default: agent_actor

        - `agent_id: string`

          The agent's ID, such as "cagt_01HX...".

      - `AdminAPIKeyActor object`

        - `type: optional "admin_api_key_actor"`

          default: admin_api_key_actor

        - `admin_api_key_id: string`

        - `ip_address: string`

        - `user_agent: string`

      - `ServiceAccountActor object`

        - `type: optional "service_account_actor"`

          default: service_account_actor

        - `ip_address: string`

        - `service_account_id: string`

        - `user_agent: string`

      - `ScimDirectorySyncActor object`

        - `type: optional "scim_directory_sync_actor"`

          default: scim_directory_sync_actor

        - `directory_id: string`

        - `workos_event_id: string`

        - `idp_connection_type: optional string or null`

      - `FederatedIdentityActor object`

        A federated external workload authenticated via a verified OIDC token.

        Carries the verified issuer, subject, and audience claims from the
        presented JWT.

        - `type: optional "federated_identity_actor"`

          default: federated_identity_actor

        - `issuer: string`

        - `subject: string`

        - `audience: optional array of string`

        - `ip_address: optional string or null`

        - `user_agent: optional string or null`

      - `FederatedActor object`

        An external identity asserted by a trusted provider — a cloud-provider
        gateway or a customer-registered federation issuer — acting without an
        Anthropic-provisioned account or service account.

        - `type: optional "federated_actor"`

          default: federated_actor

        - `provider: Aws or Azure or Gcp or Oidc`

          - `Aws object`

            Asserting party: the AWS account the organization is bound to.

            - `type: optional "aws"`

              default: aws

            - `account_id: string`

            - `signed_principal: string`

              The AWS-signed ARN of the IAM principal that requested the token.

          - `Azure object`

            Asserting party: the Azure subscription the organization is bound to.

            - `type: optional "azure"`

              default: azure

            - `subscription_id: string`

          - `Gcp object`

            Asserting party: the GCP project the organization is bound to.

            - `type: optional "gcp"`

              default: gcp

            - `project_number: string`

          - `Oidc object`

            Asserting party: a customer-registered OIDC federation issuer.

            - `type: optional "oidc"`

              default: oidc

            - `issuer: optional string or null`

              The federation issuer's URL. Null when the presented credential failed verification.

        - `ip_address: optional string or null`

        - `subject: optional string or null`

          The provider's verified identifier for the caller; its form depends on the provider.

        - `user_agent: optional string or null`

      - `AttestedDeviceActor object`

        An attested mobile device authenticated via Apple App Attest.

        - `type: optional "attested_device_actor"`

          default: attested_device_actor

        - `external_client_id: string`

        - `kid_hash: string`

        - `ip_address: optional string or null`

        - `user_agent: optional string or null`

    - `member_id: string`

      Tagged ID of the member whose access changed

    - `scan_project_id: string`

      Tagged ID of the scan project

    - `id: optional string`

      Unique identifier for the activity e.g. 'activity_abcd1234'

    - `access_via: optional "member" or "organization_admin" or "organization_capability" or 3 more or null`

      How the actor was authorized to make this change: "owner" (the scan project's owner), "member" (an individually added member), "organization_share" (the project is shared with the actor's organization), "organization_admin" (an administrator of the organization's security scanning), or "organization_capability" (one of the organization's all-projects capabilities, such as "Manage all projects", which apply to every project in their workspace). Absent when no project relationship was involved (for example, an automated change); events recorded before this field was introduced omit it.

      - `"member"`

      - `"organization_admin"`

      - `"organization_capability"`

      - `"organization_share"`

      - `"owner"`

      - `"unspecified"`

    - `created_at: optional string`

      When this activity occurred.

      format: date-time

    - `organization_id: optional string or null`

      Organization ID this activity is associated with

    - `organization_uuid: optional string or null`

      Organization UUID where the activity occurred. Null when the activity is not tied to an organization (for example, login and logout events or calls to the Compliance API).

    - `role: optional string or null`

      Role granted to the member (full, view_triage, or view); omitted for revocations

  - `ClaudeCodeSecurityScanProjectUpdated object`

    A Claude Code Security scan project was archived, unarchived, created, or migrated to a new product experience, or a user paused the project's scheduled scanning, unpaused it, lifted a billing pause on it, or changed the project's settings.

    - `type: optional "claude_code_security_scan_project_updated"`

      default: claude_code_security_scan_project_updated

    - `action: "archived" or "billing_pause_lifted" or "created" or 7 more`

      The state change applied to the scan project.

      - `"archived"`

      - `"billing_pause_lifted"`

      - `"created"`

      - `"migrated"`

      - `"paused"`

      - `"resumed"`

      - `"settings_updated"`

      - `"unarchived"`

      - `"unpaused"`

      - `"unspecified"`

    - `actor: APIActor or UserActor or UnauthenticatedUserActor or 9 more`

      - `APIActor object`

        - `type: optional "api_actor"`

          default: api_actor

        - `api_key_id: string`

        - `ip_address: string`

        - `user_agent: string`

      - `UserActor object`

        - `type: optional "user_actor"`

          default: user_actor

        - `email_address: string`

          format: email

        - `ip_address: string`

        - `user_agent: string`

        - `user_id: string`

      - `UnauthenticatedUserActor object`

        - `type: optional "unauthenticated_user_actor"`

          default: unauthenticated_user_actor

        - `ip_address: string`

        - `user_agent: string`

        - `unauthenticated_email_address: optional string or null`

          format: email

      - `AnthropicActor object`

        - `type: optional "anthropic_actor"`

          default: anthropic_actor

        - `email_address: optional string or null`

          format: email

      - `SystemActor object`

        Automated background processing performed by Anthropic systems, acting
        without a user or customer credential.

        - `type: optional "system_actor"`

          default: system_actor

        - `service: optional string or null`

          Name of the automated process that performed the action, when known.

      - `AgentActor object`

        An agent acting under its own identity rather than a user's.

        - `type: optional "agent_actor"`

          default: agent_actor

        - `agent_id: string`

          The agent's ID, such as "cagt_01HX...".

      - `AdminAPIKeyActor object`

        - `type: optional "admin_api_key_actor"`

          default: admin_api_key_actor

        - `admin_api_key_id: string`

        - `ip_address: string`

        - `user_agent: string`

      - `ServiceAccountActor object`

        - `type: optional "service_account_actor"`

          default: service_account_actor

        - `ip_address: string`

        - `service_account_id: string`

        - `user_agent: string`

      - `ScimDirectorySyncActor object`

        - `type: optional "scim_directory_sync_actor"`

          default: scim_directory_sync_actor

        - `directory_id: string`

        - `workos_event_id: string`

        - `idp_connection_type: optional string or null`

      - `FederatedIdentityActor object`

        A federated external workload authenticated via a verified OIDC token.

        Carries the verified issuer, subject, and audience claims from the
        presented JWT.

        - `type: optional "federated_identity_actor"`

          default: federated_identity_actor

        - `issuer: string`

        - `subject: string`

        - `audience: optional array of string`

        - `ip_address: optional string or null`

        - `user_agent: optional string or null`

      - `FederatedActor object`

        An external identity asserted by a trusted provider — a cloud-provider
        gateway or a customer-registered federation issuer — acting without an
        Anthropic-provisioned account or service account.

        - `type: optional "federated_actor"`

          default: federated_actor

        - `provider: Aws or Azure or Gcp or Oidc`

          - `Aws object`

            Asserting party: the AWS account the organization is bound to.

            - `type: optional "aws"`

              default: aws

            - `account_id: string`

            - `signed_principal: string`

              The AWS-signed ARN of the IAM principal that requested the token.

          - `Azure object`

            Asserting party: the Azure subscription the organization is bound to.

            - `type: optional "azure"`

              default: azure

            - `subscription_id: string`

          - `Gcp object`

            Asserting party: the GCP project the organization is bound to.

            - `type: optional "gcp"`

              default: gcp

            - `project_number: string`

          - `Oidc object`

            Asserting party: a customer-registered OIDC federation issuer.

            - `type: optional "oidc"`

              default: oidc

            - `issuer: optional string or null`

              The federation issuer's URL. Null when the presented credential failed verification.

        - `ip_address: optional string or null`

        - `subject: optional string or null`

          The provider's verified identifier for the caller; its form depends on the provider.

        - `user_agent: optional string or null`

      - `AttestedDeviceActor object`

        An attested mobile device authenticated via Apple App Attest.

        - `type: optional "attested_device_actor"`

          default: attested_device_actor

        - `external_client_id: string`

        - `kid_hash: string`

        - `ip_address: optional string or null`

        - `user_agent: optional string or null`

    - `scan_project_id: string`

      Tagged ID of the scan project

    - `id: optional string`

      Unique identifier for the activity e.g. 'activity_abcd1234'

    - `access_via: optional "member" or "organization_admin" or "organization_capability" or 3 more or null`

      How the actor was authorized to make this change: "owner" (the scan project's owner), "member" (an individually added member), "organization_share" (the project is shared with the actor's organization), "organization_admin" (an administrator of the organization's security scanning), or "organization_capability" (one of the organization's all-projects capabilities, such as "Manage all projects", which apply to every project in their workspace). Absent when no project relationship was involved (the project's creation, or an automated change); events recorded before this field was introduced omit it.

      - `"member"`

      - `"organization_admin"`

      - `"organization_capability"`

      - `"organization_share"`

      - `"owner"`

      - `"unspecified"`

    - `created_at: optional string`

      When this activity occurred.

      format: date-time

    - `organization_id: optional string or null`

      Organization ID this activity is associated with

    - `organization_uuid: optional string or null`

      Organization UUID where the activity occurred. Null when the activity is not tied to an organization (for example, login and logout events or calls to the Compliance API).

    - `updated_fields: optional array of string`

      The settings that changed, e.g. "scan_effort". Empty unless the action is "settings_updated".

  - `ClaudeCodeSecurityScanProjectVisibilityUpdated object`

    A Claude Code Security scan project was shared with the organization or made private.

    - `type: optional "claude_code_security_scan_project_visibility_updated"`

      default: claude_code_security_scan_project_visibility_updated

    - `action: "shared" or "unshared" or "unspecified"`

      Whether the project was shared with the organization or made private

      - `"shared"`

      - `"unshared"`

      - `"unspecified"`

    - `actor: APIActor or UserActor or UnauthenticatedUserActor or 9 more`

      - `APIActor object`

        - `type: optional "api_actor"`

          default: api_actor

        - `api_key_id: string`

        - `ip_address: string`

        - `user_agent: string`

      - `UserActor object`

        - `type: optional "user_actor"`

          default: user_actor

        - `email_address: string`

          format: email

        - `ip_address: string`

        - `user_agent: string`

        - `user_id: string`

      - `UnauthenticatedUserActor object`

        - `type: optional "unauthenticated_user_actor"`

          default: unauthenticated_user_actor

        - `ip_address: string`

        - `user_agent: string`

        - `unauthenticated_email_address: optional string or null`

          format: email

      - `AnthropicActor object`

        - `type: optional "anthropic_actor"`

          default: anthropic_actor

        - `email_address: optional string or null`

          format: email

      - `SystemActor object`

        Automated background processing performed by Anthropic systems, acting
        without a user or customer credential.

        - `type: optional "system_actor"`

          default: system_actor

        - `service: optional string or null`

          Name of the automated process that performed the action, when known.

      - `AgentActor object`

        An agent acting under its own identity rather than a user's.

        - `type: optional "agent_actor"`

          default: agent_actor

        - `agent_id: string`

          The agent's ID, such as "cagt_01HX...".

      - `AdminAPIKeyActor object`

        - `type: optional "admin_api_key_actor"`

          default: admin_api_key_actor

        - `admin_api_key_id: string`

        - `ip_address: string`

        - `user_agent: string`

      - `ServiceAccountActor object`

        - `type: optional "service_account_actor"`

          default: service_account_actor

        - `ip_address: string`

        - `service_account_id: string`

        - `user_agent: string`

      - `ScimDirectorySyncActor object`

        - `type: optional "scim_directory_sync_actor"`

          default: scim_directory_sync_actor

        - `directory_id: string`

        - `workos_event_id: string`

        - `idp_connection_type: optional string or null`

      - `FederatedIdentityActor object`

        A federated external workload authenticated via a verified OIDC token.

        Carries the verified issuer, subject, and audience claims from the
        presented JWT.

        - `type: optional "federated_identity_actor"`

          default: federated_identity_actor

        - `issuer: string`

        - `subject: string`

        - `audience: optional array of string`

        - `ip_address: optional string or null`

        - `user_agent: optional string or null`

      - `FederatedActor object`

        An external identity asserted by a trusted provider — a cloud-provider
        gateway or a customer-registered federation issuer — acting without an
        Anthropic-provisioned account or service account.

        - `type: optional "federated_actor"`

          default: federated_actor

        - `provider: Aws or Azure or Gcp or Oidc`

          - `Aws object`

            Asserting party: the AWS account the organization is bound to.

            - `type: optional "aws"`

              default: aws

            - `account_id: string`

            - `signed_principal: string`

              The AWS-signed ARN of the IAM principal that requested the token.

          - `Azure object`

            Asserting party: the Azure subscription the organization is bound to.

            - `type: optional "azure"`

              default: azure

            - `subscription_id: string`

          - `Gcp object`

            Asserting party: the GCP project the organization is bound to.

            - `type: optional "gcp"`

              default: gcp

            - `project_number: string`

          - `Oidc object`

            Asserting party: a customer-registered OIDC federation issuer.

            - `type: optional "oidc"`

              default: oidc

            - `issuer: optional string or null`

              The federation issuer's URL. Null when the presented credential failed verification.

        - `ip_address: optional string or null`

        - `subject: optional string or null`

          The provider's verified identifier for the caller; its form depends on the provider.

        - `user_agent: optional string or null`

      - `AttestedDeviceActor object`

        An attested mobile device authenticated via Apple App Attest.

        - `type: optional "attested_device_actor"`

          default: attested_device_actor

        - `external_client_id: string`

        - `kid_hash: string`

        - `ip_address: optional string or null`

        - `user_agent: optional string or null`

    - `scan_project_id: string`

      Tagged ID of the scan project

    - `id: optional string`

      Unique identifier for the activity e.g. 'activity_abcd1234'

    - `access_level: optional string or null`

      Access level granted to organization members (read_only or full); only set when shared

    - `access_via: optional "member" or "organization_admin" or "organization_capability" or 3 more or null`

      How the actor was authorized to make this change: "owner" (the scan project's owner), "member" (an individually added member), "organization_share" (the project is shared with the actor's organization), "organization_admin" (an administrator of the organization's security scanning), or "organization_capability" (one of the organization's all-projects capabilities, such as "Manage all projects", which apply to every project in their workspace). Absent when no project relationship was involved (for example, an automated change); events recorded before this field was introduced omit it.

      - `"member"`

      - `"organization_admin"`

      - `"organization_capability"`

      - `"organization_share"`

      - `"owner"`

      - `"unspecified"`

    - `created_at: optional string`

      When this activity occurred.

      format: date-time

    - `organization_id: optional string or null`

      Organization ID this activity is associated with

    - `organization_uuid: optional string or null`

      Organization UUID where the activity occurred. Null when the activity is not tied to an organization (for example, login and logout events or calls to the Compliance API).

  - `ClaudeCodeSecurityScanRunUpdated object`

    A single Claude Code Security scan run was archived, unarchived, or resumed after a billing pause.

    - `type: optional "claude_code_security_scan_run_updated"`

      default: claude_code_security_scan_run_updated

    - `action: "archived" or "created" or "migrated" or 3 more`

      The state change applied to the scan run

      - `"archived"`

      - `"created"`

      - `"migrated"`

      - `"resumed"`

      - `"unarchived"`

      - `"unspecified"`

    - `actor: APIActor or UserActor or UnauthenticatedUserActor or 9 more`

      - `APIActor object`

        - `type: optional "api_actor"`

          default: api_actor

        - `api_key_id: string`

        - `ip_address: string`

        - `user_agent: string`

      - `UserActor object`

        - `type: optional "user_actor"`

          default: user_actor

        - `email_address: string`

          format: email

        - `ip_address: string`

        - `user_agent: string`

        - `user_id: string`

      - `UnauthenticatedUserActor object`

        - `type: optional "unauthenticated_user_actor"`

          default: unauthenticated_user_actor

        - `ip_address: string`

        - `user_agent: string`

        - `unauthenticated_email_address: optional string or null`

          format: email

      - `AnthropicActor object`

        - `type: optional "anthropic_actor"`

          default: anthropic_actor

        - `email_address: optional string or null`

          format: email

      - `SystemActor object`

        Automated background processing performed by Anthropic systems, acting
        without a user or customer credential.

        - `type: optional "system_actor"`

          default: system_actor

        - `service: optional string or null`

          Name of the automated process that performed the action, when known.

      - `AgentActor object`

        An agent acting under its own identity rather than a user's.

        - `type: optional "agent_actor"`

          default: agent_actor

        - `agent_id: string`

          The agent's ID, such as "cagt_01HX...".

      - `AdminAPIKeyActor object`

        - `type: optional "admin_api_key_actor"`

          default: admin_api_key_actor

        - `admin_api_key_id: string`

        - `ip_address: string`

        - `user_agent: string`

      - `ServiceAccountActor object`

        - `type: optional "service_account_actor"`

          default: service_account_actor

        - `ip_address: string`

        - `service_account_id: string`

        - `user_agent: string`

      - `ScimDirectorySyncActor object`

        - `type: optional "scim_directory_sync_actor"`

          default: scim_directory_sync_actor

        - `directory_id: string`

        - `workos_event_id: string`

        - `idp_connection_type: optional string or null`

      - `FederatedIdentityActor object`

        A federated external workload authenticated via a verified OIDC token.

        Carries the verified issuer, subject, and audience claims from the
        presented JWT.

        - `type: optional "federated_identity_actor"`

          default: federated_identity_actor

        - `issuer: string`

        - `subject: string`

        - `audience: optional array of string`

        - `ip_address: optional string or null`

        - `user_agent: optional string or null`

      - `FederatedActor object`

        An external identity asserted by a trusted provider — a cloud-provider
        gateway or a customer-registered federation issuer — acting without an
        Anthropic-provisioned account or service account.

        - `type: optional "federated_actor"`

          default: federated_actor

        - `provider: Aws or Azure or Gcp or Oidc`

          - `Aws object`

            Asserting party: the AWS account the organization is bound to.

            - `type: optional "aws"`

              default: aws

            - `account_id: string`

            - `signed_principal: string`

              The AWS-signed ARN of the IAM principal that requested the token.

          - `Azure object`

            Asserting party: the Azure subscription the organization is bound to.

            - `type: optional "azure"`

              default: azure

            - `subscription_id: string`

          - `Gcp object`

            Asserting party: the GCP project the organization is bound to.

            - `type: optional "gcp"`

              default: gcp

            - `project_number: string`

          - `Oidc object`

            Asserting party: a customer-registered OIDC federation issuer.

            - `type: optional "oidc"`

              default: oidc

            - `issuer: optional string or null`

              The federation issuer's URL. Null when the presented credential failed verification.

        - `ip_address: optional string or null`

        - `subject: optional string or null`

          The provider's verified identifier for the caller; its form depends on the provider.

        - `user_agent: optional string or null`

      - `AttestedDeviceActor object`

        An attested mobile device authenticated via Apple App Attest.

        - `type: optional "attested_device_actor"`

          default: attested_device_actor

        - `external_client_id: string`

        - `kid_hash: string`

        - `ip_address: optional string or null`

        - `user_agent: optional string or null`

    - `scan_id: string`

      Tagged ID of the scan the request named — for archive/unarchive any scan in the run, not necessarily its canonical (run_index=0) scan; for resume, the paused scan

    - `id: optional string`

      Unique identifier for the activity e.g. 'activity_abcd1234'

    - `created_at: optional string`

      When this activity occurred.

      format: date-time

    - `organization_id: optional string or null`

      Organization ID this activity is associated with

    - `organization_uuid: optional string or null`

      Organization UUID where the activity occurred. Null when the activity is not tied to an organization (for example, login and logout events or calls to the Compliance API).

  - `ClaudeCodeSecurityScanScheduleDeleted object`

    A recurring scan schedule was deleted for a Claude Code Security project.

    - `type: optional "claude_code_security_scan_schedule_deleted"`

      default: claude_code_security_scan_schedule_deleted

    - `actor: APIActor or UserActor or UnauthenticatedUserActor or 9 more`

      - `APIActor object`

        - `type: optional "api_actor"`

          default: api_actor

        - `api_key_id: string`

        - `ip_address: string`

        - `user_agent: string`

      - `UserActor object`

        - `type: optional "user_actor"`

          default: user_actor

        - `email_address: string`

          format: email

        - `ip_address: string`

        - `user_agent: string`

        - `user_id: string`

      - `UnauthenticatedUserActor object`

        - `type: optional "unauthenticated_user_actor"`

          default: unauthenticated_user_actor

        - `ip_address: string`

        - `user_agent: string`

        - `unauthenticated_email_address: optional string or null`

          format: email

      - `AnthropicActor object`

        - `type: optional "anthropic_actor"`

          default: anthropic_actor

        - `email_address: optional string or null`

          format: email

      - `SystemActor object`

        Automated background processing performed by Anthropic systems, acting
        without a user or customer credential.

        - `type: optional "system_actor"`

          default: system_actor

        - `service: optional string or null`

          Name of the automated process that performed the action, when known.

      - `AgentActor object`

        An agent acting under its own identity rather than a user's.

        - `type: optional "agent_actor"`

          default: agent_actor

        - `agent_id: string`

          The agent's ID, such as "cagt_01HX...".

      - `AdminAPIKeyActor object`

        - `type: optional "admin_api_key_actor"`

          default: admin_api_key_actor

        - `admin_api_key_id: string`

        - `ip_address: string`

        - `user_agent: string`

      - `ServiceAccountActor object`

        - `type: optional "service_account_actor"`

          default: service_account_actor

        - `ip_address: string`

        - `service_account_id: string`

        - `user_agent: string`

      - `ScimDirectorySyncActor object`

        - `type: optional "scim_directory_sync_actor"`

          default: scim_directory_sync_actor

        - `directory_id: string`

        - `workos_event_id: string`

        - `idp_connection_type: optional string or null`

      - `FederatedIdentityActor object`

        A federated external workload authenticated via a verified OIDC token.

        Carries the verified issuer, subject, and audience claims from the
        presented JWT.

        - `type: optional "federated_identity_actor"`

          default: federated_identity_actor

        - `issuer: string`

        - `subject: string`

        - `audience: optional array of string`

        - `ip_address: optional string or null`

        - `user_agent: optional string or null`

      - `FederatedActor object`

        An external identity asserted by a trusted provider — a cloud-provider
        gateway or a customer-registered federation issuer — acting without an
        Anthropic-provisioned account or service account.

        - `type: optional "federated_actor"`

          default: federated_actor

        - `provider: Aws or Azure or Gcp or Oidc`

          - `Aws object`

            Asserting party: the AWS account the organization is bound to.

            - `type: optional "aws"`

              default: aws

            - `account_id: string`

            - `signed_principal: string`

              The AWS-signed ARN of the IAM principal that requested the token.

          - `Azure object`

            Asserting party: the Azure subscription the organization is bound to.

            - `type: optional "azure"`

              default: azure

            - `subscription_id: string`

          - `Gcp object`

            Asserting party: the GCP project the organization is bound to.

            - `type: optional "gcp"`

              default: gcp

            - `project_number: string`

          - `Oidc object`

            Asserting party: a customer-registered OIDC federation issuer.

            - `type: optional "oidc"`

              default: oidc

            - `issuer: optional string or null`

              The federation issuer's URL. Null when the presented credential failed verification.

        - `ip_address: optional string or null`

        - `subject: optional string or null`

          The provider's verified identifier for the caller; its form depends on the provider.

        - `user_agent: optional string or null`

      - `AttestedDeviceActor object`

        An attested mobile device authenticated via Apple App Attest.

        - `type: optional "attested_device_actor"`

          default: attested_device_actor

        - `external_client_id: string`

        - `kid_hash: string`

        - `ip_address: optional string or null`

        - `user_agent: optional string or null`

    - `scan_project_id: string`

      Tagged ID of the scan project

    - `id: optional string`

      Unique identifier for the activity e.g. 'activity_abcd1234'

    - `created_at: optional string`

      When this activity occurred.

      format: date-time

    - `organization_id: optional string or null`

      Organization ID this activity is associated with

    - `organization_uuid: optional string or null`

      Organization UUID where the activity occurred. Null when the activity is not tied to an organization (for example, login and logout events or calls to the Compliance API).

  - `ClaudeCodeSecurityScanScheduleUpdated object`

    A recurring scan schedule was set or replaced for a Claude Code Security project.

    - `type: optional "claude_code_security_scan_schedule_updated"`

      default: claude_code_security_scan_schedule_updated

    - `actor: APIActor or UserActor or UnauthenticatedUserActor or 9 more`

      - `APIActor object`

        - `type: optional "api_actor"`

          default: api_actor

        - `api_key_id: string`

        - `ip_address: string`

        - `user_agent: string`

      - `UserActor object`

        - `type: optional "user_actor"`

          default: user_actor

        - `email_address: string`

          format: email

        - `ip_address: string`

        - `user_agent: string`

        - `user_id: string`

      - `UnauthenticatedUserActor object`

        - `type: optional "unauthenticated_user_actor"`

          default: unauthenticated_user_actor

        - `ip_address: string`

        - `user_agent: string`

        - `unauthenticated_email_address: optional string or null`

          format: email

      - `AnthropicActor object`

        - `type: optional "anthropic_actor"`

          default: anthropic_actor

        - `email_address: optional string or null`

          format: email

      - `SystemActor object`

        Automated background processing performed by Anthropic systems, acting
        without a user or customer credential.

        - `type: optional "system_actor"`

          default: system_actor

        - `service: optional string or null`

          Name of the automated process that performed the action, when known.

      - `AgentActor object`

        An agent acting under its own identity rather than a user's.

        - `type: optional "agent_actor"`

          default: agent_actor

        - `agent_id: string`

          The agent's ID, such as "cagt_01HX...".

      - `AdminAPIKeyActor object`

        - `type: optional "admin_api_key_actor"`

          default: admin_api_key_actor

        - `admin_api_key_id: string`

        - `ip_address: string`

        - `user_agent: string`

      - `ServiceAccountActor object`

        - `type: optional "service_account_actor"`

          default: service_account_actor

        - `ip_address: string`

        - `service_account_id: string`

        - `user_agent: string`

      - `ScimDirectorySyncActor object`

        - `type: optional "scim_directory_sync_actor"`

          default: scim_directory_sync_actor

        - `directory_id: string`

        - `workos_event_id: string`

        - `idp_connection_type: optional string or null`

      - `FederatedIdentityActor object`

        A federated external workload authenticated via a verified OIDC token.

        Carries the verified issuer, subject, and audience claims from the
        presented JWT.

        - `type: optional "federated_identity_actor"`

          default: federated_identity_actor

        - `issuer: string`

        - `subject: string`

        - `audience: optional array of string`

        - `ip_address: optional string or null`

        - `user_agent: optional string or null`

      - `FederatedActor object`

        An external identity asserted by a trusted provider — a cloud-provider
        gateway or a customer-registered federation issuer — acting without an
        Anthropic-provisioned account or service account.

        - `type: optional "federated_actor"`

          default: federated_actor

        - `provider: Aws or Azure or Gcp or Oidc`

          - `Aws object`

            Asserting party: the AWS account the organization is bound to.

            - `type: optional "aws"`

              default: aws

            - `account_id: string`

            - `signed_principal: string`

              The AWS-signed ARN of the IAM principal that requested the token.

          - `Azure object`

            Asserting party: the Azure subscription the organization is bound to.

            - `type: optional "azure"`

              default: azure

            - `subscription_id: string`

          - `Gcp object`

            Asserting party: the GCP project the organization is bound to.

            - `type: optional "gcp"`

              default: gcp

            - `project_number: string`

          - `Oidc object`

            Asserting party: a customer-registered OIDC federation issuer.

            - `type: optional "oidc"`

              default: oidc

            - `issuer: optional string or null`

              The federation issuer's URL. Null when the presented credential failed verification.

        - `ip_address: optional string or null`

        - `subject: optional string or null`

          The provider's verified identifier for the caller; its form depends on the provider.

        - `user_agent: optional string or null`

      - `AttestedDeviceActor object`

        An attested mobile device authenticated via Apple App Attest.

        - `type: optional "attested_device_actor"`

          default: attested_device_actor

        - `external_client_id: string`

        - `kid_hash: string`

        - `ip_address: optional string or null`

        - `user_agent: optional string or null`

    - `cadence: string`

    - `scan_project_id: string`

      Tagged ID of the scan project

    - `id: optional string`

      Unique identifier for the activity e.g. 'activity_abcd1234'

    - `created_at: optional string`

      When this activity occurred.

      format: date-time

    - `organization_id: optional string or null`

      Organization ID this activity is associated with

    - `organization_uuid: optional string or null`

      Organization UUID where the activity occurred. Null when the activity is not tied to an organization (for example, login and logout events or calls to the Compliance API).

  - `ClaudeCodeSecurityVulnerabilityDeleted object`

    A Claude Code Security vulnerability finding was permanently deleted.

    - `type: optional "claude_code_security_vulnerability_deleted"`

      default: claude_code_security_vulnerability_deleted

    - `actor: APIActor or UserActor or UnauthenticatedUserActor or 9 more`

      - `APIActor object`

        - `type: optional "api_actor"`

          default: api_actor

        - `api_key_id: string`

        - `ip_address: string`

        - `user_agent: string`

      - `UserActor object`

        - `type: optional "user_actor"`

          default: user_actor

        - `email_address: string`

          format: email

        - `ip_address: string`

        - `user_agent: string`

        - `user_id: string`

      - `UnauthenticatedUserActor object`

        - `type: optional "unauthenticated_user_actor"`

          default: unauthenticated_user_actor

        - `ip_address: string`

        - `user_agent: string`

        - `unauthenticated_email_address: optional string or null`

          format: email

      - `AnthropicActor object`

        - `type: optional "anthropic_actor"`

          default: anthropic_actor

        - `email_address: optional string or null`

          format: email

      - `SystemActor object`

        Automated background processing performed by Anthropic systems, acting
        without a user or customer credential.

        - `type: optional "system_actor"`

          default: system_actor

        - `service: optional string or null`

          Name of the automated process that performed the action, when known.

      - `AgentActor object`

        An agent acting under its own identity rather than a user's.

        - `type: optional "agent_actor"`

          default: agent_actor

        - `agent_id: string`

          The agent's ID, such as "cagt_01HX...".

      - `AdminAPIKeyActor object`

        - `type: optional "admin_api_key_actor"`

          default: admin_api_key_actor

        - `admin_api_key_id: string`

        - `ip_address: string`

        - `user_agent: string`

      - `ServiceAccountActor object`

        - `type: optional "service_account_actor"`

          default: service_account_actor

        - `ip_address: string`

        - `service_account_id: string`

        - `user_agent: string`

      - `ScimDirectorySyncActor object`

        - `type: optional "scim_directory_sync_actor"`

          default: scim_directory_sync_actor

        - `directory_id: string`

        - `workos_event_id: string`

        - `idp_connection_type: optional string or null`

      - `FederatedIdentityActor object`

        A federated external workload authenticated via a verified OIDC token.

        Carries the verified issuer, subject, and audience claims from the
        presented JWT.

        - `type: optional "federated_identity_actor"`

          default: federated_identity_actor

        - `issuer: string`

        - `subject: string`

        - `audience: optional array of string`

        - `ip_address: optional string or null`

        - `user_agent: optional string or null`

      - `FederatedActor object`

        An external identity asserted by a trusted provider — a cloud-provider
        gateway or a customer-registered federation issuer — acting without an
        Anthropic-provisioned account or service account.

        - `type: optional "federated_actor"`

          default: federated_actor

        - `provider: Aws or Azure or Gcp or Oidc`

          - `Aws object`

            Asserting party: the AWS account the organization is bound to.

            - `type: optional "aws"`

              default: aws

            - `account_id: string`

            - `signed_principal: string`

              The AWS-signed ARN of the IAM principal that requested the token.

          - `Azure object`

            Asserting party: the Azure subscription the organization is bound to.

            - `type: optional "azure"`

              default: azure

            - `subscription_id: string`

          - `Gcp object`

            Asserting party: the GCP project the organization is bound to.

            - `type: optional "gcp"`

              default: gcp

            - `project_number: string`

          - `Oidc object`

            Asserting party: a customer-registered OIDC federation issuer.

            - `type: optional "oidc"`

              default: oidc

            - `issuer: optional string or null`

              The federation issuer's URL. Null when the presented credential failed verification.

        - `ip_address: optional string or null`

        - `subject: optional string or null`

          The provider's verified identifier for the caller; its form depends on the provider.

        - `user_agent: optional string or null`

      - `AttestedDeviceActor object`

        An attested mobile device authenticated via Apple App Attest.

        - `type: optional "attested_device_actor"`

          default: attested_device_actor

        - `external_client_id: string`

        - `kid_hash: string`

        - `ip_address: optional string or null`

        - `user_agent: optional string or null`

    - `scan_id: string`

      Tagged ID of the scan the finding belonged to

    - `vulnerability_id: number`

      Numeric ID of the deleted finding, as shown in the product

    - `id: optional string`

      Unique identifier for the activity e.g. 'activity_abcd1234'

    - `created_at: optional string`

      When this activity occurred.

      format: date-time

    - `organization_id: optional string or null`

      Organization ID this activity is associated with

    - `organization_uuid: optional string or null`

      Organization UUID where the activity occurred. Null when the activity is not tied to an organization (for example, login and logout events or calls to the Compliance API).

  - `ClaudeCodeSecurityVulnerabilityFixSessionCreated object`

    A Claude Code remediation session was created for a Claude Code Security vulnerability finding.

    - `type: optional "claude_code_security_vulnerability_fix_session_created"`

      default: claude_code_security_vulnerability_fix_session_created

    - `actor: APIActor or UserActor or UnauthenticatedUserActor or 9 more`

      - `APIActor object`

        - `type: optional "api_actor"`

          default: api_actor

        - `api_key_id: string`

        - `ip_address: string`

        - `user_agent: string`

      - `UserActor object`

        - `type: optional "user_actor"`

          default: user_actor

        - `email_address: string`

          format: email

        - `ip_address: string`

        - `user_agent: string`

        - `user_id: string`

      - `UnauthenticatedUserActor object`

        - `type: optional "unauthenticated_user_actor"`

          default: unauthenticated_user_actor

        - `ip_address: string`

        - `user_agent: string`

        - `unauthenticated_email_address: optional string or null`

          format: email

      - `AnthropicActor object`

        - `type: optional "anthropic_actor"`

          default: anthropic_actor

        - `email_address: optional string or null`

          format: email

      - `SystemActor object`

        Automated background processing performed by Anthropic systems, acting
        without a user or customer credential.

        - `type: optional "system_actor"`

          default: system_actor

        - `service: optional string or null`

          Name of the automated process that performed the action, when known.

      - `AgentActor object`

        An agent acting under its own identity rather than a user's.

        - `type: optional "agent_actor"`

          default: agent_actor

        - `agent_id: string`

          The agent's ID, such as "cagt_01HX...".

      - `AdminAPIKeyActor object`

        - `type: optional "admin_api_key_actor"`

          default: admin_api_key_actor

        - `admin_api_key_id: string`

        - `ip_address: string`

        - `user_agent: string`

      - `ServiceAccountActor object`

        - `type: optional "service_account_actor"`

          default: service_account_actor

        - `ip_address: string`

        - `service_account_id: string`

        - `user_agent: string`

      - `ScimDirectorySyncActor object`

        - `type: optional "scim_directory_sync_actor"`

          default: scim_directory_sync_actor

        - `directory_id: string`

        - `workos_event_id: string`

        - `idp_connection_type: optional string or null`

      - `FederatedIdentityActor object`

        A federated external workload authenticated via a verified OIDC token.

        Carries the verified issuer, subject, and audience claims from the
        presented JWT.

        - `type: optional "federated_identity_actor"`

          default: federated_identity_actor

        - `issuer: string`

        - `subject: string`

        - `audience: optional array of string`

        - `ip_address: optional string or null`

        - `user_agent: optional string or null`

      - `FederatedActor object`

        An external identity asserted by a trusted provider — a cloud-provider
        gateway or a customer-registered federation issuer — acting without an
        Anthropic-provisioned account or service account.

        - `type: optional "federated_actor"`

          default: federated_actor

        - `provider: Aws or Azure or Gcp or Oidc`

          - `Aws object`

            Asserting party: the AWS account the organization is bound to.

            - `type: optional "aws"`

              default: aws

            - `account_id: string`

            - `signed_principal: string`

              The AWS-signed ARN of the IAM principal that requested the token.

          - `Azure object`

            Asserting party: the Azure subscription the organization is bound to.

            - `type: optional "azure"`

              default: azure

            - `subscription_id: string`

          - `Gcp object`

            Asserting party: the GCP project the organization is bound to.

            - `type: optional "gcp"`

              default: gcp

            - `project_number: string`

          - `Oidc object`

            Asserting party: a customer-registered OIDC federation issuer.

            - `type: optional "oidc"`

              default: oidc

            - `issuer: optional string or null`

              The federation issuer's URL. Null when the presented credential failed verification.

        - `ip_address: optional string or null`

        - `subject: optional string or null`

          The provider's verified identifier for the caller; its form depends on the provider.

        - `user_agent: optional string or null`

      - `AttestedDeviceActor object`

        An attested mobile device authenticated via Apple App Attest.

        - `type: optional "attested_device_actor"`

          default: attested_device_actor

        - `external_client_id: string`

        - `kid_hash: string`

        - `ip_address: optional string or null`

        - `user_agent: optional string or null`

    - `scan_id: string`

      Tagged ID of the scan the finding belongs to

    - `session_id: string`

      ID of the created remediation session

    - `id: optional string`

      Unique identifier for the activity e.g. 'activity_abcd1234'

    - `access_via: optional "member" or "organization_admin" or "organization_capability" or 3 more or null`

      How the actor was authorized to make this change: "owner" (the scan project's owner), "member" (an individually added member), "organization_share" (the project is shared with the actor's organization), "organization_admin" (an administrator of the organization's security scanning), or "organization_capability" (one of the organization's all-projects capabilities, such as "Manage all projects", which apply to every project in their workspace). Absent when no project relationship was involved; events recorded before this field was introduced omit it.

      - `"member"`

      - `"organization_admin"`

      - `"organization_capability"`

      - `"organization_share"`

      - `"owner"`

      - `"unspecified"`

    - `created_at: optional string`

      When this activity occurred.

      format: date-time

    - `finding_id: optional string or null`

      Tagged ID of the finding the session was created for, omitted from some events, such as those recorded before this field was introduced.

    - `organization_id: optional string or null`

      Organization ID this activity is associated with

    - `organization_uuid: optional string or null`

      Organization UUID where the activity occurred. Null when the activity is not tied to an organization (for example, login and logout events or calls to the Compliance API).

    - `scan_project_id: optional string or null`

      Tagged ID of the scan project the finding belongs to, omitted from some events, such as those recorded before this field was introduced.

  - `ClaudeCodeSecurityVulnerabilityUpdated object`

    A Claude Code Security vulnerability finding was dismissed, restored, marked fixed, or reopened.

    - `type: optional "claude_code_security_vulnerability_updated"`

      default: claude_code_security_vulnerability_updated

    - `action: "dismissed" or "fixed" or "restored" or 2 more`

      The state change applied to the finding

      - `"dismissed"`

      - `"fixed"`

      - `"restored"`

      - `"unfixed"`

      - `"unspecified"`

    - `actor: APIActor or UserActor or UnauthenticatedUserActor or 9 more`

      - `APIActor object`

        - `type: optional "api_actor"`

          default: api_actor

        - `api_key_id: string`

        - `ip_address: string`

        - `user_agent: string`

      - `UserActor object`

        - `type: optional "user_actor"`

          default: user_actor

        - `email_address: string`

          format: email

        - `ip_address: string`

        - `user_agent: string`

        - `user_id: string`

      - `UnauthenticatedUserActor object`

        - `type: optional "unauthenticated_user_actor"`

          default: unauthenticated_user_actor

        - `ip_address: string`

        - `user_agent: string`

        - `unauthenticated_email_address: optional string or null`

          format: email

      - `AnthropicActor object`

        - `type: optional "anthropic_actor"`

          default: anthropic_actor

        - `email_address: optional string or null`

          format: email

      - `SystemActor object`

        Automated background processing performed by Anthropic systems, acting
        without a user or customer credential.

        - `type: optional "system_actor"`

          default: system_actor

        - `service: optional string or null`

          Name of the automated process that performed the action, when known.

      - `AgentActor object`

        An agent acting under its own identity rather than a user's.

        - `type: optional "agent_actor"`

          default: agent_actor

        - `agent_id: string`

          The agent's ID, such as "cagt_01HX...".

      - `AdminAPIKeyActor object`

        - `type: optional "admin_api_key_actor"`

          default: admin_api_key_actor

        - `admin_api_key_id: string`

        - `ip_address: string`

        - `user_agent: string`

      - `ServiceAccountActor object`

        - `type: optional "service_account_actor"`

          default: service_account_actor

        - `ip_address: string`

        - `service_account_id: string`

        - `user_agent: string`

      - `ScimDirectorySyncActor object`

        - `type: optional "scim_directory_sync_actor"`

          default: scim_directory_sync_actor

        - `directory_id: string`

        - `workos_event_id: string`

        - `idp_connection_type: optional string or null`

      - `FederatedIdentityActor object`

        A federated external workload authenticated via a verified OIDC token.

        Carries the verified issuer, subject, and audience claims from the
        presented JWT.

        - `type: optional "federated_identity_actor"`

          default: federated_identity_actor

        - `issuer: string`

        - `subject: string`

        - `audience: optional array of string`

        - `ip_address: optional string or null`

        - `user_agent: optional string or null`

      - `FederatedActor object`

        An external identity asserted by a trusted provider — a cloud-provider
        gateway or a customer-registered federation issuer — acting without an
        Anthropic-provisioned account or service account.

        - `type: optional "federated_actor"`

          default: federated_actor

        - `provider: Aws or Azure or Gcp or Oidc`

          - `Aws object`

            Asserting party: the AWS account the organization is bound to.

            - `type: optional "aws"`

              default: aws

            - `account_id: string`

            - `signed_principal: string`

              The AWS-signed ARN of the IAM principal that requested the token.

          - `Azure object`

            Asserting party: the Azure subscription the organization is bound to.

            - `type: optional "azure"`

              default: azure

            - `subscription_id: string`

          - `Gcp object`

            Asserting party: the GCP project the organization is bound to.

            - `type: optional "gcp"`

              default: gcp

            - `project_number: string`

          - `Oidc object`

            Asserting party: a customer-registered OIDC federation issuer.

            - `type: optional "oidc"`

              default: oidc

            - `issuer: optional string or null`

              The federation issuer's URL. Null when the presented credential failed verification.

        - `ip_address: optional string or null`

        - `subject: optional string or null`

          The provider's verified identifier for the caller; its form depends on the provider.

        - `user_agent: optional string or null`

      - `AttestedDeviceActor object`

        An attested mobile device authenticated via Apple App Attest.

        - `type: optional "attested_device_actor"`

          default: attested_device_actor

        - `external_client_id: string`

        - `kid_hash: string`

        - `ip_address: optional string or null`

        - `user_agent: optional string or null`

    - `scan_id: string`

      Tagged ID of the scan the finding belongs to

    - `id: optional string`

      Unique identifier for the activity e.g. 'activity_abcd1234'

    - `created_at: optional string`

      When this activity occurred.

      format: date-time

    - `dismissal_reason: optional string or null`

      The categorized dismissal reason (only set when the finding was dismissed)

    - `organization_id: optional string or null`

      Organization ID this activity is associated with

    - `organization_uuid: optional string or null`

      Organization UUID where the activity occurred. Null when the activity is not tied to an organization (for example, login and logout events or calls to the Compliance API).

  - `ClaudeCodeSecurityWebhookCreated object`

    A Claude Code Security outbound webhook was created.

    - `type: optional "claude_code_security_webhook_created"`

      default: claude_code_security_webhook_created

    - `actor: APIActor or UserActor or UnauthenticatedUserActor or 9 more`

      - `APIActor object`

        - `type: optional "api_actor"`

          default: api_actor

        - `api_key_id: string`

        - `ip_address: string`

        - `user_agent: string`

      - `UserActor object`

        - `type: optional "user_actor"`

          default: user_actor

        - `email_address: string`

          format: email

        - `ip_address: string`

        - `user_agent: string`

        - `user_id: string`

      - `UnauthenticatedUserActor object`

        - `type: optional "unauthenticated_user_actor"`

          default: unauthenticated_user_actor

        - `ip_address: string`

        - `user_agent: string`

        - `unauthenticated_email_address: optional string or null`

          format: email

      - `AnthropicActor object`

        - `type: optional "anthropic_actor"`

          default: anthropic_actor

        - `email_address: optional string or null`

          format: email

      - `SystemActor object`

        Automated background processing performed by Anthropic systems, acting
        without a user or customer credential.

        - `type: optional "system_actor"`

          default: system_actor

        - `service: optional string or null`

          Name of the automated process that performed the action, when known.

      - `AgentActor object`

        An agent acting under its own identity rather than a user's.

        - `type: optional "agent_actor"`

          default: agent_actor

        - `agent_id: string`

          The agent's ID, such as "cagt_01HX...".

      - `AdminAPIKeyActor object`

        - `type: optional "admin_api_key_actor"`

          default: admin_api_key_actor

        - `admin_api_key_id: string`

        - `ip_address: string`

        - `user_agent: string`

      - `ServiceAccountActor object`

        - `type: optional "service_account_actor"`

          default: service_account_actor

        - `ip_address: string`

        - `service_account_id: string`

        - `user_agent: string`

      - `ScimDirectorySyncActor object`

        - `type: optional "scim_directory_sync_actor"`

          default: scim_directory_sync_actor

        - `directory_id: string`

        - `workos_event_id: string`

        - `idp_connection_type: optional string or null`

      - `FederatedIdentityActor object`

        A federated external workload authenticated via a verified OIDC token.

        Carries the verified issuer, subject, and audience claims from the
        presented JWT.

        - `type: optional "federated_identity_actor"`

          default: federated_identity_actor

        - `issuer: string`

        - `subject: string`

        - `audience: optional array of string`

        - `ip_address: optional string or null`

        - `user_agent: optional string or null`

      - `FederatedActor object`

        An external identity asserted by a trusted provider — a cloud-provider
        gateway or a customer-registered federation issuer — acting without an
        Anthropic-provisioned account or service account.

        - `type: optional "federated_actor"`

          default: federated_actor

        - `provider: Aws or Azure or Gcp or Oidc`

          - `Aws object`

            Asserting party: the AWS account the organization is bound to.

            - `type: optional "aws"`

              default: aws

            - `account_id: string`

            - `signed_principal: string`

              The AWS-signed ARN of the IAM principal that requested the token.

          - `Azure object`

            Asserting party: the Azure subscription the organization is bound to.

            - `type: optional "azure"`

              default: azure

            - `subscription_id: string`

          - `Gcp object`

            Asserting party: the GCP project the organization is bound to.

            - `type: optional "gcp"`

              default: gcp

            - `project_number: string`

          - `Oidc object`

            Asserting party: a customer-registered OIDC federation issuer.

            - `type: optional "oidc"`

              default: oidc

            - `issuer: optional string or null`

              The federation issuer's URL. Null when the presented credential failed verification.

        - `ip_address: optional string or null`

        - `subject: optional string or null`

          The provider's verified identifier for the caller; its form depends on the provider.

        - `user_agent: optional string or null`

      - `AttestedDeviceActor object`

        An attested mobile device authenticated via Apple App Attest.

        - `type: optional "attested_device_actor"`

          default: attested_device_actor

        - `external_client_id: string`

        - `kid_hash: string`

        - `ip_address: optional string or null`

        - `user_agent: optional string or null`

    - `url: string`

    - `webhook_id: string`

      Tagged ID of the webhook

    - `id: optional string`

      Unique identifier for the activity e.g. 'activity_abcd1234'

    - `created_at: optional string`

      When this activity occurred.

      format: date-time

    - `organization_id: optional string or null`

      Organization ID this activity is associated with

    - `organization_uuid: optional string or null`

      Organization UUID where the activity occurred. Null when the activity is not tied to an organization (for example, login and logout events or calls to the Compliance API).

    - `scan_project_id: optional string or null`

      Tagged ID of the scan project (null for organization-wide webhooks)

    - `scope: optional "all" or "organization_shared_projects" or "single_project" or "unspecified" or null`

      Which scan projects in its workspace the webhook covers: "single_project" (the one in scan_project_id, shared or private), "organization_shared_projects" (any project while it is shared with the organization), or "all" (any project, shared or private). This setting can't be changed later. Absent on records written before this field was introduced.

      - `"all"`

      - `"organization_shared_projects"`

      - `"single_project"`

      - `"unspecified"`

  - `ClaudeCodeSecurityWebhookDeleted object`

    A Claude Code Security outbound webhook was deleted.

    - `type: optional "claude_code_security_webhook_deleted"`

      default: claude_code_security_webhook_deleted

    - `actor: APIActor or UserActor or UnauthenticatedUserActor or 9 more`

      - `APIActor object`

        - `type: optional "api_actor"`

          default: api_actor

        - `api_key_id: string`

        - `ip_address: string`

        - `user_agent: string`

      - `UserActor object`

        - `type: optional "user_actor"`

          default: user_actor

        - `email_address: string`

          format: email

        - `ip_address: string`

        - `user_agent: string`

        - `user_id: string`

      - `UnauthenticatedUserActor object`

        - `type: optional "unauthenticated_user_actor"`

          default: unauthenticated_user_actor

        - `ip_address: string`

        - `user_agent: string`

        - `unauthenticated_email_address: optional string or null`

          format: email

      - `AnthropicActor object`

        - `type: optional "anthropic_actor"`

          default: anthropic_actor

        - `email_address: optional string or null`

          format: email

      - `SystemActor object`

        Automated background processing performed by Anthropic systems, acting
        without a user or customer credential.

        - `type: optional "system_actor"`

          default: system_actor

        - `service: optional string or null`

          Name of the automated process that performed the action, when known.

      - `AgentActor object`

        An agent acting under its own identity rather than a user's.

        - `type: optional "agent_actor"`

          default: agent_actor

        - `agent_id: string`

          The agent's ID, such as "cagt_01HX...".

      - `AdminAPIKeyActor object`

        - `type: optional "admin_api_key_actor"`

          default: admin_api_key_actor

        - `admin_api_key_id: string`

        - `ip_address: string`

        - `user_agent: string`

      - `ServiceAccountActor object`

        - `type: optional "service_account_actor"`

          default: service_account_actor

        - `ip_address: string`

        - `service_account_id: string`

        - `user_agent: string`

      - `ScimDirectorySyncActor object`

        - `type: optional "scim_directory_sync_actor"`

          default: scim_directory_sync_actor

        - `directory_id: string`

        - `workos_event_id: string`

        - `idp_connection_type: optional string or null`

      - `FederatedIdentityActor object`

        A federated external workload authenticated via a verified OIDC token.

        Carries the verified issuer, subject, and audience claims from the
        presented JWT.

        - `type: optional "federated_identity_actor"`

          default: federated_identity_actor

        - `issuer: string`

        - `subject: string`

        - `audience: optional array of string`

        - `ip_address: optional string or null`

        - `user_agent: optional string or null`

      - `FederatedActor object`

        An external identity asserted by a trusted provider — a cloud-provider
        gateway or a customer-registered federation issuer — acting without an
        Anthropic-provisioned account or service account.

        - `type: optional "federated_actor"`

          default: federated_actor

        - `provider: Aws or Azure or Gcp or Oidc`

          - `Aws object`

            Asserting party: the AWS account the organization is bound to.

            - `type: optional "aws"`

              default: aws

            - `account_id: string`

            - `signed_principal: string`

              The AWS-signed ARN of the IAM principal that requested the token.

          - `Azure object`

            Asserting party: the Azure subscription the organization is bound to.

            - `type: optional "azure"`

              default: azure

            - `subscription_id: string`

          - `Gcp object`

            Asserting party: the GCP project the organization is bound to.

            - `type: optional "gcp"`

              default: gcp

            - `project_number: string`

          - `Oidc object`

            Asserting party: a customer-registered OIDC federation issuer.

            - `type: optional "oidc"`

              default: oidc

            - `issuer: optional string or null`

              The federation issuer's URL. Null when the presented credential failed verification.

        - `ip_address: optional string or null`

        - `subject: optional string or null`

          The provider's verified identifier for the caller; its form depends on the provider.

        - `user_agent: optional string or null`

      - `AttestedDeviceActor object`

        An attested mobile device authenticated via Apple App Attest.

        - `type: optional "attested_device_actor"`

          default: attested_device_actor

        - `external_client_id: string`

        - `kid_hash: string`

        - `ip_address: optional string or null`

        - `user_agent: optional string or null`

    - `webhook_id: string`

      Tagged ID of the webhook

    - `id: optional string`

      Unique identifier for the activity e.g. 'activity_abcd1234'

    - `created_at: optional string`

      When this activity occurred.

      format: date-time

    - `organization_id: optional string or null`

      Organization ID this activity is associated with

    - `organization_uuid: optional string or null`

      Organization UUID where the activity occurred. Null when the activity is not tied to an organization (for example, login and logout events or calls to the Compliance API).

    - `scan_project_id: optional string or null`

      Tagged ID of the scan project (null for organization-wide webhooks)

  - `ClaudeCodeSecurityWebhookSecretUpdated object`

    The HMAC signing secret for a Claude Code Security webhook was rotated.

    - `type: optional "claude_code_security_webhook_secret_updated"`

      default: claude_code_security_webhook_secret_updated

    - `actor: APIActor or UserActor or UnauthenticatedUserActor or 9 more`

      - `APIActor object`

        - `type: optional "api_actor"`

          default: api_actor

        - `api_key_id: string`

        - `ip_address: string`

        - `user_agent: string`

      - `UserActor object`

        - `type: optional "user_actor"`

          default: user_actor

        - `email_address: string`

          format: email

        - `ip_address: string`

        - `user_agent: string`

        - `user_id: string`

      - `UnauthenticatedUserActor object`

        - `type: optional "unauthenticated_user_actor"`

          default: unauthenticated_user_actor

        - `ip_address: string`

        - `user_agent: string`

        - `unauthenticated_email_address: optional string or null`

          format: email

      - `AnthropicActor object`

        - `type: optional "anthropic_actor"`

          default: anthropic_actor

        - `email_address: optional string or null`

          format: email

      - `SystemActor object`

        Automated background processing performed by Anthropic systems, acting
        without a user or customer credential.

        - `type: optional "system_actor"`

          default: system_actor

        - `service: optional string or null`

          Name of the automated process that performed the action, when known.

      - `AgentActor object`

        An agent acting under its own identity rather than a user's.

        - `type: optional "agent_actor"`

          default: agent_actor

        - `agent_id: string`

          The agent's ID, such as "cagt_01HX...".

      - `AdminAPIKeyActor object`

        - `type: optional "admin_api_key_actor"`

          default: admin_api_key_actor

        - `admin_api_key_id: string`

        - `ip_address: string`

        - `user_agent: string`

      - `ServiceAccountActor object`

        - `type: optional "service_account_actor"`

          default: service_account_actor

        - `ip_address: string`

        - `service_account_id: string`

        - `user_agent: string`

      - `ScimDirectorySyncActor object`

        - `type: optional "scim_directory_sync_actor"`

          default: scim_directory_sync_actor

        - `directory_id: string`

        - `workos_event_id: string`

        - `idp_connection_type: optional string or null`

      - `FederatedIdentityActor object`

        A federated external workload authenticated via a verified OIDC token.

        Carries the verified issuer, subject, and audience claims from the
        presented JWT.

        - `type: optional "federated_identity_actor"`

          default: federated_identity_actor

        - `issuer: string`

        - `subject: string`

        - `audience: optional array of string`

        - `ip_address: optional string or null`

        - `user_agent: optional string or null`

      - `FederatedActor object`

        An external identity asserted by a trusted provider — a cloud-provider
        gateway or a customer-registered federation issuer — acting without an
        Anthropic-provisioned account or service account.

        - `type: optional "federated_actor"`

          default: federated_actor

        - `provider: Aws or Azure or Gcp or Oidc`

          - `Aws object`

            Asserting party: the AWS account the organization is bound to.

            - `type: optional "aws"`

              default: aws

            - `account_id: string`

            - `signed_principal: string`

              The AWS-signed ARN of the IAM principal that requested the token.

          - `Azure object`

            Asserting party: the Azure subscription the organization is bound to.

            - `type: optional "azure"`

              default: azure

            - `subscription_id: string`

          - `Gcp object`

            Asserting party: the GCP project the organization is bound to.

            - `type: optional "gcp"`

              default: gcp

            - `project_number: string`

          - `Oidc object`

            Asserting party: a customer-registered OIDC federation issuer.

            - `type: optional "oidc"`

              default: oidc

            - `issuer: optional string or null`

              The federation issuer's URL. Null when the presented credential failed verification.

        - `ip_address: optional string or null`

        - `subject: optional string or null`

          The provider's verified identifier for the caller; its form depends on the provider.

        - `user_agent: optional string or null`

      - `AttestedDeviceActor object`

        An attested mobile device authenticated via Apple App Attest.

        - `type: optional "attested_device_actor"`

          default: attested_device_actor

        - `external_client_id: string`

        - `kid_hash: string`

        - `ip_address: optional string or null`

        - `user_agent: optional string or null`

    - `webhook_id: string`

      Tagged ID of the webhook

    - `id: optional string`

      Unique identifier for the activity e.g. 'activity_abcd1234'

    - `created_at: optional string`

      When this activity occurred.

      format: date-time

    - `organization_id: optional string or null`

      Organization ID this activity is associated with

    - `organization_uuid: optional string or null`

      Organization UUID where the activity occurred. Null when the activity is not tied to an organization (for example, login and logout events or calls to the Compliance API).

    - `scan_project_id: optional string or null`

      Tagged ID of the scan project (null for organization-wide webhooks)

  - `ClaudeCodeSecurityWebhookUpdated object`

    A Claude Code Security outbound webhook was updated.

    - `type: optional "claude_code_security_webhook_updated"`

      default: claude_code_security_webhook_updated

    - `actor: APIActor or UserActor or UnauthenticatedUserActor or 9 more`

      - `APIActor object`

        - `type: optional "api_actor"`

          default: api_actor

        - `api_key_id: string`

        - `ip_address: string`

        - `user_agent: string`

      - `UserActor object`

        - `type: optional "user_actor"`

          default: user_actor

        - `email_address: string`

          format: email

        - `ip_address: string`

        - `user_agent: string`

        - `user_id: string`

      - `UnauthenticatedUserActor object`

        - `type: optional "unauthenticated_user_actor"`

          default: unauthenticated_user_actor

        - `ip_address: string`

        - `user_agent: string`

        - `unauthenticated_email_address: optional string or null`

          format: email

      - `AnthropicActor object`

        - `type: optional "anthropic_actor"`

          default: anthropic_actor

        - `email_address: optional string or null`

          format: email

      - `SystemActor object`

        Automated background processing performed by Anthropic systems, acting
        without a user or customer credential.

        - `type: optional "system_actor"`

          default: system_actor

        - `service: optional string or null`

          Name of the automated process that performed the action, when known.

      - `AgentActor object`

        An agent acting under its own identity rather than a user's.

        - `type: optional "agent_actor"`

          default: agent_actor

        - `agent_id: string`

          The agent's ID, such as "cagt_01HX...".

      - `AdminAPIKeyActor object`

        - `type: optional "admin_api_key_actor"`

          default: admin_api_key_actor

        - `admin_api_key_id: string`

        - `ip_address: string`

        - `user_agent: string`

      - `ServiceAccountActor object`

        - `type: optional "service_account_actor"`

          default: service_account_actor

        - `ip_address: string`

        - `service_account_id: string`

        - `user_agent: string`

      - `ScimDirectorySyncActor object`

        - `type: optional "scim_directory_sync_actor"`

          default: scim_directory_sync_actor

        - `directory_id: string`

        - `workos_event_id: string`

        - `idp_connection_type: optional string or null`

      - `FederatedIdentityActor object`

        A federated external workload authenticated via a verified OIDC token.

        Carries the verified issuer, subject, and audience claims from the
        presented JWT.

        - `type: optional "federated_identity_actor"`

          default: federated_identity_actor

        - `issuer: string`

        - `subject: string`

        - `audience: optional array of string`

        - `ip_address: optional string or null`

        - `user_agent: optional string or null`

      - `FederatedActor object`

        An external identity asserted by a trusted provider — a cloud-provider
        gateway or a customer-registered federation issuer — acting without an
        Anthropic-provisioned account or service account.

        - `type: optional "federated_actor"`

          default: federated_actor

        - `provider: Aws or Azure or Gcp or Oidc`

          - `Aws object`

            Asserting party: the AWS account the organization is bound to.

            - `type: optional "aws"`

              default: aws

            - `account_id: string`

            - `signed_principal: string`

              The AWS-signed ARN of the IAM principal that requested the token.

          - `Azure object`

            Asserting party: the Azure subscription the organization is bound to.

            - `type: optional "azure"`

              default: azure

            - `subscription_id: string`

          - `Gcp object`

            Asserting party: the GCP project the organization is bound to.

            - `type: optional "gcp"`

              default: gcp

            - `project_number: string`

          - `Oidc object`

            Asserting party: a customer-registered OIDC federation issuer.

            - `type: optional "oidc"`

              default: oidc

            - `issuer: optional string or null`

              The federation issuer's URL. Null when the presented credential failed verification.

        - `ip_address: optional string or null`

        - `subject: optional string or null`

          The provider's verified identifier for the caller; its form depends on the provider.

        - `user_agent: optional string or null`

      - `AttestedDeviceActor object`

        An attested mobile device authenticated via Apple App Attest.

        - `type: optional "attested_device_actor"`

          default: attested_device_actor

        - `external_client_id: string`

        - `kid_hash: string`

        - `ip_address: optional string or null`

        - `user_agent: optional string or null`

    - `webhook_id: string`

      Tagged ID of the webhook

    - `id: optional string`

      Unique identifier for the activity e.g. 'activity_abcd1234'

    - `created_at: optional string`

      When this activity occurred.

      format: date-time

    - `organization_id: optional string or null`

      Organization ID this activity is associated with

    - `organization_uuid: optional string or null`

      Organization UUID where the activity occurred. Null when the activity is not tied to an organization (for example, login and logout events or calls to the Compliance API).

    - `scan_project_id: optional string or null`

      Tagged ID of the scan project (null for organization-wide webhooks)

  - `ClaudeCodeTeamMemoryACLUpdated object`

    An RBAC group was added to or removed from the Claude Code team-memory ACL.

    - `type: optional "claude_code_team_memory_acl_updated"`

      default: claude_code_team_memory_acl_updated

    - `action: "removed" or "set" or "unspecified"`

      Whether the group was set (added/updated) or removed

      - `"removed"`

      - `"set"`

      - `"unspecified"`

    - `actor: APIActor or UserActor or UnauthenticatedUserActor or 9 more`

      - `APIActor object`

        - `type: optional "api_actor"`

          default: api_actor

        - `api_key_id: string`

        - `ip_address: string`

        - `user_agent: string`

      - `UserActor object`

        - `type: optional "user_actor"`

          default: user_actor

        - `email_address: string`

          format: email

        - `ip_address: string`

        - `user_agent: string`

        - `user_id: string`

      - `UnauthenticatedUserActor object`

        - `type: optional "unauthenticated_user_actor"`

          default: unauthenticated_user_actor

        - `ip_address: string`

        - `user_agent: string`

        - `unauthenticated_email_address: optional string or null`

          format: email

      - `AnthropicActor object`

        - `type: optional "anthropic_actor"`

          default: anthropic_actor

        - `email_address: optional string or null`

          format: email

      - `SystemActor object`

        Automated background processing performed by Anthropic systems, acting
        without a user or customer credential.

        - `type: optional "system_actor"`

          default: system_actor

        - `service: optional string or null`

          Name of the automated process that performed the action, when known.

      - `AgentActor object`

        An agent acting under its own identity rather than a user's.

        - `type: optional "agent_actor"`

          default: agent_actor

        - `agent_id: string`

          The agent's ID, such as "cagt_01HX...".

      - `AdminAPIKeyActor object`

        - `type: optional "admin_api_key_actor"`

          default: admin_api_key_actor

        - `admin_api_key_id: string`

        - `ip_address: string`

        - `user_agent: string`

      - `ServiceAccountActor object`

        - `type: optional "service_account_actor"`

          default: service_account_actor

        - `ip_address: string`

        - `service_account_id: string`

        - `user_agent: string`

      - `ScimDirectorySyncActor object`

        - `type: optional "scim_directory_sync_actor"`

          default: scim_directory_sync_actor

        - `directory_id: string`

        - `workos_event_id: string`

        - `idp_connection_type: optional string or null`

      - `FederatedIdentityActor object`

        A federated external workload authenticated via a verified OIDC token.

        Carries the verified issuer, subject, and audience claims from the
        presented JWT.

        - `type: optional "federated_identity_actor"`

          default: federated_identity_actor

        - `issuer: string`

        - `subject: string`

        - `audience: optional array of string`

        - `ip_address: optional string or null`

        - `user_agent: optional string or null`

      - `FederatedActor object`

        An external identity asserted by a trusted provider — a cloud-provider
        gateway or a customer-registered federation issuer — acting without an
        Anthropic-provisioned account or service account.

        - `type: optional "federated_actor"`

          default: federated_actor

        - `provider: Aws or Azure or Gcp or Oidc`

          - `Aws object`

            Asserting party: the AWS account the organization is bound to.

            - `type: optional "aws"`

              default: aws

            - `account_id: string`

            - `signed_principal: string`

              The AWS-signed ARN of the IAM principal that requested the token.

          - `Azure object`

            Asserting party: the Azure subscription the organization is bound to.

            - `type: optional "azure"`

              default: azure

            - `subscription_id: string`

          - `Gcp object`

            Asserting party: the GCP project the organization is bound to.

            - `type: optional "gcp"`

              default: gcp

            - `project_number: string`

          - `Oidc object`

            Asserting party: a customer-registered OIDC federation issuer.

            - `type: optional "oidc"`

              default: oidc

            - `issuer: optional string or null`

              The federation issuer's URL. Null when the presented credential failed verification.

        - `ip_address: optional string or null`

        - `subject: optional string or null`

          The provider's verified identifier for the caller; its form depends on the provider.

        - `user_agent: optional string or null`

      - `AttestedDeviceActor object`

        An attested mobile device authenticated via Apple App Attest.

        - `type: optional "attested_device_actor"`

          default: attested_device_actor

        - `external_client_id: string`

        - `kid_hash: string`

        - `ip_address: optional string or null`

        - `user_agent: optional string or null`

    - `group_id: string`

      Tagged ID of the RBAC group

    - `id: optional string`

      Unique identifier for the activity e.g. 'activity_abcd1234'

    - `access_level: optional string or null`

      Access level granted (when action=set)

    - `created_at: optional string`

      When this activity occurred.

      format: date-time

    - `organization_id: optional string or null`

      Organization ID this activity is associated with

    - `organization_uuid: optional string or null`

      Organization UUID where the activity occurred. Null when the activity is not tied to an organization (for example, login and logout events or calls to the Compliance API).

    - `previous_access_level: optional string or null`

      Access level the group had before this change; absent when the group was not previously in the access list. For removals this is the access level that was removed.

  - `ClaudeCodeTeamMemoryUpdated object`

    Claude Code team memory shared with the organization was updated.

    - `type: optional "claude_code_team_memory_updated"`

      default: claude_code_team_memory_updated

    - `actor: APIActor or UserActor or UnauthenticatedUserActor or 9 more`

      - `APIActor object`

        - `type: optional "api_actor"`

          default: api_actor

        - `api_key_id: string`

        - `ip_address: string`

        - `user_agent: string`

      - `UserActor object`

        - `type: optional "user_actor"`

          default: user_actor

        - `email_address: string`

          format: email

        - `ip_address: string`

        - `user_agent: string`

        - `user_id: string`

      - `UnauthenticatedUserActor object`

        - `type: optional "unauthenticated_user_actor"`

          default: unauthenticated_user_actor

        - `ip_address: string`

        - `user_agent: string`

        - `unauthenticated_email_address: optional string or null`

          format: email

      - `AnthropicActor object`

        - `type: optional "anthropic_actor"`

          default: anthropic_actor

        - `email_address: optional string or null`

          format: email

      - `SystemActor object`

        Automated background processing performed by Anthropic systems, acting
        without a user or customer credential.

        - `type: optional "system_actor"`

          default: system_actor

        - `service: optional string or null`

          Name of the automated process that performed the action, when known.

      - `AgentActor object`

        An agent acting under its own identity rather than a user's.

        - `type: optional "agent_actor"`

          default: agent_actor

        - `agent_id: string`

          The agent's ID, such as "cagt_01HX...".

      - `AdminAPIKeyActor object`

        - `type: optional "admin_api_key_actor"`

          default: admin_api_key_actor

        - `admin_api_key_id: string`

        - `ip_address: string`

        - `user_agent: string`

      - `ServiceAccountActor object`

        - `type: optional "service_account_actor"`

          default: service_account_actor

        - `ip_address: string`

        - `service_account_id: string`

        - `user_agent: string`

      - `ScimDirectorySyncActor object`

        - `type: optional "scim_directory_sync_actor"`

          default: scim_directory_sync_actor

        - `directory_id: string`

        - `workos_event_id: string`

        - `idp_connection_type: optional string or null`

      - `FederatedIdentityActor object`

        A federated external workload authenticated via a verified OIDC token.

        Carries the verified issuer, subject, and audience claims from the
        presented JWT.

        - `type: optional "federated_identity_actor"`

          default: federated_identity_actor

        - `issuer: string`

        - `subject: string`

        - `audience: optional array of string`

        - `ip_address: optional string or null`

        - `user_agent: optional string or null`

      - `FederatedActor object`

        An external identity asserted by a trusted provider — a cloud-provider
        gateway or a customer-registered federation issuer — acting without an
        Anthropic-provisioned account or service account.

        - `type: optional "federated_actor"`

          default: federated_actor

        - `provider: Aws or Azure or Gcp or Oidc`

          - `Aws object`

            Asserting party: the AWS account the organization is bound to.

            - `type: optional "aws"`

              default: aws

            - `account_id: string`

            - `signed_principal: string`

              The AWS-signed ARN of the IAM principal that requested the token.

          - `Azure object`

            Asserting party: the Azure subscription the organization is bound to.

            - `type: optional "azure"`

              default: azure

            - `subscription_id: string`

          - `Gcp object`

            Asserting party: the GCP project the organization is bound to.

            - `type: optional "gcp"`

              default: gcp

            - `project_number: string`

          - `Oidc object`

            Asserting party: a customer-registered OIDC federation issuer.

            - `type: optional "oidc"`

              default: oidc

            - `issuer: optional string or null`

              The federation issuer's URL. Null when the presented credential failed verification.

        - `ip_address: optional string or null`

        - `subject: optional string or null`

          The provider's verified identifier for the caller; its form depends on the provider.

        - `user_agent: optional string or null`

      - `AttestedDeviceActor object`

        An attested mobile device authenticated via Apple App Attest.

        - `type: optional "attested_device_actor"`

          default: attested_device_actor

        - `external_client_id: string`

        - `kid_hash: string`

        - `ip_address: optional string or null`

        - `user_agent: optional string or null`

    - `deleted_all: boolean`

      True when the entire team memory store for this scope was deleted in one request.

    - `id: optional string`

      Unique identifier for the activity e.g. 'activity_abcd1234'

    - `created_at: optional string`

      When this activity occurred.

      format: date-time

    - `keys_deleted: optional array of string`

      Withdrawn — never populated. See `keys_deleted_count`.

    - `keys_deleted_count: optional number or null`

      Number of team memory entries removed.

    - `keys_written: optional array of string`

      Withdrawn — never populated. See `keys_written_count`.

    - `keys_written_count: optional number or null`

      Number of team memory entries created or updated.

    - `new_checksum: optional string or null`

      Checksum of the team memory after this change.

    - `organization_id: optional string or null`

      Organization ID this activity is associated with

    - `organization_uuid: optional string or null`

      Organization UUID where the activity occurred. Null when the activity is not tied to an organization (for example, login and logout events or calls to the Compliance API).

    - `previous_checksum: optional string or null`

      Checksum of the team memory before this change; null when it did not exist.

    - `repo: optional string or null`

      Withdrawn — never populated.

    - `version: optional number or null`

      Version number of the team memory store after this change.

  - `ClaudeCodeTeamOnboardingGuideUpdated object`

    A Claude Code team onboarding guide was created, updated, or deleted.

    - `type: optional "claude_code_team_onboarding_guide_updated"`

      default: claude_code_team_onboarding_guide_updated

    - `action: "created" or "deleted" or "unspecified" or "updated"`

      The state change applied to the onboarding guide.

      - `"created"`

      - `"deleted"`

      - `"unspecified"`

      - `"updated"`

    - `actor: APIActor or UserActor or UnauthenticatedUserActor or 9 more`

      - `APIActor object`

        - `type: optional "api_actor"`

          default: api_actor

        - `api_key_id: string`

        - `ip_address: string`

        - `user_agent: string`

      - `UserActor object`

        - `type: optional "user_actor"`

          default: user_actor

        - `email_address: string`

          format: email

        - `ip_address: string`

        - `user_agent: string`

        - `user_id: string`

      - `UnauthenticatedUserActor object`

        - `type: optional "unauthenticated_user_actor"`

          default: unauthenticated_user_actor

        - `ip_address: string`

        - `user_agent: string`

        - `unauthenticated_email_address: optional string or null`

          format: email

      - `AnthropicActor object`

        - `type: optional "anthropic_actor"`

          default: anthropic_actor

        - `email_address: optional string or null`

          format: email

      - `SystemActor object`

        Automated background processing performed by Anthropic systems, acting
        without a user or customer credential.

        - `type: optional "system_actor"`

          default: system_actor

        - `service: optional string or null`

          Name of the automated process that performed the action, when known.

      - `AgentActor object`

        An agent acting under its own identity rather than a user's.

        - `type: optional "agent_actor"`

          default: agent_actor

        - `agent_id: string`

          The agent's ID, such as "cagt_01HX...".

      - `AdminAPIKeyActor object`

        - `type: optional "admin_api_key_actor"`

          default: admin_api_key_actor

        - `admin_api_key_id: string`

        - `ip_address: string`

        - `user_agent: string`

      - `ServiceAccountActor object`

        - `type: optional "service_account_actor"`

          default: service_account_actor

        - `ip_address: string`

        - `service_account_id: string`

        - `user_agent: string`

      - `ScimDirectorySyncActor object`

        - `type: optional "scim_directory_sync_actor"`

          default: scim_directory_sync_actor

        - `directory_id: string`

        - `workos_event_id: string`

        - `idp_connection_type: optional string or null`

      - `FederatedIdentityActor object`

        A federated external workload authenticated via a verified OIDC token.

        Carries the verified issuer, subject, and audience claims from the
        presented JWT.

        - `type: optional "federated_identity_actor"`

          default: federated_identity_actor

        - `issuer: string`

        - `subject: string`

        - `audience: optional array of string`

        - `ip_address: optional string or null`

        - `user_agent: optional string or null`

      - `FederatedActor object`

        An external identity asserted by a trusted provider — a cloud-provider
        gateway or a customer-registered federation issuer — acting without an
        Anthropic-provisioned account or service account.

        - `type: optional "federated_actor"`

          default: federated_actor

        - `provider: Aws or Azure or Gcp or Oidc`

          - `Aws object`

            Asserting party: the AWS account the organization is bound to.

            - `type: optional "aws"`

              default: aws

            - `account_id: string`

            - `signed_principal: string`

              The AWS-signed ARN of the IAM principal that requested the token.

          - `Azure object`

            Asserting party: the Azure subscription the organization is bound to.

            - `type: optional "azure"`

              default: azure

            - `subscription_id: string`

          - `Gcp object`

            Asserting party: the GCP project the organization is bound to.

            - `type: optional "gcp"`

              default: gcp

            - `project_number: string`

          - `Oidc object`

            Asserting party: a customer-registered OIDC federation issuer.

            - `type: optional "oidc"`

              default: oidc

            - `issuer: optional string or null`

              The federation issuer's URL. Null when the presented credential failed verification.

        - `ip_address: optional string or null`

        - `subject: optional string or null`

          The provider's verified identifier for the caller; its form depends on the provider.

        - `user_agent: optional string or null`

      - `AttestedDeviceActor object`

        An attested mobile device authenticated via Apple App Attest.

        - `type: optional "attested_device_actor"`

          default: attested_device_actor

        - `external_client_id: string`

        - `kid_hash: string`

        - `ip_address: optional string or null`

        - `user_agent: optional string or null`

    - `guide_short_code: string`

      Short code identifying the onboarding guide — the public URL handle shown in the share link.

    - `id: optional string`

      Unique identifier for the activity e.g. 'activity_abcd1234'

    - `created_at: optional string`

      When this activity occurred.

      format: date-time

    - `guide_id: optional string or null`

      Tagged ID of the onboarding guide.

    - `guide_name: optional string or null`

      Withdrawn — never populated.

    - `new_checksum: optional string or null`

      Checksum of the guide content after this change; null when the guide was deleted.

    - `organization_id: optional string or null`

      Organization ID this activity is associated with

    - `organization_uuid: optional string or null`

      Organization UUID where the activity occurred. Null when the activity is not tied to an organization (for example, login and logout events or calls to the Compliance API).

    - `previous_checksum: optional string or null`

      Checksum of the guide content before this change; null when the guide did not exist.

  - `ClaudeCodeUsageDataDeleted object`

    All of the organization's Claude Code usage data was deleted from its usage analytics.

    - `type: optional "claude_code_usage_data_deleted"`

      default: claude_code_usage_data_deleted

    - `actor: APIActor or UserActor or UnauthenticatedUserActor or 9 more`

      - `APIActor object`

        - `type: optional "api_actor"`

          default: api_actor

        - `api_key_id: string`

        - `ip_address: string`

        - `user_agent: string`

      - `UserActor object`

        - `type: optional "user_actor"`

          default: user_actor

        - `email_address: string`

          format: email

        - `ip_address: string`

        - `user_agent: string`

        - `user_id: string`

      - `UnauthenticatedUserActor object`

        - `type: optional "unauthenticated_user_actor"`

          default: unauthenticated_user_actor

        - `ip_address: string`

        - `user_agent: string`

        - `unauthenticated_email_address: optional string or null`

          format: email

      - `AnthropicActor object`

        - `type: optional "anthropic_actor"`

          default: anthropic_actor

        - `email_address: optional string or null`

          format: email

      - `SystemActor object`

        Automated background processing performed by Anthropic systems, acting
        without a user or customer credential.

        - `type: optional "system_actor"`

          default: system_actor

        - `service: optional string or null`

          Name of the automated process that performed the action, when known.

      - `AgentActor object`

        An agent acting under its own identity rather than a user's.

        - `type: optional "agent_actor"`

          default: agent_actor

        - `agent_id: string`

          The agent's ID, such as "cagt_01HX...".

      - `AdminAPIKeyActor object`

        - `type: optional "admin_api_key_actor"`

          default: admin_api_key_actor

        - `admin_api_key_id: string`

        - `ip_address: string`

        - `user_agent: string`

      - `ServiceAccountActor object`

        - `type: optional "service_account_actor"`

          default: service_account_actor

        - `ip_address: string`

        - `service_account_id: string`

        - `user_agent: string`

      - `ScimDirectorySyncActor object`

        - `type: optional "scim_directory_sync_actor"`

          default: scim_directory_sync_actor

        - `directory_id: string`

        - `workos_event_id: string`

        - `idp_connection_type: optional string or null`

      - `FederatedIdentityActor object`

        A federated external workload authenticated via a verified OIDC token.

        Carries the verified issuer, subject, and audience claims from the
        presented JWT.

        - `type: optional "federated_identity_actor"`

          default: federated_identity_actor

        - `issuer: string`

        - `subject: string`

        - `audience: optional array of string`

        - `ip_address: optional string or null`

        - `user_agent: optional string or null`

      - `FederatedActor object`

        An external identity asserted by a trusted provider — a cloud-provider
        gateway or a customer-registered federation issuer — acting without an
        Anthropic-provisioned account or service account.

        - `type: optional "federated_actor"`

          default: federated_actor

        - `provider: Aws or Azure or Gcp or Oidc`

          - `Aws object`

            Asserting party: the AWS account the organization is bound to.

            - `type: optional "aws"`

              default: aws

            - `account_id: string`

            - `signed_principal: string`

              The AWS-signed ARN of the IAM principal that requested the token.

          - `Azure object`

            Asserting party: the Azure subscription the organization is bound to.

            - `type: optional "azure"`

              default: azure

            - `subscription_id: string`

          - `Gcp object`

            Asserting party: the GCP project the organization is bound to.

            - `type: optional "gcp"`

              default: gcp

            - `project_number: string`

          - `Oidc object`

            Asserting party: a customer-registered OIDC federation issuer.

            - `type: optional "oidc"`

              default: oidc

            - `issuer: optional string or null`

              The federation issuer's URL. Null when the presented credential failed verification.

        - `ip_address: optional string or null`

        - `subject: optional string or null`

          The provider's verified identifier for the caller; its form depends on the provider.

        - `user_agent: optional string or null`

      - `AttestedDeviceActor object`

        An attested mobile device authenticated via Apple App Attest.

        - `type: optional "attested_device_actor"`

          default: attested_device_actor

        - `external_client_id: string`

        - `kid_hash: string`

        - `ip_address: optional string or null`

        - `user_agent: optional string or null`

    - `id: optional string`

      Unique identifier for the activity e.g. 'activity_abcd1234'

    - `created_at: optional string`

      When this activity occurred.

      format: date-time

    - `organization_id: optional string or null`

      Organization ID this activity is associated with

    - `organization_uuid: optional string or null`

      Organization UUID where the activity occurred. Null when the activity is not tied to an organization (for example, login and logout events or calls to the Compliance API).

  - `ClaudeCodeUserMarketplacesUpdated object`

    A user's Claude Code plugin marketplace selections were updated on Anthropic servers.

    - `type: optional "claude_code_user_marketplaces_updated"`

      default: claude_code_user_marketplaces_updated

    - `actor: APIActor or UserActor or UnauthenticatedUserActor or 9 more`

      - `APIActor object`

        - `type: optional "api_actor"`

          default: api_actor

        - `api_key_id: string`

        - `ip_address: string`

        - `user_agent: string`

      - `UserActor object`

        - `type: optional "user_actor"`

          default: user_actor

        - `email_address: string`

          format: email

        - `ip_address: string`

        - `user_agent: string`

        - `user_id: string`

      - `UnauthenticatedUserActor object`

        - `type: optional "unauthenticated_user_actor"`

          default: unauthenticated_user_actor

        - `ip_address: string`

        - `user_agent: string`

        - `unauthenticated_email_address: optional string or null`

          format: email

      - `AnthropicActor object`

        - `type: optional "anthropic_actor"`

          default: anthropic_actor

        - `email_address: optional string or null`

          format: email

      - `SystemActor object`

        Automated background processing performed by Anthropic systems, acting
        without a user or customer credential.

        - `type: optional "system_actor"`

          default: system_actor

        - `service: optional string or null`

          Name of the automated process that performed the action, when known.

      - `AgentActor object`

        An agent acting under its own identity rather than a user's.

        - `type: optional "agent_actor"`

          default: agent_actor

        - `agent_id: string`

          The agent's ID, such as "cagt_01HX...".

      - `AdminAPIKeyActor object`

        - `type: optional "admin_api_key_actor"`

          default: admin_api_key_actor

        - `admin_api_key_id: string`

        - `ip_address: string`

        - `user_agent: string`

      - `ServiceAccountActor object`

        - `type: optional "service_account_actor"`

          default: service_account_actor

        - `ip_address: string`

        - `service_account_id: string`

        - `user_agent: string`

      - `ScimDirectorySyncActor object`

        - `type: optional "scim_directory_sync_actor"`

          default: scim_directory_sync_actor

        - `directory_id: string`

        - `workos_event_id: string`

        - `idp_connection_type: optional string or null`

      - `FederatedIdentityActor object`

        A federated external workload authenticated via a verified OIDC token.

        Carries the verified issuer, subject, and audience claims from the
        presented JWT.

        - `type: optional "federated_identity_actor"`

          default: federated_identity_actor

        - `issuer: string`

        - `subject: string`

        - `audience: optional array of string`

        - `ip_address: optional string or null`

        - `user_agent: optional string or null`

      - `FederatedActor object`

        An external identity asserted by a trusted provider — a cloud-provider
        gateway or a customer-registered federation issuer — acting without an
        Anthropic-provisioned account or service account.

        - `type: optional "federated_actor"`

          default: federated_actor

        - `provider: Aws or Azure or Gcp or Oidc`

          - `Aws object`

            Asserting party: the AWS account the organization is bound to.

            - `type: optional "aws"`

              default: aws

            - `account_id: string`

            - `signed_principal: string`

              The AWS-signed ARN of the IAM principal that requested the token.

          - `Azure object`

            Asserting party: the Azure subscription the organization is bound to.

            - `type: optional "azure"`

              default: azure

            - `subscription_id: string`

          - `Gcp object`

            Asserting party: the GCP project the organization is bound to.

            - `type: optional "gcp"`

              default: gcp

            - `project_number: string`

          - `Oidc object`

            Asserting party: a customer-registered OIDC federation issuer.

            - `type: optional "oidc"`

              default: oidc

            - `issuer: optional string or null`

              The federation issuer's URL. Null when the presented credential failed verification.

        - `ip_address: optional string or null`

        - `subject: optional string or null`

          The provider's verified identifier for the caller; its form depends on the provider.

        - `user_agent: optional string or null`

      - `AttestedDeviceActor object`

        An attested mobile device authenticated via Apple App Attest.

        - `type: optional "attested_device_actor"`

          default: attested_device_actor

        - `external_client_id: string`

        - `kid_hash: string`

        - `ip_address: optional string or null`

        - `user_agent: optional string or null`

    - `deleted_all: boolean`

      True when all of the user's marketplace selections were removed in one request.

    - `id: optional string`

      Unique identifier for the activity e.g. 'activity_abcd1234'

    - `created_at: optional string`

      When this activity occurred.

      format: date-time

    - `keys_deleted: optional array of string`

      Withdrawn — never populated. See `keys_deleted_count`.

    - `keys_deleted_count: optional number or null`

      Number of marketplace selections removed.

    - `keys_written: optional array of string`

      Withdrawn — never populated. See `keys_written_count`.

    - `keys_written_count: optional number or null`

      Number of marketplace selections added or whose source changed.

    - `new_value: optional string or null`

      Withdrawn — never populated.

    - `organization_id: optional string or null`

      Organization ID this activity is associated with

    - `organization_uuid: optional string or null`

      Organization UUID where the activity occurred. Null when the activity is not tied to an organization (for example, login and logout events or calls to the Compliance API).

    - `previous_value: optional string or null`

      Withdrawn — never populated.

  - `ClaudeCodeUserMemoryUpdated object`

    A user's synced private Claude Code memory was updated or deleted on Anthropic servers.

    - `type: optional "claude_code_user_memory_updated"`

      default: claude_code_user_memory_updated

    - `actor: APIActor or UserActor or UnauthenticatedUserActor or 9 more`

      - `APIActor object`

        - `type: optional "api_actor"`

          default: api_actor

        - `api_key_id: string`

        - `ip_address: string`

        - `user_agent: string`

      - `UserActor object`

        - `type: optional "user_actor"`

          default: user_actor

        - `email_address: string`

          format: email

        - `ip_address: string`

        - `user_agent: string`

        - `user_id: string`

      - `UnauthenticatedUserActor object`

        - `type: optional "unauthenticated_user_actor"`

          default: unauthenticated_user_actor

        - `ip_address: string`

        - `user_agent: string`

        - `unauthenticated_email_address: optional string or null`

          format: email

      - `AnthropicActor object`

        - `type: optional "anthropic_actor"`

          default: anthropic_actor

        - `email_address: optional string or null`

          format: email

      - `SystemActor object`

        Automated background processing performed by Anthropic systems, acting
        without a user or customer credential.

        - `type: optional "system_actor"`

          default: system_actor

        - `service: optional string or null`

          Name of the automated process that performed the action, when known.

      - `AgentActor object`

        An agent acting under its own identity rather than a user's.

        - `type: optional "agent_actor"`

          default: agent_actor

        - `agent_id: string`

          The agent's ID, such as "cagt_01HX...".

      - `AdminAPIKeyActor object`

        - `type: optional "admin_api_key_actor"`

          default: admin_api_key_actor

        - `admin_api_key_id: string`

        - `ip_address: string`

        - `user_agent: string`

      - `ServiceAccountActor object`

        - `type: optional "service_account_actor"`

          default: service_account_actor

        - `ip_address: string`

        - `service_account_id: string`

        - `user_agent: string`

      - `ScimDirectorySyncActor object`

        - `type: optional "scim_directory_sync_actor"`

          default: scim_directory_sync_actor

        - `directory_id: string`

        - `workos_event_id: string`

        - `idp_connection_type: optional string or null`

      - `FederatedIdentityActor object`

        A federated external workload authenticated via a verified OIDC token.

        Carries the verified issuer, subject, and audience claims from the
        presented JWT.

        - `type: optional "federated_identity_actor"`

          default: federated_identity_actor

        - `issuer: string`

        - `subject: string`

        - `audience: optional array of string`

        - `ip_address: optional string or null`

        - `user_agent: optional string or null`

      - `FederatedActor object`

        An external identity asserted by a trusted provider — a cloud-provider
        gateway or a customer-registered federation issuer — acting without an
        Anthropic-provisioned account or service account.

        - `type: optional "federated_actor"`

          default: federated_actor

        - `provider: Aws or Azure or Gcp or Oidc`

          - `Aws object`

            Asserting party: the AWS account the organization is bound to.

            - `type: optional "aws"`

              default: aws

            - `account_id: string`

            - `signed_principal: string`

              The AWS-signed ARN of the IAM principal that requested the token.

          - `Azure object`

            Asserting party: the Azure subscription the organization is bound to.

            - `type: optional "azure"`

              default: azure

            - `subscription_id: string`

          - `Gcp object`

            Asserting party: the GCP project the organization is bound to.

            - `type: optional "gcp"`

              default: gcp

            - `project_number: string`

          - `Oidc object`

            Asserting party: a customer-registered OIDC federation issuer.

            - `type: optional "oidc"`

              default: oidc

            - `issuer: optional string or null`

              The federation issuer's URL. Null when the presented credential failed verification.

        - `ip_address: optional string or null`

        - `subject: optional string or null`

          The provider's verified identifier for the caller; its form depends on the provider.

        - `user_agent: optional string or null`

      - `AttestedDeviceActor object`

        An attested mobile device authenticated via Apple App Attest.

        - `type: optional "attested_device_actor"`

          default: attested_device_actor

        - `external_client_id: string`

        - `kid_hash: string`

        - `ip_address: optional string or null`

        - `user_agent: optional string or null`

    - `deleted_all: boolean`

      True when the user's entire synced memory for this scope was deleted in one request.

    - `id: optional string`

      Unique identifier for the activity e.g. 'activity_abcd1234'

    - `created_at: optional string`

      When this activity occurred.

      format: date-time

    - `keys_deleted: optional array of string`

      Withdrawn — never populated. See `keys_deleted_count`.

    - `keys_deleted_count: optional number or null`

      Number of memory file paths removed.

    - `keys_written: optional array of string`

      Withdrawn — never populated. See `keys_written_count`.

    - `keys_written_count: optional number or null`

      Number of memory file paths created or updated.

    - `new_checksum: optional string or null`

      Checksum of the user's synced memory after this change.

    - `organization_id: optional string or null`

      Organization ID this activity is associated with

    - `organization_uuid: optional string or null`

      Organization UUID where the activity occurred. Null when the activity is not tied to an organization (for example, login and logout events or calls to the Compliance API).

    - `previous_checksum: optional string or null`

      Checksum of the user's synced memory before this change; null when the store did not exist.

    - `repo: optional string or null`

      Withdrawn — never populated.

  - `ClaudeCodeUserPluginsUpdated object`

    A user's Claude Code plugin selections — which plugins are installed and enabled — were updated on Anthropic servers.

    - `type: optional "claude_code_user_plugins_updated"`

      default: claude_code_user_plugins_updated

    - `actor: APIActor or UserActor or UnauthenticatedUserActor or 9 more`

      - `APIActor object`

        - `type: optional "api_actor"`

          default: api_actor

        - `api_key_id: string`

        - `ip_address: string`

        - `user_agent: string`

      - `UserActor object`

        - `type: optional "user_actor"`

          default: user_actor

        - `email_address: string`

          format: email

        - `ip_address: string`

        - `user_agent: string`

        - `user_id: string`

      - `UnauthenticatedUserActor object`

        - `type: optional "unauthenticated_user_actor"`

          default: unauthenticated_user_actor

        - `ip_address: string`

        - `user_agent: string`

        - `unauthenticated_email_address: optional string or null`

          format: email

      - `AnthropicActor object`

        - `type: optional "anthropic_actor"`

          default: anthropic_actor

        - `email_address: optional string or null`

          format: email

      - `SystemActor object`

        Automated background processing performed by Anthropic systems, acting
        without a user or customer credential.

        - `type: optional "system_actor"`

          default: system_actor

        - `service: optional string or null`

          Name of the automated process that performed the action, when known.

      - `AgentActor object`

        An agent acting under its own identity rather than a user's.

        - `type: optional "agent_actor"`

          default: agent_actor

        - `agent_id: string`

          The agent's ID, such as "cagt_01HX...".

      - `AdminAPIKeyActor object`

        - `type: optional "admin_api_key_actor"`

          default: admin_api_key_actor

        - `admin_api_key_id: string`

        - `ip_address: string`

        - `user_agent: string`

      - `ServiceAccountActor object`

        - `type: optional "service_account_actor"`

          default: service_account_actor

        - `ip_address: string`

        - `service_account_id: string`

        - `user_agent: string`

      - `ScimDirectorySyncActor object`

        - `type: optional "scim_directory_sync_actor"`

          default: scim_directory_sync_actor

        - `directory_id: string`

        - `workos_event_id: string`

        - `idp_connection_type: optional string or null`

      - `FederatedIdentityActor object`

        A federated external workload authenticated via a verified OIDC token.

        Carries the verified issuer, subject, and audience claims from the
        presented JWT.

        - `type: optional "federated_identity_actor"`

          default: federated_identity_actor

        - `issuer: string`

        - `subject: string`

        - `audience: optional array of string`

        - `ip_address: optional string or null`

        - `user_agent: optional string or null`

      - `FederatedActor object`

        An external identity asserted by a trusted provider — a cloud-provider
        gateway or a customer-registered federation issuer — acting without an
        Anthropic-provisioned account or service account.

        - `type: optional "federated_actor"`

          default: federated_actor

        - `provider: Aws or Azure or Gcp or Oidc`

          - `Aws object`

            Asserting party: the AWS account the organization is bound to.

            - `type: optional "aws"`

              default: aws

            - `account_id: string`

            - `signed_principal: string`

              The AWS-signed ARN of the IAM principal that requested the token.

          - `Azure object`

            Asserting party: the Azure subscription the organization is bound to.

            - `type: optional "azure"`

              default: azure

            - `subscription_id: string`

          - `Gcp object`

            Asserting party: the GCP project the organization is bound to.

            - `type: optional "gcp"`

              default: gcp

            - `project_number: string`

          - `Oidc object`

            Asserting party: a customer-registered OIDC federation issuer.

            - `type: optional "oidc"`

              default: oidc

            - `issuer: optional string or null`

              The federation issuer's URL. Null when the presented credential failed verification.

        - `ip_address: optional string or null`

        - `subject: optional string or null`

          The provider's verified identifier for the caller; its form depends on the provider.

        - `user_agent: optional string or null`

      - `AttestedDeviceActor object`

        An attested mobile device authenticated via Apple App Attest.

        - `type: optional "attested_device_actor"`

          default: attested_device_actor

        - `external_client_id: string`

        - `kid_hash: string`

        - `ip_address: optional string or null`

        - `user_agent: optional string or null`

    - `deleted_all: boolean`

      True when all of the user's plugin selections were removed in one request.

    - `id: optional string`

      Unique identifier for the activity e.g. 'activity_abcd1234'

    - `created_at: optional string`

      When this activity occurred.

      format: date-time

    - `keys_deleted: optional array of string`

      Withdrawn — never populated. See `keys_deleted_count`.

    - `keys_deleted_count: optional number or null`

      Number of plugin selections removed.

    - `keys_written: optional array of string`

      Withdrawn — never populated. See `keys_written_count`.

    - `keys_written_count: optional number or null`

      Number of plugin selections added or whose enabled state changed.

    - `new_value: optional string or null`

      The targeted plugin's new enabled state, when a single plugin's state changed.

    - `organization_id: optional string or null`

      Organization ID this activity is associated with

    - `organization_uuid: optional string or null`

      Organization UUID where the activity occurred. Null when the activity is not tied to an organization (for example, login and logout events or calls to the Compliance API).

    - `previous_value: optional string or null`

      The targeted plugin's previous enabled state, when a single plugin's state changed; null when the plugin did not previously exist or multiple plugins changed.

  - `ClaudeCodeUserSettingsUpdated object`

    A user's synced Claude Code settings were updated or deleted on Anthropic servers.

    - `type: optional "claude_code_user_settings_updated"`

      default: claude_code_user_settings_updated

    - `actor: APIActor or UserActor or UnauthenticatedUserActor or 9 more`

      - `APIActor object`

        - `type: optional "api_actor"`

          default: api_actor

        - `api_key_id: string`

        - `ip_address: string`

        - `user_agent: string`

      - `UserActor object`

        - `type: optional "user_actor"`

          default: user_actor

        - `email_address: string`

          format: email

        - `ip_address: string`

        - `user_agent: string`

        - `user_id: string`

      - `UnauthenticatedUserActor object`

        - `type: optional "unauthenticated_user_actor"`

          default: unauthenticated_user_actor

        - `ip_address: string`

        - `user_agent: string`

        - `unauthenticated_email_address: optional string or null`

          format: email

      - `AnthropicActor object`

        - `type: optional "anthropic_actor"`

          default: anthropic_actor

        - `email_address: optional string or null`

          format: email

      - `SystemActor object`

        Automated background processing performed by Anthropic systems, acting
        without a user or customer credential.

        - `type: optional "system_actor"`

          default: system_actor

        - `service: optional string or null`

          Name of the automated process that performed the action, when known.

      - `AgentActor object`

        An agent acting under its own identity rather than a user's.

        - `type: optional "agent_actor"`

          default: agent_actor

        - `agent_id: string`

          The agent's ID, such as "cagt_01HX...".

      - `AdminAPIKeyActor object`

        - `type: optional "admin_api_key_actor"`

          default: admin_api_key_actor

        - `admin_api_key_id: string`

        - `ip_address: string`

        - `user_agent: string`

      - `ServiceAccountActor object`

        - `type: optional "service_account_actor"`

          default: service_account_actor

        - `ip_address: string`

        - `service_account_id: string`

        - `user_agent: string`

      - `ScimDirectorySyncActor object`

        - `type: optional "scim_directory_sync_actor"`

          default: scim_directory_sync_actor

        - `directory_id: string`

        - `workos_event_id: string`

        - `idp_connection_type: optional string or null`

      - `FederatedIdentityActor object`

        A federated external workload authenticated via a verified OIDC token.

        Carries the verified issuer, subject, and audience claims from the
        presented JWT.

        - `type: optional "federated_identity_actor"`

          default: federated_identity_actor

        - `issuer: string`

        - `subject: string`

        - `audience: optional array of string`

        - `ip_address: optional string or null`

        - `user_agent: optional string or null`

      - `FederatedActor object`

        An external identity asserted by a trusted provider — a cloud-provider
        gateway or a customer-registered federation issuer — acting without an
        Anthropic-provisioned account or service account.

        - `type: optional "federated_actor"`

          default: federated_actor

        - `provider: Aws or Azure or Gcp or Oidc`

          - `Aws object`

            Asserting party: the AWS account the organization is bound to.

            - `type: optional "aws"`

              default: aws

            - `account_id: string`

            - `signed_principal: string`

              The AWS-signed ARN of the IAM principal that requested the token.

          - `Azure object`

            Asserting party: the Azure subscription the organization is bound to.

            - `type: optional "azure"`

              default: azure

            - `subscription_id: string`

          - `Gcp object`

            Asserting party: the GCP project the organization is bound to.

            - `type: optional "gcp"`

              default: gcp

            - `project_number: string`

          - `Oidc object`

            Asserting party: a customer-registered OIDC federation issuer.

            - `type: optional "oidc"`

              default: oidc

            - `issuer: optional string or null`

              The federation issuer's URL. Null when the presented credential failed verification.

        - `ip_address: optional string or null`

        - `subject: optional string or null`

          The provider's verified identifier for the caller; its form depends on the provider.

        - `user_agent: optional string or null`

      - `AttestedDeviceActor object`

        An attested mobile device authenticated via Apple App Attest.

        - `type: optional "attested_device_actor"`

          default: attested_device_actor

        - `external_client_id: string`

        - `kid_hash: string`

        - `ip_address: optional string or null`

        - `user_agent: optional string or null`

    - `deleted_all: boolean`

      True when the user's entire synced settings store was deleted in one request.

    - `id: optional string`

      Unique identifier for the activity e.g. 'activity_abcd1234'

    - `created_at: optional string`

      When this activity occurred.

      format: date-time

    - `keys_deleted: optional array of string`

      Withdrawn — never populated. See `keys_deleted_count`.

    - `keys_deleted_count: optional number or null`

      Number of settings entries removed.

    - `keys_written: optional array of string`

      Withdrawn — never populated. See `keys_written_count`.

    - `keys_written_count: optional number or null`

      Number of settings entries created or updated.

    - `new_checksum: optional string or null`

      Checksum of the user's synced settings after this change.

    - `organization_id: optional string or null`

      Organization ID this activity is associated with

    - `organization_uuid: optional string or null`

      Organization UUID where the activity occurred. Null when the activity is not tied to an organization (for example, login and logout events or calls to the Compliance API).

    - `previous_checksum: optional string or null`

      Checksum of the user's synced settings before this change; null when the store did not exist.

  - `ClaudeDesktopDeploymentConfigurationUpdated object`

    An administrator created or replaced the organization's Claude Desktop deployment configuration, which tells members' desktop apps which inference provider to use and which desktop policies apply; the event records the resulting provider, status and version, which endpoint settings changed and the host names they pointed at before and after, which settings that run or read something on members' machines changed, and which non-URL provider / project / account / client settings changed -- not the configuration content.

    - `type: optional "claude_desktop_deployment_configuration_updated"`

      default: claude_desktop_deployment_configuration_updated

    - `actor: APIActor or UserActor or UnauthenticatedUserActor or 9 more`

      - `APIActor object`

        - `type: optional "api_actor"`

          default: api_actor

        - `api_key_id: string`

        - `ip_address: string`

        - `user_agent: string`

      - `UserActor object`

        - `type: optional "user_actor"`

          default: user_actor

        - `email_address: string`

          format: email

        - `ip_address: string`

        - `user_agent: string`

        - `user_id: string`

      - `UnauthenticatedUserActor object`

        - `type: optional "unauthenticated_user_actor"`

          default: unauthenticated_user_actor

        - `ip_address: string`

        - `user_agent: string`

        - `unauthenticated_email_address: optional string or null`

          format: email

      - `AnthropicActor object`

        - `type: optional "anthropic_actor"`

          default: anthropic_actor

        - `email_address: optional string or null`

          format: email

      - `SystemActor object`

        Automated background processing performed by Anthropic systems, acting
        without a user or customer credential.

        - `type: optional "system_actor"`

          default: system_actor

        - `service: optional string or null`

          Name of the automated process that performed the action, when known.

      - `AgentActor object`

        An agent acting under its own identity rather than a user's.

        - `type: optional "agent_actor"`

          default: agent_actor

        - `agent_id: string`

          The agent's ID, such as "cagt_01HX...".

      - `AdminAPIKeyActor object`

        - `type: optional "admin_api_key_actor"`

          default: admin_api_key_actor

        - `admin_api_key_id: string`

        - `ip_address: string`

        - `user_agent: string`

      - `ServiceAccountActor object`

        - `type: optional "service_account_actor"`

          default: service_account_actor

        - `ip_address: string`

        - `service_account_id: string`

        - `user_agent: string`

      - `ScimDirectorySyncActor object`

        - `type: optional "scim_directory_sync_actor"`

          default: scim_directory_sync_actor

        - `directory_id: string`

        - `workos_event_id: string`

        - `idp_connection_type: optional string or null`

      - `FederatedIdentityActor object`

        A federated external workload authenticated via a verified OIDC token.

        Carries the verified issuer, subject, and audience claims from the
        presented JWT.

        - `type: optional "federated_identity_actor"`

          default: federated_identity_actor

        - `issuer: string`

        - `subject: string`

        - `audience: optional array of string`

        - `ip_address: optional string or null`

        - `user_agent: optional string or null`

      - `FederatedActor object`

        An external identity asserted by a trusted provider — a cloud-provider
        gateway or a customer-registered federation issuer — acting without an
        Anthropic-provisioned account or service account.

        - `type: optional "federated_actor"`

          default: federated_actor

        - `provider: Aws or Azure or Gcp or Oidc`

          - `Aws object`

            Asserting party: the AWS account the organization is bound to.

            - `type: optional "aws"`

              default: aws

            - `account_id: string`

            - `signed_principal: string`

              The AWS-signed ARN of the IAM principal that requested the token.

          - `Azure object`

            Asserting party: the Azure subscription the organization is bound to.

            - `type: optional "azure"`

              default: azure

            - `subscription_id: string`

          - `Gcp object`

            Asserting party: the GCP project the organization is bound to.

            - `type: optional "gcp"`

              default: gcp

            - `project_number: string`

          - `Oidc object`

            Asserting party: a customer-registered OIDC federation issuer.

            - `type: optional "oidc"`

              default: oidc

            - `issuer: optional string or null`

              The federation issuer's URL. Null when the presented credential failed verification.

        - `ip_address: optional string or null`

        - `subject: optional string or null`

          The provider's verified identifier for the caller; its form depends on the provider.

        - `user_agent: optional string or null`

      - `AttestedDeviceActor object`

        An attested mobile device authenticated via Apple App Attest.

        - `type: optional "attested_device_actor"`

          default: attested_device_actor

        - `external_client_id: string`

        - `kid_hash: string`

        - `ip_address: optional string or null`

        - `user_agent: optional string or null`

    - `provider: "bedrock" or "foundry" or "gateway" or 3 more`

      The inference provider the configuration selects after the update.

      - `"bedrock"`

      - `"foundry"`

      - `"gateway"`

      - `"mantle"`

      - `"unspecified"`

      - `"vertex"`

    - `status: "active" or "disabled" or "unspecified"`

      Whether the configuration is active (delivered to members' desktop apps) or disabled after the update.

      - `"active"`

      - `"disabled"`

      - `"unspecified"`

    - `version: number`

      The configuration's version number after the update. It starts at 1 and increases by one each time the content or status changes.

    - `id: optional string`

      Unique identifier for the activity e.g. 'activity_abcd1234'

    - `created_at: optional string`

      When this activity occurred.

      format: date-time

    - `endpoint_changes: optional array of object`

      The endpoint settings -- inference endpoint, identity provider endpoints, telemetry collector, managed MCP servers, banner links (organization-wide and per group) -- whose value the update added, changed or removed, by setting path, each with the host it pointed at before and after. On the configuration's first version this lists every endpoint setting it states. Host lists that are not URLs are not endpoint entries: the workspace egress allowlist is reported under local_execution_settings_changed, extra sign-in redirect referrer hosts are not reported.

      - `host: string`

        The host the setting points at after the update, in the same form. Empty when the update removed the setting, or when its value has no recognisable host name. Equal to previous_host when another part of the URL (such as a tenant path) changed.

      - `previous_host: string`

        The host the setting pointed at before the update: a lower-case host name or IP literal, with the port when it is not 443 -- never a path or query string. Empty when the setting was not set before the update, or when its stored value has no recognisable host name.

      - `setting: string`

        The setting, by path: "inference.baseUrl", "inference.credential.ssoStartUrl", "inference.credential.oidc.issuer", ".authorizationUrl", ".tokenUrl" or ".resource", "otlp.endpoint", "banner.linkUrl", "mcp.managedServers["<server name>"].url" or "group_settings["<group id>"].banner.linkUrl" (a list element is named in brackets by its JSON-quoted name).

    - `identity_settings_changed: optional array of string`

      The settings that are not URLs but decide whose provider, project, account, tenant or client members' desktop apps use -- the provider itself ("inference.provider"), its region, the Vertex AI project, the Azure AI Foundry resource and tenant, the Bedrock sign-in account, role and region, the credential kind, the AWS region handed to a credential helper program, and the OAuth / OIDC / workforce client ids, audience and billing project; and, outside the inference settings, which preset a managed MCP server is, its search provider, tenant, client, cloud and scope ("mcp.managedServers["<server name>"].tenantId") and the claude.ai import client id ("claudeAiImport.oauthClientId") -- whose value the update added, changed or removed, given by setting path; the values themselves are never included. On the configuration's first version this lists every such setting it states.

    - `local_execution_settings_changed: optional array of string`

      The settings naming something on members' machines -- a credential helper program, a local MCP server's command, arguments or environment helper, a headers helper, a cloud SDK directory, file, CLI or named profile --, deciding what may run there without asking or where it may connect -- a managed server's tool permissions and sign-in mode, the local-server and always-allow switches, extension loading and signing, auto mode, the disabled built-in tools, the workspace egress allowlist -- or deciding which managed servers a group's members are given ("group_settings["<group id>"].mcp.managedServers", and "group_settings.entries" for the groups' priority order), whose value the update added, changed or removed, given by setting path, e.g. "inference.credential.command", "mcp.localStdioEnabled" or "mcp.managedServers["<server name>"].toolPolicy", organization-wide and per group; the values themselves are never included. On the configuration's first version this lists every such setting it states.

    - `organization_id: optional string or null`

      Organization ID this activity is associated with

    - `organization_uuid: optional string or null`

      Organization UUID where the activity occurred. Null when the activity is not tied to an organization (for example, login and logout events or calls to the Compliance API).

  - `ClaudeDirectoryCaseCreated object`

    A member of the organization opened a case in the Claude directory, such as a request for Verified status or an appeal of a directory decision.

    - `type: optional "claude_directory_case_created"`

      default: claude_directory_case_created

    - `actor: APIActor or UserActor or UnauthenticatedUserActor or 9 more`

      - `APIActor object`

        - `type: optional "api_actor"`

          default: api_actor

        - `api_key_id: string`

        - `ip_address: string`

        - `user_agent: string`

      - `UserActor object`

        - `type: optional "user_actor"`

          default: user_actor

        - `email_address: string`

          format: email

        - `ip_address: string`

        - `user_agent: string`

        - `user_id: string`

      - `UnauthenticatedUserActor object`

        - `type: optional "unauthenticated_user_actor"`

          default: unauthenticated_user_actor

        - `ip_address: string`

        - `user_agent: string`

        - `unauthenticated_email_address: optional string or null`

          format: email

      - `AnthropicActor object`

        - `type: optional "anthropic_actor"`

          default: anthropic_actor

        - `email_address: optional string or null`

          format: email

      - `SystemActor object`

        Automated background processing performed by Anthropic systems, acting
        without a user or customer credential.

        - `type: optional "system_actor"`

          default: system_actor

        - `service: optional string or null`

          Name of the automated process that performed the action, when known.

      - `AgentActor object`

        An agent acting under its own identity rather than a user's.

        - `type: optional "agent_actor"`

          default: agent_actor

        - `agent_id: string`

          The agent's ID, such as "cagt_01HX...".

      - `AdminAPIKeyActor object`

        - `type: optional "admin_api_key_actor"`

          default: admin_api_key_actor

        - `admin_api_key_id: string`

        - `ip_address: string`

        - `user_agent: string`

      - `ServiceAccountActor object`

        - `type: optional "service_account_actor"`

          default: service_account_actor

        - `ip_address: string`

        - `service_account_id: string`

        - `user_agent: string`

      - `ScimDirectorySyncActor object`

        - `type: optional "scim_directory_sync_actor"`

          default: scim_directory_sync_actor

        - `directory_id: string`

        - `workos_event_id: string`

        - `idp_connection_type: optional string or null`

      - `FederatedIdentityActor object`

        A federated external workload authenticated via a verified OIDC token.

        Carries the verified issuer, subject, and audience claims from the
        presented JWT.

        - `type: optional "federated_identity_actor"`

          default: federated_identity_actor

        - `issuer: string`

        - `subject: string`

        - `audience: optional array of string`

        - `ip_address: optional string or null`

        - `user_agent: optional string or null`

      - `FederatedActor object`

        An external identity asserted by a trusted provider — a cloud-provider
        gateway or a customer-registered federation issuer — acting without an
        Anthropic-provisioned account or service account.

        - `type: optional "federated_actor"`

          default: federated_actor

        - `provider: Aws or Azure or Gcp or Oidc`

          - `Aws object`

            Asserting party: the AWS account the organization is bound to.

            - `type: optional "aws"`

              default: aws

            - `account_id: string`

            - `signed_principal: string`

              The AWS-signed ARN of the IAM principal that requested the token.

          - `Azure object`

            Asserting party: the Azure subscription the organization is bound to.

            - `type: optional "azure"`

              default: azure

            - `subscription_id: string`

          - `Gcp object`

            Asserting party: the GCP project the organization is bound to.

            - `type: optional "gcp"`

              default: gcp

            - `project_number: string`

          - `Oidc object`

            Asserting party: a customer-registered OIDC federation issuer.

            - `type: optional "oidc"`

              default: oidc

            - `issuer: optional string or null`

              The federation issuer's URL. Null when the presented credential failed verification.

        - `ip_address: optional string or null`

        - `subject: optional string or null`

          The provider's verified identifier for the caller; its form depends on the provider.

        - `user_agent: optional string or null`

      - `AttestedDeviceActor object`

        An attested mobile device authenticated via Apple App Attest.

        - `type: optional "attested_device_actor"`

          default: attested_device_actor

        - `external_client_id: string`

        - `kid_hash: string`

        - `ip_address: optional string or null`

        - `user_agent: optional string or null`

    - `case_id: string`

      The case that was opened, e.g. "dcas_01HX...".

    - `case_type: "appeal" or "oauth_app_review" or "unspecified" or 2 more`

      What the case asks for.

      - `"appeal"`

      - `"oauth_app_review"`

      - `"unspecified"`

      - `"upload_hosts_request"`

      - `"verified_request"`

    - `id: optional string`

      Unique identifier for the activity e.g. 'activity_abcd1234'

    - `created_at: optional string`

      When this activity occurred.

      format: date-time

    - `organization_id: optional string or null`

      Organization ID this activity is associated with

    - `organization_uuid: optional string or null`

      Organization UUID where the activity occurred. Null when the activity is not tied to an organization (for example, login and logout events or calls to the Compliance API).

  - `ClaudeDirectoryCaseReplied object`

    A member of the organization replied to one of the organization's open cases in the Claude directory.

    - `type: optional "claude_directory_case_replied"`

      default: claude_directory_case_replied

    - `actor: APIActor or UserActor or UnauthenticatedUserActor or 9 more`

      - `APIActor object`

        - `type: optional "api_actor"`

          default: api_actor

        - `api_key_id: string`

        - `ip_address: string`

        - `user_agent: string`

      - `UserActor object`

        - `type: optional "user_actor"`

          default: user_actor

        - `email_address: string`

          format: email

        - `ip_address: string`

        - `user_agent: string`

        - `user_id: string`

      - `UnauthenticatedUserActor object`

        - `type: optional "unauthenticated_user_actor"`

          default: unauthenticated_user_actor

        - `ip_address: string`

        - `user_agent: string`

        - `unauthenticated_email_address: optional string or null`

          format: email

      - `AnthropicActor object`

        - `type: optional "anthropic_actor"`

          default: anthropic_actor

        - `email_address: optional string or null`

          format: email

      - `SystemActor object`

        Automated background processing performed by Anthropic systems, acting
        without a user or customer credential.

        - `type: optional "system_actor"`

          default: system_actor

        - `service: optional string or null`

          Name of the automated process that performed the action, when known.

      - `AgentActor object`

        An agent acting under its own identity rather than a user's.

        - `type: optional "agent_actor"`

          default: agent_actor

        - `agent_id: string`

          The agent's ID, such as "cagt_01HX...".

      - `AdminAPIKeyActor object`

        - `type: optional "admin_api_key_actor"`

          default: admin_api_key_actor

        - `admin_api_key_id: string`

        - `ip_address: string`

        - `user_agent: string`

      - `ServiceAccountActor object`

        - `type: optional "service_account_actor"`

          default: service_account_actor

        - `ip_address: string`

        - `service_account_id: string`

        - `user_agent: string`

      - `ScimDirectorySyncActor object`

        - `type: optional "scim_directory_sync_actor"`

          default: scim_directory_sync_actor

        - `directory_id: string`

        - `workos_event_id: string`

        - `idp_connection_type: optional string or null`

      - `FederatedIdentityActor object`

        A federated external workload authenticated via a verified OIDC token.

        Carries the verified issuer, subject, and audience claims from the
        presented JWT.

        - `type: optional "federated_identity_actor"`

          default: federated_identity_actor

        - `issuer: string`

        - `subject: string`

        - `audience: optional array of string`

        - `ip_address: optional string or null`

        - `user_agent: optional string or null`

      - `FederatedActor object`

        An external identity asserted by a trusted provider — a cloud-provider
        gateway or a customer-registered federation issuer — acting without an
        Anthropic-provisioned account or service account.

        - `type: optional "federated_actor"`

          default: federated_actor

        - `provider: Aws or Azure or Gcp or Oidc`

          - `Aws object`

            Asserting party: the AWS account the organization is bound to.

            - `type: optional "aws"`

              default: aws

            - `account_id: string`

            - `signed_principal: string`

              The AWS-signed ARN of the IAM principal that requested the token.

          - `Azure object`

            Asserting party: the Azure subscription the organization is bound to.

            - `type: optional "azure"`

              default: azure

            - `subscription_id: string`

          - `Gcp object`

            Asserting party: the GCP project the organization is bound to.

            - `type: optional "gcp"`

              default: gcp

            - `project_number: string`

          - `Oidc object`

            Asserting party: a customer-registered OIDC federation issuer.

            - `type: optional "oidc"`

              default: oidc

            - `issuer: optional string or null`

              The federation issuer's URL. Null when the presented credential failed verification.

        - `ip_address: optional string or null`

        - `subject: optional string or null`

          The provider's verified identifier for the caller; its form depends on the provider.

        - `user_agent: optional string or null`

      - `AttestedDeviceActor object`

        An attested mobile device authenticated via Apple App Attest.

        - `type: optional "attested_device_actor"`

          default: attested_device_actor

        - `external_client_id: string`

        - `kid_hash: string`

        - `ip_address: optional string or null`

        - `user_agent: optional string or null`

    - `case_id: string`

      The case that was replied to, e.g. "dcas_01HX...".

    - `case_type: "appeal" or "unspecified" or "upload_hosts_request" or "verified_request"`

      What the case asks for.

      - `"appeal"`

      - `"unspecified"`

      - `"upload_hosts_request"`

      - `"verified_request"`

    - `id: optional string`

      Unique identifier for the activity e.g. 'activity_abcd1234'

    - `created_at: optional string`

      When this activity occurred.

      format: date-time

    - `organization_id: optional string or null`

      Organization ID this activity is associated with

    - `organization_uuid: optional string or null`

      Organization UUID where the activity occurred. Null when the activity is not tied to an organization (for example, login and logout events or calls to the Compliance API).

  - `ClaudeDirectoryDomainAdded object`

    An organization added a domain name it intends to prove it controls; this is separate from the organization's email domains.

    - `type: optional "claude_directory_domain_added"`

      default: claude_directory_domain_added

    - `actor: APIActor or UserActor or UnauthenticatedUserActor or 9 more`

      - `APIActor object`

        - `type: optional "api_actor"`

          default: api_actor

        - `api_key_id: string`

        - `ip_address: string`

        - `user_agent: string`

      - `UserActor object`

        - `type: optional "user_actor"`

          default: user_actor

        - `email_address: string`

          format: email

        - `ip_address: string`

        - `user_agent: string`

        - `user_id: string`

      - `UnauthenticatedUserActor object`

        - `type: optional "unauthenticated_user_actor"`

          default: unauthenticated_user_actor

        - `ip_address: string`

        - `user_agent: string`

        - `unauthenticated_email_address: optional string or null`

          format: email

      - `AnthropicActor object`

        - `type: optional "anthropic_actor"`

          default: anthropic_actor

        - `email_address: optional string or null`

          format: email

      - `SystemActor object`

        Automated background processing performed by Anthropic systems, acting
        without a user or customer credential.

        - `type: optional "system_actor"`

          default: system_actor

        - `service: optional string or null`

          Name of the automated process that performed the action, when known.

      - `AgentActor object`

        An agent acting under its own identity rather than a user's.

        - `type: optional "agent_actor"`

          default: agent_actor

        - `agent_id: string`

          The agent's ID, such as "cagt_01HX...".

      - `AdminAPIKeyActor object`

        - `type: optional "admin_api_key_actor"`

          default: admin_api_key_actor

        - `admin_api_key_id: string`

        - `ip_address: string`

        - `user_agent: string`

      - `ServiceAccountActor object`

        - `type: optional "service_account_actor"`

          default: service_account_actor

        - `ip_address: string`

        - `service_account_id: string`

        - `user_agent: string`

      - `ScimDirectorySyncActor object`

        - `type: optional "scim_directory_sync_actor"`

          default: scim_directory_sync_actor

        - `directory_id: string`

        - `workos_event_id: string`

        - `idp_connection_type: optional string or null`

      - `FederatedIdentityActor object`

        A federated external workload authenticated via a verified OIDC token.

        Carries the verified issuer, subject, and audience claims from the
        presented JWT.

        - `type: optional "federated_identity_actor"`

          default: federated_identity_actor

        - `issuer: string`

        - `subject: string`

        - `audience: optional array of string`

        - `ip_address: optional string or null`

        - `user_agent: optional string or null`

      - `FederatedActor object`

        An external identity asserted by a trusted provider — a cloud-provider
        gateway or a customer-registered federation issuer — acting without an
        Anthropic-provisioned account or service account.

        - `type: optional "federated_actor"`

          default: federated_actor

        - `provider: Aws or Azure or Gcp or Oidc`

          - `Aws object`

            Asserting party: the AWS account the organization is bound to.

            - `type: optional "aws"`

              default: aws

            - `account_id: string`

            - `signed_principal: string`

              The AWS-signed ARN of the IAM principal that requested the token.

          - `Azure object`

            Asserting party: the Azure subscription the organization is bound to.

            - `type: optional "azure"`

              default: azure

            - `subscription_id: string`

          - `Gcp object`

            Asserting party: the GCP project the organization is bound to.

            - `type: optional "gcp"`

              default: gcp

            - `project_number: string`

          - `Oidc object`

            Asserting party: a customer-registered OIDC federation issuer.

            - `type: optional "oidc"`

              default: oidc

            - `issuer: optional string or null`

              The federation issuer's URL. Null when the presented credential failed verification.

        - `ip_address: optional string or null`

        - `subject: optional string or null`

          The provider's verified identifier for the caller; its form depends on the provider.

        - `user_agent: optional string or null`

      - `AttestedDeviceActor object`

        An attested mobile device authenticated via Apple App Attest.

        - `type: optional "attested_device_actor"`

          default: attested_device_actor

        - `external_client_id: string`

        - `kid_hash: string`

        - `ip_address: optional string or null`

        - `user_agent: optional string or null`

    - `domain: string`

      The domain name that was added, e.g. "example.com".

    - `id: optional string`

      Unique identifier for the activity e.g. 'activity_abcd1234'

    - `created_at: optional string`

      When this activity occurred.

      format: date-time

    - `organization_id: optional string or null`

      Organization ID this activity is associated with

    - `organization_uuid: optional string or null`

      Organization UUID where the activity occurred. Null when the activity is not tied to an organization (for example, login and logout events or calls to the Compliance API).

  - `ClaudeDirectoryDomainChecked object`

    A check was made of whether an organization controls a domain name it added; this is separate from the organization's email domains.

    - `type: optional "claude_directory_domain_checked"`

      default: claude_directory_domain_checked

    - `actor: APIActor or UserActor or UnauthenticatedUserActor or 9 more`

      - `APIActor object`

        - `type: optional "api_actor"`

          default: api_actor

        - `api_key_id: string`

        - `ip_address: string`

        - `user_agent: string`

      - `UserActor object`

        - `type: optional "user_actor"`

          default: user_actor

        - `email_address: string`

          format: email

        - `ip_address: string`

        - `user_agent: string`

        - `user_id: string`

      - `UnauthenticatedUserActor object`

        - `type: optional "unauthenticated_user_actor"`

          default: unauthenticated_user_actor

        - `ip_address: string`

        - `user_agent: string`

        - `unauthenticated_email_address: optional string or null`

          format: email

      - `AnthropicActor object`

        - `type: optional "anthropic_actor"`

          default: anthropic_actor

        - `email_address: optional string or null`

          format: email

      - `SystemActor object`

        Automated background processing performed by Anthropic systems, acting
        without a user or customer credential.

        - `type: optional "system_actor"`

          default: system_actor

        - `service: optional string or null`

          Name of the automated process that performed the action, when known.

      - `AgentActor object`

        An agent acting under its own identity rather than a user's.

        - `type: optional "agent_actor"`

          default: agent_actor

        - `agent_id: string`

          The agent's ID, such as "cagt_01HX...".

      - `AdminAPIKeyActor object`

        - `type: optional "admin_api_key_actor"`

          default: admin_api_key_actor

        - `admin_api_key_id: string`

        - `ip_address: string`

        - `user_agent: string`

      - `ServiceAccountActor object`

        - `type: optional "service_account_actor"`

          default: service_account_actor

        - `ip_address: string`

        - `service_account_id: string`

        - `user_agent: string`

      - `ScimDirectorySyncActor object`

        - `type: optional "scim_directory_sync_actor"`

          default: scim_directory_sync_actor

        - `directory_id: string`

        - `workos_event_id: string`

        - `idp_connection_type: optional string or null`

      - `FederatedIdentityActor object`

        A federated external workload authenticated via a verified OIDC token.

        Carries the verified issuer, subject, and audience claims from the
        presented JWT.

        - `type: optional "federated_identity_actor"`

          default: federated_identity_actor

        - `issuer: string`

        - `subject: string`

        - `audience: optional array of string`

        - `ip_address: optional string or null`

        - `user_agent: optional string or null`

      - `FederatedActor object`

        An external identity asserted by a trusted provider — a cloud-provider
        gateway or a customer-registered federation issuer — acting without an
        Anthropic-provisioned account or service account.

        - `type: optional "federated_actor"`

          default: federated_actor

        - `provider: Aws or Azure or Gcp or Oidc`

          - `Aws object`

            Asserting party: the AWS account the organization is bound to.

            - `type: optional "aws"`

              default: aws

            - `account_id: string`

            - `signed_principal: string`

              The AWS-signed ARN of the IAM principal that requested the token.

          - `Azure object`

            Asserting party: the Azure subscription the organization is bound to.

            - `type: optional "azure"`

              default: azure

            - `subscription_id: string`

          - `Gcp object`

            Asserting party: the GCP project the organization is bound to.

            - `type: optional "gcp"`

              default: gcp

            - `project_number: string`

          - `Oidc object`

            Asserting party: a customer-registered OIDC federation issuer.

            - `type: optional "oidc"`

              default: oidc

            - `issuer: optional string or null`

              The federation issuer's URL. Null when the presented credential failed verification.

        - `ip_address: optional string or null`

        - `subject: optional string or null`

          The provider's verified identifier for the caller; its form depends on the provider.

        - `user_agent: optional string or null`

      - `AttestedDeviceActor object`

        An attested mobile device authenticated via Apple App Attest.

        - `type: optional "attested_device_actor"`

          default: attested_device_actor

        - `external_client_id: string`

        - `kid_hash: string`

        - `ip_address: optional string or null`

        - `user_agent: optional string or null`

    - `domain: string`

      The domain name that was checked, e.g. "example.com".

    - `method: "dns_txt" or "unspecified"`

      How the domain name was checked. `dns_txt`: by looking for a DNS TXT record for the domain name.

      - `"dns_txt"`

      - `"unspecified"`

    - `result: "could_not_check" or "not_proven" or "proven" or "unspecified"`

      What the check found. `proven`: the DNS TXT record that proves control was found. `not_proven`: the check got a usable answer from the domain's DNS, and that record was not in it. `could_not_check`: the check got no usable answer from the domain's DNS; this says nothing about who controls the domain name.

      - `"could_not_check"`

      - `"not_proven"`

      - `"proven"`

      - `"unspecified"`

    - `id: optional string`

      Unique identifier for the activity e.g. 'activity_abcd1234'

    - `created_at: optional string`

      When this activity occurred.

      format: date-time

    - `organization_id: optional string or null`

      Organization ID this activity is associated with

    - `organization_uuid: optional string or null`

      Organization UUID where the activity occurred. Null when the activity is not tied to an organization (for example, login and logout events or calls to the Compliance API).

    - `proven_after_check: optional boolean or null`

      Whether the domain name is proven after this check. This can differ from `result`: a domain name that an earlier check proved can stay proven when this check does not find the proof.

  - `ClaudeDirectoryDomainRemoved object`

    An organization removed a domain name it had added; this is separate from the organization's email domains. Also recorded when an organization adds again a domain name that it did not prove in the time allowed: the name is removed and added anew, so a `claude_directory_domain_added` record for the same name is created just after this one.

    - `type: optional "claude_directory_domain_removed"`

      default: claude_directory_domain_removed

    - `actor: APIActor or UserActor or UnauthenticatedUserActor or 9 more`

      - `APIActor object`

        - `type: optional "api_actor"`

          default: api_actor

        - `api_key_id: string`

        - `ip_address: string`

        - `user_agent: string`

      - `UserActor object`

        - `type: optional "user_actor"`

          default: user_actor

        - `email_address: string`

          format: email

        - `ip_address: string`

        - `user_agent: string`

        - `user_id: string`

      - `UnauthenticatedUserActor object`

        - `type: optional "unauthenticated_user_actor"`

          default: unauthenticated_user_actor

        - `ip_address: string`

        - `user_agent: string`

        - `unauthenticated_email_address: optional string or null`

          format: email

      - `AnthropicActor object`

        - `type: optional "anthropic_actor"`

          default: anthropic_actor

        - `email_address: optional string or null`

          format: email

      - `SystemActor object`

        Automated background processing performed by Anthropic systems, acting
        without a user or customer credential.

        - `type: optional "system_actor"`

          default: system_actor

        - `service: optional string or null`

          Name of the automated process that performed the action, when known.

      - `AgentActor object`

        An agent acting under its own identity rather than a user's.

        - `type: optional "agent_actor"`

          default: agent_actor

        - `agent_id: string`

          The agent's ID, such as "cagt_01HX...".

      - `AdminAPIKeyActor object`

        - `type: optional "admin_api_key_actor"`

          default: admin_api_key_actor

        - `admin_api_key_id: string`

        - `ip_address: string`

        - `user_agent: string`

      - `ServiceAccountActor object`

        - `type: optional "service_account_actor"`

          default: service_account_actor

        - `ip_address: string`

        - `service_account_id: string`

        - `user_agent: string`

      - `ScimDirectorySyncActor object`

        - `type: optional "scim_directory_sync_actor"`

          default: scim_directory_sync_actor

        - `directory_id: string`

        - `workos_event_id: string`

        - `idp_connection_type: optional string or null`

      - `FederatedIdentityActor object`

        A federated external workload authenticated via a verified OIDC token.

        Carries the verified issuer, subject, and audience claims from the
        presented JWT.

        - `type: optional "federated_identity_actor"`

          default: federated_identity_actor

        - `issuer: string`

        - `subject: string`

        - `audience: optional array of string`

        - `ip_address: optional string or null`

        - `user_agent: optional string or null`

      - `FederatedActor object`

        An external identity asserted by a trusted provider — a cloud-provider
        gateway or a customer-registered federation issuer — acting without an
        Anthropic-provisioned account or service account.

        - `type: optional "federated_actor"`

          default: federated_actor

        - `provider: Aws or Azure or Gcp or Oidc`

          - `Aws object`

            Asserting party: the AWS account the organization is bound to.

            - `type: optional "aws"`

              default: aws

            - `account_id: string`

            - `signed_principal: string`

              The AWS-signed ARN of the IAM principal that requested the token.

          - `Azure object`

            Asserting party: the Azure subscription the organization is bound to.

            - `type: optional "azure"`

              default: azure

            - `subscription_id: string`

          - `Gcp object`

            Asserting party: the GCP project the organization is bound to.

            - `type: optional "gcp"`

              default: gcp

            - `project_number: string`

          - `Oidc object`

            Asserting party: a customer-registered OIDC federation issuer.

            - `type: optional "oidc"`

              default: oidc

            - `issuer: optional string or null`

              The federation issuer's URL. Null when the presented credential failed verification.

        - `ip_address: optional string or null`

        - `subject: optional string or null`

          The provider's verified identifier for the caller; its form depends on the provider.

        - `user_agent: optional string or null`

      - `AttestedDeviceActor object`

        An attested mobile device authenticated via Apple App Attest.

        - `type: optional "attested_device_actor"`

          default: attested_device_actor

        - `external_client_id: string`

        - `kid_hash: string`

        - `ip_address: optional string or null`

        - `user_agent: optional string or null`

    - `domain: string`

      The domain name that was removed, e.g. "example.com".

    - `id: optional string`

      Unique identifier for the activity e.g. 'activity_abcd1234'

    - `created_at: optional string`

      When this activity occurred.

      format: date-time

    - `organization_id: optional string or null`

      Organization ID this activity is associated with

    - `organization_uuid: optional string or null`

      Organization UUID where the activity occurred. Null when the activity is not tied to an organization (for example, login and logout events or calls to the Compliance API).

  - `ClaudeEnterpriseUpgradeCreditUpdated object`

    An organization admin cancelled, or turned back on, the monthly usage credit the organization receives for upgrading from the Team plan to the Enterprise plan, together with the recurring monthly charge that accompanies it.

    - `type: optional "claude_enterprise_upgrade_credit_updated"`

      default: claude_enterprise_upgrade_credit_updated

    - `action: "cancelled" or "resumed" or "unspecified"`

      Whether the credit was cancelled or turned back on

      - `"cancelled"`

      - `"resumed"`

      - `"unspecified"`

    - `actor: APIActor or UserActor or UnauthenticatedUserActor or 9 more`

      - `APIActor object`

        - `type: optional "api_actor"`

          default: api_actor

        - `api_key_id: string`

        - `ip_address: string`

        - `user_agent: string`

      - `UserActor object`

        - `type: optional "user_actor"`

          default: user_actor

        - `email_address: string`

          format: email

        - `ip_address: string`

        - `user_agent: string`

        - `user_id: string`

      - `UnauthenticatedUserActor object`

        - `type: optional "unauthenticated_user_actor"`

          default: unauthenticated_user_actor

        - `ip_address: string`

        - `user_agent: string`

        - `unauthenticated_email_address: optional string or null`

          format: email

      - `AnthropicActor object`

        - `type: optional "anthropic_actor"`

          default: anthropic_actor

        - `email_address: optional string or null`

          format: email

      - `SystemActor object`

        Automated background processing performed by Anthropic systems, acting
        without a user or customer credential.

        - `type: optional "system_actor"`

          default: system_actor

        - `service: optional string or null`

          Name of the automated process that performed the action, when known.

      - `AgentActor object`

        An agent acting under its own identity rather than a user's.

        - `type: optional "agent_actor"`

          default: agent_actor

        - `agent_id: string`

          The agent's ID, such as "cagt_01HX...".

      - `AdminAPIKeyActor object`

        - `type: optional "admin_api_key_actor"`

          default: admin_api_key_actor

        - `admin_api_key_id: string`

        - `ip_address: string`

        - `user_agent: string`

      - `ServiceAccountActor object`

        - `type: optional "service_account_actor"`

          default: service_account_actor

        - `ip_address: string`

        - `service_account_id: string`

        - `user_agent: string`

      - `ScimDirectorySyncActor object`

        - `type: optional "scim_directory_sync_actor"`

          default: scim_directory_sync_actor

        - `directory_id: string`

        - `workos_event_id: string`

        - `idp_connection_type: optional string or null`

      - `FederatedIdentityActor object`

        A federated external workload authenticated via a verified OIDC token.

        Carries the verified issuer, subject, and audience claims from the
        presented JWT.

        - `type: optional "federated_identity_actor"`

          default: federated_identity_actor

        - `issuer: string`

        - `subject: string`

        - `audience: optional array of string`

        - `ip_address: optional string or null`

        - `user_agent: optional string or null`

      - `FederatedActor object`

        An external identity asserted by a trusted provider — a cloud-provider
        gateway or a customer-registered federation issuer — acting without an
        Anthropic-provisioned account or service account.

        - `type: optional "federated_actor"`

          default: federated_actor

        - `provider: Aws or Azure or Gcp or Oidc`

          - `Aws object`

            Asserting party: the AWS account the organization is bound to.

            - `type: optional "aws"`

              default: aws

            - `account_id: string`

            - `signed_principal: string`

              The AWS-signed ARN of the IAM principal that requested the token.

          - `Azure object`

            Asserting party: the Azure subscription the organization is bound to.

            - `type: optional "azure"`

              default: azure

            - `subscription_id: string`

          - `Gcp object`

            Asserting party: the GCP project the organization is bound to.

            - `type: optional "gcp"`

              default: gcp

            - `project_number: string`

          - `Oidc object`

            Asserting party: a customer-registered OIDC federation issuer.

            - `type: optional "oidc"`

              default: oidc

            - `issuer: optional string or null`

              The federation issuer's URL. Null when the presented credential failed verification.

        - `ip_address: optional string or null`

        - `subject: optional string or null`

          The provider's verified identifier for the caller; its form depends on the provider.

        - `user_agent: optional string or null`

      - `AttestedDeviceActor object`

        An attested mobile device authenticated via Apple App Attest.

        - `type: optional "attested_device_actor"`

          default: attested_device_actor

        - `external_client_id: string`

        - `kid_hash: string`

        - `ip_address: optional string or null`

        - `user_agent: optional string or null`

    - `id: optional string`

      Unique identifier for the activity e.g. 'activity_abcd1234'

    - `created_at: optional string`

      When this activity occurred.

      format: date-time

    - `organization_id: optional string or null`

      Organization ID this activity is associated with

    - `organization_uuid: optional string or null`

      Organization UUID where the activity occurred. Null when the activity is not tied to an organization (for example, login and logout events or calls to the Compliance API).

  - `ClaudeFileAccessFailed object`

    A user was denied access to a file in Claude.ai.

    - `type: optional "claude_file_access_failed"`

      default: claude_file_access_failed

    - `actor: APIActor or UserActor or UnauthenticatedUserActor or 9 more`

      - `APIActor object`

        - `type: optional "api_actor"`

          default: api_actor

        - `api_key_id: string`

        - `ip_address: string`

        - `user_agent: string`

      - `UserActor object`

        - `type: optional "user_actor"`

          default: user_actor

        - `email_address: string`

          format: email

        - `ip_address: string`

        - `user_agent: string`

        - `user_id: string`

      - `UnauthenticatedUserActor object`

        - `type: optional "unauthenticated_user_actor"`

          default: unauthenticated_user_actor

        - `ip_address: string`

        - `user_agent: string`

        - `unauthenticated_email_address: optional string or null`

          format: email

      - `AnthropicActor object`

        - `type: optional "anthropic_actor"`

          default: anthropic_actor

        - `email_address: optional string or null`

          format: email

      - `SystemActor object`

        Automated background processing performed by Anthropic systems, acting
        without a user or customer credential.

        - `type: optional "system_actor"`

          default: system_actor

        - `service: optional string or null`

          Name of the automated process that performed the action, when known.

      - `AgentActor object`

        An agent acting under its own identity rather than a user's.

        - `type: optional "agent_actor"`

          default: agent_actor

        - `agent_id: string`

          The agent's ID, such as "cagt_01HX...".

      - `AdminAPIKeyActor object`

        - `type: optional "admin_api_key_actor"`

          default: admin_api_key_actor

        - `admin_api_key_id: string`

        - `ip_address: string`

        - `user_agent: string`

      - `ServiceAccountActor object`

        - `type: optional "service_account_actor"`

          default: service_account_actor

        - `ip_address: string`

        - `service_account_id: string`

        - `user_agent: string`

      - `ScimDirectorySyncActor object`

        - `type: optional "scim_directory_sync_actor"`

          default: scim_directory_sync_actor

        - `directory_id: string`

        - `workos_event_id: string`

        - `idp_connection_type: optional string or null`

      - `FederatedIdentityActor object`

        A federated external workload authenticated via a verified OIDC token.

        Carries the verified issuer, subject, and audience claims from the
        presented JWT.

        - `type: optional "federated_identity_actor"`

          default: federated_identity_actor

        - `issuer: string`

        - `subject: string`

        - `audience: optional array of string`

        - `ip_address: optional string or null`

        - `user_agent: optional string or null`

      - `FederatedActor object`

        An external identity asserted by a trusted provider — a cloud-provider
        gateway or a customer-registered federation issuer — acting without an
        Anthropic-provisioned account or service account.

        - `type: optional "federated_actor"`

          default: federated_actor

        - `provider: Aws or Azure or Gcp or Oidc`

          - `Aws object`

            Asserting party: the AWS account the organization is bound to.

            - `type: optional "aws"`

              default: aws

            - `account_id: string`

            - `signed_principal: string`

              The AWS-signed ARN of the IAM principal that requested the token.

          - `Azure object`

            Asserting party: the Azure subscription the organization is bound to.

            - `type: optional "azure"`

              default: azure

            - `subscription_id: string`

          - `Gcp object`

            Asserting party: the GCP project the organization is bound to.

            - `type: optional "gcp"`

              default: gcp

            - `project_number: string`

          - `Oidc object`

            Asserting party: a customer-registered OIDC federation issuer.

            - `type: optional "oidc"`

              default: oidc

            - `issuer: optional string or null`

              The federation issuer's URL. Null when the presented credential failed verification.

        - `ip_address: optional string or null`

        - `subject: optional string or null`

          The provider's verified identifier for the caller; its form depends on the provider.

        - `user_agent: optional string or null`

      - `AttestedDeviceActor object`

        An attested mobile device authenticated via Apple App Attest.

        - `type: optional "attested_device_actor"`

          default: attested_device_actor

        - `external_client_id: string`

        - `kid_hash: string`

        - `ip_address: optional string or null`

        - `user_agent: optional string or null`

    - `claude_file_id: string`

      The file the user was denied access to, e.g. "claude_file_01HX...".

    - `id: optional string`

      Unique identifier for the activity e.g. 'activity_abcd1234'

    - `claude_artifact_id: optional string or null`

      The artifact the file was accessed through, if any, e.g. "claude_artifact_01HX...".

    - `claude_project_id: optional string or null`

      The project the file was accessed through, if any, e.g. "claude_proj_01HX...".

    - `created_at: optional string`

      When this activity occurred.

      format: date-time

    - `organization_id: optional string or null`

      Organization ID this activity is associated with

    - `organization_uuid: optional string or null`

      Organization UUID where the activity occurred. Null when the activity is not tied to an organization (for example, login and logout events or calls to the Compliance API).

    - `filename: optional string or null`

      **Deprecated**

      Deprecated — DO NOT USE. Always empty; the file's display name is intentionally omitted.

  - `ClaudeFileExported object`

    A file was exported from Claude to an external storage destination, or a person used a Claude app to download a file from the sandbox of a chat, their own or one shared with them. Downloading several files at once is one activity. A file downloaded by its file ID is recorded as `claude_file_viewed` instead.

    - `type: optional "claude_file_exported"`

      default: claude_file_exported

    - `actor: APIActor or UserActor or UnauthenticatedUserActor or 9 more`

      - `APIActor object`

        - `type: optional "api_actor"`

          default: api_actor

        - `api_key_id: string`

        - `ip_address: string`

        - `user_agent: string`

      - `UserActor object`

        - `type: optional "user_actor"`

          default: user_actor

        - `email_address: string`

          format: email

        - `ip_address: string`

        - `user_agent: string`

        - `user_id: string`

      - `UnauthenticatedUserActor object`

        - `type: optional "unauthenticated_user_actor"`

          default: unauthenticated_user_actor

        - `ip_address: string`

        - `user_agent: string`

        - `unauthenticated_email_address: optional string or null`

          format: email

      - `AnthropicActor object`

        - `type: optional "anthropic_actor"`

          default: anthropic_actor

        - `email_address: optional string or null`

          format: email

      - `SystemActor object`

        Automated background processing performed by Anthropic systems, acting
        without a user or customer credential.

        - `type: optional "system_actor"`

          default: system_actor

        - `service: optional string or null`

          Name of the automated process that performed the action, when known.

      - `AgentActor object`

        An agent acting under its own identity rather than a user's.

        - `type: optional "agent_actor"`

          default: agent_actor

        - `agent_id: string`

          The agent's ID, such as "cagt_01HX...".

      - `AdminAPIKeyActor object`

        - `type: optional "admin_api_key_actor"`

          default: admin_api_key_actor

        - `admin_api_key_id: string`

        - `ip_address: string`

        - `user_agent: string`

      - `ServiceAccountActor object`

        - `type: optional "service_account_actor"`

          default: service_account_actor

        - `ip_address: string`

        - `service_account_id: string`

        - `user_agent: string`

      - `ScimDirectorySyncActor object`

        - `type: optional "scim_directory_sync_actor"`

          default: scim_directory_sync_actor

        - `directory_id: string`

        - `workos_event_id: string`

        - `idp_connection_type: optional string or null`

      - `FederatedIdentityActor object`

        A federated external workload authenticated via a verified OIDC token.

        Carries the verified issuer, subject, and audience claims from the
        presented JWT.

        - `type: optional "federated_identity_actor"`

          default: federated_identity_actor

        - `issuer: string`

        - `subject: string`

        - `audience: optional array of string`

        - `ip_address: optional string or null`

        - `user_agent: optional string or null`

      - `FederatedActor object`

        An external identity asserted by a trusted provider — a cloud-provider
        gateway or a customer-registered federation issuer — acting without an
        Anthropic-provisioned account or service account.

        - `type: optional "federated_actor"`

          default: federated_actor

        - `provider: Aws or Azure or Gcp or Oidc`

          - `Aws object`

            Asserting party: the AWS account the organization is bound to.

            - `type: optional "aws"`

              default: aws

            - `account_id: string`

            - `signed_principal: string`

              The AWS-signed ARN of the IAM principal that requested the token.

          - `Azure object`

            Asserting party: the Azure subscription the organization is bound to.

            - `type: optional "azure"`

              default: azure

            - `subscription_id: string`

          - `Gcp object`

            Asserting party: the GCP project the organization is bound to.

            - `type: optional "gcp"`

              default: gcp

            - `project_number: string`

          - `Oidc object`

            Asserting party: a customer-registered OIDC federation issuer.

            - `type: optional "oidc"`

              default: oidc

            - `issuer: optional string or null`

              The federation issuer's URL. Null when the presented credential failed verification.

        - `ip_address: optional string or null`

        - `subject: optional string or null`

          The provider's verified identifier for the caller; its form depends on the provider.

        - `user_agent: optional string or null`

      - `AttestedDeviceActor object`

        An attested mobile device authenticated via Apple App Attest.

        - `type: optional "attested_device_actor"`

          default: attested_device_actor

        - `external_client_id: string`

        - `kid_hash: string`

        - `ip_address: optional string or null`

        - `user_agent: optional string or null`

    - `export_destination: "connector" or "device" or "google_drive" or "unspecified"`

      The destination the file was exported to.

      - `"connector"`

      - `"device"`

      - `"google_drive"`

      - `"unspecified"`

    - `id: optional string`

      Unique identifier for the activity e.g. 'activity_abcd1234'

    - `claude_chat_id: optional string or null`

      The chat conversation the file was exported from, if the export originated in a chat, e.g. "claude_chat_01HX...".

    - `claude_file_id: optional string or null`

      The exported file, e.g. "claude_file_01HX...", if the file has a stored file record; files that exist only inside a session have no file ID.

    - `created_at: optional string`

      When this activity occurred.

      format: date-time

    - `destination_confirmed: optional boolean or null`

      Whether the destination confirmed that it received the whole file. False means the destination did not confirm receipt of the whole file; some or all of it was sent, and the destination may have kept it. Set when export_destination is connector.

    - `destination_origin: optional string or null`

      Scheme, host and port of the storage the file was sent to, e.g. "https://upload.example.com"; the path and query are never included. If the host could contain a key or token, it is replaced by the connector's listed upload host that it matched, e.g. "*.example.com", or by "credential-redacted.invalid" when that listed host could contain one too; the scheme and port are kept. Set when export_destination is connector, unless the organization has a customer-managed key.

    - `file_sha256: optional string or null`

      SHA-256 digest (lowercase hex) of the exported file's bytes, so an auditor can match the event to a copy of the file; the file itself is never recorded. Set when export_destination is connector, unless the organization has a customer-managed key.

    - `mcp_server_id: optional string or null`

      Tagged ID of the connector (MCP server) the file was sent to, e.g. "mcpsrv_01Ab...". Set when export_destination is connector.

    - `organization_id: optional string or null`

      Organization ID this activity is associated with

    - `organization_uuid: optional string or null`

      Organization UUID where the activity occurred. Null when the activity is not tied to an organization (for example, login and logout events or calls to the Compliance API).

    - `size_bytes: optional number or null`

      Size of the exported file in bytes. Set when export_destination is connector.

    - `filename: string`

      **Deprecated**

      No longer populated. Where `claude_file_id` is present, resolve the name via the Compliance API files endpoint; sandbox and desktop exports carry no file id.

  - `ClaudeFileImported object`

    Claude downloaded a file, or part of one, from a connector.

    - `type: optional "claude_file_imported"`

      default: claude_file_imported

    - `actor: APIActor or UserActor or UnauthenticatedUserActor or 9 more`

      - `APIActor object`

        - `type: optional "api_actor"`

          default: api_actor

        - `api_key_id: string`

        - `ip_address: string`

        - `user_agent: string`

      - `UserActor object`

        - `type: optional "user_actor"`

          default: user_actor

        - `email_address: string`

          format: email

        - `ip_address: string`

        - `user_agent: string`

        - `user_id: string`

      - `UnauthenticatedUserActor object`

        - `type: optional "unauthenticated_user_actor"`

          default: unauthenticated_user_actor

        - `ip_address: string`

        - `user_agent: string`

        - `unauthenticated_email_address: optional string or null`

          format: email

      - `AnthropicActor object`

        - `type: optional "anthropic_actor"`

          default: anthropic_actor

        - `email_address: optional string or null`

          format: email

      - `SystemActor object`

        Automated background processing performed by Anthropic systems, acting
        without a user or customer credential.

        - `type: optional "system_actor"`

          default: system_actor

        - `service: optional string or null`

          Name of the automated process that performed the action, when known.

      - `AgentActor object`

        An agent acting under its own identity rather than a user's.

        - `type: optional "agent_actor"`

          default: agent_actor

        - `agent_id: string`

          The agent's ID, such as "cagt_01HX...".

      - `AdminAPIKeyActor object`

        - `type: optional "admin_api_key_actor"`

          default: admin_api_key_actor

        - `admin_api_key_id: string`

        - `ip_address: string`

        - `user_agent: string`

      - `ServiceAccountActor object`

        - `type: optional "service_account_actor"`

          default: service_account_actor

        - `ip_address: string`

        - `service_account_id: string`

        - `user_agent: string`

      - `ScimDirectorySyncActor object`

        - `type: optional "scim_directory_sync_actor"`

          default: scim_directory_sync_actor

        - `directory_id: string`

        - `workos_event_id: string`

        - `idp_connection_type: optional string or null`

      - `FederatedIdentityActor object`

        A federated external workload authenticated via a verified OIDC token.

        Carries the verified issuer, subject, and audience claims from the
        presented JWT.

        - `type: optional "federated_identity_actor"`

          default: federated_identity_actor

        - `issuer: string`

        - `subject: string`

        - `audience: optional array of string`

        - `ip_address: optional string or null`

        - `user_agent: optional string or null`

      - `FederatedActor object`

        An external identity asserted by a trusted provider — a cloud-provider
        gateway or a customer-registered federation issuer — acting without an
        Anthropic-provisioned account or service account.

        - `type: optional "federated_actor"`

          default: federated_actor

        - `provider: Aws or Azure or Gcp or Oidc`

          - `Aws object`

            Asserting party: the AWS account the organization is bound to.

            - `type: optional "aws"`

              default: aws

            - `account_id: string`

            - `signed_principal: string`

              The AWS-signed ARN of the IAM principal that requested the token.

          - `Azure object`

            Asserting party: the Azure subscription the organization is bound to.

            - `type: optional "azure"`

              default: azure

            - `subscription_id: string`

          - `Gcp object`

            Asserting party: the GCP project the organization is bound to.

            - `type: optional "gcp"`

              default: gcp

            - `project_number: string`

          - `Oidc object`

            Asserting party: a customer-registered OIDC federation issuer.

            - `type: optional "oidc"`

              default: oidc

            - `issuer: optional string or null`

              The federation issuer's URL. Null when the presented credential failed verification.

        - `ip_address: optional string or null`

        - `subject: optional string or null`

          The provider's verified identifier for the caller; its form depends on the provider.

        - `user_agent: optional string or null`

      - `AttestedDeviceActor object`

        An attested mobile device authenticated via Apple App Attest.

        - `type: optional "attested_device_actor"`

          default: attested_device_actor

        - `external_client_id: string`

        - `kid_hash: string`

        - `ip_address: optional string or null`

        - `user_agent: optional string or null`

    - `mcp_server_id: string`

      ID of the connector (MCP server) that the file came from, e.g. "mcpsrv_01Ab...".

    - `size_bytes: number`

      Size of the whole file in bytes.

    - `id: optional string`

      Unique identifier for the activity e.g. 'activity_abcd1234'

    - `claude_chat_id: optional string or null`

      ID of the chat that the file was downloaded for, e.g. "claude_chat_01HX...". Null if it wasn't downloaded for a chat, or if the chat is incognito or couldn't be confirmed.

    - `created_at: optional string`

      When this activity occurred.

      format: date-time

    - `file_sha256: optional string or null`

      SHA-256 digest of the file's contents, in lowercase hex. Null if the file was downloaded in parts, if the download didn't finish, or if the organization has a customer-managed key.

    - `organization_id: optional string or null`

      Organization ID this activity is associated with

    - `organization_uuid: optional string or null`

      Organization UUID where the activity occurred. Null when the activity is not tied to an organization (for example, login and logout events or calls to the Compliance API).

    - `source_origin: optional string or null`

      Scheme, host and port that the file came from, e.g. "https://files.example.com", without the path and query. A host that could contain a key or token appears as its match in the connector's host list, e.g. "*.example.com", or as "credential-redacted.invalid". Null if the organization has a customer-managed key.

  - `ClaudeFileTextExtracted object`

    Text was extracted from a file that a user added, and the file had a Microsoft Purview sensitivity label.

    - `type: optional "claude_file_text_extracted"`

      default: claude_file_text_extracted

    - `actor: APIActor or UserActor or UnauthenticatedUserActor or 9 more`

      - `APIActor object`

        - `type: optional "api_actor"`

          default: api_actor

        - `api_key_id: string`

        - `ip_address: string`

        - `user_agent: string`

      - `UserActor object`

        - `type: optional "user_actor"`

          default: user_actor

        - `email_address: string`

          format: email

        - `ip_address: string`

        - `user_agent: string`

        - `user_id: string`

      - `UnauthenticatedUserActor object`

        - `type: optional "unauthenticated_user_actor"`

          default: unauthenticated_user_actor

        - `ip_address: string`

        - `user_agent: string`

        - `unauthenticated_email_address: optional string or null`

          format: email

      - `AnthropicActor object`

        - `type: optional "anthropic_actor"`

          default: anthropic_actor

        - `email_address: optional string or null`

          format: email

      - `SystemActor object`

        Automated background processing performed by Anthropic systems, acting
        without a user or customer credential.

        - `type: optional "system_actor"`

          default: system_actor

        - `service: optional string or null`

          Name of the automated process that performed the action, when known.

      - `AgentActor object`

        An agent acting under its own identity rather than a user's.

        - `type: optional "agent_actor"`

          default: agent_actor

        - `agent_id: string`

          The agent's ID, such as "cagt_01HX...".

      - `AdminAPIKeyActor object`

        - `type: optional "admin_api_key_actor"`

          default: admin_api_key_actor

        - `admin_api_key_id: string`

        - `ip_address: string`

        - `user_agent: string`

      - `ServiceAccountActor object`

        - `type: optional "service_account_actor"`

          default: service_account_actor

        - `ip_address: string`

        - `service_account_id: string`

        - `user_agent: string`

      - `ScimDirectorySyncActor object`

        - `type: optional "scim_directory_sync_actor"`

          default: scim_directory_sync_actor

        - `directory_id: string`

        - `workos_event_id: string`

        - `idp_connection_type: optional string or null`

      - `FederatedIdentityActor object`

        A federated external workload authenticated via a verified OIDC token.

        Carries the verified issuer, subject, and audience claims from the
        presented JWT.

        - `type: optional "federated_identity_actor"`

          default: federated_identity_actor

        - `issuer: string`

        - `subject: string`

        - `audience: optional array of string`

        - `ip_address: optional string or null`

        - `user_agent: optional string or null`

      - `FederatedActor object`

        An external identity asserted by a trusted provider — a cloud-provider
        gateway or a customer-registered federation issuer — acting without an
        Anthropic-provisioned account or service account.

        - `type: optional "federated_actor"`

          default: federated_actor

        - `provider: Aws or Azure or Gcp or Oidc`

          - `Aws object`

            Asserting party: the AWS account the organization is bound to.

            - `type: optional "aws"`

              default: aws

            - `account_id: string`

            - `signed_principal: string`

              The AWS-signed ARN of the IAM principal that requested the token.

          - `Azure object`

            Asserting party: the Azure subscription the organization is bound to.

            - `type: optional "azure"`

              default: azure

            - `subscription_id: string`

          - `Gcp object`

            Asserting party: the GCP project the organization is bound to.

            - `type: optional "gcp"`

              default: gcp

            - `project_number: string`

          - `Oidc object`

            Asserting party: a customer-registered OIDC federation issuer.

            - `type: optional "oidc"`

              default: oidc

            - `issuer: optional string or null`

              The federation issuer's URL. Null when the presented credential failed verification.

        - `ip_address: optional string or null`

        - `subject: optional string or null`

          The provider's verified identifier for the caller; its form depends on the provider.

        - `user_agent: optional string or null`

      - `AttestedDeviceActor object`

        An attested mobile device authenticated via Apple App Attest.

        - `type: optional "attested_device_actor"`

          default: attested_device_actor

        - `external_client_id: string`

        - `kid_hash: string`

        - `ip_address: optional string or null`

        - `user_agent: optional string or null`

    - `purview_sensitivity_labels: Found or NotApplicable or Unreadable or NotChecked`

      The Microsoft Purview sensitivity labels that the file had when its text was extracted. The original file is not kept, so the record names no file. No record does not mean no label, as the labels of some files are not read. A file that is also uploaded has a separate upload record. The values come from unsigned text inside the file, so they are a signal to alert on and not proof of how the file is classified.

      - `Found object`

        The file's labels were read. If `labels` is empty, every place where a file of this type can store a label was read, and the file has no label other than ones marked disabled or removed.

        - `type: optional "found"`

          default: found

        - `labels: optional array of object`

          The labels that the file applies, in no particular order: at most 16, and no two with the same `label_id` and `entra_tenant_id`. If there is at least one, others may exist, because part of the file could not be read, the file names more than 16, or an ID in it is not a GUID.

          - `label_id: string`

            ID of the label in Microsoft Purview, a lowercase GUID.

          - `entra_tenant_id: optional string or null`

            Directory (tenant) ID of the Microsoft Entra tenant that the label belongs to, a lowercase GUID. Null or absent when the file does not name exactly one tenant for the label, or names something that is not a GUID.

          - `has_protection: optional boolean or null`

            Whether the file says that the label encrypts it. Null or absent when the file does not say.

          - `label_name: optional string or null`

            The name that the file gives the label, at most 256 characters. Returned only in file metadata and on the files of chat messages, not in the Activity Feed. It can differ from the label's display name in Microsoft Purview, so use `label_id` to look that up. Null or absent when no name was recorded, for example because the file stores no usable name or was uploaded before Anthropic began recording names.

          - `set_at: optional string or null`

            When the file says the label was applied, in UTC and whole seconds. Null or absent when it gives no time that can be read.

            format: date-time

      - `NotApplicable object`

        Labels are not read from files of this type, whether or not such a file could hold one.

        - `type: optional "not_applicable"`

          default: not_applicable

      - `Unreadable object`

        No label could be read because of the file itself, for example because it is damaged or in an older Office format such as .doc.

        - `type: optional "unreadable"`

          default: unreadable

      - `NotChecked object`

        The read was not made or not completed for a reason that has nothing to do with the file's content, such as a timeout.

        - `type: optional "not_checked"`

          default: not_checked

    - `id: optional string`

      Unique identifier for the activity e.g. 'activity_abcd1234'

    - `created_at: optional string`

      When this activity occurred.

      format: date-time

    - `organization_id: optional string or null`

      Organization ID this activity is associated with

    - `organization_uuid: optional string or null`

      Organization UUID where the activity occurred. Null when the activity is not tied to an organization (for example, login and logout events or calls to the Compliance API).

  - `ClaudeFileViewed object`

    A user viewed a file in Claude.ai.

    - `type: optional "claude_file_viewed"`

      default: claude_file_viewed

    - `actor: APIActor or UserActor or UnauthenticatedUserActor or 9 more`

      - `APIActor object`

        - `type: optional "api_actor"`

          default: api_actor

        - `api_key_id: string`

        - `ip_address: string`

        - `user_agent: string`

      - `UserActor object`

        - `type: optional "user_actor"`

          default: user_actor

        - `email_address: string`

          format: email

        - `ip_address: string`

        - `user_agent: string`

        - `user_id: string`

      - `UnauthenticatedUserActor object`

        - `type: optional "unauthenticated_user_actor"`

          default: unauthenticated_user_actor

        - `ip_address: string`

        - `user_agent: string`

        - `unauthenticated_email_address: optional string or null`

          format: email

      - `AnthropicActor object`

        - `type: optional "anthropic_actor"`

          default: anthropic_actor

        - `email_address: optional string or null`

          format: email

      - `SystemActor object`

        Automated background processing performed by Anthropic systems, acting
        without a user or customer credential.

        - `type: optional "system_actor"`

          default: system_actor

        - `service: optional string or null`

          Name of the automated process that performed the action, when known.

      - `AgentActor object`

        An agent acting under its own identity rather than a user's.

        - `type: optional "agent_actor"`

          default: agent_actor

        - `agent_id: string`

          The agent's ID, such as "cagt_01HX...".

      - `AdminAPIKeyActor object`

        - `type: optional "admin_api_key_actor"`

          default: admin_api_key_actor

        - `admin_api_key_id: string`

        - `ip_address: string`

        - `user_agent: string`

      - `ServiceAccountActor object`

        - `type: optional "service_account_actor"`

          default: service_account_actor

        - `ip_address: string`

        - `service_account_id: string`

        - `user_agent: string`

      - `ScimDirectorySyncActor object`

        - `type: optional "scim_directory_sync_actor"`

          default: scim_directory_sync_actor

        - `directory_id: string`

        - `workos_event_id: string`

        - `idp_connection_type: optional string or null`

      - `FederatedIdentityActor object`

        A federated external workload authenticated via a verified OIDC token.

        Carries the verified issuer, subject, and audience claims from the
        presented JWT.

        - `type: optional "federated_identity_actor"`

          default: federated_identity_actor

        - `issuer: string`

        - `subject: string`

        - `audience: optional array of string`

        - `ip_address: optional string or null`

        - `user_agent: optional string or null`

      - `FederatedActor object`

        An external identity asserted by a trusted provider — a cloud-provider
        gateway or a customer-registered federation issuer — acting without an
        Anthropic-provisioned account or service account.

        - `type: optional "federated_actor"`

          default: federated_actor

        - `provider: Aws or Azure or Gcp or Oidc`

          - `Aws object`

            Asserting party: the AWS account the organization is bound to.

            - `type: optional "aws"`

              default: aws

            - `account_id: string`

            - `signed_principal: string`

              The AWS-signed ARN of the IAM principal that requested the token.

          - `Azure object`

            Asserting party: the Azure subscription the organization is bound to.

            - `type: optional "azure"`

              default: azure

            - `subscription_id: string`

          - `Gcp object`

            Asserting party: the GCP project the organization is bound to.

            - `type: optional "gcp"`

              default: gcp

            - `project_number: string`

          - `Oidc object`

            Asserting party: a customer-registered OIDC federation issuer.

            - `type: optional "oidc"`

              default: oidc

            - `issuer: optional string or null`

              The federation issuer's URL. Null when the presented credential failed verification.

        - `ip_address: optional string or null`

        - `subject: optional string or null`

          The provider's verified identifier for the caller; its form depends on the provider.

        - `user_agent: optional string or null`

      - `AttestedDeviceActor object`

        An attested mobile device authenticated via Apple App Attest.

        - `type: optional "attested_device_actor"`

          default: attested_device_actor

        - `external_client_id: string`

        - `kid_hash: string`

        - `ip_address: optional string or null`

        - `user_agent: optional string or null`

    - `claude_file_id: string`

      The file that was viewed, e.g. "claude_file_01HX...".

    - `id: optional string`

      Unique identifier for the activity e.g. 'activity_abcd1234'

    - `claude_artifact_id: optional string or null`

      The artifact the file was accessed through, if any, e.g. "claude_artifact_01HX...".

    - `claude_project_id: optional string or null`

      The project the file was accessed through, if any, e.g. "claude_proj_01HX...".

    - `created_at: optional string`

      When this activity occurred.

      format: date-time

    - `organization_id: optional string or null`

      Organization ID this activity is associated with

    - `organization_uuid: optional string or null`

      Organization UUID where the activity occurred. Null when the activity is not tied to an organization (for example, login and logout events or calls to the Compliance API).

    - `filename: optional string or null`

      **Deprecated**

      Deprecated — DO NOT USE. Always empty; the file's display name is intentionally omitted.

  - `ClaudeInsightsAttributionSettingUpdated object`

    An organization admin set the organization's setting that allows Smart Reports to be opened in the rendering that attributes findings to individual, identified members (off: no member can open that rendering). Every write is recorded, so the two values are equal when the setting was written with the value it already had.

    - `type: optional "claude_insights_attribution_setting_updated"`

      default: claude_insights_attribution_setting_updated

    - `actor: APIActor or UserActor or UnauthenticatedUserActor or 9 more`

      - `APIActor object`

        - `type: optional "api_actor"`

          default: api_actor

        - `api_key_id: string`

        - `ip_address: string`

        - `user_agent: string`

      - `UserActor object`

        - `type: optional "user_actor"`

          default: user_actor

        - `email_address: string`

          format: email

        - `ip_address: string`

        - `user_agent: string`

        - `user_id: string`

      - `UnauthenticatedUserActor object`

        - `type: optional "unauthenticated_user_actor"`

          default: unauthenticated_user_actor

        - `ip_address: string`

        - `user_agent: string`

        - `unauthenticated_email_address: optional string or null`

          format: email

      - `AnthropicActor object`

        - `type: optional "anthropic_actor"`

          default: anthropic_actor

        - `email_address: optional string or null`

          format: email

      - `SystemActor object`

        Automated background processing performed by Anthropic systems, acting
        without a user or customer credential.

        - `type: optional "system_actor"`

          default: system_actor

        - `service: optional string or null`

          Name of the automated process that performed the action, when known.

      - `AgentActor object`

        An agent acting under its own identity rather than a user's.

        - `type: optional "agent_actor"`

          default: agent_actor

        - `agent_id: string`

          The agent's ID, such as "cagt_01HX...".

      - `AdminAPIKeyActor object`

        - `type: optional "admin_api_key_actor"`

          default: admin_api_key_actor

        - `admin_api_key_id: string`

        - `ip_address: string`

        - `user_agent: string`

      - `ServiceAccountActor object`

        - `type: optional "service_account_actor"`

          default: service_account_actor

        - `ip_address: string`

        - `service_account_id: string`

        - `user_agent: string`

      - `ScimDirectorySyncActor object`

        - `type: optional "scim_directory_sync_actor"`

          default: scim_directory_sync_actor

        - `directory_id: string`

        - `workos_event_id: string`

        - `idp_connection_type: optional string or null`

      - `FederatedIdentityActor object`

        A federated external workload authenticated via a verified OIDC token.

        Carries the verified issuer, subject, and audience claims from the
        presented JWT.

        - `type: optional "federated_identity_actor"`

          default: federated_identity_actor

        - `issuer: string`

        - `subject: string`

        - `audience: optional array of string`

        - `ip_address: optional string or null`

        - `user_agent: optional string or null`

      - `FederatedActor object`

        An external identity asserted by a trusted provider — a cloud-provider
        gateway or a customer-registered federation issuer — acting without an
        Anthropic-provisioned account or service account.

        - `type: optional "federated_actor"`

          default: federated_actor

        - `provider: Aws or Azure or Gcp or Oidc`

          - `Aws object`

            Asserting party: the AWS account the organization is bound to.

            - `type: optional "aws"`

              default: aws

            - `account_id: string`

            - `signed_principal: string`

              The AWS-signed ARN of the IAM principal that requested the token.

          - `Azure object`

            Asserting party: the Azure subscription the organization is bound to.

            - `type: optional "azure"`

              default: azure

            - `subscription_id: string`

          - `Gcp object`

            Asserting party: the GCP project the organization is bound to.

            - `type: optional "gcp"`

              default: gcp

            - `project_number: string`

          - `Oidc object`

            Asserting party: a customer-registered OIDC federation issuer.

            - `type: optional "oidc"`

              default: oidc

            - `issuer: optional string or null`

              The federation issuer's URL. Null when the presented credential failed verification.

        - `ip_address: optional string or null`

        - `subject: optional string or null`

          The provider's verified identifier for the caller; its form depends on the provider.

        - `user_agent: optional string or null`

      - `AttestedDeviceActor object`

        An attested mobile device authenticated via Apple App Attest.

        - `type: optional "attested_device_actor"`

          default: attested_device_actor

        - `external_client_id: string`

        - `kid_hash: string`

        - `ip_address: optional string or null`

        - `user_agent: optional string or null`

    - `id: optional string`

      Unique identifier for the activity e.g. 'activity_abcd1234'

    - `created_at: optional string`

      When this activity occurred.

      format: date-time

    - `current_value: optional boolean or null`

      Setting value immediately after this write

    - `organization_id: optional string or null`

      Organization ID this activity is associated with

    - `organization_uuid: optional string or null`

      Organization UUID where the activity occurred. Null when the activity is not tied to an organization (for example, login and logout events or calls to the Compliance API).

    - `previous_value: optional boolean or null`

      Setting value immediately before this write

  - `ClaudeInsightsReportArchived object`

    A Smart Report was archived, hiding it from the organization's default report list, by an organization admin or by the delegate who ran it (a member the organization allowed to run reports on a limited scope).

    - `type: optional "claude_insights_report_archived"`

      default: claude_insights_report_archived

    - `actor: APIActor or UserActor or UnauthenticatedUserActor or 9 more`

      - `APIActor object`

        - `type: optional "api_actor"`

          default: api_actor

        - `api_key_id: string`

        - `ip_address: string`

        - `user_agent: string`

      - `UserActor object`

        - `type: optional "user_actor"`

          default: user_actor

        - `email_address: string`

          format: email

        - `ip_address: string`

        - `user_agent: string`

        - `user_id: string`

      - `UnauthenticatedUserActor object`

        - `type: optional "unauthenticated_user_actor"`

          default: unauthenticated_user_actor

        - `ip_address: string`

        - `user_agent: string`

        - `unauthenticated_email_address: optional string or null`

          format: email

      - `AnthropicActor object`

        - `type: optional "anthropic_actor"`

          default: anthropic_actor

        - `email_address: optional string or null`

          format: email

      - `SystemActor object`

        Automated background processing performed by Anthropic systems, acting
        without a user or customer credential.

        - `type: optional "system_actor"`

          default: system_actor

        - `service: optional string or null`

          Name of the automated process that performed the action, when known.

      - `AgentActor object`

        An agent acting under its own identity rather than a user's.

        - `type: optional "agent_actor"`

          default: agent_actor

        - `agent_id: string`

          The agent's ID, such as "cagt_01HX...".

      - `AdminAPIKeyActor object`

        - `type: optional "admin_api_key_actor"`

          default: admin_api_key_actor

        - `admin_api_key_id: string`

        - `ip_address: string`

        - `user_agent: string`

      - `ServiceAccountActor object`

        - `type: optional "service_account_actor"`

          default: service_account_actor

        - `ip_address: string`

        - `service_account_id: string`

        - `user_agent: string`

      - `ScimDirectorySyncActor object`

        - `type: optional "scim_directory_sync_actor"`

          default: scim_directory_sync_actor

        - `directory_id: string`

        - `workos_event_id: string`

        - `idp_connection_type: optional string or null`

      - `FederatedIdentityActor object`

        A federated external workload authenticated via a verified OIDC token.

        Carries the verified issuer, subject, and audience claims from the
        presented JWT.

        - `type: optional "federated_identity_actor"`

          default: federated_identity_actor

        - `issuer: string`

        - `subject: string`

        - `audience: optional array of string`

        - `ip_address: optional string or null`

        - `user_agent: optional string or null`

      - `FederatedActor object`

        An external identity asserted by a trusted provider — a cloud-provider
        gateway or a customer-registered federation issuer — acting without an
        Anthropic-provisioned account or service account.

        - `type: optional "federated_actor"`

          default: federated_actor

        - `provider: Aws or Azure or Gcp or Oidc`

          - `Aws object`

            Asserting party: the AWS account the organization is bound to.

            - `type: optional "aws"`

              default: aws

            - `account_id: string`

            - `signed_principal: string`

              The AWS-signed ARN of the IAM principal that requested the token.

          - `Azure object`

            Asserting party: the Azure subscription the organization is bound to.

            - `type: optional "azure"`

              default: azure

            - `subscription_id: string`

          - `Gcp object`

            Asserting party: the GCP project the organization is bound to.

            - `type: optional "gcp"`

              default: gcp

            - `project_number: string`

          - `Oidc object`

            Asserting party: a customer-registered OIDC federation issuer.

            - `type: optional "oidc"`

              default: oidc

            - `issuer: optional string or null`

              The federation issuer's URL. Null when the presented credential failed verification.

        - `ip_address: optional string or null`

        - `subject: optional string or null`

          The provider's verified identifier for the caller; its form depends on the provider.

        - `user_agent: optional string or null`

      - `AttestedDeviceActor object`

        An attested mobile device authenticated via Apple App Attest.

        - `type: optional "attested_device_actor"`

          default: attested_device_actor

        - `external_client_id: string`

        - `kid_hash: string`

        - `ip_address: optional string or null`

        - `user_agent: optional string or null`

    - `report_id: string`

      The report that was archived, e.g. "insr_01HX...".

    - `id: optional string`

      Unique identifier for the activity e.g. 'activity_abcd1234'

    - `created_at: optional string`

      When this activity occurred.

      format: date-time

    - `organization_id: optional string or null`

      Organization ID this activity is associated with

    - `organization_uuid: optional string or null`

      Organization UUID where the activity occurred. Null when the activity is not tied to an organization (for example, login and logout events or calls to the Compliance API).

  - `ClaudeInsightsReportAttributionViewed object`

    A Smart Report was viewed or downloaded with its usage findings attributed to individual, identified members of the organization (rather than in the default rendering, which identifies no member), one session it lists was inspected from that attributed rendering, or an organization admin was shown which members one of its recommendations suggests.

    - `type: optional "claude_insights_report_attribution_viewed"`

      default: claude_insights_report_attribution_viewed

    - `actor: APIActor or UserActor or UnauthenticatedUserActor or 9 more`

      - `APIActor object`

        - `type: optional "api_actor"`

          default: api_actor

        - `api_key_id: string`

        - `ip_address: string`

        - `user_agent: string`

      - `UserActor object`

        - `type: optional "user_actor"`

          default: user_actor

        - `email_address: string`

          format: email

        - `ip_address: string`

        - `user_agent: string`

        - `user_id: string`

      - `UnauthenticatedUserActor object`

        - `type: optional "unauthenticated_user_actor"`

          default: unauthenticated_user_actor

        - `ip_address: string`

        - `user_agent: string`

        - `unauthenticated_email_address: optional string or null`

          format: email

      - `AnthropicActor object`

        - `type: optional "anthropic_actor"`

          default: anthropic_actor

        - `email_address: optional string or null`

          format: email

      - `SystemActor object`

        Automated background processing performed by Anthropic systems, acting
        without a user or customer credential.

        - `type: optional "system_actor"`

          default: system_actor

        - `service: optional string or null`

          Name of the automated process that performed the action, when known.

      - `AgentActor object`

        An agent acting under its own identity rather than a user's.

        - `type: optional "agent_actor"`

          default: agent_actor

        - `agent_id: string`

          The agent's ID, such as "cagt_01HX...".

      - `AdminAPIKeyActor object`

        - `type: optional "admin_api_key_actor"`

          default: admin_api_key_actor

        - `admin_api_key_id: string`

        - `ip_address: string`

        - `user_agent: string`

      - `ServiceAccountActor object`

        - `type: optional "service_account_actor"`

          default: service_account_actor

        - `ip_address: string`

        - `service_account_id: string`

        - `user_agent: string`

      - `ScimDirectorySyncActor object`

        - `type: optional "scim_directory_sync_actor"`

          default: scim_directory_sync_actor

        - `directory_id: string`

        - `workos_event_id: string`

        - `idp_connection_type: optional string or null`

      - `FederatedIdentityActor object`

        A federated external workload authenticated via a verified OIDC token.

        Carries the verified issuer, subject, and audience claims from the
        presented JWT.

        - `type: optional "federated_identity_actor"`

          default: federated_identity_actor

        - `issuer: string`

        - `subject: string`

        - `audience: optional array of string`

        - `ip_address: optional string or null`

        - `user_agent: optional string or null`

      - `FederatedActor object`

        An external identity asserted by a trusted provider — a cloud-provider
        gateway or a customer-registered federation issuer — acting without an
        Anthropic-provisioned account or service account.

        - `type: optional "federated_actor"`

          default: federated_actor

        - `provider: Aws or Azure or Gcp or Oidc`

          - `Aws object`

            Asserting party: the AWS account the organization is bound to.

            - `type: optional "aws"`

              default: aws

            - `account_id: string`

            - `signed_principal: string`

              The AWS-signed ARN of the IAM principal that requested the token.

          - `Azure object`

            Asserting party: the Azure subscription the organization is bound to.

            - `type: optional "azure"`

              default: azure

            - `subscription_id: string`

          - `Gcp object`

            Asserting party: the GCP project the organization is bound to.

            - `type: optional "gcp"`

              default: gcp

            - `project_number: string`

          - `Oidc object`

            Asserting party: a customer-registered OIDC federation issuer.

            - `type: optional "oidc"`

              default: oidc

            - `issuer: optional string or null`

              The federation issuer's URL. Null when the presented credential failed verification.

        - `ip_address: optional string or null`

        - `subject: optional string or null`

          The provider's verified identifier for the caller; its form depends on the provider.

        - `user_agent: optional string or null`

      - `AttestedDeviceActor object`

        An attested mobile device authenticated via Apple App Attest.

        - `type: optional "attested_device_actor"`

          default: attested_device_actor

        - `external_client_id: string`

        - `kid_hash: string`

        - `ip_address: optional string or null`

        - `user_agent: optional string or null`

    - `report_id: string`

      The report that was viewed with attribution, e.g. "insr_01HX...".

    - `id: optional string`

      Unique identifier for the activity e.g. 'activity_abcd1234'

    - `admission_arm: optional "admin" or "delegate" or "share_recipient" or "unspecified" or null`

      How the member who viewed the attributed rendering was admitted: an organization admin, a delegate (a member allowed to run reports on a limited scope), or a member the report was shared with. Not set on events recorded before this field existed.

      - `"admin"`

      - `"delegate"`

      - `"share_recipient"`

      - `"unspecified"`

    - `created_at: optional string`

      When this activity occurred.

      format: date-time

    - `organization_id: optional string or null`

      Organization ID this activity is associated with

    - `organization_uuid: optional string or null`

      Organization UUID where the activity occurred. Null when the activity is not tied to an organization (for example, login and logout events or calls to the Compliance API).

  - `ClaudeInsightsReportDeleted object`

    An archived Smart Report was permanently deleted, by an organization admin or by the delegate who ran it (a member the organization allowed to run reports on a limited scope): its document was removed; purge_confirmed says whether it was also removed from the organization's report list.

    - `type: optional "claude_insights_report_deleted"`

      default: claude_insights_report_deleted

    - `actor: APIActor or UserActor or UnauthenticatedUserActor or 9 more`

      - `APIActor object`

        - `type: optional "api_actor"`

          default: api_actor

        - `api_key_id: string`

        - `ip_address: string`

        - `user_agent: string`

      - `UserActor object`

        - `type: optional "user_actor"`

          default: user_actor

        - `email_address: string`

          format: email

        - `ip_address: string`

        - `user_agent: string`

        - `user_id: string`

      - `UnauthenticatedUserActor object`

        - `type: optional "unauthenticated_user_actor"`

          default: unauthenticated_user_actor

        - `ip_address: string`

        - `user_agent: string`

        - `unauthenticated_email_address: optional string or null`

          format: email

      - `AnthropicActor object`

        - `type: optional "anthropic_actor"`

          default: anthropic_actor

        - `email_address: optional string or null`

          format: email

      - `SystemActor object`

        Automated background processing performed by Anthropic systems, acting
        without a user or customer credential.

        - `type: optional "system_actor"`

          default: system_actor

        - `service: optional string or null`

          Name of the automated process that performed the action, when known.

      - `AgentActor object`

        An agent acting under its own identity rather than a user's.

        - `type: optional "agent_actor"`

          default: agent_actor

        - `agent_id: string`

          The agent's ID, such as "cagt_01HX...".

      - `AdminAPIKeyActor object`

        - `type: optional "admin_api_key_actor"`

          default: admin_api_key_actor

        - `admin_api_key_id: string`

        - `ip_address: string`

        - `user_agent: string`

      - `ServiceAccountActor object`

        - `type: optional "service_account_actor"`

          default: service_account_actor

        - `ip_address: string`

        - `service_account_id: string`

        - `user_agent: string`

      - `ScimDirectorySyncActor object`

        - `type: optional "scim_directory_sync_actor"`

          default: scim_directory_sync_actor

        - `directory_id: string`

        - `workos_event_id: string`

        - `idp_connection_type: optional string or null`

      - `FederatedIdentityActor object`

        A federated external workload authenticated via a verified OIDC token.

        Carries the verified issuer, subject, and audience claims from the
        presented JWT.

        - `type: optional "federated_identity_actor"`

          default: federated_identity_actor

        - `issuer: string`

        - `subject: string`

        - `audience: optional array of string`

        - `ip_address: optional string or null`

        - `user_agent: optional string or null`

      - `FederatedActor object`

        An external identity asserted by a trusted provider — a cloud-provider
        gateway or a customer-registered federation issuer — acting without an
        Anthropic-provisioned account or service account.

        - `type: optional "federated_actor"`

          default: federated_actor

        - `provider: Aws or Azure or Gcp or Oidc`

          - `Aws object`

            Asserting party: the AWS account the organization is bound to.

            - `type: optional "aws"`

              default: aws

            - `account_id: string`

            - `signed_principal: string`

              The AWS-signed ARN of the IAM principal that requested the token.

          - `Azure object`

            Asserting party: the Azure subscription the organization is bound to.

            - `type: optional "azure"`

              default: azure

            - `subscription_id: string`

          - `Gcp object`

            Asserting party: the GCP project the organization is bound to.

            - `type: optional "gcp"`

              default: gcp

            - `project_number: string`

          - `Oidc object`

            Asserting party: a customer-registered OIDC federation issuer.

            - `type: optional "oidc"`

              default: oidc

            - `issuer: optional string or null`

              The federation issuer's URL. Null when the presented credential failed verification.

        - `ip_address: optional string or null`

        - `subject: optional string or null`

          The provider's verified identifier for the caller; its form depends on the provider.

        - `user_agent: optional string or null`

      - `AttestedDeviceActor object`

        An attested mobile device authenticated via Apple App Attest.

        - `type: optional "attested_device_actor"`

          default: attested_device_actor

        - `external_client_id: string`

        - `kid_hash: string`

        - `ip_address: optional string or null`

        - `user_agent: optional string or null`

    - `report_id: string`

      The report that was deleted, e.g. "insr_01HX...".

    - `id: optional string`

      Unique identifier for the activity e.g. 'activity_abcd1234'

    - `created_at: optional string`

      When this activity occurred.

      format: date-time

    - `organization_id: optional string or null`

      Organization ID this activity is associated with

    - `organization_uuid: optional string or null`

      Organization UUID where the activity occurred. Null when the activity is not tied to an organization (for example, login and logout events or calls to the Compliance API).

    - `purge_confirmed: optional boolean or null`

      Whether the report was also removed from the organization's report list. False means the report document was removed but the report was not removed from the list (for example it was unarchived at the same time), so it may still appear there until a later delete succeeds. Not set on events recorded before this field existed.

  - `ClaudeInsightsReportFeedbackSubmitted object`

    Feedback was submitted on a Smart Report by an organization admin, by the delegate who ran it (a member the organization allowed to run reports on a limited scope), or by a member it was shared with. The event records which report was rated, not the ratings themselves or the member's written comment.

    - `type: optional "claude_insights_report_feedback_submitted"`

      default: claude_insights_report_feedback_submitted

    - `actor: APIActor or UserActor or UnauthenticatedUserActor or 9 more`

      - `APIActor object`

        - `type: optional "api_actor"`

          default: api_actor

        - `api_key_id: string`

        - `ip_address: string`

        - `user_agent: string`

      - `UserActor object`

        - `type: optional "user_actor"`

          default: user_actor

        - `email_address: string`

          format: email

        - `ip_address: string`

        - `user_agent: string`

        - `user_id: string`

      - `UnauthenticatedUserActor object`

        - `type: optional "unauthenticated_user_actor"`

          default: unauthenticated_user_actor

        - `ip_address: string`

        - `user_agent: string`

        - `unauthenticated_email_address: optional string or null`

          format: email

      - `AnthropicActor object`

        - `type: optional "anthropic_actor"`

          default: anthropic_actor

        - `email_address: optional string or null`

          format: email

      - `SystemActor object`

        Automated background processing performed by Anthropic systems, acting
        without a user or customer credential.

        - `type: optional "system_actor"`

          default: system_actor

        - `service: optional string or null`

          Name of the automated process that performed the action, when known.

      - `AgentActor object`

        An agent acting under its own identity rather than a user's.

        - `type: optional "agent_actor"`

          default: agent_actor

        - `agent_id: string`

          The agent's ID, such as "cagt_01HX...".

      - `AdminAPIKeyActor object`

        - `type: optional "admin_api_key_actor"`

          default: admin_api_key_actor

        - `admin_api_key_id: string`

        - `ip_address: string`

        - `user_agent: string`

      - `ServiceAccountActor object`

        - `type: optional "service_account_actor"`

          default: service_account_actor

        - `ip_address: string`

        - `service_account_id: string`

        - `user_agent: string`

      - `ScimDirectorySyncActor object`

        - `type: optional "scim_directory_sync_actor"`

          default: scim_directory_sync_actor

        - `directory_id: string`

        - `workos_event_id: string`

        - `idp_connection_type: optional string or null`

      - `FederatedIdentityActor object`

        A federated external workload authenticated via a verified OIDC token.

        Carries the verified issuer, subject, and audience claims from the
        presented JWT.

        - `type: optional "federated_identity_actor"`

          default: federated_identity_actor

        - `issuer: string`

        - `subject: string`

        - `audience: optional array of string`

        - `ip_address: optional string or null`

        - `user_agent: optional string or null`

      - `FederatedActor object`

        An external identity asserted by a trusted provider — a cloud-provider
        gateway or a customer-registered federation issuer — acting without an
        Anthropic-provisioned account or service account.

        - `type: optional "federated_actor"`

          default: federated_actor

        - `provider: Aws or Azure or Gcp or Oidc`

          - `Aws object`

            Asserting party: the AWS account the organization is bound to.

            - `type: optional "aws"`

              default: aws

            - `account_id: string`

            - `signed_principal: string`

              The AWS-signed ARN of the IAM principal that requested the token.

          - `Azure object`

            Asserting party: the Azure subscription the organization is bound to.

            - `type: optional "azure"`

              default: azure

            - `subscription_id: string`

          - `Gcp object`

            Asserting party: the GCP project the organization is bound to.

            - `type: optional "gcp"`

              default: gcp

            - `project_number: string`

          - `Oidc object`

            Asserting party: a customer-registered OIDC federation issuer.

            - `type: optional "oidc"`

              default: oidc

            - `issuer: optional string or null`

              The federation issuer's URL. Null when the presented credential failed verification.

        - `ip_address: optional string or null`

        - `subject: optional string or null`

          The provider's verified identifier for the caller; its form depends on the provider.

        - `user_agent: optional string or null`

      - `AttestedDeviceActor object`

        An attested mobile device authenticated via Apple App Attest.

        - `type: optional "attested_device_actor"`

          default: attested_device_actor

        - `external_client_id: string`

        - `kid_hash: string`

        - `ip_address: optional string or null`

        - `user_agent: optional string or null`

    - `report_id: string`

      The report the feedback was submitted on, e.g. "insr_01HX...".

    - `id: optional string`

      Unique identifier for the activity e.g. 'activity_abcd1234'

    - `created_at: optional string`

      When this activity occurred.

      format: date-time

    - `organization_id: optional string or null`

      Organization ID this activity is associated with

    - `organization_uuid: optional string or null`

      Organization UUID where the activity occurred. Null when the activity is not tied to an organization (for example, login and logout events or calls to the Compliance API).

  - `ClaudeInsightsReportRenamed object`

    A Smart Report was renamed, by an organization admin or by the delegate who ran it (a member the organization allowed to run reports on a limited scope).

    - `type: optional "claude_insights_report_renamed"`

      default: claude_insights_report_renamed

    - `actor: APIActor or UserActor or UnauthenticatedUserActor or 9 more`

      - `APIActor object`

        - `type: optional "api_actor"`

          default: api_actor

        - `api_key_id: string`

        - `ip_address: string`

        - `user_agent: string`

      - `UserActor object`

        - `type: optional "user_actor"`

          default: user_actor

        - `email_address: string`

          format: email

        - `ip_address: string`

        - `user_agent: string`

        - `user_id: string`

      - `UnauthenticatedUserActor object`

        - `type: optional "unauthenticated_user_actor"`

          default: unauthenticated_user_actor

        - `ip_address: string`

        - `user_agent: string`

        - `unauthenticated_email_address: optional string or null`

          format: email

      - `AnthropicActor object`

        - `type: optional "anthropic_actor"`

          default: anthropic_actor

        - `email_address: optional string or null`

          format: email

      - `SystemActor object`

        Automated background processing performed by Anthropic systems, acting
        without a user or customer credential.

        - `type: optional "system_actor"`

          default: system_actor

        - `service: optional string or null`

          Name of the automated process that performed the action, when known.

      - `AgentActor object`

        An agent acting under its own identity rather than a user's.

        - `type: optional "agent_actor"`

          default: agent_actor

        - `agent_id: string`

          The agent's ID, such as "cagt_01HX...".

      - `AdminAPIKeyActor object`

        - `type: optional "admin_api_key_actor"`

          default: admin_api_key_actor

        - `admin_api_key_id: string`

        - `ip_address: string`

        - `user_agent: string`

      - `ServiceAccountActor object`

        - `type: optional "service_account_actor"`

          default: service_account_actor

        - `ip_address: string`

        - `service_account_id: string`

        - `user_agent: string`

      - `ScimDirectorySyncActor object`

        - `type: optional "scim_directory_sync_actor"`

          default: scim_directory_sync_actor

        - `directory_id: string`

        - `workos_event_id: string`

        - `idp_connection_type: optional string or null`

      - `FederatedIdentityActor object`

        A federated external workload authenticated via a verified OIDC token.

        Carries the verified issuer, subject, and audience claims from the
        presented JWT.

        - `type: optional "federated_identity_actor"`

          default: federated_identity_actor

        - `issuer: string`

        - `subject: string`

        - `audience: optional array of string`

        - `ip_address: optional string or null`

        - `user_agent: optional string or null`

      - `FederatedActor object`

        An external identity asserted by a trusted provider — a cloud-provider
        gateway or a customer-registered federation issuer — acting without an
        Anthropic-provisioned account or service account.

        - `type: optional "federated_actor"`

          default: federated_actor

        - `provider: Aws or Azure or Gcp or Oidc`

          - `Aws object`

            Asserting party: the AWS account the organization is bound to.

            - `type: optional "aws"`

              default: aws

            - `account_id: string`

            - `signed_principal: string`

              The AWS-signed ARN of the IAM principal that requested the token.

          - `Azure object`

            Asserting party: the Azure subscription the organization is bound to.

            - `type: optional "azure"`

              default: azure

            - `subscription_id: string`

          - `Gcp object`

            Asserting party: the GCP project the organization is bound to.

            - `type: optional "gcp"`

              default: gcp

            - `project_number: string`

          - `Oidc object`

            Asserting party: a customer-registered OIDC federation issuer.

            - `type: optional "oidc"`

              default: oidc

            - `issuer: optional string or null`

              The federation issuer's URL. Null when the presented credential failed verification.

        - `ip_address: optional string or null`

        - `subject: optional string or null`

          The provider's verified identifier for the caller; its form depends on the provider.

        - `user_agent: optional string or null`

      - `AttestedDeviceActor object`

        An attested mobile device authenticated via Apple App Attest.

        - `type: optional "attested_device_actor"`

          default: attested_device_actor

        - `external_client_id: string`

        - `kid_hash: string`

        - `ip_address: optional string or null`

        - `user_agent: optional string or null`

    - `report_id: string`

      The report that was renamed, e.g. "insr_01HX...".

    - `id: optional string`

      Unique identifier for the activity e.g. 'activity_abcd1234'

    - `created_at: optional string`

      When this activity occurred.

      format: date-time

    - `organization_id: optional string or null`

      Organization ID this activity is associated with

    - `organization_uuid: optional string or null`

      Organization UUID where the activity occurred. Null when the activity is not tied to an organization (for example, login and logout events or calls to the Compliance API).

  - `ClaudeInsightsReportSharingUpdated object`

    An organization admin, or the delegate who ran the report (a member the organization allowed to run reports on a limited scope), changed who a Smart Report is shared with: the organization members who may open the report by link, and whether they may open the rendering that attributes findings to individual members.

    - `type: optional "claude_insights_report_sharing_updated"`

      default: claude_insights_report_sharing_updated

    - `actor: APIActor or UserActor or UnauthenticatedUserActor or 9 more`

      - `APIActor object`

        - `type: optional "api_actor"`

          default: api_actor

        - `api_key_id: string`

        - `ip_address: string`

        - `user_agent: string`

      - `UserActor object`

        - `type: optional "user_actor"`

          default: user_actor

        - `email_address: string`

          format: email

        - `ip_address: string`

        - `user_agent: string`

        - `user_id: string`

      - `UnauthenticatedUserActor object`

        - `type: optional "unauthenticated_user_actor"`

          default: unauthenticated_user_actor

        - `ip_address: string`

        - `user_agent: string`

        - `unauthenticated_email_address: optional string or null`

          format: email

      - `AnthropicActor object`

        - `type: optional "anthropic_actor"`

          default: anthropic_actor

        - `email_address: optional string or null`

          format: email

      - `SystemActor object`

        Automated background processing performed by Anthropic systems, acting
        without a user or customer credential.

        - `type: optional "system_actor"`

          default: system_actor

        - `service: optional string or null`

          Name of the automated process that performed the action, when known.

      - `AgentActor object`

        An agent acting under its own identity rather than a user's.

        - `type: optional "agent_actor"`

          default: agent_actor

        - `agent_id: string`

          The agent's ID, such as "cagt_01HX...".

      - `AdminAPIKeyActor object`

        - `type: optional "admin_api_key_actor"`

          default: admin_api_key_actor

        - `admin_api_key_id: string`

        - `ip_address: string`

        - `user_agent: string`

      - `ServiceAccountActor object`

        - `type: optional "service_account_actor"`

          default: service_account_actor

        - `ip_address: string`

        - `service_account_id: string`

        - `user_agent: string`

      - `ScimDirectorySyncActor object`

        - `type: optional "scim_directory_sync_actor"`

          default: scim_directory_sync_actor

        - `directory_id: string`

        - `workos_event_id: string`

        - `idp_connection_type: optional string or null`

      - `FederatedIdentityActor object`

        A federated external workload authenticated via a verified OIDC token.

        Carries the verified issuer, subject, and audience claims from the
        presented JWT.

        - `type: optional "federated_identity_actor"`

          default: federated_identity_actor

        - `issuer: string`

        - `subject: string`

        - `audience: optional array of string`

        - `ip_address: optional string or null`

        - `user_agent: optional string or null`

      - `FederatedActor object`

        An external identity asserted by a trusted provider — a cloud-provider
        gateway or a customer-registered federation issuer — acting without an
        Anthropic-provisioned account or service account.

        - `type: optional "federated_actor"`

          default: federated_actor

        - `provider: Aws or Azure or Gcp or Oidc`

          - `Aws object`

            Asserting party: the AWS account the organization is bound to.

            - `type: optional "aws"`

              default: aws

            - `account_id: string`

            - `signed_principal: string`

              The AWS-signed ARN of the IAM principal that requested the token.

          - `Azure object`

            Asserting party: the Azure subscription the organization is bound to.

            - `type: optional "azure"`

              default: azure

            - `subscription_id: string`

          - `Gcp object`

            Asserting party: the GCP project the organization is bound to.

            - `type: optional "gcp"`

              default: gcp

            - `project_number: string`

          - `Oidc object`

            Asserting party: a customer-registered OIDC federation issuer.

            - `type: optional "oidc"`

              default: oidc

            - `issuer: optional string or null`

              The federation issuer's URL. Null when the presented credential failed verification.

        - `ip_address: optional string or null`

        - `subject: optional string or null`

          The provider's verified identifier for the caller; its form depends on the provider.

        - `user_agent: optional string or null`

      - `AttestedDeviceActor object`

        An attested mobile device authenticated via Apple App Attest.

        - `type: optional "attested_device_actor"`

          default: attested_device_actor

        - `external_client_id: string`

        - `kid_hash: string`

        - `ip_address: optional string or null`

        - `user_agent: optional string or null`

    - `attributed_view_allowed: boolean`

      Whether, after the change, the members the report is shared with may open the rendering that attributes findings to individual members.

    - `report_id: string`

      The report whose sharing was changed, e.g. "insr_01HX...".

    - `id: optional string`

      Unique identifier for the activity e.g. 'activity_abcd1234'

    - `added_account_ids: optional array of string`

      The members granted access by this change, e.g. "user_01HX...".

    - `created_at: optional string`

      When this activity occurred.

      format: date-time

    - `organization_id: optional string or null`

      Organization ID this activity is associated with

    - `organization_uuid: optional string or null`

      Organization UUID where the activity occurred. Null when the activity is not tied to an organization (for example, login and logout events or calls to the Compliance API).

    - `removed_account_ids: optional array of string`

      The members whose access was removed by this change, e.g. "user_01HX...".

  - `ClaudeInsightsReportTemplateCreated object`

    An organization admin saved a new Smart Reports template that reports can be started from.

    - `type: optional "claude_insights_report_template_created"`

      default: claude_insights_report_template_created

    - `actor: APIActor or UserActor or UnauthenticatedUserActor or 9 more`

      - `APIActor object`

        - `type: optional "api_actor"`

          default: api_actor

        - `api_key_id: string`

        - `ip_address: string`

        - `user_agent: string`

      - `UserActor object`

        - `type: optional "user_actor"`

          default: user_actor

        - `email_address: string`

          format: email

        - `ip_address: string`

        - `user_agent: string`

        - `user_id: string`

      - `UnauthenticatedUserActor object`

        - `type: optional "unauthenticated_user_actor"`

          default: unauthenticated_user_actor

        - `ip_address: string`

        - `user_agent: string`

        - `unauthenticated_email_address: optional string or null`

          format: email

      - `AnthropicActor object`

        - `type: optional "anthropic_actor"`

          default: anthropic_actor

        - `email_address: optional string or null`

          format: email

      - `SystemActor object`

        Automated background processing performed by Anthropic systems, acting
        without a user or customer credential.

        - `type: optional "system_actor"`

          default: system_actor

        - `service: optional string or null`

          Name of the automated process that performed the action, when known.

      - `AgentActor object`

        An agent acting under its own identity rather than a user's.

        - `type: optional "agent_actor"`

          default: agent_actor

        - `agent_id: string`

          The agent's ID, such as "cagt_01HX...".

      - `AdminAPIKeyActor object`

        - `type: optional "admin_api_key_actor"`

          default: admin_api_key_actor

        - `admin_api_key_id: string`

        - `ip_address: string`

        - `user_agent: string`

      - `ServiceAccountActor object`

        - `type: optional "service_account_actor"`

          default: service_account_actor

        - `ip_address: string`

        - `service_account_id: string`

        - `user_agent: string`

      - `ScimDirectorySyncActor object`

        - `type: optional "scim_directory_sync_actor"`

          default: scim_directory_sync_actor

        - `directory_id: string`

        - `workos_event_id: string`

        - `idp_connection_type: optional string or null`

      - `FederatedIdentityActor object`

        A federated external workload authenticated via a verified OIDC token.

        Carries the verified issuer, subject, and audience claims from the
        presented JWT.

        - `type: optional "federated_identity_actor"`

          default: federated_identity_actor

        - `issuer: string`

        - `subject: string`

        - `audience: optional array of string`

        - `ip_address: optional string or null`

        - `user_agent: optional string or null`

      - `FederatedActor object`

        An external identity asserted by a trusted provider — a cloud-provider
        gateway or a customer-registered federation issuer — acting without an
        Anthropic-provisioned account or service account.

        - `type: optional "federated_actor"`

          default: federated_actor

        - `provider: Aws or Azure or Gcp or Oidc`

          - `Aws object`

            Asserting party: the AWS account the organization is bound to.

            - `type: optional "aws"`

              default: aws

            - `account_id: string`

            - `signed_principal: string`

              The AWS-signed ARN of the IAM principal that requested the token.

          - `Azure object`

            Asserting party: the Azure subscription the organization is bound to.

            - `type: optional "azure"`

              default: azure

            - `subscription_id: string`

          - `Gcp object`

            Asserting party: the GCP project the organization is bound to.

            - `type: optional "gcp"`

              default: gcp

            - `project_number: string`

          - `Oidc object`

            Asserting party: a customer-registered OIDC federation issuer.

            - `type: optional "oidc"`

              default: oidc

            - `issuer: optional string or null`

              The federation issuer's URL. Null when the presented credential failed verification.

        - `ip_address: optional string or null`

        - `subject: optional string or null`

          The provider's verified identifier for the caller; its form depends on the provider.

        - `user_agent: optional string or null`

      - `AttestedDeviceActor object`

        An attested mobile device authenticated via Apple App Attest.

        - `type: optional "attested_device_actor"`

          default: attested_device_actor

        - `external_client_id: string`

        - `kid_hash: string`

        - `ip_address: optional string or null`

        - `user_agent: optional string or null`

    - `template_id: string`

      The template that was created, e.g. "itpl_01HX...".

    - `id: optional string`

      Unique identifier for the activity e.g. 'activity_abcd1234'

    - `created_at: optional string`

      When this activity occurred.

      format: date-time

    - `organization_id: optional string or null`

      Organization ID this activity is associated with

    - `organization_uuid: optional string or null`

      Organization UUID where the activity occurred. Null when the activity is not tied to an organization (for example, login and logout events or calls to the Compliance API).

  - `ClaudeInsightsReportTemplateDeleted object`

    An organization admin permanently deleted one of the organization's Smart Reports templates; reports already started from it are kept.

    - `type: optional "claude_insights_report_template_deleted"`

      default: claude_insights_report_template_deleted

    - `actor: APIActor or UserActor or UnauthenticatedUserActor or 9 more`

      - `APIActor object`

        - `type: optional "api_actor"`

          default: api_actor

        - `api_key_id: string`

        - `ip_address: string`

        - `user_agent: string`

      - `UserActor object`

        - `type: optional "user_actor"`

          default: user_actor

        - `email_address: string`

          format: email

        - `ip_address: string`

        - `user_agent: string`

        - `user_id: string`

      - `UnauthenticatedUserActor object`

        - `type: optional "unauthenticated_user_actor"`

          default: unauthenticated_user_actor

        - `ip_address: string`

        - `user_agent: string`

        - `unauthenticated_email_address: optional string or null`

          format: email

      - `AnthropicActor object`

        - `type: optional "anthropic_actor"`

          default: anthropic_actor

        - `email_address: optional string or null`

          format: email

      - `SystemActor object`

        Automated background processing performed by Anthropic systems, acting
        without a user or customer credential.

        - `type: optional "system_actor"`

          default: system_actor

        - `service: optional string or null`

          Name of the automated process that performed the action, when known.

      - `AgentActor object`

        An agent acting under its own identity rather than a user's.

        - `type: optional "agent_actor"`

          default: agent_actor

        - `agent_id: string`

          The agent's ID, such as "cagt_01HX...".

      - `AdminAPIKeyActor object`

        - `type: optional "admin_api_key_actor"`

          default: admin_api_key_actor

        - `admin_api_key_id: string`

        - `ip_address: string`

        - `user_agent: string`

      - `ServiceAccountActor object`

        - `type: optional "service_account_actor"`

          default: service_account_actor

        - `ip_address: string`

        - `service_account_id: string`

        - `user_agent: string`

      - `ScimDirectorySyncActor object`

        - `type: optional "scim_directory_sync_actor"`

          default: scim_directory_sync_actor

        - `directory_id: string`

        - `workos_event_id: string`

        - `idp_connection_type: optional string or null`

      - `FederatedIdentityActor object`

        A federated external workload authenticated via a verified OIDC token.

        Carries the verified issuer, subject, and audience claims from the
        presented JWT.

        - `type: optional "federated_identity_actor"`

          default: federated_identity_actor

        - `issuer: string`

        - `subject: string`

        - `audience: optional array of string`

        - `ip_address: optional string or null`

        - `user_agent: optional string or null`

      - `FederatedActor object`

        An external identity asserted by a trusted provider — a cloud-provider
        gateway or a customer-registered federation issuer — acting without an
        Anthropic-provisioned account or service account.

        - `type: optional "federated_actor"`

          default: federated_actor

        - `provider: Aws or Azure or Gcp or Oidc`

          - `Aws object`

            Asserting party: the AWS account the organization is bound to.

            - `type: optional "aws"`

              default: aws

            - `account_id: string`

            - `signed_principal: string`

              The AWS-signed ARN of the IAM principal that requested the token.

          - `Azure object`

            Asserting party: the Azure subscription the organization is bound to.

            - `type: optional "azure"`

              default: azure

            - `subscription_id: string`

          - `Gcp object`

            Asserting party: the GCP project the organization is bound to.

            - `type: optional "gcp"`

              default: gcp

            - `project_number: string`

          - `Oidc object`

            Asserting party: a customer-registered OIDC federation issuer.

            - `type: optional "oidc"`

              default: oidc

            - `issuer: optional string or null`

              The federation issuer's URL. Null when the presented credential failed verification.

        - `ip_address: optional string or null`

        - `subject: optional string or null`

          The provider's verified identifier for the caller; its form depends on the provider.

        - `user_agent: optional string or null`

      - `AttestedDeviceActor object`

        An attested mobile device authenticated via Apple App Attest.

        - `type: optional "attested_device_actor"`

          default: attested_device_actor

        - `external_client_id: string`

        - `kid_hash: string`

        - `ip_address: optional string or null`

        - `user_agent: optional string or null`

    - `template_id: string`

      The template that was deleted, e.g. "itpl_01HX...".

    - `id: optional string`

      Unique identifier for the activity e.g. 'activity_abcd1234'

    - `created_at: optional string`

      When this activity occurred.

      format: date-time

    - `organization_id: optional string or null`

      Organization ID this activity is associated with

    - `organization_uuid: optional string or null`

      Organization UUID where the activity occurred. Null when the activity is not tied to an organization (for example, login and logout events or calls to the Compliance API).

  - `ClaudeInsightsReportTemplateUpdated object`

    An organization admin saved changes to one of the organization's Smart Reports templates.

    - `type: optional "claude_insights_report_template_updated"`

      default: claude_insights_report_template_updated

    - `actor: APIActor or UserActor or UnauthenticatedUserActor or 9 more`

      - `APIActor object`

        - `type: optional "api_actor"`

          default: api_actor

        - `api_key_id: string`

        - `ip_address: string`

        - `user_agent: string`

      - `UserActor object`

        - `type: optional "user_actor"`

          default: user_actor

        - `email_address: string`

          format: email

        - `ip_address: string`

        - `user_agent: string`

        - `user_id: string`

      - `UnauthenticatedUserActor object`

        - `type: optional "unauthenticated_user_actor"`

          default: unauthenticated_user_actor

        - `ip_address: string`

        - `user_agent: string`

        - `unauthenticated_email_address: optional string or null`

          format: email

      - `AnthropicActor object`

        - `type: optional "anthropic_actor"`

          default: anthropic_actor

        - `email_address: optional string or null`

          format: email

      - `SystemActor object`

        Automated background processing performed by Anthropic systems, acting
        without a user or customer credential.

        - `type: optional "system_actor"`

          default: system_actor

        - `service: optional string or null`

          Name of the automated process that performed the action, when known.

      - `AgentActor object`

        An agent acting under its own identity rather than a user's.

        - `type: optional "agent_actor"`

          default: agent_actor

        - `agent_id: string`

          The agent's ID, such as "cagt_01HX...".

      - `AdminAPIKeyActor object`

        - `type: optional "admin_api_key_actor"`

          default: admin_api_key_actor

        - `admin_api_key_id: string`

        - `ip_address: string`

        - `user_agent: string`

      - `ServiceAccountActor object`

        - `type: optional "service_account_actor"`

          default: service_account_actor

        - `ip_address: string`

        - `service_account_id: string`

        - `user_agent: string`

      - `ScimDirectorySyncActor object`

        - `type: optional "scim_directory_sync_actor"`

          default: scim_directory_sync_actor

        - `directory_id: string`

        - `workos_event_id: string`

        - `idp_connection_type: optional string or null`

      - `FederatedIdentityActor object`

        A federated external workload authenticated via a verified OIDC token.

        Carries the verified issuer, subject, and audience claims from the
        presented JWT.

        - `type: optional "federated_identity_actor"`

          default: federated_identity_actor

        - `issuer: string`

        - `subject: string`

        - `audience: optional array of string`

        - `ip_address: optional string or null`

        - `user_agent: optional string or null`

      - `FederatedActor object`

        An external identity asserted by a trusted provider — a cloud-provider
        gateway or a customer-registered federation issuer — acting without an
        Anthropic-provisioned account or service account.

        - `type: optional "federated_actor"`

          default: federated_actor

        - `provider: Aws or Azure or Gcp or Oidc`

          - `Aws object`

            Asserting party: the AWS account the organization is bound to.

            - `type: optional "aws"`

              default: aws

            - `account_id: string`

            - `signed_principal: string`

              The AWS-signed ARN of the IAM principal that requested the token.

          - `Azure object`

            Asserting party: the Azure subscription the organization is bound to.

            - `type: optional "azure"`

              default: azure

            - `subscription_id: string`

          - `Gcp object`

            Asserting party: the GCP project the organization is bound to.

            - `type: optional "gcp"`

              default: gcp

            - `project_number: string`

          - `Oidc object`

            Asserting party: a customer-registered OIDC federation issuer.

            - `type: optional "oidc"`

              default: oidc

            - `issuer: optional string or null`

              The federation issuer's URL. Null when the presented credential failed verification.

        - `ip_address: optional string or null`

        - `subject: optional string or null`

          The provider's verified identifier for the caller; its form depends on the provider.

        - `user_agent: optional string or null`

      - `AttestedDeviceActor object`

        An attested mobile device authenticated via Apple App Attest.

        - `type: optional "attested_device_actor"`

          default: attested_device_actor

        - `external_client_id: string`

        - `kid_hash: string`

        - `ip_address: optional string or null`

        - `user_agent: optional string or null`

    - `template_id: string`

      The template that was changed, e.g. "itpl_01HX...".

    - `version: number`

      The template's version number after this save: its first save is version 1, and each later save adds one.

    - `id: optional string`

      Unique identifier for the activity e.g. 'activity_abcd1234'

    - `created_at: optional string`

      When this activity occurred.

      format: date-time

    - `organization_id: optional string or null`

      Organization ID this activity is associated with

    - `organization_uuid: optional string or null`

      Organization UUID where the activity occurred. Null when the activity is not tied to an organization (for example, login and logout events or calls to the Compliance API).

  - `ClaudeInsightsReportTriggered object`

    A Smart Report was triggered by an organization admin, or by a delegate: a member the organization allowed to run reports on a limited scope. A Smart Report is an aggregate analysis of the organization's usage over a date range, optionally scoped to one or more directory groups, to a directory attribute's values, or to product surfaces.

    - `type: optional "claude_insights_report_triggered"`

      default: claude_insights_report_triggered

    - `actor: APIActor or UserActor or UnauthenticatedUserActor or 9 more`

      - `APIActor object`

        - `type: optional "api_actor"`

          default: api_actor

        - `api_key_id: string`

        - `ip_address: string`

        - `user_agent: string`

      - `UserActor object`

        - `type: optional "user_actor"`

          default: user_actor

        - `email_address: string`

          format: email

        - `ip_address: string`

        - `user_agent: string`

        - `user_id: string`

      - `UnauthenticatedUserActor object`

        - `type: optional "unauthenticated_user_actor"`

          default: unauthenticated_user_actor

        - `ip_address: string`

        - `user_agent: string`

        - `unauthenticated_email_address: optional string or null`

          format: email

      - `AnthropicActor object`

        - `type: optional "anthropic_actor"`

          default: anthropic_actor

        - `email_address: optional string or null`

          format: email

      - `SystemActor object`

        Automated background processing performed by Anthropic systems, acting
        without a user or customer credential.

        - `type: optional "system_actor"`

          default: system_actor

        - `service: optional string or null`

          Name of the automated process that performed the action, when known.

      - `AgentActor object`

        An agent acting under its own identity rather than a user's.

        - `type: optional "agent_actor"`

          default: agent_actor

        - `agent_id: string`

          The agent's ID, such as "cagt_01HX...".

      - `AdminAPIKeyActor object`

        - `type: optional "admin_api_key_actor"`

          default: admin_api_key_actor

        - `admin_api_key_id: string`

        - `ip_address: string`

        - `user_agent: string`

      - `ServiceAccountActor object`

        - `type: optional "service_account_actor"`

          default: service_account_actor

        - `ip_address: string`

        - `service_account_id: string`

        - `user_agent: string`

      - `ScimDirectorySyncActor object`

        - `type: optional "scim_directory_sync_actor"`

          default: scim_directory_sync_actor

        - `directory_id: string`

        - `workos_event_id: string`

        - `idp_connection_type: optional string or null`

      - `FederatedIdentityActor object`

        A federated external workload authenticated via a verified OIDC token.

        Carries the verified issuer, subject, and audience claims from the
        presented JWT.

        - `type: optional "federated_identity_actor"`

          default: federated_identity_actor

        - `issuer: string`

        - `subject: string`

        - `audience: optional array of string`

        - `ip_address: optional string or null`

        - `user_agent: optional string or null`

      - `FederatedActor object`

        An external identity asserted by a trusted provider — a cloud-provider
        gateway or a customer-registered federation issuer — acting without an
        Anthropic-provisioned account or service account.

        - `type: optional "federated_actor"`

          default: federated_actor

        - `provider: Aws or Azure or Gcp or Oidc`

          - `Aws object`

            Asserting party: the AWS account the organization is bound to.

            - `type: optional "aws"`

              default: aws

            - `account_id: string`

            - `signed_principal: string`

              The AWS-signed ARN of the IAM principal that requested the token.

          - `Azure object`

            Asserting party: the Azure subscription the organization is bound to.

            - `type: optional "azure"`

              default: azure

            - `subscription_id: string`

          - `Gcp object`

            Asserting party: the GCP project the organization is bound to.

            - `type: optional "gcp"`

              default: gcp

            - `project_number: string`

          - `Oidc object`

            Asserting party: a customer-registered OIDC federation issuer.

            - `type: optional "oidc"`

              default: oidc

            - `issuer: optional string or null`

              The federation issuer's URL. Null when the presented credential failed verification.

        - `ip_address: optional string or null`

        - `subject: optional string or null`

          The provider's verified identifier for the caller; its form depends on the provider.

        - `user_agent: optional string or null`

      - `AttestedDeviceActor object`

        An attested mobile device authenticated via Apple App Attest.

        - `type: optional "attested_device_actor"`

          default: attested_device_actor

        - `external_client_id: string`

        - `kid_hash: string`

        - `ip_address: optional string or null`

        - `user_agent: optional string or null`

    - `report_id: string`

      The report that was triggered, e.g. "insr_01HX...".

    - `id: optional string`

      Unique identifier for the activity e.g. 'activity_abcd1234'

    - `admission_arm: optional "admin" or "delegate" or "unspecified" or null`

      How the member who triggered the report was admitted: an organization admin or a delegate. Not set on events recorded before this field existed.

      - `"admin"`

      - `"delegate"`

      - `"unspecified"`

    - `created_at: optional string`

      When this activity occurred.

      format: date-time

    - `end_date: optional string or null`

      Last day (ISO 8601 date) of the date range the report covers, when specified.

    - `organization_id: optional string or null`

      Organization ID this activity is associated with

    - `organization_uuid: optional string or null`

      Organization UUID where the activity occurred. Null when the activity is not tied to an organization (for example, login and logout events or calls to the Compliance API).

    - `products: optional array of string`

      Product surfaces the report was scoped to, for example "chat", "cc" (Claude Code) or "cowork". Empty when the report covers all products.

    - `requester_account_id: optional string or null`

      The member who triggered the report, e.g. "user_01HX...". Not set on events recorded before this field existed.

    - `resolved_population: optional number or null`

      How many accounts the directory listed under the selected groups or attribute values when the report was triggered. Not set for a report covering the whole organization, nor on events recorded before this field existed.

    - `scim_group_ids: optional array of string`

      Directory groups the report was scoped to. Empty when the report covers the whole organization.

    - `scope_attribute: optional string or null`

      Directory attribute ("department" / "cost_center") the report was scoped to. Unset when the report is not attribute-scoped.

    - `scope_attribute_values: optional array of string`

      The selected values of that attribute as the directory carries them (customer directory text). Empty when the report is not attribute-scoped.

    - `scope_kind: optional "attribute" or "groups" or "unspecified" or "whole_organization" or null`

      What the report's population was scoped to. Not set on events recorded before this field existed.

      - `"attribute"`

      - `"groups"`

      - `"unspecified"`

      - `"whole_organization"`

    - `start_date: optional string or null`

      First day (ISO 8601 date) of the date range the report covers, when specified.

  - `ClaudeInsightsReportUnarchived object`

    An archived Smart Report was restored to the organization's default report list, by an organization admin or by the delegate who ran it (a member the organization allowed to run reports on a limited scope).

    - `type: optional "claude_insights_report_unarchived"`

      default: claude_insights_report_unarchived

    - `actor: APIActor or UserActor or UnauthenticatedUserActor or 9 more`

      - `APIActor object`

        - `type: optional "api_actor"`

          default: api_actor

        - `api_key_id: string`

        - `ip_address: string`

        - `user_agent: string`

      - `UserActor object`

        - `type: optional "user_actor"`

          default: user_actor

        - `email_address: string`

          format: email

        - `ip_address: string`

        - `user_agent: string`

        - `user_id: string`

      - `UnauthenticatedUserActor object`

        - `type: optional "unauthenticated_user_actor"`

          default: unauthenticated_user_actor

        - `ip_address: string`

        - `user_agent: string`

        - `unauthenticated_email_address: optional string or null`

          format: email

      - `AnthropicActor object`

        - `type: optional "anthropic_actor"`

          default: anthropic_actor

        - `email_address: optional string or null`

          format: email

      - `SystemActor object`

        Automated background processing performed by Anthropic systems, acting
        without a user or customer credential.

        - `type: optional "system_actor"`

          default: system_actor

        - `service: optional string or null`

          Name of the automated process that performed the action, when known.

      - `AgentActor object`

        An agent acting under its own identity rather than a user's.

        - `type: optional "agent_actor"`

          default: agent_actor

        - `agent_id: string`

          The agent's ID, such as "cagt_01HX...".

      - `AdminAPIKeyActor object`

        - `type: optional "admin_api_key_actor"`

          default: admin_api_key_actor

        - `admin_api_key_id: string`

        - `ip_address: string`

        - `user_agent: string`

      - `ServiceAccountActor object`

        - `type: optional "service_account_actor"`

          default: service_account_actor

        - `ip_address: string`

        - `service_account_id: string`

        - `user_agent: string`

      - `ScimDirectorySyncActor object`

        - `type: optional "scim_directory_sync_actor"`

          default: scim_directory_sync_actor

        - `directory_id: string`

        - `workos_event_id: string`

        - `idp_connection_type: optional string or null`

      - `FederatedIdentityActor object`

        A federated external workload authenticated via a verified OIDC token.

        Carries the verified issuer, subject, and audience claims from the
        presented JWT.

        - `type: optional "federated_identity_actor"`

          default: federated_identity_actor

        - `issuer: string`

        - `subject: string`

        - `audience: optional array of string`

        - `ip_address: optional string or null`

        - `user_agent: optional string or null`

      - `FederatedActor object`

        An external identity asserted by a trusted provider — a cloud-provider
        gateway or a customer-registered federation issuer — acting without an
        Anthropic-provisioned account or service account.

        - `type: optional "federated_actor"`

          default: federated_actor

        - `provider: Aws or Azure or Gcp or Oidc`

          - `Aws object`

            Asserting party: the AWS account the organization is bound to.

            - `type: optional "aws"`

              default: aws

            - `account_id: string`

            - `signed_principal: string`

              The AWS-signed ARN of the IAM principal that requested the token.

          - `Azure object`

            Asserting party: the Azure subscription the organization is bound to.

            - `type: optional "azure"`

              default: azure

            - `subscription_id: string`

          - `Gcp object`

            Asserting party: the GCP project the organization is bound to.

            - `type: optional "gcp"`

              default: gcp

            - `project_number: string`

          - `Oidc object`

            Asserting party: a customer-registered OIDC federation issuer.

            - `type: optional "oidc"`

              default: oidc

            - `issuer: optional string or null`

              The federation issuer's URL. Null when the presented credential failed verification.

        - `ip_address: optional string or null`

        - `subject: optional string or null`

          The provider's verified identifier for the caller; its form depends on the provider.

        - `user_agent: optional string or null`

      - `AttestedDeviceActor object`

        An attested mobile device authenticated via Apple App Attest.

        - `type: optional "attested_device_actor"`

          default: attested_device_actor

        - `external_client_id: string`

        - `kid_hash: string`

        - `ip_address: optional string or null`

        - `user_agent: optional string or null`

    - `report_id: string`

      The report that was restored, e.g. "insr_01HX...".

    - `id: optional string`

      Unique identifier for the activity e.g. 'activity_abcd1234'

    - `created_at: optional string`

      When this activity occurred.

      format: date-time

    - `organization_id: optional string or null`

      Organization ID this activity is associated with

    - `organization_uuid: optional string or null`

      Organization UUID where the activity occurred. Null when the activity is not tied to an organization (for example, login and logout events or calls to the Compliance API).

  - `ClaudeInsightsReportViewed object`

    A Smart Report was viewed or downloaded in its default rendering, which identifies no member of the organization (viewing or downloading the rendering that attributes findings to individual members is recorded as a separate activity).

    - `type: optional "claude_insights_report_viewed"`

      default: claude_insights_report_viewed

    - `actor: APIActor or UserActor or UnauthenticatedUserActor or 9 more`

      - `APIActor object`

        - `type: optional "api_actor"`

          default: api_actor

        - `api_key_id: string`

        - `ip_address: string`

        - `user_agent: string`

      - `UserActor object`

        - `type: optional "user_actor"`

          default: user_actor

        - `email_address: string`

          format: email

        - `ip_address: string`

        - `user_agent: string`

        - `user_id: string`

      - `UnauthenticatedUserActor object`

        - `type: optional "unauthenticated_user_actor"`

          default: unauthenticated_user_actor

        - `ip_address: string`

        - `user_agent: string`

        - `unauthenticated_email_address: optional string or null`

          format: email

      - `AnthropicActor object`

        - `type: optional "anthropic_actor"`

          default: anthropic_actor

        - `email_address: optional string or null`

          format: email

      - `SystemActor object`

        Automated background processing performed by Anthropic systems, acting
        without a user or customer credential.

        - `type: optional "system_actor"`

          default: system_actor

        - `service: optional string or null`

          Name of the automated process that performed the action, when known.

      - `AgentActor object`

        An agent acting under its own identity rather than a user's.

        - `type: optional "agent_actor"`

          default: agent_actor

        - `agent_id: string`

          The agent's ID, such as "cagt_01HX...".

      - `AdminAPIKeyActor object`

        - `type: optional "admin_api_key_actor"`

          default: admin_api_key_actor

        - `admin_api_key_id: string`

        - `ip_address: string`

        - `user_agent: string`

      - `ServiceAccountActor object`

        - `type: optional "service_account_actor"`

          default: service_account_actor

        - `ip_address: string`

        - `service_account_id: string`

        - `user_agent: string`

      - `ScimDirectorySyncActor object`

        - `type: optional "scim_directory_sync_actor"`

          default: scim_directory_sync_actor

        - `directory_id: string`

        - `workos_event_id: string`

        - `idp_connection_type: optional string or null`

      - `FederatedIdentityActor object`

        A federated external workload authenticated via a verified OIDC token.

        Carries the verified issuer, subject, and audience claims from the
        presented JWT.

        - `type: optional "federated_identity_actor"`

          default: federated_identity_actor

        - `issuer: string`

        - `subject: string`

        - `audience: optional array of string`

        - `ip_address: optional string or null`

        - `user_agent: optional string or null`

      - `FederatedActor object`

        An external identity asserted by a trusted provider — a cloud-provider
        gateway or a customer-registered federation issuer — acting without an
        Anthropic-provisioned account or service account.

        - `type: optional "federated_actor"`

          default: federated_actor

        - `provider: Aws or Azure or Gcp or Oidc`

          - `Aws object`

            Asserting party: the AWS account the organization is bound to.

            - `type: optional "aws"`

              default: aws

            - `account_id: string`

            - `signed_principal: string`

              The AWS-signed ARN of the IAM principal that requested the token.

          - `Azure object`

            Asserting party: the Azure subscription the organization is bound to.

            - `type: optional "azure"`

              default: azure

            - `subscription_id: string`

          - `Gcp object`

            Asserting party: the GCP project the organization is bound to.

            - `type: optional "gcp"`

              default: gcp

            - `project_number: string`

          - `Oidc object`

            Asserting party: a customer-registered OIDC federation issuer.

            - `type: optional "oidc"`

              default: oidc

            - `issuer: optional string or null`

              The federation issuer's URL. Null when the presented credential failed verification.

        - `ip_address: optional string or null`

        - `subject: optional string or null`

          The provider's verified identifier for the caller; its form depends on the provider.

        - `user_agent: optional string or null`

      - `AttestedDeviceActor object`

        An attested mobile device authenticated via Apple App Attest.

        - `type: optional "attested_device_actor"`

          default: attested_device_actor

        - `external_client_id: string`

        - `kid_hash: string`

        - `ip_address: optional string or null`

        - `user_agent: optional string or null`

    - `report_id: string`

      The report that was viewed, e.g. "insr_01HX...".

    - `id: optional string`

      Unique identifier for the activity e.g. 'activity_abcd1234'

    - `admission_arm: optional "admin" or "delegate" or "share_recipient" or "unspecified" or null`

      How the member who viewed the report was admitted: an organization admin, a delegate (a member allowed to run reports on a limited scope), or a member the report was shared with.

      - `"admin"`

      - `"delegate"`

      - `"share_recipient"`

      - `"unspecified"`

    - `created_at: optional string`

      When this activity occurred.

      format: date-time

    - `organization_id: optional string or null`

      Organization ID this activity is associated with

    - `organization_uuid: optional string or null`

      Organization UUID where the activity occurred. Null when the activity is not tied to an organization (for example, login and logout events or calls to the Compliance API).

  - `ClaudeInsightsResourceAccessUpdated object`

    Which directory groups, or which values of one directory attribute, a member may run Smart Reports on (the member's delegated scope) changed: an organization admin set or revoked it, or Smart Reports itself (a system actor) revoked it when the member left the organization.

    - `type: optional "claude_insights_resource_access_updated"`

      default: claude_insights_resource_access_updated

    - `account_id: string`

      The member whose delegated scope changed, e.g. "user_01HX...".

    - `actor: APIActor or UserActor or UnauthenticatedUserActor or 9 more`

      - `APIActor object`

        - `type: optional "api_actor"`

          default: api_actor

        - `api_key_id: string`

        - `ip_address: string`

        - `user_agent: string`

      - `UserActor object`

        - `type: optional "user_actor"`

          default: user_actor

        - `email_address: string`

          format: email

        - `ip_address: string`

        - `user_agent: string`

        - `user_id: string`

      - `UnauthenticatedUserActor object`

        - `type: optional "unauthenticated_user_actor"`

          default: unauthenticated_user_actor

        - `ip_address: string`

        - `user_agent: string`

        - `unauthenticated_email_address: optional string or null`

          format: email

      - `AnthropicActor object`

        - `type: optional "anthropic_actor"`

          default: anthropic_actor

        - `email_address: optional string or null`

          format: email

      - `SystemActor object`

        Automated background processing performed by Anthropic systems, acting
        without a user or customer credential.

        - `type: optional "system_actor"`

          default: system_actor

        - `service: optional string or null`

          Name of the automated process that performed the action, when known.

      - `AgentActor object`

        An agent acting under its own identity rather than a user's.

        - `type: optional "agent_actor"`

          default: agent_actor

        - `agent_id: string`

          The agent's ID, such as "cagt_01HX...".

      - `AdminAPIKeyActor object`

        - `type: optional "admin_api_key_actor"`

          default: admin_api_key_actor

        - `admin_api_key_id: string`

        - `ip_address: string`

        - `user_agent: string`

      - `ServiceAccountActor object`

        - `type: optional "service_account_actor"`

          default: service_account_actor

        - `ip_address: string`

        - `service_account_id: string`

        - `user_agent: string`

      - `ScimDirectorySyncActor object`

        - `type: optional "scim_directory_sync_actor"`

          default: scim_directory_sync_actor

        - `directory_id: string`

        - `workos_event_id: string`

        - `idp_connection_type: optional string or null`

      - `FederatedIdentityActor object`

        A federated external workload authenticated via a verified OIDC token.

        Carries the verified issuer, subject, and audience claims from the
        presented JWT.

        - `type: optional "federated_identity_actor"`

          default: federated_identity_actor

        - `issuer: string`

        - `subject: string`

        - `audience: optional array of string`

        - `ip_address: optional string or null`

        - `user_agent: optional string or null`

      - `FederatedActor object`

        An external identity asserted by a trusted provider — a cloud-provider
        gateway or a customer-registered federation issuer — acting without an
        Anthropic-provisioned account or service account.

        - `type: optional "federated_actor"`

          default: federated_actor

        - `provider: Aws or Azure or Gcp or Oidc`

          - `Aws object`

            Asserting party: the AWS account the organization is bound to.

            - `type: optional "aws"`

              default: aws

            - `account_id: string`

            - `signed_principal: string`

              The AWS-signed ARN of the IAM principal that requested the token.

          - `Azure object`

            Asserting party: the Azure subscription the organization is bound to.

            - `type: optional "azure"`

              default: azure

            - `subscription_id: string`

          - `Gcp object`

            Asserting party: the GCP project the organization is bound to.

            - `type: optional "gcp"`

              default: gcp

            - `project_number: string`

          - `Oidc object`

            Asserting party: a customer-registered OIDC federation issuer.

            - `type: optional "oidc"`

              default: oidc

            - `issuer: optional string or null`

              The federation issuer's URL. Null when the presented credential failed verification.

        - `ip_address: optional string or null`

        - `subject: optional string or null`

          The provider's verified identifier for the caller; its form depends on the provider.

        - `user_agent: optional string or null`

      - `AttestedDeviceActor object`

        An attested mobile device authenticated via Apple App Attest.

        - `type: optional "attested_device_actor"`

          default: attested_device_actor

        - `external_client_id: string`

        - `kid_hash: string`

        - `ip_address: optional string or null`

        - `user_agent: optional string or null`

    - `id: optional string`

      Unique identifier for the activity e.g. 'activity_abcd1234'

    - `added_scim_group_ids: optional array of string`

      Directory groups this change added to the member's scope.

    - `added_scope_attribute: optional string or null`

      Directory attribute ("department" / "cost_center") of the added values below. Unset when no attribute value was added.

    - `added_scope_attribute_values: optional array of string`

      The values of that attribute this change added, as the directory carries them (customer directory text).

    - `created_at: optional string`

      When this activity occurred.

      format: date-time

    - `organization_id: optional string or null`

      Organization ID this activity is associated with

    - `organization_uuid: optional string or null`

      Organization UUID where the activity occurred. Null when the activity is not tied to an organization (for example, login and logout events or calls to the Compliance API).

    - `removed_scim_group_ids: optional array of string`

      Directory groups this change removed from the member's scope.

    - `removed_scope_attribute: optional string or null`

      Directory attribute of the removed values below. Unset when no attribute value was removed.

    - `removed_scope_attribute_values: optional array of string`

      The values of that attribute this change removed.

  - `ClaudePluginArchiveAccessed object`

    A version archive of a member-owned plugin, containing that member's own files, was downloaded.

    - `type: optional "claude_plugin_archive_accessed"`

      default: claude_plugin_archive_accessed

    - `actor: APIActor or UserActor or UnauthenticatedUserActor or 9 more`

      - `APIActor object`

        - `type: optional "api_actor"`

          default: api_actor

        - `api_key_id: string`

        - `ip_address: string`

        - `user_agent: string`

      - `UserActor object`

        - `type: optional "user_actor"`

          default: user_actor

        - `email_address: string`

          format: email

        - `ip_address: string`

        - `user_agent: string`

        - `user_id: string`

      - `UnauthenticatedUserActor object`

        - `type: optional "unauthenticated_user_actor"`

          default: unauthenticated_user_actor

        - `ip_address: string`

        - `user_agent: string`

        - `unauthenticated_email_address: optional string or null`

          format: email

      - `AnthropicActor object`

        - `type: optional "anthropic_actor"`

          default: anthropic_actor

        - `email_address: optional string or null`

          format: email

      - `SystemActor object`

        Automated background processing performed by Anthropic systems, acting
        without a user or customer credential.

        - `type: optional "system_actor"`

          default: system_actor

        - `service: optional string or null`

          Name of the automated process that performed the action, when known.

      - `AgentActor object`

        An agent acting under its own identity rather than a user's.

        - `type: optional "agent_actor"`

          default: agent_actor

        - `agent_id: string`

          The agent's ID, such as "cagt_01HX...".

      - `AdminAPIKeyActor object`

        - `type: optional "admin_api_key_actor"`

          default: admin_api_key_actor

        - `admin_api_key_id: string`

        - `ip_address: string`

        - `user_agent: string`

      - `ServiceAccountActor object`

        - `type: optional "service_account_actor"`

          default: service_account_actor

        - `ip_address: string`

        - `service_account_id: string`

        - `user_agent: string`

      - `ScimDirectorySyncActor object`

        - `type: optional "scim_directory_sync_actor"`

          default: scim_directory_sync_actor

        - `directory_id: string`

        - `workos_event_id: string`

        - `idp_connection_type: optional string or null`

      - `FederatedIdentityActor object`

        A federated external workload authenticated via a verified OIDC token.

        Carries the verified issuer, subject, and audience claims from the
        presented JWT.

        - `type: optional "federated_identity_actor"`

          default: federated_identity_actor

        - `issuer: string`

        - `subject: string`

        - `audience: optional array of string`

        - `ip_address: optional string or null`

        - `user_agent: optional string or null`

      - `FederatedActor object`

        An external identity asserted by a trusted provider — a cloud-provider
        gateway or a customer-registered federation issuer — acting without an
        Anthropic-provisioned account or service account.

        - `type: optional "federated_actor"`

          default: federated_actor

        - `provider: Aws or Azure or Gcp or Oidc`

          - `Aws object`

            Asserting party: the AWS account the organization is bound to.

            - `type: optional "aws"`

              default: aws

            - `account_id: string`

            - `signed_principal: string`

              The AWS-signed ARN of the IAM principal that requested the token.

          - `Azure object`

            Asserting party: the Azure subscription the organization is bound to.

            - `type: optional "azure"`

              default: azure

            - `subscription_id: string`

          - `Gcp object`

            Asserting party: the GCP project the organization is bound to.

            - `type: optional "gcp"`

              default: gcp

            - `project_number: string`

          - `Oidc object`

            Asserting party: a customer-registered OIDC federation issuer.

            - `type: optional "oidc"`

              default: oidc

            - `issuer: optional string or null`

              The federation issuer's URL. Null when the presented credential failed verification.

        - `ip_address: optional string or null`

        - `subject: optional string or null`

          The provider's verified identifier for the caller; its form depends on the provider.

        - `user_agent: optional string or null`

      - `AttestedDeviceActor object`

        An attested mobile device authenticated via Apple App Attest.

        - `type: optional "attested_device_actor"`

          default: attested_device_actor

        - `external_client_id: string`

        - `kid_hash: string`

        - `ip_address: optional string or null`

        - `user_agent: optional string or null`

    - `marketplace_id: string`

      The member's personal marketplace the plugin belongs to.

    - `owner_user_id: string`

      The member who owns the plugin.

    - `plugin_id: string`

      The plugin whose archive was downloaded.

    - `plugin_version_id: string`

      The version whose archive was downloaded.

    - `id: optional string`

      Unique identifier for the activity e.g. 'activity_abcd1234'

    - `created_at: optional string`

      When this activity occurred.

      format: date-time

    - `organization_id: optional string or null`

      Organization ID this activity is associated with

    - `organization_uuid: optional string or null`

      Organization UUID where the activity occurred. Null when the activity is not tied to an organization (for example, login and logout events or calls to the Compliance API).

  - `ClaudePluginDownloaded object`

    The archive of the plugin version a member was served was downloaded to install or update the plugin in one of the member's Claude apps (Claude in the browser, the Claude desktop app, Claude Code, or a cloud session). Recorded when the member explicitly installs, updates or downloads the plugin (user_action), and when a fetch creates the member's install record for the plugin — its first delivery to them, whether a background sync of a plugin distributed to them or their own first install, which then carries both records (first_delivery). A plugin the member enabled in Claude is on the feed as claude_plugin_enabled and its later delivery by a client's background sync is not recorded again; nor are re-syncs, or fetches that only display the plugin's files in the browser.

    - `type: optional "claude_plugin_downloaded"`

      default: claude_plugin_downloaded

    - `actor: APIActor or UserActor or UnauthenticatedUserActor or 9 more`

      - `APIActor object`

        - `type: optional "api_actor"`

          default: api_actor

        - `api_key_id: string`

        - `ip_address: string`

        - `user_agent: string`

      - `UserActor object`

        - `type: optional "user_actor"`

          default: user_actor

        - `email_address: string`

          format: email

        - `ip_address: string`

        - `user_agent: string`

        - `user_id: string`

      - `UnauthenticatedUserActor object`

        - `type: optional "unauthenticated_user_actor"`

          default: unauthenticated_user_actor

        - `ip_address: string`

        - `user_agent: string`

        - `unauthenticated_email_address: optional string or null`

          format: email

      - `AnthropicActor object`

        - `type: optional "anthropic_actor"`

          default: anthropic_actor

        - `email_address: optional string or null`

          format: email

      - `SystemActor object`

        Automated background processing performed by Anthropic systems, acting
        without a user or customer credential.

        - `type: optional "system_actor"`

          default: system_actor

        - `service: optional string or null`

          Name of the automated process that performed the action, when known.

      - `AgentActor object`

        An agent acting under its own identity rather than a user's.

        - `type: optional "agent_actor"`

          default: agent_actor

        - `agent_id: string`

          The agent's ID, such as "cagt_01HX...".

      - `AdminAPIKeyActor object`

        - `type: optional "admin_api_key_actor"`

          default: admin_api_key_actor

        - `admin_api_key_id: string`

        - `ip_address: string`

        - `user_agent: string`

      - `ServiceAccountActor object`

        - `type: optional "service_account_actor"`

          default: service_account_actor

        - `ip_address: string`

        - `service_account_id: string`

        - `user_agent: string`

      - `ScimDirectorySyncActor object`

        - `type: optional "scim_directory_sync_actor"`

          default: scim_directory_sync_actor

        - `directory_id: string`

        - `workos_event_id: string`

        - `idp_connection_type: optional string or null`

      - `FederatedIdentityActor object`

        A federated external workload authenticated via a verified OIDC token.

        Carries the verified issuer, subject, and audience claims from the
        presented JWT.

        - `type: optional "federated_identity_actor"`

          default: federated_identity_actor

        - `issuer: string`

        - `subject: string`

        - `audience: optional array of string`

        - `ip_address: optional string or null`

        - `user_agent: optional string or null`

      - `FederatedActor object`

        An external identity asserted by a trusted provider — a cloud-provider
        gateway or a customer-registered federation issuer — acting without an
        Anthropic-provisioned account or service account.

        - `type: optional "federated_actor"`

          default: federated_actor

        - `provider: Aws or Azure or Gcp or Oidc`

          - `Aws object`

            Asserting party: the AWS account the organization is bound to.

            - `type: optional "aws"`

              default: aws

            - `account_id: string`

            - `signed_principal: string`

              The AWS-signed ARN of the IAM principal that requested the token.

          - `Azure object`

            Asserting party: the Azure subscription the organization is bound to.

            - `type: optional "azure"`

              default: azure

            - `subscription_id: string`

          - `Gcp object`

            Asserting party: the GCP project the organization is bound to.

            - `type: optional "gcp"`

              default: gcp

            - `project_number: string`

          - `Oidc object`

            Asserting party: a customer-registered OIDC federation issuer.

            - `type: optional "oidc"`

              default: oidc

            - `issuer: optional string or null`

              The federation issuer's URL. Null when the presented credential failed verification.

        - `ip_address: optional string or null`

        - `subject: optional string or null`

          The provider's verified identifier for the caller; its form depends on the provider.

        - `user_agent: optional string or null`

      - `AttestedDeviceActor object`

        An attested mobile device authenticated via Apple App Attest.

        - `type: optional "attested_device_actor"`

          default: attested_device_actor

        - `external_client_id: string`

        - `kid_hash: string`

        - `ip_address: optional string or null`

        - `user_agent: optional string or null`

    - `marketplace_id: string`

      The marketplace the plugin belongs to.

    - `plugin_id: string`

      The plugin that was downloaded.

    - `id: optional string`

      Unique identifier for the activity e.g. 'activity_abcd1234'

    - `created_at: optional string`

      When this activity occurred.

      format: date-time

    - `organization_id: optional string or null`

      Organization ID this activity is associated with

    - `organization_uuid: optional string or null`

      Organization UUID where the activity occurred. Null when the activity is not tied to an organization (for example, login and logout events or calls to the Compliance API).

    - `plugin_version_id: optional string or null`

      The version whose archive was downloaded; unset for a plugin that predates version records.

    - `reason: optional "first_delivery" or "unspecified" or "user_action" or null`

      Why this download was recorded: the member's explicit action, or the archive's first delivery to them.

      - `"first_delivery"`

      - `"unspecified"`

      - `"user_action"`

  - `ClaudePluginListedWebRequestSitesAccepted object`

    The new sites in a plugin version were accepted for the organization by an admin, so Claude can reach them.

    - `type: optional "claude_plugin_listed_web_request_sites_accepted"`

      default: claude_plugin_listed_web_request_sites_accepted

    - `actor: APIActor or UserActor or UnauthenticatedUserActor or 9 more`

      - `APIActor object`

        - `type: optional "api_actor"`

          default: api_actor

        - `api_key_id: string`

        - `ip_address: string`

        - `user_agent: string`

      - `UserActor object`

        - `type: optional "user_actor"`

          default: user_actor

        - `email_address: string`

          format: email

        - `ip_address: string`

        - `user_agent: string`

        - `user_id: string`

      - `UnauthenticatedUserActor object`

        - `type: optional "unauthenticated_user_actor"`

          default: unauthenticated_user_actor

        - `ip_address: string`

        - `user_agent: string`

        - `unauthenticated_email_address: optional string or null`

          format: email

      - `AnthropicActor object`

        - `type: optional "anthropic_actor"`

          default: anthropic_actor

        - `email_address: optional string or null`

          format: email

      - `SystemActor object`

        Automated background processing performed by Anthropic systems, acting
        without a user or customer credential.

        - `type: optional "system_actor"`

          default: system_actor

        - `service: optional string or null`

          Name of the automated process that performed the action, when known.

      - `AgentActor object`

        An agent acting under its own identity rather than a user's.

        - `type: optional "agent_actor"`

          default: agent_actor

        - `agent_id: string`

          The agent's ID, such as "cagt_01HX...".

      - `AdminAPIKeyActor object`

        - `type: optional "admin_api_key_actor"`

          default: admin_api_key_actor

        - `admin_api_key_id: string`

        - `ip_address: string`

        - `user_agent: string`

      - `ServiceAccountActor object`

        - `type: optional "service_account_actor"`

          default: service_account_actor

        - `ip_address: string`

        - `service_account_id: string`

        - `user_agent: string`

      - `ScimDirectorySyncActor object`

        - `type: optional "scim_directory_sync_actor"`

          default: scim_directory_sync_actor

        - `directory_id: string`

        - `workos_event_id: string`

        - `idp_connection_type: optional string or null`

      - `FederatedIdentityActor object`

        A federated external workload authenticated via a verified OIDC token.

        Carries the verified issuer, subject, and audience claims from the
        presented JWT.

        - `type: optional "federated_identity_actor"`

          default: federated_identity_actor

        - `issuer: string`

        - `subject: string`

        - `audience: optional array of string`

        - `ip_address: optional string or null`

        - `user_agent: optional string or null`

      - `FederatedActor object`

        An external identity asserted by a trusted provider — a cloud-provider
        gateway or a customer-registered federation issuer — acting without an
        Anthropic-provisioned account or service account.

        - `type: optional "federated_actor"`

          default: federated_actor

        - `provider: Aws or Azure or Gcp or Oidc`

          - `Aws object`

            Asserting party: the AWS account the organization is bound to.

            - `type: optional "aws"`

              default: aws

            - `account_id: string`

            - `signed_principal: string`

              The AWS-signed ARN of the IAM principal that requested the token.

          - `Azure object`

            Asserting party: the Azure subscription the organization is bound to.

            - `type: optional "azure"`

              default: azure

            - `subscription_id: string`

          - `Gcp object`

            Asserting party: the GCP project the organization is bound to.

            - `type: optional "gcp"`

              default: gcp

            - `project_number: string`

          - `Oidc object`

            Asserting party: a customer-registered OIDC federation issuer.

            - `type: optional "oidc"`

              default: oidc

            - `issuer: optional string or null`

              The federation issuer's URL. Null when the presented credential failed verification.

        - `ip_address: optional string or null`

        - `subject: optional string or null`

          The provider's verified identifier for the caller; its form depends on the provider.

        - `user_agent: optional string or null`

      - `AttestedDeviceActor object`

        An attested mobile device authenticated via Apple App Attest.

        - `type: optional "attested_device_actor"`

          default: attested_device_actor

        - `external_client_id: string`

        - `kid_hash: string`

        - `ip_address: optional string or null`

        - `user_agent: optional string or null`

    - `marketplace_id: string`

      The marketplace the plugin belongs to.

    - `opened_site_count: number`

      How many sites this change opened for the organization.

    - `plugin_id: string`

      The plugin whose new sites were accepted.

    - `plugin_version_id: string`

      The version whose sites were accepted.

    - `id: optional string`

      Unique identifier for the activity e.g. 'activity_abcd1234'

    - `created_at: optional string`

      When this activity occurred.

      format: date-time

    - `organization_id: optional string or null`

      Organization ID this activity is associated with

    - `organization_uuid: optional string or null`

      Organization UUID where the activity occurred. Null when the activity is not tied to an organization (for example, login and logout events or calls to the Compliance API).

    - `previous_plugin_version_id: optional string or null`

      The version whose sites the organization had accepted before this change. Unset when there was none.

  - `ClaudePluginSecurityScanOverrideUpdated object`

    An administrator allowed a plugin version despite its security scan's verdict, or that allowance was revoked.

    - `type: optional "claude_plugin_security_scan_override_updated"`

      default: claude_plugin_security_scan_override_updated

    - `action: "allowed" or "revoked" or "unspecified"`

      Whether the allowance was recorded or revoked.

      - `"allowed"`

      - `"revoked"`

      - `"unspecified"`

    - `actor: APIActor or UserActor or UnauthenticatedUserActor or 9 more`

      - `APIActor object`

        - `type: optional "api_actor"`

          default: api_actor

        - `api_key_id: string`

        - `ip_address: string`

        - `user_agent: string`

      - `UserActor object`

        - `type: optional "user_actor"`

          default: user_actor

        - `email_address: string`

          format: email

        - `ip_address: string`

        - `user_agent: string`

        - `user_id: string`

      - `UnauthenticatedUserActor object`

        - `type: optional "unauthenticated_user_actor"`

          default: unauthenticated_user_actor

        - `ip_address: string`

        - `user_agent: string`

        - `unauthenticated_email_address: optional string or null`

          format: email

      - `AnthropicActor object`

        - `type: optional "anthropic_actor"`

          default: anthropic_actor

        - `email_address: optional string or null`

          format: email

      - `SystemActor object`

        Automated background processing performed by Anthropic systems, acting
        without a user or customer credential.

        - `type: optional "system_actor"`

          default: system_actor

        - `service: optional string or null`

          Name of the automated process that performed the action, when known.

      - `AgentActor object`

        An agent acting under its own identity rather than a user's.

        - `type: optional "agent_actor"`

          default: agent_actor

        - `agent_id: string`

          The agent's ID, such as "cagt_01HX...".

      - `AdminAPIKeyActor object`

        - `type: optional "admin_api_key_actor"`

          default: admin_api_key_actor

        - `admin_api_key_id: string`

        - `ip_address: string`

        - `user_agent: string`

      - `ServiceAccountActor object`

        - `type: optional "service_account_actor"`

          default: service_account_actor

        - `ip_address: string`

        - `service_account_id: string`

        - `user_agent: string`

      - `ScimDirectorySyncActor object`

        - `type: optional "scim_directory_sync_actor"`

          default: scim_directory_sync_actor

        - `directory_id: string`

        - `workos_event_id: string`

        - `idp_connection_type: optional string or null`

      - `FederatedIdentityActor object`

        A federated external workload authenticated via a verified OIDC token.

        Carries the verified issuer, subject, and audience claims from the
        presented JWT.

        - `type: optional "federated_identity_actor"`

          default: federated_identity_actor

        - `issuer: string`

        - `subject: string`

        - `audience: optional array of string`

        - `ip_address: optional string or null`

        - `user_agent: optional string or null`

      - `FederatedActor object`

        An external identity asserted by a trusted provider — a cloud-provider
        gateway or a customer-registered federation issuer — acting without an
        Anthropic-provisioned account or service account.

        - `type: optional "federated_actor"`

          default: federated_actor

        - `provider: Aws or Azure or Gcp or Oidc`

          - `Aws object`

            Asserting party: the AWS account the organization is bound to.

            - `type: optional "aws"`

              default: aws

            - `account_id: string`

            - `signed_principal: string`

              The AWS-signed ARN of the IAM principal that requested the token.

          - `Azure object`

            Asserting party: the Azure subscription the organization is bound to.

            - `type: optional "azure"`

              default: azure

            - `subscription_id: string`

          - `Gcp object`

            Asserting party: the GCP project the organization is bound to.

            - `type: optional "gcp"`

              default: gcp

            - `project_number: string`

          - `Oidc object`

            Asserting party: a customer-registered OIDC federation issuer.

            - `type: optional "oidc"`

              default: oidc

            - `issuer: optional string or null`

              The federation issuer's URL. Null when the presented credential failed verification.

        - `ip_address: optional string or null`

        - `subject: optional string or null`

          The provider's verified identifier for the caller; its form depends on the provider.

        - `user_agent: optional string or null`

      - `AttestedDeviceActor object`

        An attested mobile device authenticated via Apple App Attest.

        - `type: optional "attested_device_actor"`

          default: attested_device_actor

        - `external_client_id: string`

        - `kid_hash: string`

        - `ip_address: optional string or null`

        - `user_agent: optional string or null`

    - `marketplace_id: string`

      The marketplace the plugin belongs to.

    - `plugin_id: string`

      Identifier of the plugin.

    - `plugin_version: string`

      Version of the plugin the decision applies to, as the security scan reported it.

    - `plugin_version_id: string`

      Identifier of the plugin version the decision applies to.

    - `revocation_reason: "admin" or "superseded" or "unspecified"`

      Why the allowance was revoked: admin when an administrator revoked it; superseded when the system revoked it because a newer completed scan replaced the allowed one or the allowed scan was no longer on record; unspecified when the allowance was recorded. The system records a superseded revocation only when an administrator next allows or revokes on the version, so the event can come long after the allowance stopped applying, or not at all.

      - `"admin"`

      - `"superseded"`

      - `"unspecified"`

    - `scan_id: string`

      Identifier of the security scan whose verdict the decision applies to.

    - `id: optional string`

      Unique identifier for the activity e.g. 'activity_abcd1234'

    - `allowed_at: optional string or null`

      When the allowance was recorded (on a revocation, when the revoked allowance had been recorded).

      format: date-time

    - `allowed_by_user_id: optional string or null`

      On a revocation, the administrator who had recorded the allowance; null on an allow, where the event's actor is the administrator who allowed it.

    - `created_at: optional string`

      When this activity occurred.

      format: date-time

    - `organization_id: optional string or null`

      Organization ID this activity is associated with

    - `organization_uuid: optional string or null`

      Organization UUID where the activity occurred. Null when the activity is not tied to an organization (for example, login and logout events or calls to the Compliance API).

    - `scan: optional object or null`

      A snapshot of the security scan in effect for the version at that moment; null when the version had no scan or the scan's result could not be read.

      - `assessment: "fail" or "pass" or "unknown" or 2 more`

        The Anthropic security scan's own verdict.

        - `"fail"`

        - `"pass"`

        - `"unknown"`

        - `"unspecified"`

        - `"warn"`

      - `combined_assessment: "fail" or "pass" or "unknown" or 2 more`

        The scan's overall verdict; never less strict than assessment. From least to most strict: pass, warn, unknown, fail.

        - `"fail"`

        - `"pass"`

        - `"unknown"`

        - `"unspecified"`

        - `"warn"`

      - `scan_id: string`

        Identifier of the scan described here. It differs from the event's scan_id when a newer completed scan had replaced the allowed one, or the allowed scan was no longer on record.

      - `content_hash: optional string or null`

        A fingerprint of the scanned files: scans with the same value scanned the same content. Null when the scan had not completed, or was recorded before fingerprints were kept.

      - `reason: optional string or null`

        The main reason code behind the scan's own warn or fail verdict, for example "covert-record-tampering".

      - `secondary_reasons: optional array of string`

        Further reason codes the scan reported.

  - `ClaudePluginServedVersionUpdated object`

    A plugin's served version was updated: an administrator or the owner chose a version, a saved or synchronized version became the served version, or an accepted library submission was published into the plugin.

    - `type: optional "claude_plugin_served_version_updated"`

      default: claude_plugin_served_version_updated

    - `actor: APIActor or UserActor or UnauthenticatedUserActor or 9 more`

      - `APIActor object`

        - `type: optional "api_actor"`

          default: api_actor

        - `api_key_id: string`

        - `ip_address: string`

        - `user_agent: string`

      - `UserActor object`

        - `type: optional "user_actor"`

          default: user_actor

        - `email_address: string`

          format: email

        - `ip_address: string`

        - `user_agent: string`

        - `user_id: string`

      - `UnauthenticatedUserActor object`

        - `type: optional "unauthenticated_user_actor"`

          default: unauthenticated_user_actor

        - `ip_address: string`

        - `user_agent: string`

        - `unauthenticated_email_address: optional string or null`

          format: email

      - `AnthropicActor object`

        - `type: optional "anthropic_actor"`

          default: anthropic_actor

        - `email_address: optional string or null`

          format: email

      - `SystemActor object`

        Automated background processing performed by Anthropic systems, acting
        without a user or customer credential.

        - `type: optional "system_actor"`

          default: system_actor

        - `service: optional string or null`

          Name of the automated process that performed the action, when known.

      - `AgentActor object`

        An agent acting under its own identity rather than a user's.

        - `type: optional "agent_actor"`

          default: agent_actor

        - `agent_id: string`

          The agent's ID, such as "cagt_01HX...".

      - `AdminAPIKeyActor object`

        - `type: optional "admin_api_key_actor"`

          default: admin_api_key_actor

        - `admin_api_key_id: string`

        - `ip_address: string`

        - `user_agent: string`

      - `ServiceAccountActor object`

        - `type: optional "service_account_actor"`

          default: service_account_actor

        - `ip_address: string`

        - `service_account_id: string`

        - `user_agent: string`

      - `ScimDirectorySyncActor object`

        - `type: optional "scim_directory_sync_actor"`

          default: scim_directory_sync_actor

        - `directory_id: string`

        - `workos_event_id: string`

        - `idp_connection_type: optional string or null`

      - `FederatedIdentityActor object`

        A federated external workload authenticated via a verified OIDC token.

        Carries the verified issuer, subject, and audience claims from the
        presented JWT.

        - `type: optional "federated_identity_actor"`

          default: federated_identity_actor

        - `issuer: string`

        - `subject: string`

        - `audience: optional array of string`

        - `ip_address: optional string or null`

        - `user_agent: optional string or null`

      - `FederatedActor object`

        An external identity asserted by a trusted provider — a cloud-provider
        gateway or a customer-registered federation issuer — acting without an
        Anthropic-provisioned account or service account.

        - `type: optional "federated_actor"`

          default: federated_actor

        - `provider: Aws or Azure or Gcp or Oidc`

          - `Aws object`

            Asserting party: the AWS account the organization is bound to.

            - `type: optional "aws"`

              default: aws

            - `account_id: string`

            - `signed_principal: string`

              The AWS-signed ARN of the IAM principal that requested the token.

          - `Azure object`

            Asserting party: the Azure subscription the organization is bound to.

            - `type: optional "azure"`

              default: azure

            - `subscription_id: string`

          - `Gcp object`

            Asserting party: the GCP project the organization is bound to.

            - `type: optional "gcp"`

              default: gcp

            - `project_number: string`

          - `Oidc object`

            Asserting party: a customer-registered OIDC federation issuer.

            - `type: optional "oidc"`

              default: oidc

            - `issuer: optional string or null`

              The federation issuer's URL. Null when the presented credential failed verification.

        - `ip_address: optional string or null`

        - `subject: optional string or null`

          The provider's verified identifier for the caller; its form depends on the provider.

        - `user_agent: optional string or null`

      - `AttestedDeviceActor object`

        An attested mobile device authenticated via Apple App Attest.

        - `type: optional "attested_device_actor"`

          default: attested_device_actor

        - `external_client_id: string`

        - `kid_hash: string`

        - `ip_address: optional string or null`

        - `user_agent: optional string or null`

    - `marketplace_id: string`

      The marketplace the plugin belongs to.

    - `plugin_id: string`

      The plugin whose served version was updated.

    - `to_plugin_version_id: string`

      The served version after the update.

    - `trigger: "library_publish" or "manual" or "marketplace_sync" or 2 more`

      What caused the update.

      - `"library_publish"`

      - `"manual"`

      - `"marketplace_sync"`

      - `"save"`

      - `"unspecified"`

    - `id: optional string`

      Unique identifier for the activity e.g. 'activity_abcd1234'

    - `created_at: optional string`

      When this activity occurred.

      format: date-time

    - `from_plugin_version_id: optional string or null`

      The served version before the update; the same as to_plugin_version_id when the update kept the served version. Unset when the plugin had no served version.

    - `organization_id: optional string or null`

      Organization ID this activity is associated with

    - `organization_uuid: optional string or null`

      Organization UUID where the activity occurred. Null when the activity is not tied to an organization (for example, login and logout events or calls to the Compliance API).

  - `ClaudePluginVersionCreated object`

    A new version of a plugin was created.

    - `type: optional "claude_plugin_version_created"`

      default: claude_plugin_version_created

    - `actor: APIActor or UserActor or UnauthenticatedUserActor or 9 more`

      - `APIActor object`

        - `type: optional "api_actor"`

          default: api_actor

        - `api_key_id: string`

        - `ip_address: string`

        - `user_agent: string`

      - `UserActor object`

        - `type: optional "user_actor"`

          default: user_actor

        - `email_address: string`

          format: email

        - `ip_address: string`

        - `user_agent: string`

        - `user_id: string`

      - `UnauthenticatedUserActor object`

        - `type: optional "unauthenticated_user_actor"`

          default: unauthenticated_user_actor

        - `ip_address: string`

        - `user_agent: string`

        - `unauthenticated_email_address: optional string or null`

          format: email

      - `AnthropicActor object`

        - `type: optional "anthropic_actor"`

          default: anthropic_actor

        - `email_address: optional string or null`

          format: email

      - `SystemActor object`

        Automated background processing performed by Anthropic systems, acting
        without a user or customer credential.

        - `type: optional "system_actor"`

          default: system_actor

        - `service: optional string or null`

          Name of the automated process that performed the action, when known.

      - `AgentActor object`

        An agent acting under its own identity rather than a user's.

        - `type: optional "agent_actor"`

          default: agent_actor

        - `agent_id: string`

          The agent's ID, such as "cagt_01HX...".

      - `AdminAPIKeyActor object`

        - `type: optional "admin_api_key_actor"`

          default: admin_api_key_actor

        - `admin_api_key_id: string`

        - `ip_address: string`

        - `user_agent: string`

      - `ServiceAccountActor object`

        - `type: optional "service_account_actor"`

          default: service_account_actor

        - `ip_address: string`

        - `service_account_id: string`

        - `user_agent: string`

      - `ScimDirectorySyncActor object`

        - `type: optional "scim_directory_sync_actor"`

          default: scim_directory_sync_actor

        - `directory_id: string`

        - `workos_event_id: string`

        - `idp_connection_type: optional string or null`

      - `FederatedIdentityActor object`

        A federated external workload authenticated via a verified OIDC token.

        Carries the verified issuer, subject, and audience claims from the
        presented JWT.

        - `type: optional "federated_identity_actor"`

          default: federated_identity_actor

        - `issuer: string`

        - `subject: string`

        - `audience: optional array of string`

        - `ip_address: optional string or null`

        - `user_agent: optional string or null`

      - `FederatedActor object`

        An external identity asserted by a trusted provider — a cloud-provider
        gateway or a customer-registered federation issuer — acting without an
        Anthropic-provisioned account or service account.

        - `type: optional "federated_actor"`

          default: federated_actor

        - `provider: Aws or Azure or Gcp or Oidc`

          - `Aws object`

            Asserting party: the AWS account the organization is bound to.

            - `type: optional "aws"`

              default: aws

            - `account_id: string`

            - `signed_principal: string`

              The AWS-signed ARN of the IAM principal that requested the token.

          - `Azure object`

            Asserting party: the Azure subscription the organization is bound to.

            - `type: optional "azure"`

              default: azure

            - `subscription_id: string`

          - `Gcp object`

            Asserting party: the GCP project the organization is bound to.

            - `type: optional "gcp"`

              default: gcp

            - `project_number: string`

          - `Oidc object`

            Asserting party: a customer-registered OIDC federation issuer.

            - `type: optional "oidc"`

              default: oidc

            - `issuer: optional string or null`

              The federation issuer's URL. Null when the presented credential failed verification.

        - `ip_address: optional string or null`

        - `subject: optional string or null`

          The provider's verified identifier for the caller; its form depends on the provider.

        - `user_agent: optional string or null`

      - `AttestedDeviceActor object`

        An attested mobile device authenticated via Apple App Attest.

        - `type: optional "attested_device_actor"`

          default: attested_device_actor

        - `external_client_id: string`

        - `kid_hash: string`

        - `ip_address: optional string or null`

        - `user_agent: optional string or null`

    - `is_initial_version: boolean`

      Whether this version also created the plugin (its first version).

    - `marketplace_id: string`

      The marketplace the plugin belongs to.

    - `origin: "library_publish" or "marketplace_sync" or "unspecified" or "upload"`

      How the version came to exist.

      - `"library_publish"`

      - `"marketplace_sync"`

      - `"unspecified"`

      - `"upload"`

    - `plugin_id: string`

      The plugin that gained a version.

    - `plugin_version_id: string`

      The new version.

    - `id: optional string`

      Unique identifier for the activity e.g. 'activity_abcd1234'

    - `became_served_version: optional boolean or null`

      Whether this became the plugin's served version as soon as it was created; if so, there may be no claude_plugin_served_version_updated record for the change. When false, the served version stayed as it was, and making this the served version later is recorded as claude_plugin_served_version_updated.

    - `created_at: optional string`

      When this activity occurred.

      format: date-time

    - `organization_id: optional string or null`

      Organization ID this activity is associated with

    - `organization_uuid: optional string or null`

      Organization UUID where the activity occurred. Null when the activity is not tied to an organization (for example, login and logout events or calls to the Compliance API).

  - `ClaudeProjectSyncSourceCreated object`

    A sync source was connected to a Claude project's knowledge base.

    - `type: optional "claude_project_sync_source_created"`

      default: claude_project_sync_source_created

    - `actor: APIActor or UserActor or UnauthenticatedUserActor or 9 more`

      - `APIActor object`

        - `type: optional "api_actor"`

          default: api_actor

        - `api_key_id: string`

        - `ip_address: string`

        - `user_agent: string`

      - `UserActor object`

        - `type: optional "user_actor"`

          default: user_actor

        - `email_address: string`

          format: email

        - `ip_address: string`

        - `user_agent: string`

        - `user_id: string`

      - `UnauthenticatedUserActor object`

        - `type: optional "unauthenticated_user_actor"`

          default: unauthenticated_user_actor

        - `ip_address: string`

        - `user_agent: string`

        - `unauthenticated_email_address: optional string or null`

          format: email

      - `AnthropicActor object`

        - `type: optional "anthropic_actor"`

          default: anthropic_actor

        - `email_address: optional string or null`

          format: email

      - `SystemActor object`

        Automated background processing performed by Anthropic systems, acting
        without a user or customer credential.

        - `type: optional "system_actor"`

          default: system_actor

        - `service: optional string or null`

          Name of the automated process that performed the action, when known.

      - `AgentActor object`

        An agent acting under its own identity rather than a user's.

        - `type: optional "agent_actor"`

          default: agent_actor

        - `agent_id: string`

          The agent's ID, such as "cagt_01HX...".

      - `AdminAPIKeyActor object`

        - `type: optional "admin_api_key_actor"`

          default: admin_api_key_actor

        - `admin_api_key_id: string`

        - `ip_address: string`

        - `user_agent: string`

      - `ServiceAccountActor object`

        - `type: optional "service_account_actor"`

          default: service_account_actor

        - `ip_address: string`

        - `service_account_id: string`

        - `user_agent: string`

      - `ScimDirectorySyncActor object`

        - `type: optional "scim_directory_sync_actor"`

          default: scim_directory_sync_actor

        - `directory_id: string`

        - `workos_event_id: string`

        - `idp_connection_type: optional string or null`

      - `FederatedIdentityActor object`

        A federated external workload authenticated via a verified OIDC token.

        Carries the verified issuer, subject, and audience claims from the
        presented JWT.

        - `type: optional "federated_identity_actor"`

          default: federated_identity_actor

        - `issuer: string`

        - `subject: string`

        - `audience: optional array of string`

        - `ip_address: optional string or null`

        - `user_agent: optional string or null`

      - `FederatedActor object`

        An external identity asserted by a trusted provider — a cloud-provider
        gateway or a customer-registered federation issuer — acting without an
        Anthropic-provisioned account or service account.

        - `type: optional "federated_actor"`

          default: federated_actor

        - `provider: Aws or Azure or Gcp or Oidc`

          - `Aws object`

            Asserting party: the AWS account the organization is bound to.

            - `type: optional "aws"`

              default: aws

            - `account_id: string`

            - `signed_principal: string`

              The AWS-signed ARN of the IAM principal that requested the token.

          - `Azure object`

            Asserting party: the Azure subscription the organization is bound to.

            - `type: optional "azure"`

              default: azure

            - `subscription_id: string`

          - `Gcp object`

            Asserting party: the GCP project the organization is bound to.

            - `type: optional "gcp"`

              default: gcp

            - `project_number: string`

          - `Oidc object`

            Asserting party: a customer-registered OIDC federation issuer.

            - `type: optional "oidc"`

              default: oidc

            - `issuer: optional string or null`

              The federation issuer's URL. Null when the presented credential failed verification.

        - `ip_address: optional string or null`

        - `subject: optional string or null`

          The provider's verified identifier for the caller; its form depends on the provider.

        - `user_agent: optional string or null`

      - `AttestedDeviceActor object`

        An attested mobile device authenticated via Apple App Attest.

        - `type: optional "attested_device_actor"`

          default: attested_device_actor

        - `external_client_id: string`

        - `kid_hash: string`

        - `ip_address: optional string or null`

        - `user_agent: optional string or null`

    - `claude_project_id: string`

      Tagged ID of the project the sync source was connected to.

    - `claude_project_sync_source_id: string`

      Tagged ID of the per-project sync source that was created.

    - `provider: string`

      The external provider backing the sync source, e.g. `github`, `google_drive`, `outline`, `slack`, `salesforce`, `google_calendar`, `gmail`, `asana`, or `mcp_resources`.

    - `id: optional string`

      Unique identifier for the activity e.g. 'activity_abcd1234'

    - `created_at: optional string`

      When this activity occurred.

      format: date-time

    - `organization_id: optional string or null`

      Organization ID this activity is associated with

    - `organization_uuid: optional string or null`

      Organization UUID where the activity occurred. Null when the activity is not tied to an organization (for example, login and logout events or calls to the Compliance API).

    - `resource_descriptor: optional string or null`

      A short provider-specific identifier for the external resource that was connected, e.g. `owner/repo` for GitHub or a file ID for Google Drive.

  - `ClaudeProjectSyncSourceDeleted object`

    A sync source was disconnected from a Claude project's knowledge base.

    - `type: optional "claude_project_sync_source_deleted"`

      default: claude_project_sync_source_deleted

    - `actor: APIActor or UserActor or UnauthenticatedUserActor or 9 more`

      - `APIActor object`

        - `type: optional "api_actor"`

          default: api_actor

        - `api_key_id: string`

        - `ip_address: string`

        - `user_agent: string`

      - `UserActor object`

        - `type: optional "user_actor"`

          default: user_actor

        - `email_address: string`

          format: email

        - `ip_address: string`

        - `user_agent: string`

        - `user_id: string`

      - `UnauthenticatedUserActor object`

        - `type: optional "unauthenticated_user_actor"`

          default: unauthenticated_user_actor

        - `ip_address: string`

        - `user_agent: string`

        - `unauthenticated_email_address: optional string or null`

          format: email

      - `AnthropicActor object`

        - `type: optional "anthropic_actor"`

          default: anthropic_actor

        - `email_address: optional string or null`

          format: email

      - `SystemActor object`

        Automated background processing performed by Anthropic systems, acting
        without a user or customer credential.

        - `type: optional "system_actor"`

          default: system_actor

        - `service: optional string or null`

          Name of the automated process that performed the action, when known.

      - `AgentActor object`

        An agent acting under its own identity rather than a user's.

        - `type: optional "agent_actor"`

          default: agent_actor

        - `agent_id: string`

          The agent's ID, such as "cagt_01HX...".

      - `AdminAPIKeyActor object`

        - `type: optional "admin_api_key_actor"`

          default: admin_api_key_actor

        - `admin_api_key_id: string`

        - `ip_address: string`

        - `user_agent: string`

      - `ServiceAccountActor object`

        - `type: optional "service_account_actor"`

          default: service_account_actor

        - `ip_address: string`

        - `service_account_id: string`

        - `user_agent: string`

      - `ScimDirectorySyncActor object`

        - `type: optional "scim_directory_sync_actor"`

          default: scim_directory_sync_actor

        - `directory_id: string`

        - `workos_event_id: string`

        - `idp_connection_type: optional string or null`

      - `FederatedIdentityActor object`

        A federated external workload authenticated via a verified OIDC token.

        Carries the verified issuer, subject, and audience claims from the
        presented JWT.

        - `type: optional "federated_identity_actor"`

          default: federated_identity_actor

        - `issuer: string`

        - `subject: string`

        - `audience: optional array of string`

        - `ip_address: optional string or null`

        - `user_agent: optional string or null`

      - `FederatedActor object`

        An external identity asserted by a trusted provider — a cloud-provider
        gateway or a customer-registered federation issuer — acting without an
        Anthropic-provisioned account or service account.

        - `type: optional "federated_actor"`

          default: federated_actor

        - `provider: Aws or Azure or Gcp or Oidc`

          - `Aws object`

            Asserting party: the AWS account the organization is bound to.

            - `type: optional "aws"`

              default: aws

            - `account_id: string`

            - `signed_principal: string`

              The AWS-signed ARN of the IAM principal that requested the token.

          - `Azure object`

            Asserting party: the Azure subscription the organization is bound to.

            - `type: optional "azure"`

              default: azure

            - `subscription_id: string`

          - `Gcp object`

            Asserting party: the GCP project the organization is bound to.

            - `type: optional "gcp"`

              default: gcp

            - `project_number: string`

          - `Oidc object`

            Asserting party: a customer-registered OIDC federation issuer.

            - `type: optional "oidc"`

              default: oidc

            - `issuer: optional string or null`

              The federation issuer's URL. Null when the presented credential failed verification.

        - `ip_address: optional string or null`

        - `subject: optional string or null`

          The provider's verified identifier for the caller; its form depends on the provider.

        - `user_agent: optional string or null`

      - `AttestedDeviceActor object`

        An attested mobile device authenticated via Apple App Attest.

        - `type: optional "attested_device_actor"`

          default: attested_device_actor

        - `external_client_id: string`

        - `kid_hash: string`

        - `ip_address: optional string or null`

        - `user_agent: optional string or null`

    - `claude_project_id: string`

      Tagged ID of the project the sync source was disconnected from.

    - `claude_project_sync_source_id: string`

      Tagged ID of the per-project sync source that was deleted.

    - `provider: string`

      The external provider backing the sync source. Always `unspecified` for deletion events.

    - `id: optional string`

      Unique identifier for the activity e.g. 'activity_abcd1234'

    - `created_at: optional string`

      When this activity occurred.

      format: date-time

    - `organization_id: optional string or null`

      Organization ID this activity is associated with

    - `organization_uuid: optional string or null`

      Organization UUID where the activity occurred. Null when the activity is not tied to an organization (for example, login and logout events or calls to the Compliance API).

  - `ClaudeProjectSyncSourceUpdated object`

    A Claude project sync source's configuration was updated.

    - `type: optional "claude_project_sync_source_updated"`

      default: claude_project_sync_source_updated

    - `actor: APIActor or UserActor or UnauthenticatedUserActor or 9 more`

      - `APIActor object`

        - `type: optional "api_actor"`

          default: api_actor

        - `api_key_id: string`

        - `ip_address: string`

        - `user_agent: string`

      - `UserActor object`

        - `type: optional "user_actor"`

          default: user_actor

        - `email_address: string`

          format: email

        - `ip_address: string`

        - `user_agent: string`

        - `user_id: string`

      - `UnauthenticatedUserActor object`

        - `type: optional "unauthenticated_user_actor"`

          default: unauthenticated_user_actor

        - `ip_address: string`

        - `user_agent: string`

        - `unauthenticated_email_address: optional string or null`

          format: email

      - `AnthropicActor object`

        - `type: optional "anthropic_actor"`

          default: anthropic_actor

        - `email_address: optional string or null`

          format: email

      - `SystemActor object`

        Automated background processing performed by Anthropic systems, acting
        without a user or customer credential.

        - `type: optional "system_actor"`

          default: system_actor

        - `service: optional string or null`

          Name of the automated process that performed the action, when known.

      - `AgentActor object`

        An agent acting under its own identity rather than a user's.

        - `type: optional "agent_actor"`

          default: agent_actor

        - `agent_id: string`

          The agent's ID, such as "cagt_01HX...".

      - `AdminAPIKeyActor object`

        - `type: optional "admin_api_key_actor"`

          default: admin_api_key_actor

        - `admin_api_key_id: string`

        - `ip_address: string`

        - `user_agent: string`

      - `ServiceAccountActor object`

        - `type: optional "service_account_actor"`

          default: service_account_actor

        - `ip_address: string`

        - `service_account_id: string`

        - `user_agent: string`

      - `ScimDirectorySyncActor object`

        - `type: optional "scim_directory_sync_actor"`

          default: scim_directory_sync_actor

        - `directory_id: string`

        - `workos_event_id: string`

        - `idp_connection_type: optional string or null`

      - `FederatedIdentityActor object`

        A federated external workload authenticated via a verified OIDC token.

        Carries the verified issuer, subject, and audience claims from the
        presented JWT.

        - `type: optional "federated_identity_actor"`

          default: federated_identity_actor

        - `issuer: string`

        - `subject: string`

        - `audience: optional array of string`

        - `ip_address: optional string or null`

        - `user_agent: optional string or null`

      - `FederatedActor object`

        An external identity asserted by a trusted provider — a cloud-provider
        gateway or a customer-registered federation issuer — acting without an
        Anthropic-provisioned account or service account.

        - `type: optional "federated_actor"`

          default: federated_actor

        - `provider: Aws or Azure or Gcp or Oidc`

          - `Aws object`

            Asserting party: the AWS account the organization is bound to.

            - `type: optional "aws"`

              default: aws

            - `account_id: string`

            - `signed_principal: string`

              The AWS-signed ARN of the IAM principal that requested the token.

          - `Azure object`

            Asserting party: the Azure subscription the organization is bound to.

            - `type: optional "azure"`

              default: azure

            - `subscription_id: string`

          - `Gcp object`

            Asserting party: the GCP project the organization is bound to.

            - `type: optional "gcp"`

              default: gcp

            - `project_number: string`

          - `Oidc object`

            Asserting party: a customer-registered OIDC federation issuer.

            - `type: optional "oidc"`

              default: oidc

            - `issuer: optional string or null`

              The federation issuer's URL. Null when the presented credential failed verification.

        - `ip_address: optional string or null`

        - `subject: optional string or null`

          The provider's verified identifier for the caller; its form depends on the provider.

        - `user_agent: optional string or null`

      - `AttestedDeviceActor object`

        An attested mobile device authenticated via Apple App Attest.

        - `type: optional "attested_device_actor"`

          default: attested_device_actor

        - `external_client_id: string`

        - `kid_hash: string`

        - `ip_address: optional string or null`

        - `user_agent: optional string or null`

    - `claude_project_id: string`

      Tagged ID of the project the sync source belongs to.

    - `claude_project_sync_source_id: string`

      Tagged ID of the per-project sync source that was updated.

    - `provider: string`

      The external provider backing the sync source, e.g. `github`, `google_drive`, `outline`, `slack`, `salesforce`, `google_calendar`, `gmail`, `asana`, or `mcp_resources`.

    - `id: optional string`

      Unique identifier for the activity e.g. 'activity_abcd1234'

    - `config_changed: optional boolean or null`

      Whether the update changed the stored sync-source configuration, including sync settings such as path filters. False for a re-sync or a metadata-only refresh of the same resource.

    - `created_at: optional string`

      When this activity occurred.

      format: date-time

    - `organization_id: optional string or null`

      Organization ID this activity is associated with

    - `organization_uuid: optional string or null`

      Organization UUID where the activity occurred. Null when the activity is not tied to an organization (for example, login and logout events or calls to the Compliance API).

    - `resource_descriptor: optional string or null`

      A short provider-specific identifier for the external resource after the update, e.g. `owner/repo` for GitHub or a file ID for Google Drive.

  - `ClaudeProjectTagKeyCreated object`

    A tag key for Claude projects, such as a cost code, was created.

    - `type: optional "claude_project_tag_key_created"`

      default: claude_project_tag_key_created

    - `actor: APIActor or UserActor or UnauthenticatedUserActor or 9 more`

      - `APIActor object`

        - `type: optional "api_actor"`

          default: api_actor

        - `api_key_id: string`

        - `ip_address: string`

        - `user_agent: string`

      - `UserActor object`

        - `type: optional "user_actor"`

          default: user_actor

        - `email_address: string`

          format: email

        - `ip_address: string`

        - `user_agent: string`

        - `user_id: string`

      - `UnauthenticatedUserActor object`

        - `type: optional "unauthenticated_user_actor"`

          default: unauthenticated_user_actor

        - `ip_address: string`

        - `user_agent: string`

        - `unauthenticated_email_address: optional string or null`

          format: email

      - `AnthropicActor object`

        - `type: optional "anthropic_actor"`

          default: anthropic_actor

        - `email_address: optional string or null`

          format: email

      - `SystemActor object`

        Automated background processing performed by Anthropic systems, acting
        without a user or customer credential.

        - `type: optional "system_actor"`

          default: system_actor

        - `service: optional string or null`

          Name of the automated process that performed the action, when known.

      - `AgentActor object`

        An agent acting under its own identity rather than a user's.

        - `type: optional "agent_actor"`

          default: agent_actor

        - `agent_id: string`

          The agent's ID, such as "cagt_01HX...".

      - `AdminAPIKeyActor object`

        - `type: optional "admin_api_key_actor"`

          default: admin_api_key_actor

        - `admin_api_key_id: string`

        - `ip_address: string`

        - `user_agent: string`

      - `ServiceAccountActor object`

        - `type: optional "service_account_actor"`

          default: service_account_actor

        - `ip_address: string`

        - `service_account_id: string`

        - `user_agent: string`

      - `ScimDirectorySyncActor object`

        - `type: optional "scim_directory_sync_actor"`

          default: scim_directory_sync_actor

        - `directory_id: string`

        - `workos_event_id: string`

        - `idp_connection_type: optional string or null`

      - `FederatedIdentityActor object`

        A federated external workload authenticated via a verified OIDC token.

        Carries the verified issuer, subject, and audience claims from the
        presented JWT.

        - `type: optional "federated_identity_actor"`

          default: federated_identity_actor

        - `issuer: string`

        - `subject: string`

        - `audience: optional array of string`

        - `ip_address: optional string or null`

        - `user_agent: optional string or null`

      - `FederatedActor object`

        An external identity asserted by a trusted provider — a cloud-provider
        gateway or a customer-registered federation issuer — acting without an
        Anthropic-provisioned account or service account.

        - `type: optional "federated_actor"`

          default: federated_actor

        - `provider: Aws or Azure or Gcp or Oidc`

          - `Aws object`

            Asserting party: the AWS account the organization is bound to.

            - `type: optional "aws"`

              default: aws

            - `account_id: string`

            - `signed_principal: string`

              The AWS-signed ARN of the IAM principal that requested the token.

          - `Azure object`

            Asserting party: the Azure subscription the organization is bound to.

            - `type: optional "azure"`

              default: azure

            - `subscription_id: string`

          - `Gcp object`

            Asserting party: the GCP project the organization is bound to.

            - `type: optional "gcp"`

              default: gcp

            - `project_number: string`

          - `Oidc object`

            Asserting party: a customer-registered OIDC federation issuer.

            - `type: optional "oidc"`

              default: oidc

            - `issuer: optional string or null`

              The federation issuer's URL. Null when the presented credential failed verification.

        - `ip_address: optional string or null`

        - `subject: optional string or null`

          The provider's verified identifier for the caller; its form depends on the provider.

        - `user_agent: optional string or null`

      - `AttestedDeviceActor object`

        An attested mobile device authenticated via Apple App Attest.

        - `type: optional "attested_device_actor"`

          default: attested_device_actor

        - `external_client_id: string`

        - `kid_hash: string`

        - `ip_address: optional string or null`

        - `user_agent: optional string or null`

    - `claude_project_tag_key_id: string`

      Tagged ID of the tag key, e.g. "tkey_01Ab...".

    - `id: optional string`

      Unique identifier for the activity e.g. 'activity_abcd1234'

    - `created_at: optional string`

      When this activity occurred.

      format: date-time

    - `organization_id: optional string or null`

      Organization ID this activity is associated with

    - `organization_uuid: optional string or null`

      Organization UUID where the activity occurred. Null when the activity is not tied to an organization (for example, login and logout events or calls to the Compliance API).

  - `ClaudeProjectTagKeyUpdated object`

    A tag key for Claude projects was archived or made active again, its setting for asking for a value on new projects or for allowing or requiring the key on chats and sessions was changed, or it was switched between accepting any value and accepting only values from its list.

    - `type: optional "claude_project_tag_key_updated"`

      default: claude_project_tag_key_updated

    - `action: "allow_on_chats_and_sessions_updated" or "allowed_values_changed" or "archived" or 4 more`

      What changed: "archived" (the key can no longer be given a new value on a project, and projects keep the value they have), "unarchived" (the archived key is active again), "prompt_on_new_projects_updated" (the setting for asking for a value on new projects was changed), "allow_on_chats_and_sessions_updated" (the setting for allowing the key on chats and sessions was changed), "require_on_chats_and_sessions_updated" (the setting for requiring the key on chats and sessions was changed) or "allowed_values_changed" (the key was switched between accepting any value and accepting only values from its list).

      - `"allow_on_chats_and_sessions_updated"`

      - `"allowed_values_changed"`

      - `"archived"`

      - `"prompt_on_new_projects_updated"`

      - `"require_on_chats_and_sessions_updated"`

      - `"unarchived"`

      - `"unspecified"`

    - `actor: APIActor or UserActor or UnauthenticatedUserActor or 9 more`

      - `APIActor object`

        - `type: optional "api_actor"`

          default: api_actor

        - `api_key_id: string`

        - `ip_address: string`

        - `user_agent: string`

      - `UserActor object`

        - `type: optional "user_actor"`

          default: user_actor

        - `email_address: string`

          format: email

        - `ip_address: string`

        - `user_agent: string`

        - `user_id: string`

      - `UnauthenticatedUserActor object`

        - `type: optional "unauthenticated_user_actor"`

          default: unauthenticated_user_actor

        - `ip_address: string`

        - `user_agent: string`

        - `unauthenticated_email_address: optional string or null`

          format: email

      - `AnthropicActor object`

        - `type: optional "anthropic_actor"`

          default: anthropic_actor

        - `email_address: optional string or null`

          format: email

      - `SystemActor object`

        Automated background processing performed by Anthropic systems, acting
        without a user or customer credential.

        - `type: optional "system_actor"`

          default: system_actor

        - `service: optional string or null`

          Name of the automated process that performed the action, when known.

      - `AgentActor object`

        An agent acting under its own identity rather than a user's.

        - `type: optional "agent_actor"`

          default: agent_actor

        - `agent_id: string`

          The agent's ID, such as "cagt_01HX...".

      - `AdminAPIKeyActor object`

        - `type: optional "admin_api_key_actor"`

          default: admin_api_key_actor

        - `admin_api_key_id: string`

        - `ip_address: string`

        - `user_agent: string`

      - `ServiceAccountActor object`

        - `type: optional "service_account_actor"`

          default: service_account_actor

        - `ip_address: string`

        - `service_account_id: string`

        - `user_agent: string`

      - `ScimDirectorySyncActor object`

        - `type: optional "scim_directory_sync_actor"`

          default: scim_directory_sync_actor

        - `directory_id: string`

        - `workos_event_id: string`

        - `idp_connection_type: optional string or null`

      - `FederatedIdentityActor object`

        A federated external workload authenticated via a verified OIDC token.

        Carries the verified issuer, subject, and audience claims from the
        presented JWT.

        - `type: optional "federated_identity_actor"`

          default: federated_identity_actor

        - `issuer: string`

        - `subject: string`

        - `audience: optional array of string`

        - `ip_address: optional string or null`

        - `user_agent: optional string or null`

      - `FederatedActor object`

        An external identity asserted by a trusted provider — a cloud-provider
        gateway or a customer-registered federation issuer — acting without an
        Anthropic-provisioned account or service account.

        - `type: optional "federated_actor"`

          default: federated_actor

        - `provider: Aws or Azure or Gcp or Oidc`

          - `Aws object`

            Asserting party: the AWS account the organization is bound to.

            - `type: optional "aws"`

              default: aws

            - `account_id: string`

            - `signed_principal: string`

              The AWS-signed ARN of the IAM principal that requested the token.

          - `Azure object`

            Asserting party: the Azure subscription the organization is bound to.

            - `type: optional "azure"`

              default: azure

            - `subscription_id: string`

          - `Gcp object`

            Asserting party: the GCP project the organization is bound to.

            - `type: optional "gcp"`

              default: gcp

            - `project_number: string`

          - `Oidc object`

            Asserting party: a customer-registered OIDC federation issuer.

            - `type: optional "oidc"`

              default: oidc

            - `issuer: optional string or null`

              The federation issuer's URL. Null when the presented credential failed verification.

        - `ip_address: optional string or null`

        - `subject: optional string or null`

          The provider's verified identifier for the caller; its form depends on the provider.

        - `user_agent: optional string or null`

      - `AttestedDeviceActor object`

        An attested mobile device authenticated via Apple App Attest.

        - `type: optional "attested_device_actor"`

          default: attested_device_actor

        - `external_client_id: string`

        - `kid_hash: string`

        - `ip_address: optional string or null`

        - `user_agent: optional string or null`

    - `claude_project_tag_key_id: string`

      Tagged ID of the tag key, e.g. "tkey_01Ab...".

    - `id: optional string`

      Unique identifier for the activity e.g. 'activity_abcd1234'

    - `allow_on_chats_and_sessions: optional boolean or null`

      True when people can now put this key on chats and sessions; null unless action is "allow_on_chats_and_sessions_updated".

    - `allowed_values_type: optional "any" or "list" or "unspecified" or null`

      Which values the key accepts after the change: "any" (a value need not be on the key's list) or "list" (only values from the key's list); present only when action is "allowed_values_changed".

      - `"any"`

      - `"list"`

      - `"unspecified"`

    - `created_at: optional string`

      When this activity occurred.

      format: date-time

    - `organization_id: optional string or null`

      Organization ID this activity is associated with

    - `organization_uuid: optional string or null`

      Organization UUID where the activity occurred. Null when the activity is not tied to an organization (for example, login and logout events or calls to the Compliance API).

    - `prompt_on_new_projects: optional boolean or null`

      True when someone creating a project is now asked for a value for this key; present only when action is "prompt_on_new_projects_updated" or "unarchived".

    - `require_on_chats_and_sessions: optional boolean or null`

      True when an admin now requires this key on chats and sessions; null unless action is "require_on_chats_and_sessions_updated".

  - `ClaudeProjectTagKeyValuesUpdated object`

    Values were added to, put back on or archived from the list of values a tag key for Claude projects accepts.

    - `type: optional "claude_project_tag_key_values_updated"`

      default: claude_project_tag_key_values_updated

    - `actor: APIActor or UserActor or UnauthenticatedUserActor or 9 more`

      - `APIActor object`

        - `type: optional "api_actor"`

          default: api_actor

        - `api_key_id: string`

        - `ip_address: string`

        - `user_agent: string`

      - `UserActor object`

        - `type: optional "user_actor"`

          default: user_actor

        - `email_address: string`

          format: email

        - `ip_address: string`

        - `user_agent: string`

        - `user_id: string`

      - `UnauthenticatedUserActor object`

        - `type: optional "unauthenticated_user_actor"`

          default: unauthenticated_user_actor

        - `ip_address: string`

        - `user_agent: string`

        - `unauthenticated_email_address: optional string or null`

          format: email

      - `AnthropicActor object`

        - `type: optional "anthropic_actor"`

          default: anthropic_actor

        - `email_address: optional string or null`

          format: email

      - `SystemActor object`

        Automated background processing performed by Anthropic systems, acting
        without a user or customer credential.

        - `type: optional "system_actor"`

          default: system_actor

        - `service: optional string or null`

          Name of the automated process that performed the action, when known.

      - `AgentActor object`

        An agent acting under its own identity rather than a user's.

        - `type: optional "agent_actor"`

          default: agent_actor

        - `agent_id: string`

          The agent's ID, such as "cagt_01HX...".

      - `AdminAPIKeyActor object`

        - `type: optional "admin_api_key_actor"`

          default: admin_api_key_actor

        - `admin_api_key_id: string`

        - `ip_address: string`

        - `user_agent: string`

      - `ServiceAccountActor object`

        - `type: optional "service_account_actor"`

          default: service_account_actor

        - `ip_address: string`

        - `service_account_id: string`

        - `user_agent: string`

      - `ScimDirectorySyncActor object`

        - `type: optional "scim_directory_sync_actor"`

          default: scim_directory_sync_actor

        - `directory_id: string`

        - `workos_event_id: string`

        - `idp_connection_type: optional string or null`

      - `FederatedIdentityActor object`

        A federated external workload authenticated via a verified OIDC token.

        Carries the verified issuer, subject, and audience claims from the
        presented JWT.

        - `type: optional "federated_identity_actor"`

          default: federated_identity_actor

        - `issuer: string`

        - `subject: string`

        - `audience: optional array of string`

        - `ip_address: optional string or null`

        - `user_agent: optional string or null`

      - `FederatedActor object`

        An external identity asserted by a trusted provider — a cloud-provider
        gateway or a customer-registered federation issuer — acting without an
        Anthropic-provisioned account or service account.

        - `type: optional "federated_actor"`

          default: federated_actor

        - `provider: Aws or Azure or Gcp or Oidc`

          - `Aws object`

            Asserting party: the AWS account the organization is bound to.

            - `type: optional "aws"`

              default: aws

            - `account_id: string`

            - `signed_principal: string`

              The AWS-signed ARN of the IAM principal that requested the token.

          - `Azure object`

            Asserting party: the Azure subscription the organization is bound to.

            - `type: optional "azure"`

              default: azure

            - `subscription_id: string`

          - `Gcp object`

            Asserting party: the GCP project the organization is bound to.

            - `type: optional "gcp"`

              default: gcp

            - `project_number: string`

          - `Oidc object`

            Asserting party: a customer-registered OIDC federation issuer.

            - `type: optional "oidc"`

              default: oidc

            - `issuer: optional string or null`

              The federation issuer's URL. Null when the presented credential failed verification.

        - `ip_address: optional string or null`

        - `subject: optional string or null`

          The provider's verified identifier for the caller; its form depends on the provider.

        - `user_agent: optional string or null`

      - `AttestedDeviceActor object`

        An attested mobile device authenticated via Apple App Attest.

        - `type: optional "attested_device_actor"`

          default: attested_device_actor

        - `external_client_id: string`

        - `kid_hash: string`

        - `ip_address: optional string or null`

        - `user_agent: optional string or null`

    - `added_count: number`

      Number of values added to the list.

    - `archived_count: number`

      Number of values archived from the list.

    - `claude_project_tag_key_id: string`

      Tagged ID of the tag key whose list changed, e.g. "tkey_01Ab...".

    - `unarchived_count: number`

      Number of archived values put back on the list.

    - `id: optional string`

      Unique identifier for the activity e.g. 'activity_abcd1234'

    - `created_at: optional string`

      When this activity occurred.

      format: date-time

    - `organization_id: optional string or null`

      Organization ID this activity is associated with

    - `organization_uuid: optional string or null`

      Organization UUID where the activity occurred. Null when the activity is not tied to an organization (for example, login and logout events or calls to the Compliance API).

  - `ClaudeProjectTagsUpdated object`

    The tags on a Claude project were changed: a value was set or changed for some tag keys, or removed for others.

    - `type: optional "claude_project_tags_updated"`

      default: claude_project_tags_updated

    - `actor: APIActor or UserActor or UnauthenticatedUserActor or 9 more`

      - `APIActor object`

        - `type: optional "api_actor"`

          default: api_actor

        - `api_key_id: string`

        - `ip_address: string`

        - `user_agent: string`

      - `UserActor object`

        - `type: optional "user_actor"`

          default: user_actor

        - `email_address: string`

          format: email

        - `ip_address: string`

        - `user_agent: string`

        - `user_id: string`

      - `UnauthenticatedUserActor object`

        - `type: optional "unauthenticated_user_actor"`

          default: unauthenticated_user_actor

        - `ip_address: string`

        - `user_agent: string`

        - `unauthenticated_email_address: optional string or null`

          format: email

      - `AnthropicActor object`

        - `type: optional "anthropic_actor"`

          default: anthropic_actor

        - `email_address: optional string or null`

          format: email

      - `SystemActor object`

        Automated background processing performed by Anthropic systems, acting
        without a user or customer credential.

        - `type: optional "system_actor"`

          default: system_actor

        - `service: optional string or null`

          Name of the automated process that performed the action, when known.

      - `AgentActor object`

        An agent acting under its own identity rather than a user's.

        - `type: optional "agent_actor"`

          default: agent_actor

        - `agent_id: string`

          The agent's ID, such as "cagt_01HX...".

      - `AdminAPIKeyActor object`

        - `type: optional "admin_api_key_actor"`

          default: admin_api_key_actor

        - `admin_api_key_id: string`

        - `ip_address: string`

        - `user_agent: string`

      - `ServiceAccountActor object`

        - `type: optional "service_account_actor"`

          default: service_account_actor

        - `ip_address: string`

        - `service_account_id: string`

        - `user_agent: string`

      - `ScimDirectorySyncActor object`

        - `type: optional "scim_directory_sync_actor"`

          default: scim_directory_sync_actor

        - `directory_id: string`

        - `workos_event_id: string`

        - `idp_connection_type: optional string or null`

      - `FederatedIdentityActor object`

        A federated external workload authenticated via a verified OIDC token.

        Carries the verified issuer, subject, and audience claims from the
        presented JWT.

        - `type: optional "federated_identity_actor"`

          default: federated_identity_actor

        - `issuer: string`

        - `subject: string`

        - `audience: optional array of string`

        - `ip_address: optional string or null`

        - `user_agent: optional string or null`

      - `FederatedActor object`

        An external identity asserted by a trusted provider — a cloud-provider
        gateway or a customer-registered federation issuer — acting without an
        Anthropic-provisioned account or service account.

        - `type: optional "federated_actor"`

          default: federated_actor

        - `provider: Aws or Azure or Gcp or Oidc`

          - `Aws object`

            Asserting party: the AWS account the organization is bound to.

            - `type: optional "aws"`

              default: aws

            - `account_id: string`

            - `signed_principal: string`

              The AWS-signed ARN of the IAM principal that requested the token.

          - `Azure object`

            Asserting party: the Azure subscription the organization is bound to.

            - `type: optional "azure"`

              default: azure

            - `subscription_id: string`

          - `Gcp object`

            Asserting party: the GCP project the organization is bound to.

            - `type: optional "gcp"`

              default: gcp

            - `project_number: string`

          - `Oidc object`

            Asserting party: a customer-registered OIDC federation issuer.

            - `type: optional "oidc"`

              default: oidc

            - `issuer: optional string or null`

              The federation issuer's URL. Null when the presented credential failed verification.

        - `ip_address: optional string or null`

        - `subject: optional string or null`

          The provider's verified identifier for the caller; its form depends on the provider.

        - `user_agent: optional string or null`

      - `AttestedDeviceActor object`

        An attested mobile device authenticated via Apple App Attest.

        - `type: optional "attested_device_actor"`

          default: attested_device_actor

        - `external_client_id: string`

        - `kid_hash: string`

        - `ip_address: optional string or null`

        - `user_agent: optional string or null`

    - `claude_project_id: string`

      Tagged ID of the project.

    - `id: optional string`

      Unique identifier for the activity e.g. 'activity_abcd1234'

    - `created_at: optional string`

      When this activity occurred.

      format: date-time

    - `organization_id: optional string or null`

      Organization ID this activity is associated with

    - `organization_uuid: optional string or null`

      Organization UUID where the activity occurred. Null when the activity is not tied to an organization (for example, login and logout events or calls to the Compliance API).

    - `removed_claude_project_tag_key_ids: optional array of string`

      Tagged IDs of the tag keys whose value was removed from the project.

    - `set_claude_project_tag_key_ids: optional array of string`

      Tagged IDs of the tag keys whose value on the project was set or changed.

  - `ClaudePublishedArtifactRestored object`

    A published artifact that Anthropic had unpublished was made available again by Anthropic, reversing any `claude_published_artifact_deleted` activity recorded for it.

    - `type: optional "claude_published_artifact_restored"`

      default: claude_published_artifact_restored

    - `actor: APIActor or UserActor or UnauthenticatedUserActor or 9 more`

      - `APIActor object`

        - `type: optional "api_actor"`

          default: api_actor

        - `api_key_id: string`

        - `ip_address: string`

        - `user_agent: string`

      - `UserActor object`

        - `type: optional "user_actor"`

          default: user_actor

        - `email_address: string`

          format: email

        - `ip_address: string`

        - `user_agent: string`

        - `user_id: string`

      - `UnauthenticatedUserActor object`

        - `type: optional "unauthenticated_user_actor"`

          default: unauthenticated_user_actor

        - `ip_address: string`

        - `user_agent: string`

        - `unauthenticated_email_address: optional string or null`

          format: email

      - `AnthropicActor object`

        - `type: optional "anthropic_actor"`

          default: anthropic_actor

        - `email_address: optional string or null`

          format: email

      - `SystemActor object`

        Automated background processing performed by Anthropic systems, acting
        without a user or customer credential.

        - `type: optional "system_actor"`

          default: system_actor

        - `service: optional string or null`

          Name of the automated process that performed the action, when known.

      - `AgentActor object`

        An agent acting under its own identity rather than a user's.

        - `type: optional "agent_actor"`

          default: agent_actor

        - `agent_id: string`

          The agent's ID, such as "cagt_01HX...".

      - `AdminAPIKeyActor object`

        - `type: optional "admin_api_key_actor"`

          default: admin_api_key_actor

        - `admin_api_key_id: string`

        - `ip_address: string`

        - `user_agent: string`

      - `ServiceAccountActor object`

        - `type: optional "service_account_actor"`

          default: service_account_actor

        - `ip_address: string`

        - `service_account_id: string`

        - `user_agent: string`

      - `ScimDirectorySyncActor object`

        - `type: optional "scim_directory_sync_actor"`

          default: scim_directory_sync_actor

        - `directory_id: string`

        - `workos_event_id: string`

        - `idp_connection_type: optional string or null`

      - `FederatedIdentityActor object`

        A federated external workload authenticated via a verified OIDC token.

        Carries the verified issuer, subject, and audience claims from the
        presented JWT.

        - `type: optional "federated_identity_actor"`

          default: federated_identity_actor

        - `issuer: string`

        - `subject: string`

        - `audience: optional array of string`

        - `ip_address: optional string or null`

        - `user_agent: optional string or null`

      - `FederatedActor object`

        An external identity asserted by a trusted provider — a cloud-provider
        gateway or a customer-registered federation issuer — acting without an
        Anthropic-provisioned account or service account.

        - `type: optional "federated_actor"`

          default: federated_actor

        - `provider: Aws or Azure or Gcp or Oidc`

          - `Aws object`

            Asserting party: the AWS account the organization is bound to.

            - `type: optional "aws"`

              default: aws

            - `account_id: string`

            - `signed_principal: string`

              The AWS-signed ARN of the IAM principal that requested the token.

          - `Azure object`

            Asserting party: the Azure subscription the organization is bound to.

            - `type: optional "azure"`

              default: azure

            - `subscription_id: string`

          - `Gcp object`

            Asserting party: the GCP project the organization is bound to.

            - `type: optional "gcp"`

              default: gcp

            - `project_number: string`

          - `Oidc object`

            Asserting party: a customer-registered OIDC federation issuer.

            - `type: optional "oidc"`

              default: oidc

            - `issuer: optional string or null`

              The federation issuer's URL. Null when the presented credential failed verification.

        - `ip_address: optional string or null`

        - `subject: optional string or null`

          The provider's verified identifier for the caller; its form depends on the provider.

        - `user_agent: optional string or null`

      - `AttestedDeviceActor object`

        An attested mobile device authenticated via Apple App Attest.

        - `type: optional "attested_device_actor"`

          default: attested_device_actor

        - `external_client_id: string`

        - `kid_hash: string`

        - `ip_address: optional string or null`

        - `user_agent: optional string or null`

    - `claude_published_artifact_id: string`

      The published artifact's identifier.

    - `id: optional string`

      Unique identifier for the activity e.g. 'activity_abcd1234'

    - `created_at: optional string`

      When this activity occurred.

      format: date-time

    - `organization_id: optional string or null`

      Organization ID this activity is associated with

    - `organization_uuid: optional string or null`

      Organization UUID where the activity occurred. Null when the activity is not tied to an organization (for example, login and logout events or calls to the Compliance API).

  - `ClaudeSecurityAccessTokenCreated object`

    A user created a personal access token for the Claude Security API.

    - `type: optional "claude_security_access_token_created"`

      default: claude_security_access_token_created

    - `actor: APIActor or UserActor or UnauthenticatedUserActor or 9 more`

      - `APIActor object`

        - `type: optional "api_actor"`

          default: api_actor

        - `api_key_id: string`

        - `ip_address: string`

        - `user_agent: string`

      - `UserActor object`

        - `type: optional "user_actor"`

          default: user_actor

        - `email_address: string`

          format: email

        - `ip_address: string`

        - `user_agent: string`

        - `user_id: string`

      - `UnauthenticatedUserActor object`

        - `type: optional "unauthenticated_user_actor"`

          default: unauthenticated_user_actor

        - `ip_address: string`

        - `user_agent: string`

        - `unauthenticated_email_address: optional string or null`

          format: email

      - `AnthropicActor object`

        - `type: optional "anthropic_actor"`

          default: anthropic_actor

        - `email_address: optional string or null`

          format: email

      - `SystemActor object`

        Automated background processing performed by Anthropic systems, acting
        without a user or customer credential.

        - `type: optional "system_actor"`

          default: system_actor

        - `service: optional string or null`

          Name of the automated process that performed the action, when known.

      - `AgentActor object`

        An agent acting under its own identity rather than a user's.

        - `type: optional "agent_actor"`

          default: agent_actor

        - `agent_id: string`

          The agent's ID, such as "cagt_01HX...".

      - `AdminAPIKeyActor object`

        - `type: optional "admin_api_key_actor"`

          default: admin_api_key_actor

        - `admin_api_key_id: string`

        - `ip_address: string`

        - `user_agent: string`

      - `ServiceAccountActor object`

        - `type: optional "service_account_actor"`

          default: service_account_actor

        - `ip_address: string`

        - `service_account_id: string`

        - `user_agent: string`

      - `ScimDirectorySyncActor object`

        - `type: optional "scim_directory_sync_actor"`

          default: scim_directory_sync_actor

        - `directory_id: string`

        - `workos_event_id: string`

        - `idp_connection_type: optional string or null`

      - `FederatedIdentityActor object`

        A federated external workload authenticated via a verified OIDC token.

        Carries the verified issuer, subject, and audience claims from the
        presented JWT.

        - `type: optional "federated_identity_actor"`

          default: federated_identity_actor

        - `issuer: string`

        - `subject: string`

        - `audience: optional array of string`

        - `ip_address: optional string or null`

        - `user_agent: optional string or null`

      - `FederatedActor object`

        An external identity asserted by a trusted provider — a cloud-provider
        gateway or a customer-registered federation issuer — acting without an
        Anthropic-provisioned account or service account.

        - `type: optional "federated_actor"`

          default: federated_actor

        - `provider: Aws or Azure or Gcp or Oidc`

          - `Aws object`

            Asserting party: the AWS account the organization is bound to.

            - `type: optional "aws"`

              default: aws

            - `account_id: string`

            - `signed_principal: string`

              The AWS-signed ARN of the IAM principal that requested the token.

          - `Azure object`

            Asserting party: the Azure subscription the organization is bound to.

            - `type: optional "azure"`

              default: azure

            - `subscription_id: string`

          - `Gcp object`

            Asserting party: the GCP project the organization is bound to.

            - `type: optional "gcp"`

              default: gcp

            - `project_number: string`

          - `Oidc object`

            Asserting party: a customer-registered OIDC federation issuer.

            - `type: optional "oidc"`

              default: oidc

            - `issuer: optional string or null`

              The federation issuer's URL. Null when the presented credential failed verification.

        - `ip_address: optional string or null`

        - `subject: optional string or null`

          The provider's verified identifier for the caller; its form depends on the provider.

        - `user_agent: optional string or null`

      - `AttestedDeviceActor object`

        An attested mobile device authenticated via Apple App Attest.

        - `type: optional "attested_device_actor"`

          default: attested_device_actor

        - `external_client_id: string`

        - `kid_hash: string`

        - `ip_address: optional string or null`

        - `user_agent: optional string or null`

    - `token_id: string`

      Tagged ID of the created token, e.g. "sctk_...". The token itself is never recorded.

    - `id: optional string`

      Unique identifier for the activity e.g. 'activity_abcd1234'

    - `created_at: optional string`

      When this activity occurred.

      format: date-time

    - `expires_at: optional string or null`

      When the token expires.

      format: date-time

    - `organization_id: optional string or null`

      Organization ID this activity is associated with

    - `organization_uuid: optional string or null`

      Organization UUID where the activity occurred. Null when the activity is not tied to an organization (for example, login and logout events or calls to the Compliance API).

  - `ClaudeSecurityAccessTokenRevoked object`

    A user revoked one of their personal access tokens for the Claude Security API. Some revocations are not recorded, such as those made outside Claude Security.

    - `type: optional "claude_security_access_token_revoked"`

      default: claude_security_access_token_revoked

    - `actor: APIActor or UserActor or UnauthenticatedUserActor or 9 more`

      - `APIActor object`

        - `type: optional "api_actor"`

          default: api_actor

        - `api_key_id: string`

        - `ip_address: string`

        - `user_agent: string`

      - `UserActor object`

        - `type: optional "user_actor"`

          default: user_actor

        - `email_address: string`

          format: email

        - `ip_address: string`

        - `user_agent: string`

        - `user_id: string`

      - `UnauthenticatedUserActor object`

        - `type: optional "unauthenticated_user_actor"`

          default: unauthenticated_user_actor

        - `ip_address: string`

        - `user_agent: string`

        - `unauthenticated_email_address: optional string or null`

          format: email

      - `AnthropicActor object`

        - `type: optional "anthropic_actor"`

          default: anthropic_actor

        - `email_address: optional string or null`

          format: email

      - `SystemActor object`

        Automated background processing performed by Anthropic systems, acting
        without a user or customer credential.

        - `type: optional "system_actor"`

          default: system_actor

        - `service: optional string or null`

          Name of the automated process that performed the action, when known.

      - `AgentActor object`

        An agent acting under its own identity rather than a user's.

        - `type: optional "agent_actor"`

          default: agent_actor

        - `agent_id: string`

          The agent's ID, such as "cagt_01HX...".

      - `AdminAPIKeyActor object`

        - `type: optional "admin_api_key_actor"`

          default: admin_api_key_actor

        - `admin_api_key_id: string`

        - `ip_address: string`

        - `user_agent: string`

      - `ServiceAccountActor object`

        - `type: optional "service_account_actor"`

          default: service_account_actor

        - `ip_address: string`

        - `service_account_id: string`

        - `user_agent: string`

      - `ScimDirectorySyncActor object`

        - `type: optional "scim_directory_sync_actor"`

          default: scim_directory_sync_actor

        - `directory_id: string`

        - `workos_event_id: string`

        - `idp_connection_type: optional string or null`

      - `FederatedIdentityActor object`

        A federated external workload authenticated via a verified OIDC token.

        Carries the verified issuer, subject, and audience claims from the
        presented JWT.

        - `type: optional "federated_identity_actor"`

          default: federated_identity_actor

        - `issuer: string`

        - `subject: string`

        - `audience: optional array of string`

        - `ip_address: optional string or null`

        - `user_agent: optional string or null`

      - `FederatedActor object`

        An external identity asserted by a trusted provider — a cloud-provider
        gateway or a customer-registered federation issuer — acting without an
        Anthropic-provisioned account or service account.

        - `type: optional "federated_actor"`

          default: federated_actor

        - `provider: Aws or Azure or Gcp or Oidc`

          - `Aws object`

            Asserting party: the AWS account the organization is bound to.

            - `type: optional "aws"`

              default: aws

            - `account_id: string`

            - `signed_principal: string`

              The AWS-signed ARN of the IAM principal that requested the token.

          - `Azure object`

            Asserting party: the Azure subscription the organization is bound to.

            - `type: optional "azure"`

              default: azure

            - `subscription_id: string`

          - `Gcp object`

            Asserting party: the GCP project the organization is bound to.

            - `type: optional "gcp"`

              default: gcp

            - `project_number: string`

          - `Oidc object`

            Asserting party: a customer-registered OIDC federation issuer.

            - `type: optional "oidc"`

              default: oidc

            - `issuer: optional string or null`

              The federation issuer's URL. Null when the presented credential failed verification.

        - `ip_address: optional string or null`

        - `subject: optional string or null`

          The provider's verified identifier for the caller; its form depends on the provider.

        - `user_agent: optional string or null`

      - `AttestedDeviceActor object`

        An attested mobile device authenticated via Apple App Attest.

        - `type: optional "attested_device_actor"`

          default: attested_device_actor

        - `external_client_id: string`

        - `kid_hash: string`

        - `ip_address: optional string or null`

        - `user_agent: optional string or null`

    - `token_id: string`

      Tagged ID of the revoked token, e.g. "sctk_...".

    - `id: optional string`

      Unique identifier for the activity e.g. 'activity_abcd1234'

    - `created_at: optional string`

      When this activity occurred.

      format: date-time

    - `organization_id: optional string or null`

      Organization ID this activity is associated with

    - `organization_uuid: optional string or null`

      Organization UUID where the activity occurred. Null when the activity is not tied to an organization (for example, login and logout events or calls to the Compliance API).

  - `ClaudeSecurityFindingDeleted object`

    A Claude Security finding was permanently deleted by a user.

    - `type: optional "claude_security_finding_deleted"`

      default: claude_security_finding_deleted

    - `actor: APIActor or UserActor or UnauthenticatedUserActor or 9 more`

      - `APIActor object`

        - `type: optional "api_actor"`

          default: api_actor

        - `api_key_id: string`

        - `ip_address: string`

        - `user_agent: string`

      - `UserActor object`

        - `type: optional "user_actor"`

          default: user_actor

        - `email_address: string`

          format: email

        - `ip_address: string`

        - `user_agent: string`

        - `user_id: string`

      - `UnauthenticatedUserActor object`

        - `type: optional "unauthenticated_user_actor"`

          default: unauthenticated_user_actor

        - `ip_address: string`

        - `user_agent: string`

        - `unauthenticated_email_address: optional string or null`

          format: email

      - `AnthropicActor object`

        - `type: optional "anthropic_actor"`

          default: anthropic_actor

        - `email_address: optional string or null`

          format: email

      - `SystemActor object`

        Automated background processing performed by Anthropic systems, acting
        without a user or customer credential.

        - `type: optional "system_actor"`

          default: system_actor

        - `service: optional string or null`

          Name of the automated process that performed the action, when known.

      - `AgentActor object`

        An agent acting under its own identity rather than a user's.

        - `type: optional "agent_actor"`

          default: agent_actor

        - `agent_id: string`

          The agent's ID, such as "cagt_01HX...".

      - `AdminAPIKeyActor object`

        - `type: optional "admin_api_key_actor"`

          default: admin_api_key_actor

        - `admin_api_key_id: string`

        - `ip_address: string`

        - `user_agent: string`

      - `ServiceAccountActor object`

        - `type: optional "service_account_actor"`

          default: service_account_actor

        - `ip_address: string`

        - `service_account_id: string`

        - `user_agent: string`

      - `ScimDirectorySyncActor object`

        - `type: optional "scim_directory_sync_actor"`

          default: scim_directory_sync_actor

        - `directory_id: string`

        - `workos_event_id: string`

        - `idp_connection_type: optional string or null`

      - `FederatedIdentityActor object`

        A federated external workload authenticated via a verified OIDC token.

        Carries the verified issuer, subject, and audience claims from the
        presented JWT.

        - `type: optional "federated_identity_actor"`

          default: federated_identity_actor

        - `issuer: string`

        - `subject: string`

        - `audience: optional array of string`

        - `ip_address: optional string or null`

        - `user_agent: optional string or null`

      - `FederatedActor object`

        An external identity asserted by a trusted provider — a cloud-provider
        gateway or a customer-registered federation issuer — acting without an
        Anthropic-provisioned account or service account.

        - `type: optional "federated_actor"`

          default: federated_actor

        - `provider: Aws or Azure or Gcp or Oidc`

          - `Aws object`

            Asserting party: the AWS account the organization is bound to.

            - `type: optional "aws"`

              default: aws

            - `account_id: string`

            - `signed_principal: string`

              The AWS-signed ARN of the IAM principal that requested the token.

          - `Azure object`

            Asserting party: the Azure subscription the organization is bound to.

            - `type: optional "azure"`

              default: azure

            - `subscription_id: string`

          - `Gcp object`

            Asserting party: the GCP project the organization is bound to.

            - `type: optional "gcp"`

              default: gcp

            - `project_number: string`

          - `Oidc object`

            Asserting party: a customer-registered OIDC federation issuer.

            - `type: optional "oidc"`

              default: oidc

            - `issuer: optional string or null`

              The federation issuer's URL. Null when the presented credential failed verification.

        - `ip_address: optional string or null`

        - `subject: optional string or null`

          The provider's verified identifier for the caller; its form depends on the provider.

        - `user_agent: optional string or null`

      - `AttestedDeviceActor object`

        An attested mobile device authenticated via Apple App Attest.

        - `type: optional "attested_device_actor"`

          default: attested_device_actor

        - `external_client_id: string`

        - `kid_hash: string`

        - `ip_address: optional string or null`

        - `user_agent: optional string or null`

    - `finding_id: string`

      The finding that was deleted, e.g. "find_...".

    - `scan_project_id: string`

      The scan project the finding belonged to, e.g. "spj_...".

    - `id: optional string`

      Unique identifier for the activity e.g. 'activity_abcd1234'

    - `access_via: optional "member" or "organization_admin" or "organization_capability" or 3 more or null`

      How the actor was authorized to make this change: "owner" (the scan project's owner), "member" (an individually added member), "organization_share" (the project is shared with the actor's organization), "organization_admin" (an administrator of the organization's security scanning), or "organization_capability" (one of the organization's all-projects capabilities, such as "Manage all projects", which apply to every project in their workspace). Absent when no project relationship was involved; events recorded before this field was introduced omit it.

      - `"member"`

      - `"organization_admin"`

      - `"organization_capability"`

      - `"organization_share"`

      - `"owner"`

      - `"unspecified"`

    - `created_at: optional string`

      When this activity occurred.

      format: date-time

    - `organization_id: optional string or null`

      Organization ID this activity is associated with

    - `organization_uuid: optional string or null`

      Organization UUID where the activity occurred. Null when the activity is not tied to an organization (for example, login and logout events or calls to the Compliance API).

  - `ClaudeSecurityFindingUpdated object`

    A Claude Security finding was resolved or reopened by a user, or by an automated Claude Security process (a system actor whose service field names the process).

    - `type: optional "claude_security_finding_updated"`

      default: claude_security_finding_updated

    - `action: "reopened" or "resolved" or "unspecified"`

      The state change applied to the finding.

      - `"reopened"`

      - `"resolved"`

      - `"unspecified"`

    - `actor: APIActor or UserActor or UnauthenticatedUserActor or 9 more`

      - `APIActor object`

        - `type: optional "api_actor"`

          default: api_actor

        - `api_key_id: string`

        - `ip_address: string`

        - `user_agent: string`

      - `UserActor object`

        - `type: optional "user_actor"`

          default: user_actor

        - `email_address: string`

          format: email

        - `ip_address: string`

        - `user_agent: string`

        - `user_id: string`

      - `UnauthenticatedUserActor object`

        - `type: optional "unauthenticated_user_actor"`

          default: unauthenticated_user_actor

        - `ip_address: string`

        - `user_agent: string`

        - `unauthenticated_email_address: optional string or null`

          format: email

      - `AnthropicActor object`

        - `type: optional "anthropic_actor"`

          default: anthropic_actor

        - `email_address: optional string or null`

          format: email

      - `SystemActor object`

        Automated background processing performed by Anthropic systems, acting
        without a user or customer credential.

        - `type: optional "system_actor"`

          default: system_actor

        - `service: optional string or null`

          Name of the automated process that performed the action, when known.

      - `AgentActor object`

        An agent acting under its own identity rather than a user's.

        - `type: optional "agent_actor"`

          default: agent_actor

        - `agent_id: string`

          The agent's ID, such as "cagt_01HX...".

      - `AdminAPIKeyActor object`

        - `type: optional "admin_api_key_actor"`

          default: admin_api_key_actor

        - `admin_api_key_id: string`

        - `ip_address: string`

        - `user_agent: string`

      - `ServiceAccountActor object`

        - `type: optional "service_account_actor"`

          default: service_account_actor

        - `ip_address: string`

        - `service_account_id: string`

        - `user_agent: string`

      - `ScimDirectorySyncActor object`

        - `type: optional "scim_directory_sync_actor"`

          default: scim_directory_sync_actor

        - `directory_id: string`

        - `workos_event_id: string`

        - `idp_connection_type: optional string or null`

      - `FederatedIdentityActor object`

        A federated external workload authenticated via a verified OIDC token.

        Carries the verified issuer, subject, and audience claims from the
        presented JWT.

        - `type: optional "federated_identity_actor"`

          default: federated_identity_actor

        - `issuer: string`

        - `subject: string`

        - `audience: optional array of string`

        - `ip_address: optional string or null`

        - `user_agent: optional string or null`

      - `FederatedActor object`

        An external identity asserted by a trusted provider — a cloud-provider
        gateway or a customer-registered federation issuer — acting without an
        Anthropic-provisioned account or service account.

        - `type: optional "federated_actor"`

          default: federated_actor

        - `provider: Aws or Azure or Gcp or Oidc`

          - `Aws object`

            Asserting party: the AWS account the organization is bound to.

            - `type: optional "aws"`

              default: aws

            - `account_id: string`

            - `signed_principal: string`

              The AWS-signed ARN of the IAM principal that requested the token.

          - `Azure object`

            Asserting party: the Azure subscription the organization is bound to.

            - `type: optional "azure"`

              default: azure

            - `subscription_id: string`

          - `Gcp object`

            Asserting party: the GCP project the organization is bound to.

            - `type: optional "gcp"`

              default: gcp

            - `project_number: string`

          - `Oidc object`

            Asserting party: a customer-registered OIDC federation issuer.

            - `type: optional "oidc"`

              default: oidc

            - `issuer: optional string or null`

              The federation issuer's URL. Null when the presented credential failed verification.

        - `ip_address: optional string or null`

        - `subject: optional string or null`

          The provider's verified identifier for the caller; its form depends on the provider.

        - `user_agent: optional string or null`

      - `AttestedDeviceActor object`

        An attested mobile device authenticated via Apple App Attest.

        - `type: optional "attested_device_actor"`

          default: attested_device_actor

        - `external_client_id: string`

        - `kid_hash: string`

        - `ip_address: optional string or null`

        - `user_agent: optional string or null`

    - `finding_id: string`

      The finding that was acted on, e.g. "find_...".

    - `scan_project_id: string`

      The scan project the finding belongs to, e.g. "spj_...".

    - `id: optional string`

      Unique identifier for the activity e.g. 'activity_abcd1234'

    - `access_via: optional "member" or "organization_admin" or "organization_capability" or 3 more or null`

      How the actor was authorized to make this change: "owner" (the scan project's owner), "member" (an individually added member), "organization_share" (the project is shared with the actor's organization), "organization_admin" (an administrator of the organization's security scanning), or "organization_capability" (one of the organization's all-projects capabilities, such as "Manage all projects", which apply to every project in their workspace). Absent when the change was made by an automated process, or when no project relationship was involved; events recorded before this field was introduced omit it.

      - `"member"`

      - `"organization_admin"`

      - `"organization_capability"`

      - `"organization_share"`

      - `"owner"`

      - `"unspecified"`

    - `created_at: optional string`

      When this activity occurred.

      format: date-time

    - `organization_id: optional string or null`

      Organization ID this activity is associated with

    - `organization_uuid: optional string or null`

      Organization UUID where the activity occurred. Null when the activity is not tied to an organization (for example, login and logout events or calls to the Compliance API).

    - `resolution_reason: optional string or null`

      The categorized reason the finding was resolved: "false_positive", "accepted_risk", "fixed", "duplicate", or "other". Set only when the action is "resolved".

  - `ClaudeSecurityKnowledgeDocumentCreated object`

    A knowledge document was created in a Claude Security scan project.

    - `type: optional "claude_security_knowledge_document_created"`

      default: claude_security_knowledge_document_created

    - `actor: APIActor or UserActor or UnauthenticatedUserActor or 9 more`

      - `APIActor object`

        - `type: optional "api_actor"`

          default: api_actor

        - `api_key_id: string`

        - `ip_address: string`

        - `user_agent: string`

      - `UserActor object`

        - `type: optional "user_actor"`

          default: user_actor

        - `email_address: string`

          format: email

        - `ip_address: string`

        - `user_agent: string`

        - `user_id: string`

      - `UnauthenticatedUserActor object`

        - `type: optional "unauthenticated_user_actor"`

          default: unauthenticated_user_actor

        - `ip_address: string`

        - `user_agent: string`

        - `unauthenticated_email_address: optional string or null`

          format: email

      - `AnthropicActor object`

        - `type: optional "anthropic_actor"`

          default: anthropic_actor

        - `email_address: optional string or null`

          format: email

      - `SystemActor object`

        Automated background processing performed by Anthropic systems, acting
        without a user or customer credential.

        - `type: optional "system_actor"`

          default: system_actor

        - `service: optional string or null`

          Name of the automated process that performed the action, when known.

      - `AgentActor object`

        An agent acting under its own identity rather than a user's.

        - `type: optional "agent_actor"`

          default: agent_actor

        - `agent_id: string`

          The agent's ID, such as "cagt_01HX...".

      - `AdminAPIKeyActor object`

        - `type: optional "admin_api_key_actor"`

          default: admin_api_key_actor

        - `admin_api_key_id: string`

        - `ip_address: string`

        - `user_agent: string`

      - `ServiceAccountActor object`

        - `type: optional "service_account_actor"`

          default: service_account_actor

        - `ip_address: string`

        - `service_account_id: string`

        - `user_agent: string`

      - `ScimDirectorySyncActor object`

        - `type: optional "scim_directory_sync_actor"`

          default: scim_directory_sync_actor

        - `directory_id: string`

        - `workos_event_id: string`

        - `idp_connection_type: optional string or null`

      - `FederatedIdentityActor object`

        A federated external workload authenticated via a verified OIDC token.

        Carries the verified issuer, subject, and audience claims from the
        presented JWT.

        - `type: optional "federated_identity_actor"`

          default: federated_identity_actor

        - `issuer: string`

        - `subject: string`

        - `audience: optional array of string`

        - `ip_address: optional string or null`

        - `user_agent: optional string or null`

      - `FederatedActor object`

        An external identity asserted by a trusted provider — a cloud-provider
        gateway or a customer-registered federation issuer — acting without an
        Anthropic-provisioned account or service account.

        - `type: optional "federated_actor"`

          default: federated_actor

        - `provider: Aws or Azure or Gcp or Oidc`

          - `Aws object`

            Asserting party: the AWS account the organization is bound to.

            - `type: optional "aws"`

              default: aws

            - `account_id: string`

            - `signed_principal: string`

              The AWS-signed ARN of the IAM principal that requested the token.

          - `Azure object`

            Asserting party: the Azure subscription the organization is bound to.

            - `type: optional "azure"`

              default: azure

            - `subscription_id: string`

          - `Gcp object`

            Asserting party: the GCP project the organization is bound to.

            - `type: optional "gcp"`

              default: gcp

            - `project_number: string`

          - `Oidc object`

            Asserting party: a customer-registered OIDC federation issuer.

            - `type: optional "oidc"`

              default: oidc

            - `issuer: optional string or null`

              The federation issuer's URL. Null when the presented credential failed verification.

        - `ip_address: optional string or null`

        - `subject: optional string or null`

          The provider's verified identifier for the caller; its form depends on the provider.

        - `user_agent: optional string or null`

      - `AttestedDeviceActor object`

        An attested mobile device authenticated via Apple App Attest.

        - `type: optional "attested_device_actor"`

          default: attested_device_actor

        - `external_client_id: string`

        - `kid_hash: string`

        - `ip_address: optional string or null`

        - `user_agent: optional string or null`

    - `memory_id: string`

      The memory ID of the knowledge document that was created, e.g. "mem_...".

    - `scan_project_id: string`

      The scan project the document belongs to, e.g. "spj_...".

    - `workspace_id: string`

      The workspace the scan project belongs to, e.g. "wrkspc_...".

    - `id: optional string`

      Unique identifier for the activity e.g. 'activity_abcd1234'

    - `access_via: optional "member" or "organization_admin" or "organization_capability" or 3 more or null`

      How the actor was authorized to make this change: "owner" (the scan project's owner), "member" (an individually added member), "organization_share" (the project is shared with the actor's organization), "organization_admin" (an administrator of the organization's security scanning), or "organization_capability" (one of the organization's all-projects capabilities, such as "Manage all projects", which apply to every project in their workspace). Absent when no project relationship was involved; events recorded before this field was introduced omit it.

      - `"member"`

      - `"organization_admin"`

      - `"organization_capability"`

      - `"organization_share"`

      - `"owner"`

      - `"unspecified"`

    - `created_at: optional string`

      When this activity occurred.

      format: date-time

    - `memory_version_id: optional string or null`

      The version of the document this change produced, e.g. "memver_...", which links this event to the document's version history; absent in the rare case that no version identifier is available for the change.

    - `organization_id: optional string or null`

      Organization ID this activity is associated with

    - `organization_uuid: optional string or null`

      Organization UUID where the activity occurred. Null when the activity is not tied to an organization (for example, login and logout events or calls to the Compliance API).

  - `ClaudeSecurityKnowledgeDocumentDeleted object`

    A knowledge document was deleted from a Claude Security scan project.

    - `type: optional "claude_security_knowledge_document_deleted"`

      default: claude_security_knowledge_document_deleted

    - `actor: APIActor or UserActor or UnauthenticatedUserActor or 9 more`

      - `APIActor object`

        - `type: optional "api_actor"`

          default: api_actor

        - `api_key_id: string`

        - `ip_address: string`

        - `user_agent: string`

      - `UserActor object`

        - `type: optional "user_actor"`

          default: user_actor

        - `email_address: string`

          format: email

        - `ip_address: string`

        - `user_agent: string`

        - `user_id: string`

      - `UnauthenticatedUserActor object`

        - `type: optional "unauthenticated_user_actor"`

          default: unauthenticated_user_actor

        - `ip_address: string`

        - `user_agent: string`

        - `unauthenticated_email_address: optional string or null`

          format: email

      - `AnthropicActor object`

        - `type: optional "anthropic_actor"`

          default: anthropic_actor

        - `email_address: optional string or null`

          format: email

      - `SystemActor object`

        Automated background processing performed by Anthropic systems, acting
        without a user or customer credential.

        - `type: optional "system_actor"`

          default: system_actor

        - `service: optional string or null`

          Name of the automated process that performed the action, when known.

      - `AgentActor object`

        An agent acting under its own identity rather than a user's.

        - `type: optional "agent_actor"`

          default: agent_actor

        - `agent_id: string`

          The agent's ID, such as "cagt_01HX...".

      - `AdminAPIKeyActor object`

        - `type: optional "admin_api_key_actor"`

          default: admin_api_key_actor

        - `admin_api_key_id: string`

        - `ip_address: string`

        - `user_agent: string`

      - `ServiceAccountActor object`

        - `type: optional "service_account_actor"`

          default: service_account_actor

        - `ip_address: string`

        - `service_account_id: string`

        - `user_agent: string`

      - `ScimDirectorySyncActor object`

        - `type: optional "scim_directory_sync_actor"`

          default: scim_directory_sync_actor

        - `directory_id: string`

        - `workos_event_id: string`

        - `idp_connection_type: optional string or null`

      - `FederatedIdentityActor object`

        A federated external workload authenticated via a verified OIDC token.

        Carries the verified issuer, subject, and audience claims from the
        presented JWT.

        - `type: optional "federated_identity_actor"`

          default: federated_identity_actor

        - `issuer: string`

        - `subject: string`

        - `audience: optional array of string`

        - `ip_address: optional string or null`

        - `user_agent: optional string or null`

      - `FederatedActor object`

        An external identity asserted by a trusted provider — a cloud-provider
        gateway or a customer-registered federation issuer — acting without an
        Anthropic-provisioned account or service account.

        - `type: optional "federated_actor"`

          default: federated_actor

        - `provider: Aws or Azure or Gcp or Oidc`

          - `Aws object`

            Asserting party: the AWS account the organization is bound to.

            - `type: optional "aws"`

              default: aws

            - `account_id: string`

            - `signed_principal: string`

              The AWS-signed ARN of the IAM principal that requested the token.

          - `Azure object`

            Asserting party: the Azure subscription the organization is bound to.

            - `type: optional "azure"`

              default: azure

            - `subscription_id: string`

          - `Gcp object`

            Asserting party: the GCP project the organization is bound to.

            - `type: optional "gcp"`

              default: gcp

            - `project_number: string`

          - `Oidc object`

            Asserting party: a customer-registered OIDC federation issuer.

            - `type: optional "oidc"`

              default: oidc

            - `issuer: optional string or null`

              The federation issuer's URL. Null when the presented credential failed verification.

        - `ip_address: optional string or null`

        - `subject: optional string or null`

          The provider's verified identifier for the caller; its form depends on the provider.

        - `user_agent: optional string or null`

      - `AttestedDeviceActor object`

        An attested mobile device authenticated via Apple App Attest.

        - `type: optional "attested_device_actor"`

          default: attested_device_actor

        - `external_client_id: string`

        - `kid_hash: string`

        - `ip_address: optional string or null`

        - `user_agent: optional string or null`

    - `memory_id: string`

      The memory ID of the knowledge document that was deleted, e.g. "mem_..."; empty when the deletion did not return the document's ID.

    - `scan_project_id: string`

      The scan project the document belonged to, e.g. "spj_...".

    - `workspace_id: string`

      The workspace the scan project belongs to, e.g. "wrkspc_...".

    - `id: optional string`

      Unique identifier for the activity e.g. 'activity_abcd1234'

    - `access_via: optional "member" or "organization_admin" or "organization_capability" or 3 more or null`

      How the actor was authorized to make this change: "owner" (the scan project's owner), "member" (an individually added member), "organization_share" (the project is shared with the actor's organization), "organization_admin" (an administrator of the organization's security scanning), or "organization_capability" (one of the organization's all-projects capabilities, such as "Manage all projects", which apply to every project in their workspace). Absent when no project relationship was involved.

      - `"member"`

      - `"organization_admin"`

      - `"organization_capability"`

      - `"organization_share"`

      - `"owner"`

      - `"unspecified"`

    - `created_at: optional string`

      When this activity occurred.

      format: date-time

    - `organization_id: optional string or null`

      Organization ID this activity is associated with

    - `organization_uuid: optional string or null`

      Organization UUID where the activity occurred. Null when the activity is not tied to an organization (for example, login and logout events or calls to the Compliance API).

    - `previous_memory_version_id: optional string or null`

      The document's current version when it was deleted, e.g. "memver_...", which links this event to the document's version history; absent when it could not be confirmed which version was deleted.

  - `ClaudeSecurityKnowledgeDocumentUpdated object`

    A Claude Security scan project's knowledge document, such as its threat model, was changed.

    - `type: optional "claude_security_knowledge_document_updated"`

      default: claude_security_knowledge_document_updated

    - `actor: APIActor or UserActor or UnauthenticatedUserActor or 9 more`

      - `APIActor object`

        - `type: optional "api_actor"`

          default: api_actor

        - `api_key_id: string`

        - `ip_address: string`

        - `user_agent: string`

      - `UserActor object`

        - `type: optional "user_actor"`

          default: user_actor

        - `email_address: string`

          format: email

        - `ip_address: string`

        - `user_agent: string`

        - `user_id: string`

      - `UnauthenticatedUserActor object`

        - `type: optional "unauthenticated_user_actor"`

          default: unauthenticated_user_actor

        - `ip_address: string`

        - `user_agent: string`

        - `unauthenticated_email_address: optional string or null`

          format: email

      - `AnthropicActor object`

        - `type: optional "anthropic_actor"`

          default: anthropic_actor

        - `email_address: optional string or null`

          format: email

      - `SystemActor object`

        Automated background processing performed by Anthropic systems, acting
        without a user or customer credential.

        - `type: optional "system_actor"`

          default: system_actor

        - `service: optional string or null`

          Name of the automated process that performed the action, when known.

      - `AgentActor object`

        An agent acting under its own identity rather than a user's.

        - `type: optional "agent_actor"`

          default: agent_actor

        - `agent_id: string`

          The agent's ID, such as "cagt_01HX...".

      - `AdminAPIKeyActor object`

        - `type: optional "admin_api_key_actor"`

          default: admin_api_key_actor

        - `admin_api_key_id: string`

        - `ip_address: string`

        - `user_agent: string`

      - `ServiceAccountActor object`

        - `type: optional "service_account_actor"`

          default: service_account_actor

        - `ip_address: string`

        - `service_account_id: string`

        - `user_agent: string`

      - `ScimDirectorySyncActor object`

        - `type: optional "scim_directory_sync_actor"`

          default: scim_directory_sync_actor

        - `directory_id: string`

        - `workos_event_id: string`

        - `idp_connection_type: optional string or null`

      - `FederatedIdentityActor object`

        A federated external workload authenticated via a verified OIDC token.

        Carries the verified issuer, subject, and audience claims from the
        presented JWT.

        - `type: optional "federated_identity_actor"`

          default: federated_identity_actor

        - `issuer: string`

        - `subject: string`

        - `audience: optional array of string`

        - `ip_address: optional string or null`

        - `user_agent: optional string or null`

      - `FederatedActor object`

        An external identity asserted by a trusted provider — a cloud-provider
        gateway or a customer-registered federation issuer — acting without an
        Anthropic-provisioned account or service account.

        - `type: optional "federated_actor"`

          default: federated_actor

        - `provider: Aws or Azure or Gcp or Oidc`

          - `Aws object`

            Asserting party: the AWS account the organization is bound to.

            - `type: optional "aws"`

              default: aws

            - `account_id: string`

            - `signed_principal: string`

              The AWS-signed ARN of the IAM principal that requested the token.

          - `Azure object`

            Asserting party: the Azure subscription the organization is bound to.

            - `type: optional "azure"`

              default: azure

            - `subscription_id: string`

          - `Gcp object`

            Asserting party: the GCP project the organization is bound to.

            - `type: optional "gcp"`

              default: gcp

            - `project_number: string`

          - `Oidc object`

            Asserting party: a customer-registered OIDC federation issuer.

            - `type: optional "oidc"`

              default: oidc

            - `issuer: optional string or null`

              The federation issuer's URL. Null when the presented credential failed verification.

        - `ip_address: optional string or null`

        - `subject: optional string or null`

          The provider's verified identifier for the caller; its form depends on the provider.

        - `user_agent: optional string or null`

      - `AttestedDeviceActor object`

        An attested mobile device authenticated via Apple App Attest.

        - `type: optional "attested_device_actor"`

          default: attested_device_actor

        - `external_client_id: string`

        - `kid_hash: string`

        - `ip_address: optional string or null`

        - `user_agent: optional string or null`

    - `memory_id: string`

      The memory ID of the knowledge document that was changed, e.g. "mem_...".

    - `scan_project_id: string`

      The scan project the document belongs to, e.g. "spj_...".

    - `workspace_id: string`

      The workspace the scan project belongs to, e.g. "wrkspc_...".

    - `id: optional string`

      Unique identifier for the activity e.g. 'activity_abcd1234'

    - `access_via: optional "member" or "organization_admin" or "organization_capability" or 3 more or null`

      How the actor was authorized to make this change: "owner" (the scan project's owner), "member" (an individually added member), "organization_share" (the project is shared with the actor's organization), "organization_admin" (an administrator of the organization's security scanning), or "organization_capability" (one of the organization's all-projects capabilities, such as "Manage all projects", which apply to every project in their workspace). Absent when no project relationship was involved; events recorded before this field was introduced omit it.

      - `"member"`

      - `"organization_admin"`

      - `"organization_capability"`

      - `"organization_share"`

      - `"owner"`

      - `"unspecified"`

    - `created_at: optional string`

      When this activity occurred.

      format: date-time

    - `memory_version_id: optional string or null`

      The version of the document this change produced, e.g. "memver_...", which links this event to the document's version history; absent in the rare case that no version identifier is available for the change.

    - `organization_id: optional string or null`

      Organization ID this activity is associated with

    - `organization_uuid: optional string or null`

      Organization UUID where the activity occurred. Null when the activity is not tied to an organization (for example, login and logout events or calls to the Compliance API).

    - `updated_fields: optional array of string`

      The parts of the document that were changed: "content" (its text), "name". Absent or empty on events that did not record which parts were changed.

  - `ClaudeSecurityKnowledgeDocumentVersionRestored object`

    An earlier version of a Claude Security scan project's knowledge document, such as its threat model, was written back as the document's newest version.

    - `type: optional "claude_security_knowledge_document_version_restored"`

      default: claude_security_knowledge_document_version_restored

    - `actor: APIActor or UserActor or UnauthenticatedUserActor or 9 more`

      - `APIActor object`

        - `type: optional "api_actor"`

          default: api_actor

        - `api_key_id: string`

        - `ip_address: string`

        - `user_agent: string`

      - `UserActor object`

        - `type: optional "user_actor"`

          default: user_actor

        - `email_address: string`

          format: email

        - `ip_address: string`

        - `user_agent: string`

        - `user_id: string`

      - `UnauthenticatedUserActor object`

        - `type: optional "unauthenticated_user_actor"`

          default: unauthenticated_user_actor

        - `ip_address: string`

        - `user_agent: string`

        - `unauthenticated_email_address: optional string or null`

          format: email

      - `AnthropicActor object`

        - `type: optional "anthropic_actor"`

          default: anthropic_actor

        - `email_address: optional string or null`

          format: email

      - `SystemActor object`

        Automated background processing performed by Anthropic systems, acting
        without a user or customer credential.

        - `type: optional "system_actor"`

          default: system_actor

        - `service: optional string or null`

          Name of the automated process that performed the action, when known.

      - `AgentActor object`

        An agent acting under its own identity rather than a user's.

        - `type: optional "agent_actor"`

          default: agent_actor

        - `agent_id: string`

          The agent's ID, such as "cagt_01HX...".

      - `AdminAPIKeyActor object`

        - `type: optional "admin_api_key_actor"`

          default: admin_api_key_actor

        - `admin_api_key_id: string`

        - `ip_address: string`

        - `user_agent: string`

      - `ServiceAccountActor object`

        - `type: optional "service_account_actor"`

          default: service_account_actor

        - `ip_address: string`

        - `service_account_id: string`

        - `user_agent: string`

      - `ScimDirectorySyncActor object`

        - `type: optional "scim_directory_sync_actor"`

          default: scim_directory_sync_actor

        - `directory_id: string`

        - `workos_event_id: string`

        - `idp_connection_type: optional string or null`

      - `FederatedIdentityActor object`

        A federated external workload authenticated via a verified OIDC token.

        Carries the verified issuer, subject, and audience claims from the
        presented JWT.

        - `type: optional "federated_identity_actor"`

          default: federated_identity_actor

        - `issuer: string`

        - `subject: string`

        - `audience: optional array of string`

        - `ip_address: optional string or null`

        - `user_agent: optional string or null`

      - `FederatedActor object`

        An external identity asserted by a trusted provider — a cloud-provider
        gateway or a customer-registered federation issuer — acting without an
        Anthropic-provisioned account or service account.

        - `type: optional "federated_actor"`

          default: federated_actor

        - `provider: Aws or Azure or Gcp or Oidc`

          - `Aws object`

            Asserting party: the AWS account the organization is bound to.

            - `type: optional "aws"`

              default: aws

            - `account_id: string`

            - `signed_principal: string`

              The AWS-signed ARN of the IAM principal that requested the token.

          - `Azure object`

            Asserting party: the Azure subscription the organization is bound to.

            - `type: optional "azure"`

              default: azure

            - `subscription_id: string`

          - `Gcp object`

            Asserting party: the GCP project the organization is bound to.

            - `type: optional "gcp"`

              default: gcp

            - `project_number: string`

          - `Oidc object`

            Asserting party: a customer-registered OIDC federation issuer.

            - `type: optional "oidc"`

              default: oidc

            - `issuer: optional string or null`

              The federation issuer's URL. Null when the presented credential failed verification.

        - `ip_address: optional string or null`

        - `subject: optional string or null`

          The provider's verified identifier for the caller; its form depends on the provider.

        - `user_agent: optional string or null`

      - `AttestedDeviceActor object`

        An attested mobile device authenticated via Apple App Attest.

        - `type: optional "attested_device_actor"`

          default: attested_device_actor

        - `external_client_id: string`

        - `kid_hash: string`

        - `ip_address: optional string or null`

        - `user_agent: optional string or null`

    - `memory_id: string`

      The memory ID of the knowledge document that was restored, e.g. "mem_...".

    - `restored_from_memory_version_id: string`

      The earlier version whose text was written back, e.g. "memver_...".

    - `scan_project_id: string`

      The scan project the document belongs to, e.g. "spj_...".

    - `workspace_id: string`

      The workspace the scan project belongs to, e.g. "wrkspc_...".

    - `id: optional string`

      Unique identifier for the activity e.g. 'activity_abcd1234'

    - `access_via: optional "member" or "organization_admin" or "organization_capability" or 3 more or null`

      How the actor was authorized to make this change: "owner" (the scan project's owner), "member" (an individually added member), "organization_share" (the project is shared with the actor's organization), "organization_admin" (an administrator of the organization's security scanning), or "organization_capability" (one of the organization's all-projects capabilities, such as "Manage all projects", which apply to every project in their workspace). Absent when no project relationship was involved; events recorded before this field was introduced omit it.

      - `"member"`

      - `"organization_admin"`

      - `"organization_capability"`

      - `"organization_share"`

      - `"owner"`

      - `"unspecified"`

    - `created_at: optional string`

      When this activity occurred.

      format: date-time

    - `memory_version_id: optional string or null`

      The new version this restore produced, e.g. "memver_...", which links this event to the document's version history; absent in the rare case that no version identifier is available for the change.

    - `organization_id: optional string or null`

      Organization ID this activity is associated with

    - `organization_uuid: optional string or null`

      Organization UUID where the activity occurred. Null when the activity is not tied to an organization (for example, login and logout events or calls to the Compliance API).

  - `ClaudeSecurityScanProjectAssetAdded object`

    A repository was added to a Claude Security scan project.

    - `type: optional "claude_security_scan_project_asset_added"`

      default: claude_security_scan_project_asset_added

    - `actor: APIActor or UserActor or UnauthenticatedUserActor or 9 more`

      - `APIActor object`

        - `type: optional "api_actor"`

          default: api_actor

        - `api_key_id: string`

        - `ip_address: string`

        - `user_agent: string`

      - `UserActor object`

        - `type: optional "user_actor"`

          default: user_actor

        - `email_address: string`

          format: email

        - `ip_address: string`

        - `user_agent: string`

        - `user_id: string`

      - `UnauthenticatedUserActor object`

        - `type: optional "unauthenticated_user_actor"`

          default: unauthenticated_user_actor

        - `ip_address: string`

        - `user_agent: string`

        - `unauthenticated_email_address: optional string or null`

          format: email

      - `AnthropicActor object`

        - `type: optional "anthropic_actor"`

          default: anthropic_actor

        - `email_address: optional string or null`

          format: email

      - `SystemActor object`

        Automated background processing performed by Anthropic systems, acting
        without a user or customer credential.

        - `type: optional "system_actor"`

          default: system_actor

        - `service: optional string or null`

          Name of the automated process that performed the action, when known.

      - `AgentActor object`

        An agent acting under its own identity rather than a user's.

        - `type: optional "agent_actor"`

          default: agent_actor

        - `agent_id: string`

          The agent's ID, such as "cagt_01HX...".

      - `AdminAPIKeyActor object`

        - `type: optional "admin_api_key_actor"`

          default: admin_api_key_actor

        - `admin_api_key_id: string`

        - `ip_address: string`

        - `user_agent: string`

      - `ServiceAccountActor object`

        - `type: optional "service_account_actor"`

          default: service_account_actor

        - `ip_address: string`

        - `service_account_id: string`

        - `user_agent: string`

      - `ScimDirectorySyncActor object`

        - `type: optional "scim_directory_sync_actor"`

          default: scim_directory_sync_actor

        - `directory_id: string`

        - `workos_event_id: string`

        - `idp_connection_type: optional string or null`

      - `FederatedIdentityActor object`

        A federated external workload authenticated via a verified OIDC token.

        Carries the verified issuer, subject, and audience claims from the
        presented JWT.

        - `type: optional "federated_identity_actor"`

          default: federated_identity_actor

        - `issuer: string`

        - `subject: string`

        - `audience: optional array of string`

        - `ip_address: optional string or null`

        - `user_agent: optional string or null`

      - `FederatedActor object`

        An external identity asserted by a trusted provider — a cloud-provider
        gateway or a customer-registered federation issuer — acting without an
        Anthropic-provisioned account or service account.

        - `type: optional "federated_actor"`

          default: federated_actor

        - `provider: Aws or Azure or Gcp or Oidc`

          - `Aws object`

            Asserting party: the AWS account the organization is bound to.

            - `type: optional "aws"`

              default: aws

            - `account_id: string`

            - `signed_principal: string`

              The AWS-signed ARN of the IAM principal that requested the token.

          - `Azure object`

            Asserting party: the Azure subscription the organization is bound to.

            - `type: optional "azure"`

              default: azure

            - `subscription_id: string`

          - `Gcp object`

            Asserting party: the GCP project the organization is bound to.

            - `type: optional "gcp"`

              default: gcp

            - `project_number: string`

          - `Oidc object`

            Asserting party: a customer-registered OIDC federation issuer.

            - `type: optional "oidc"`

              default: oidc

            - `issuer: optional string or null`

              The federation issuer's URL. Null when the presented credential failed verification.

        - `ip_address: optional string or null`

        - `subject: optional string or null`

          The provider's verified identifier for the caller; its form depends on the provider.

        - `user_agent: optional string or null`

      - `AttestedDeviceActor object`

        An attested mobile device authenticated via Apple App Attest.

        - `type: optional "attested_device_actor"`

          default: attested_device_actor

        - `external_client_id: string`

        - `kid_hash: string`

        - `ip_address: optional string or null`

        - `user_agent: optional string or null`

    - `asset_id: string`

      The asset ID of the repository, e.g. "asst_...".

    - `scan_project_id: string`

      The scan project the repository was added to, e.g. "spj_...".

    - `workspace_id: string`

      The workspace the scan project belongs to, e.g. "wrkspc_...".

    - `id: optional string`

      Unique identifier for the activity e.g. 'activity_abcd1234'

    - `access_via: optional "member" or "organization_admin" or "organization_capability" or 3 more or null`

      How the actor was authorized to make this change: "owner" (the scan project's owner), "member" (an individually added member), "organization_share" (the project is shared with the actor's organization), "organization_admin" (an administrator of the organization's security scanning), or "organization_capability" (one of the organization's all-projects capabilities, such as "Manage all projects", which apply to every project in their workspace). Absent when no project relationship was involved.

      - `"member"`

      - `"organization_admin"`

      - `"organization_capability"`

      - `"organization_share"`

      - `"owner"`

      - `"unspecified"`

    - `created_at: optional string`

      When this activity occurred.

      format: date-time

    - `organization_id: optional string or null`

      Organization ID this activity is associated with

    - `organization_uuid: optional string or null`

      Organization UUID where the activity occurred. Null when the activity is not tied to an organization (for example, login and logout events or calls to the Compliance API).

  - `ClaudeSecurityScanProjectAssetRemoved object`

    A repository was removed from a Claude Security scan project.

    - `type: optional "claude_security_scan_project_asset_removed"`

      default: claude_security_scan_project_asset_removed

    - `actor: APIActor or UserActor or UnauthenticatedUserActor or 9 more`

      - `APIActor object`

        - `type: optional "api_actor"`

          default: api_actor

        - `api_key_id: string`

        - `ip_address: string`

        - `user_agent: string`

      - `UserActor object`

        - `type: optional "user_actor"`

          default: user_actor

        - `email_address: string`

          format: email

        - `ip_address: string`

        - `user_agent: string`

        - `user_id: string`

      - `UnauthenticatedUserActor object`

        - `type: optional "unauthenticated_user_actor"`

          default: unauthenticated_user_actor

        - `ip_address: string`

        - `user_agent: string`

        - `unauthenticated_email_address: optional string or null`

          format: email

      - `AnthropicActor object`

        - `type: optional "anthropic_actor"`

          default: anthropic_actor

        - `email_address: optional string or null`

          format: email

      - `SystemActor object`

        Automated background processing performed by Anthropic systems, acting
        without a user or customer credential.

        - `type: optional "system_actor"`

          default: system_actor

        - `service: optional string or null`

          Name of the automated process that performed the action, when known.

      - `AgentActor object`

        An agent acting under its own identity rather than a user's.

        - `type: optional "agent_actor"`

          default: agent_actor

        - `agent_id: string`

          The agent's ID, such as "cagt_01HX...".

      - `AdminAPIKeyActor object`

        - `type: optional "admin_api_key_actor"`

          default: admin_api_key_actor

        - `admin_api_key_id: string`

        - `ip_address: string`

        - `user_agent: string`

      - `ServiceAccountActor object`

        - `type: optional "service_account_actor"`

          default: service_account_actor

        - `ip_address: string`

        - `service_account_id: string`

        - `user_agent: string`

      - `ScimDirectorySyncActor object`

        - `type: optional "scim_directory_sync_actor"`

          default: scim_directory_sync_actor

        - `directory_id: string`

        - `workos_event_id: string`

        - `idp_connection_type: optional string or null`

      - `FederatedIdentityActor object`

        A federated external workload authenticated via a verified OIDC token.

        Carries the verified issuer, subject, and audience claims from the
        presented JWT.

        - `type: optional "federated_identity_actor"`

          default: federated_identity_actor

        - `issuer: string`

        - `subject: string`

        - `audience: optional array of string`

        - `ip_address: optional string or null`

        - `user_agent: optional string or null`

      - `FederatedActor object`

        An external identity asserted by a trusted provider — a cloud-provider
        gateway or a customer-registered federation issuer — acting without an
        Anthropic-provisioned account or service account.

        - `type: optional "federated_actor"`

          default: federated_actor

        - `provider: Aws or Azure or Gcp or Oidc`

          - `Aws object`

            Asserting party: the AWS account the organization is bound to.

            - `type: optional "aws"`

              default: aws

            - `account_id: string`

            - `signed_principal: string`

              The AWS-signed ARN of the IAM principal that requested the token.

          - `Azure object`

            Asserting party: the Azure subscription the organization is bound to.

            - `type: optional "azure"`

              default: azure

            - `subscription_id: string`

          - `Gcp object`

            Asserting party: the GCP project the organization is bound to.

            - `type: optional "gcp"`

              default: gcp

            - `project_number: string`

          - `Oidc object`

            Asserting party: a customer-registered OIDC federation issuer.

            - `type: optional "oidc"`

              default: oidc

            - `issuer: optional string or null`

              The federation issuer's URL. Null when the presented credential failed verification.

        - `ip_address: optional string or null`

        - `subject: optional string or null`

          The provider's verified identifier for the caller; its form depends on the provider.

        - `user_agent: optional string or null`

      - `AttestedDeviceActor object`

        An attested mobile device authenticated via Apple App Attest.

        - `type: optional "attested_device_actor"`

          default: attested_device_actor

        - `external_client_id: string`

        - `kid_hash: string`

        - `ip_address: optional string or null`

        - `user_agent: optional string or null`

    - `asset_id: string`

      The asset ID of the repository, e.g. "asst_...".

    - `scan_project_id: string`

      The scan project the repository was removed from, e.g. "spj_...".

    - `workspace_id: string`

      The workspace the scan project belongs to, e.g. "wrkspc_...".

    - `id: optional string`

      Unique identifier for the activity e.g. 'activity_abcd1234'

    - `access_via: optional "member" or "organization_admin" or "organization_capability" or 3 more or null`

      How the actor was authorized to make this change: "owner" (the scan project's owner), "member" (an individually added member), "organization_share" (the project is shared with the actor's organization), "organization_admin" (an administrator of the organization's security scanning), or "organization_capability" (one of the organization's all-projects capabilities, such as "Manage all projects", which apply to every project in their workspace). Absent when no project relationship was involved.

      - `"member"`

      - `"organization_admin"`

      - `"organization_capability"`

      - `"organization_share"`

      - `"owner"`

      - `"unspecified"`

    - `created_at: optional string`

      When this activity occurred.

      format: date-time

    - `organization_id: optional string or null`

      Organization ID this activity is associated with

    - `organization_uuid: optional string or null`

      Organization UUID where the activity occurred. Null when the activity is not tied to an organization (for example, login and logout events or calls to the Compliance API).

  - `ClaudeSecurityScanProjectAssetUpdated object`

    A repository's scan settings, such as its branch or directories, were changed in a Claude Security scan project.

    - `type: optional "claude_security_scan_project_asset_updated"`

      default: claude_security_scan_project_asset_updated

    - `actor: APIActor or UserActor or UnauthenticatedUserActor or 9 more`

      - `APIActor object`

        - `type: optional "api_actor"`

          default: api_actor

        - `api_key_id: string`

        - `ip_address: string`

        - `user_agent: string`

      - `UserActor object`

        - `type: optional "user_actor"`

          default: user_actor

        - `email_address: string`

          format: email

        - `ip_address: string`

        - `user_agent: string`

        - `user_id: string`

      - `UnauthenticatedUserActor object`

        - `type: optional "unauthenticated_user_actor"`

          default: unauthenticated_user_actor

        - `ip_address: string`

        - `user_agent: string`

        - `unauthenticated_email_address: optional string or null`

          format: email

      - `AnthropicActor object`

        - `type: optional "anthropic_actor"`

          default: anthropic_actor

        - `email_address: optional string or null`

          format: email

      - `SystemActor object`

        Automated background processing performed by Anthropic systems, acting
        without a user or customer credential.

        - `type: optional "system_actor"`

          default: system_actor

        - `service: optional string or null`

          Name of the automated process that performed the action, when known.

      - `AgentActor object`

        An agent acting under its own identity rather than a user's.

        - `type: optional "agent_actor"`

          default: agent_actor

        - `agent_id: string`

          The agent's ID, such as "cagt_01HX...".

      - `AdminAPIKeyActor object`

        - `type: optional "admin_api_key_actor"`

          default: admin_api_key_actor

        - `admin_api_key_id: string`

        - `ip_address: string`

        - `user_agent: string`

      - `ServiceAccountActor object`

        - `type: optional "service_account_actor"`

          default: service_account_actor

        - `ip_address: string`

        - `service_account_id: string`

        - `user_agent: string`

      - `ScimDirectorySyncActor object`

        - `type: optional "scim_directory_sync_actor"`

          default: scim_directory_sync_actor

        - `directory_id: string`

        - `workos_event_id: string`

        - `idp_connection_type: optional string or null`

      - `FederatedIdentityActor object`

        A federated external workload authenticated via a verified OIDC token.

        Carries the verified issuer, subject, and audience claims from the
        presented JWT.

        - `type: optional "federated_identity_actor"`

          default: federated_identity_actor

        - `issuer: string`

        - `subject: string`

        - `audience: optional array of string`

        - `ip_address: optional string or null`

        - `user_agent: optional string or null`

      - `FederatedActor object`

        An external identity asserted by a trusted provider — a cloud-provider
        gateway or a customer-registered federation issuer — acting without an
        Anthropic-provisioned account or service account.

        - `type: optional "federated_actor"`

          default: federated_actor

        - `provider: Aws or Azure or Gcp or Oidc`

          - `Aws object`

            Asserting party: the AWS account the organization is bound to.

            - `type: optional "aws"`

              default: aws

            - `account_id: string`

            - `signed_principal: string`

              The AWS-signed ARN of the IAM principal that requested the token.

          - `Azure object`

            Asserting party: the Azure subscription the organization is bound to.

            - `type: optional "azure"`

              default: azure

            - `subscription_id: string`

          - `Gcp object`

            Asserting party: the GCP project the organization is bound to.

            - `type: optional "gcp"`

              default: gcp

            - `project_number: string`

          - `Oidc object`

            Asserting party: a customer-registered OIDC federation issuer.

            - `type: optional "oidc"`

              default: oidc

            - `issuer: optional string or null`

              The federation issuer's URL. Null when the presented credential failed verification.

        - `ip_address: optional string or null`

        - `subject: optional string or null`

          The provider's verified identifier for the caller; its form depends on the provider.

        - `user_agent: optional string or null`

      - `AttestedDeviceActor object`

        An attested mobile device authenticated via Apple App Attest.

        - `type: optional "attested_device_actor"`

          default: attested_device_actor

        - `external_client_id: string`

        - `kid_hash: string`

        - `ip_address: optional string or null`

        - `user_agent: optional string or null`

    - `asset_id: string`

      The asset ID of the repository, e.g. "asst_...".

    - `scan_project_id: string`

      The scan project the repository belongs to, e.g. "spj_...".

    - `workspace_id: string`

      The workspace the scan project belongs to, e.g. "wrkspc_...".

    - `id: optional string`

      Unique identifier for the activity e.g. 'activity_abcd1234'

    - `access_via: optional "member" or "organization_admin" or "organization_capability" or 3 more or null`

      How the actor was authorized to make this change: "owner" (the scan project's owner), "member" (an individually added member), "organization_share" (the project is shared with the actor's organization), "organization_admin" (an administrator of the organization's security scanning), or "organization_capability" (one of the organization's all-projects capabilities, such as "Manage all projects", which apply to every project in their workspace). Absent when no project relationship was involved.

      - `"member"`

      - `"organization_admin"`

      - `"organization_capability"`

      - `"organization_share"`

      - `"owner"`

      - `"unspecified"`

    - `created_at: optional string`

      When this activity occurred.

      format: date-time

    - `organization_id: optional string or null`

      Organization ID this activity is associated with

    - `organization_uuid: optional string or null`

      Organization UUID where the activity occurred. Null when the activity is not tied to an organization (for example, login and logout events or calls to the Compliance API).

    - `updated_fields: optional array of string`

      The settings whose value changed, e.g. "branch", "base_paths" (directories that are scanned) or "exclude_paths" (directories left out). The list can be empty.

  - `ClaudeSecurityScanProjectOwnershipTransferred object`

    Ownership of a Claude Security scan project was transferred to a member of the organization.

    - `type: optional "claude_security_scan_project_ownership_transferred"`

      default: claude_security_scan_project_ownership_transferred

    - `actor: APIActor or UserActor or UnauthenticatedUserActor or 9 more`

      - `APIActor object`

        - `type: optional "api_actor"`

          default: api_actor

        - `api_key_id: string`

        - `ip_address: string`

        - `user_agent: string`

      - `UserActor object`

        - `type: optional "user_actor"`

          default: user_actor

        - `email_address: string`

          format: email

        - `ip_address: string`

        - `user_agent: string`

        - `user_id: string`

      - `UnauthenticatedUserActor object`

        - `type: optional "unauthenticated_user_actor"`

          default: unauthenticated_user_actor

        - `ip_address: string`

        - `user_agent: string`

        - `unauthenticated_email_address: optional string or null`

          format: email

      - `AnthropicActor object`

        - `type: optional "anthropic_actor"`

          default: anthropic_actor

        - `email_address: optional string or null`

          format: email

      - `SystemActor object`

        Automated background processing performed by Anthropic systems, acting
        without a user or customer credential.

        - `type: optional "system_actor"`

          default: system_actor

        - `service: optional string or null`

          Name of the automated process that performed the action, when known.

      - `AgentActor object`

        An agent acting under its own identity rather than a user's.

        - `type: optional "agent_actor"`

          default: agent_actor

        - `agent_id: string`

          The agent's ID, such as "cagt_01HX...".

      - `AdminAPIKeyActor object`

        - `type: optional "admin_api_key_actor"`

          default: admin_api_key_actor

        - `admin_api_key_id: string`

        - `ip_address: string`

        - `user_agent: string`

      - `ServiceAccountActor object`

        - `type: optional "service_account_actor"`

          default: service_account_actor

        - `ip_address: string`

        - `service_account_id: string`

        - `user_agent: string`

      - `ScimDirectorySyncActor object`

        - `type: optional "scim_directory_sync_actor"`

          default: scim_directory_sync_actor

        - `directory_id: string`

        - `workos_event_id: string`

        - `idp_connection_type: optional string or null`

      - `FederatedIdentityActor object`

        A federated external workload authenticated via a verified OIDC token.

        Carries the verified issuer, subject, and audience claims from the
        presented JWT.

        - `type: optional "federated_identity_actor"`

          default: federated_identity_actor

        - `issuer: string`

        - `subject: string`

        - `audience: optional array of string`

        - `ip_address: optional string or null`

        - `user_agent: optional string or null`

      - `FederatedActor object`

        An external identity asserted by a trusted provider — a cloud-provider
        gateway or a customer-registered federation issuer — acting without an
        Anthropic-provisioned account or service account.

        - `type: optional "federated_actor"`

          default: federated_actor

        - `provider: Aws or Azure or Gcp or Oidc`

          - `Aws object`

            Asserting party: the AWS account the organization is bound to.

            - `type: optional "aws"`

              default: aws

            - `account_id: string`

            - `signed_principal: string`

              The AWS-signed ARN of the IAM principal that requested the token.

          - `Azure object`

            Asserting party: the Azure subscription the organization is bound to.

            - `type: optional "azure"`

              default: azure

            - `subscription_id: string`

          - `Gcp object`

            Asserting party: the GCP project the organization is bound to.

            - `type: optional "gcp"`

              default: gcp

            - `project_number: string`

          - `Oidc object`

            Asserting party: a customer-registered OIDC federation issuer.

            - `type: optional "oidc"`

              default: oidc

            - `issuer: optional string or null`

              The federation issuer's URL. Null when the presented credential failed verification.

        - `ip_address: optional string or null`

        - `subject: optional string or null`

          The provider's verified identifier for the caller; its form depends on the provider.

        - `user_agent: optional string or null`

      - `AttestedDeviceActor object`

        An attested mobile device authenticated via Apple App Attest.

        - `type: optional "attested_device_actor"`

          default: attested_device_actor

        - `external_client_id: string`

        - `kid_hash: string`

        - `ip_address: optional string or null`

        - `user_agent: optional string or null`

    - `new_owner_id: string`

      The person who became the scan project's owner, e.g. "user_...".

    - `scan_project_id: string`

      The scan project whose ownership was transferred, e.g. "spj_...".

    - `workspace_id: string`

      The workspace the scan project belongs to, e.g. "wrkspc_...".

    - `id: optional string`

      Unique identifier for the activity e.g. 'activity_abcd1234'

    - `access_via: optional "organization_admin" or "organization_capability" or "owner" or "unspecified" or null`

      How the actor was authorized to make this change: "owner" (the scan project's owner before the transfer), "organization_admin" (an administrator of the organization's security scanning), or "organization_capability" (one of the organization's all-projects capabilities, such as "Manage all projects", which apply to every project in their workspace); absent when no project relationship was involved.

      - `"organization_admin"`

      - `"organization_capability"`

      - `"owner"`

      - `"unspecified"`

    - `created_at: optional string`

      When this activity occurred.

      format: date-time

    - `organization_id: optional string or null`

      Organization ID this activity is associated with

    - `organization_uuid: optional string or null`

      Organization UUID where the activity occurred. Null when the activity is not tied to an organization (for example, login and logout events or calls to the Compliance API).

    - `previous_owner_id: optional string or null`

      The person who owned the scan project before the transfer, e.g. "user_..."; absent when the scan project had no owner before the transfer.

  - `ClaudeSkillAutoDisabled object`

    A skill that had been turned on for a member automatically was turned off for them automatically, not by the member; reason says why.

    - `type: optional "claude_skill_auto_disabled"`

      default: claude_skill_auto_disabled

    - `actor: APIActor or UserActor or UnauthenticatedUserActor or 9 more`

      - `APIActor object`

        - `type: optional "api_actor"`

          default: api_actor

        - `api_key_id: string`

        - `ip_address: string`

        - `user_agent: string`

      - `UserActor object`

        - `type: optional "user_actor"`

          default: user_actor

        - `email_address: string`

          format: email

        - `ip_address: string`

        - `user_agent: string`

        - `user_id: string`

      - `UnauthenticatedUserActor object`

        - `type: optional "unauthenticated_user_actor"`

          default: unauthenticated_user_actor

        - `ip_address: string`

        - `user_agent: string`

        - `unauthenticated_email_address: optional string or null`

          format: email

      - `AnthropicActor object`

        - `type: optional "anthropic_actor"`

          default: anthropic_actor

        - `email_address: optional string or null`

          format: email

      - `SystemActor object`

        Automated background processing performed by Anthropic systems, acting
        without a user or customer credential.

        - `type: optional "system_actor"`

          default: system_actor

        - `service: optional string or null`

          Name of the automated process that performed the action, when known.

      - `AgentActor object`

        An agent acting under its own identity rather than a user's.

        - `type: optional "agent_actor"`

          default: agent_actor

        - `agent_id: string`

          The agent's ID, such as "cagt_01HX...".

      - `AdminAPIKeyActor object`

        - `type: optional "admin_api_key_actor"`

          default: admin_api_key_actor

        - `admin_api_key_id: string`

        - `ip_address: string`

        - `user_agent: string`

      - `ServiceAccountActor object`

        - `type: optional "service_account_actor"`

          default: service_account_actor

        - `ip_address: string`

        - `service_account_id: string`

        - `user_agent: string`

      - `ScimDirectorySyncActor object`

        - `type: optional "scim_directory_sync_actor"`

          default: scim_directory_sync_actor

        - `directory_id: string`

        - `workos_event_id: string`

        - `idp_connection_type: optional string or null`

      - `FederatedIdentityActor object`

        A federated external workload authenticated via a verified OIDC token.

        Carries the verified issuer, subject, and audience claims from the
        presented JWT.

        - `type: optional "federated_identity_actor"`

          default: federated_identity_actor

        - `issuer: string`

        - `subject: string`

        - `audience: optional array of string`

        - `ip_address: optional string or null`

        - `user_agent: optional string or null`

      - `FederatedActor object`

        An external identity asserted by a trusted provider — a cloud-provider
        gateway or a customer-registered federation issuer — acting without an
        Anthropic-provisioned account or service account.

        - `type: optional "federated_actor"`

          default: federated_actor

        - `provider: Aws or Azure or Gcp or Oidc`

          - `Aws object`

            Asserting party: the AWS account the organization is bound to.

            - `type: optional "aws"`

              default: aws

            - `account_id: string`

            - `signed_principal: string`

              The AWS-signed ARN of the IAM principal that requested the token.

          - `Azure object`

            Asserting party: the Azure subscription the organization is bound to.

            - `type: optional "azure"`

              default: azure

            - `subscription_id: string`

          - `Gcp object`

            Asserting party: the GCP project the organization is bound to.

            - `type: optional "gcp"`

              default: gcp

            - `project_number: string`

          - `Oidc object`

            Asserting party: a customer-registered OIDC federation issuer.

            - `type: optional "oidc"`

              default: oidc

            - `issuer: optional string or null`

              The federation issuer's URL. Null when the presented credential failed verification.

        - `ip_address: optional string or null`

        - `subject: optional string or null`

          The provider's verified identifier for the caller; its form depends on the provider.

        - `user_agent: optional string or null`

      - `AttestedDeviceActor object`

        An attested mobile device authenticated via Apple App Attest.

        - `type: optional "attested_device_actor"`

          default: attested_device_actor

        - `external_client_id: string`

        - `kid_hash: string`

        - `ip_address: optional string or null`

        - `user_agent: optional string or null`

    - `reason: "auto_enable_reverted" or "content_changed" or "unspecified"`

      Why the skill was turned off automatically: "content_changed" (a change to the skill was saved or attempted, or the skill was scanned again, and it could not be confirmed as still eligible to be on automatically) or "auto_enable_reverted" (Anthropic turned off skills that had been turned on automatically; not in response to a change to this skill).

      - `"auto_enable_reverted"`

      - `"content_changed"`

      - `"unspecified"`

    - `user_id: string`

      The member the skill was turned off for.

    - `id: optional string`

      Unique identifier for the activity e.g. 'activity_abcd1234'

    - `created_at: optional string`

      When this activity occurred.

      format: date-time

    - `organization_id: optional string or null`

      Organization ID this activity is associated with

    - `organization_uuid: optional string or null`

      Organization UUID where the activity occurred. Null when the activity is not tied to an organization (for example, login and logout events or calls to the Compliance API).

    - `shared_by_user_id: optional string or null`

      For a skill that had been turned on because it was shared: the member who shared it.

    - `skill_id: optional string or null`

      The skill that was turned off.

    - `skill_name: optional string or null`

      The name of the skill that was turned off.

    - `skill_version: optional string or null`

      The version of the skill the member had just before it was turned off. Absent when not known.

  - `ClaudeSkillAutoEnabled object`

    A skill was turned on for a member automatically, not by the member; trigger gives the cause, such as another member sharing an eligible skill with them.

    - `type: optional "claude_skill_auto_enabled"`

      default: claude_skill_auto_enabled

    - `actor: APIActor or UserActor or UnauthenticatedUserActor or 9 more`

      - `APIActor object`

        - `type: optional "api_actor"`

          default: api_actor

        - `api_key_id: string`

        - `ip_address: string`

        - `user_agent: string`

      - `UserActor object`

        - `type: optional "user_actor"`

          default: user_actor

        - `email_address: string`

          format: email

        - `ip_address: string`

        - `user_agent: string`

        - `user_id: string`

      - `UnauthenticatedUserActor object`

        - `type: optional "unauthenticated_user_actor"`

          default: unauthenticated_user_actor

        - `ip_address: string`

        - `user_agent: string`

        - `unauthenticated_email_address: optional string or null`

          format: email

      - `AnthropicActor object`

        - `type: optional "anthropic_actor"`

          default: anthropic_actor

        - `email_address: optional string or null`

          format: email

      - `SystemActor object`

        Automated background processing performed by Anthropic systems, acting
        without a user or customer credential.

        - `type: optional "system_actor"`

          default: system_actor

        - `service: optional string or null`

          Name of the automated process that performed the action, when known.

      - `AgentActor object`

        An agent acting under its own identity rather than a user's.

        - `type: optional "agent_actor"`

          default: agent_actor

        - `agent_id: string`

          The agent's ID, such as "cagt_01HX...".

      - `AdminAPIKeyActor object`

        - `type: optional "admin_api_key_actor"`

          default: admin_api_key_actor

        - `admin_api_key_id: string`

        - `ip_address: string`

        - `user_agent: string`

      - `ServiceAccountActor object`

        - `type: optional "service_account_actor"`

          default: service_account_actor

        - `ip_address: string`

        - `service_account_id: string`

        - `user_agent: string`

      - `ScimDirectorySyncActor object`

        - `type: optional "scim_directory_sync_actor"`

          default: scim_directory_sync_actor

        - `directory_id: string`

        - `workos_event_id: string`

        - `idp_connection_type: optional string or null`

      - `FederatedIdentityActor object`

        A federated external workload authenticated via a verified OIDC token.

        Carries the verified issuer, subject, and audience claims from the
        presented JWT.

        - `type: optional "federated_identity_actor"`

          default: federated_identity_actor

        - `issuer: string`

        - `subject: string`

        - `audience: optional array of string`

        - `ip_address: optional string or null`

        - `user_agent: optional string or null`

      - `FederatedActor object`

        An external identity asserted by a trusted provider — a cloud-provider
        gateway or a customer-registered federation issuer — acting without an
        Anthropic-provisioned account or service account.

        - `type: optional "federated_actor"`

          default: federated_actor

        - `provider: Aws or Azure or Gcp or Oidc`

          - `Aws object`

            Asserting party: the AWS account the organization is bound to.

            - `type: optional "aws"`

              default: aws

            - `account_id: string`

            - `signed_principal: string`

              The AWS-signed ARN of the IAM principal that requested the token.

          - `Azure object`

            Asserting party: the Azure subscription the organization is bound to.

            - `type: optional "azure"`

              default: azure

            - `subscription_id: string`

          - `Gcp object`

            Asserting party: the GCP project the organization is bound to.

            - `type: optional "gcp"`

              default: gcp

            - `project_number: string`

          - `Oidc object`

            Asserting party: a customer-registered OIDC federation issuer.

            - `type: optional "oidc"`

              default: oidc

            - `issuer: optional string or null`

              The federation issuer's URL. Null when the presented credential failed verification.

        - `ip_address: optional string or null`

        - `subject: optional string or null`

          The provider's verified identifier for the caller; its form depends on the provider.

        - `user_agent: optional string or null`

      - `AttestedDeviceActor object`

        An attested mobile device authenticated via Apple App Attest.

        - `type: optional "attested_device_actor"`

          default: attested_device_actor

        - `external_client_id: string`

        - `kid_hash: string`

        - `ip_address: optional string or null`

        - `user_agent: optional string or null`

    - `trigger: "share" or "unspecified"`

      What caused the skill to be turned on automatically: "share" (another member shared it with the member, directly or through a group).

      - `"share"`

      - `"unspecified"`

    - `user_id: string`

      The member the skill was turned on for.

    - `id: optional string`

      Unique identifier for the activity e.g. 'activity_abcd1234'

    - `created_at: optional string`

      When this activity occurred.

      format: date-time

    - `organization_id: optional string or null`

      Organization ID this activity is associated with

    - `organization_uuid: optional string or null`

      Organization UUID where the activity occurred. Null when the activity is not tied to an organization (for example, login and logout events or calls to the Compliance API).

    - `shared_at: optional string or null`

      For a skill turned on because it was shared: when it was shared with the member or with their group.

      format: date-time

    - `shared_by_user_id: optional string or null`

      For a skill turned on because it was shared: the member who shared it.

    - `shared_via: optional "direct" or "group" or "unspecified" or null`

      For a skill turned on because it was shared: "direct" if shared with the member themselves, "group" if shared with a group they belong to.

      - `"direct"`

      - `"group"`

      - `"unspecified"`

    - `skill_id: optional string or null`

      The skill that was turned on.

    - `skill_name: optional string or null`

      The name of the skill that was turned on.

    - `skill_version: optional string or null`

      The version of the skill that was turned on.

  - `ClaudeSkillDownloaded object`

    A member explicitly downloaded a skill's files to their device: the Download action in Claude, a single file saved from the skill viewer, or an install they asked one of their Claude apps for. Background syncs to the Claude apps, viewing a skill in the app and services reading a skill on the member's behalf are not recorded.

    - `type: optional "claude_skill_downloaded"`

      default: claude_skill_downloaded

    - `actor: APIActor or UserActor or UnauthenticatedUserActor or 9 more`

      - `APIActor object`

        - `type: optional "api_actor"`

          default: api_actor

        - `api_key_id: string`

        - `ip_address: string`

        - `user_agent: string`

      - `UserActor object`

        - `type: optional "user_actor"`

          default: user_actor

        - `email_address: string`

          format: email

        - `ip_address: string`

        - `user_agent: string`

        - `user_id: string`

      - `UnauthenticatedUserActor object`

        - `type: optional "unauthenticated_user_actor"`

          default: unauthenticated_user_actor

        - `ip_address: string`

        - `user_agent: string`

        - `unauthenticated_email_address: optional string or null`

          format: email

      - `AnthropicActor object`

        - `type: optional "anthropic_actor"`

          default: anthropic_actor

        - `email_address: optional string or null`

          format: email

      - `SystemActor object`

        Automated background processing performed by Anthropic systems, acting
        without a user or customer credential.

        - `type: optional "system_actor"`

          default: system_actor

        - `service: optional string or null`

          Name of the automated process that performed the action, when known.

      - `AgentActor object`

        An agent acting under its own identity rather than a user's.

        - `type: optional "agent_actor"`

          default: agent_actor

        - `agent_id: string`

          The agent's ID, such as "cagt_01HX...".

      - `AdminAPIKeyActor object`

        - `type: optional "admin_api_key_actor"`

          default: admin_api_key_actor

        - `admin_api_key_id: string`

        - `ip_address: string`

        - `user_agent: string`

      - `ServiceAccountActor object`

        - `type: optional "service_account_actor"`

          default: service_account_actor

        - `ip_address: string`

        - `service_account_id: string`

        - `user_agent: string`

      - `ScimDirectorySyncActor object`

        - `type: optional "scim_directory_sync_actor"`

          default: scim_directory_sync_actor

        - `directory_id: string`

        - `workos_event_id: string`

        - `idp_connection_type: optional string or null`

      - `FederatedIdentityActor object`

        A federated external workload authenticated via a verified OIDC token.

        Carries the verified issuer, subject, and audience claims from the
        presented JWT.

        - `type: optional "federated_identity_actor"`

          default: federated_identity_actor

        - `issuer: string`

        - `subject: string`

        - `audience: optional array of string`

        - `ip_address: optional string or null`

        - `user_agent: optional string or null`

      - `FederatedActor object`

        An external identity asserted by a trusted provider — a cloud-provider
        gateway or a customer-registered federation issuer — acting without an
        Anthropic-provisioned account or service account.

        - `type: optional "federated_actor"`

          default: federated_actor

        - `provider: Aws or Azure or Gcp or Oidc`

          - `Aws object`

            Asserting party: the AWS account the organization is bound to.

            - `type: optional "aws"`

              default: aws

            - `account_id: string`

            - `signed_principal: string`

              The AWS-signed ARN of the IAM principal that requested the token.

          - `Azure object`

            Asserting party: the Azure subscription the organization is bound to.

            - `type: optional "azure"`

              default: azure

            - `subscription_id: string`

          - `Gcp object`

            Asserting party: the GCP project the organization is bound to.

            - `type: optional "gcp"`

              default: gcp

            - `project_number: string`

          - `Oidc object`

            Asserting party: a customer-registered OIDC federation issuer.

            - `type: optional "oidc"`

              default: oidc

            - `issuer: optional string or null`

              The federation issuer's URL. Null when the presented credential failed verification.

        - `ip_address: optional string or null`

        - `subject: optional string or null`

          The provider's verified identifier for the caller; its form depends on the provider.

        - `user_agent: optional string or null`

      - `AttestedDeviceActor object`

        An attested mobile device authenticated via Apple App Attest.

        - `type: optional "attested_device_actor"`

          default: attested_device_actor

        - `external_client_id: string`

        - `kid_hash: string`

        - `ip_address: optional string or null`

        - `user_agent: optional string or null`

    - `download_kind: "bundle" or "file" or "instructions" or "unspecified"`

      Whether the whole bundle, one file, or only the instructions were downloaded.

      - `"bundle"`

      - `"file"`

      - `"instructions"`

      - `"unspecified"`

    - `skill_id: string`

      The skill that was downloaded.

    - `id: optional string`

      Unique identifier for the activity e.g. 'activity_abcd1234'

    - `created_at: optional string`

      When this activity occurred.

      format: date-time

    - `marketplace_id: optional string or null`

      The marketplace of the plugin that carries the skill, if any.

    - `organization_id: optional string or null`

      Organization ID this activity is associated with

    - `organization_uuid: optional string or null`

      Organization UUID where the activity occurred. Null when the activity is not tied to an organization (for example, login and logout events or calls to the Compliance API).

    - `owner_user_id: optional string or null`

      The member who owns the skill; unset for an organization-owned skill.

    - `plugin_id: optional string or null`

      The plugin that carries the skill, if any.

    - `scope: optional "organization" or "personal" or "unspecified" or null`

      Whether the skill is a member's own or the organization's.

      - `"organization"`

      - `"personal"`

      - `"unspecified"`

    - `skill_name: optional string or null`

      The name of the skill that was downloaded.

    - `skill_version: optional string or null`

      The version that was downloaded; unset for an unversioned skill.

  - `ClaudeSkillSecurityScanOverrideUpdated object`

    An administrator allowed a skill version despite its security scan's verdict, or that allowance was revoked.

    For a skill that works as a plugin,
    claude_plugin_security_scan_override_updated is recorded instead.

    - `type: optional "claude_skill_security_scan_override_updated"`

      default: claude_skill_security_scan_override_updated

    - `action: "allowed" or "revoked" or "unspecified"`

      Whether the allowance was recorded or revoked.

      - `"allowed"`

      - `"revoked"`

      - `"unspecified"`

    - `actor: APIActor or UserActor or UnauthenticatedUserActor or 9 more`

      - `APIActor object`

        - `type: optional "api_actor"`

          default: api_actor

        - `api_key_id: string`

        - `ip_address: string`

        - `user_agent: string`

      - `UserActor object`

        - `type: optional "user_actor"`

          default: user_actor

        - `email_address: string`

          format: email

        - `ip_address: string`

        - `user_agent: string`

        - `user_id: string`

      - `UnauthenticatedUserActor object`

        - `type: optional "unauthenticated_user_actor"`

          default: unauthenticated_user_actor

        - `ip_address: string`

        - `user_agent: string`

        - `unauthenticated_email_address: optional string or null`

          format: email

      - `AnthropicActor object`

        - `type: optional "anthropic_actor"`

          default: anthropic_actor

        - `email_address: optional string or null`

          format: email

      - `SystemActor object`

        Automated background processing performed by Anthropic systems, acting
        without a user or customer credential.

        - `type: optional "system_actor"`

          default: system_actor

        - `service: optional string or null`

          Name of the automated process that performed the action, when known.

      - `AgentActor object`

        An agent acting under its own identity rather than a user's.

        - `type: optional "agent_actor"`

          default: agent_actor

        - `agent_id: string`

          The agent's ID, such as "cagt_01HX...".

      - `AdminAPIKeyActor object`

        - `type: optional "admin_api_key_actor"`

          default: admin_api_key_actor

        - `admin_api_key_id: string`

        - `ip_address: string`

        - `user_agent: string`

      - `ServiceAccountActor object`

        - `type: optional "service_account_actor"`

          default: service_account_actor

        - `ip_address: string`

        - `service_account_id: string`

        - `user_agent: string`

      - `ScimDirectorySyncActor object`

        - `type: optional "scim_directory_sync_actor"`

          default: scim_directory_sync_actor

        - `directory_id: string`

        - `workos_event_id: string`

        - `idp_connection_type: optional string or null`

      - `FederatedIdentityActor object`

        A federated external workload authenticated via a verified OIDC token.

        Carries the verified issuer, subject, and audience claims from the
        presented JWT.

        - `type: optional "federated_identity_actor"`

          default: federated_identity_actor

        - `issuer: string`

        - `subject: string`

        - `audience: optional array of string`

        - `ip_address: optional string or null`

        - `user_agent: optional string or null`

      - `FederatedActor object`

        An external identity asserted by a trusted provider — a cloud-provider
        gateway or a customer-registered federation issuer — acting without an
        Anthropic-provisioned account or service account.

        - `type: optional "federated_actor"`

          default: federated_actor

        - `provider: Aws or Azure or Gcp or Oidc`

          - `Aws object`

            Asserting party: the AWS account the organization is bound to.

            - `type: optional "aws"`

              default: aws

            - `account_id: string`

            - `signed_principal: string`

              The AWS-signed ARN of the IAM principal that requested the token.

          - `Azure object`

            Asserting party: the Azure subscription the organization is bound to.

            - `type: optional "azure"`

              default: azure

            - `subscription_id: string`

          - `Gcp object`

            Asserting party: the GCP project the organization is bound to.

            - `type: optional "gcp"`

              default: gcp

            - `project_number: string`

          - `Oidc object`

            Asserting party: a customer-registered OIDC federation issuer.

            - `type: optional "oidc"`

              default: oidc

            - `issuer: optional string or null`

              The federation issuer's URL. Null when the presented credential failed verification.

        - `ip_address: optional string or null`

        - `subject: optional string or null`

          The provider's verified identifier for the caller; its form depends on the provider.

        - `user_agent: optional string or null`

      - `AttestedDeviceActor object`

        An attested mobile device authenticated via Apple App Attest.

        - `type: optional "attested_device_actor"`

          default: attested_device_actor

        - `external_client_id: string`

        - `kid_hash: string`

        - `ip_address: optional string or null`

        - `user_agent: optional string or null`

    - `revocation_reason: "admin" or "superseded" or "unspecified"`

      Why the allowance was revoked: admin when an administrator revoked it; superseded when the system revoked it because a newer completed scan replaced the allowed one or the allowed scan was no longer on record; unspecified when the allowance was recorded. The system records a superseded revocation only when an administrator next allows or revokes on the version, so the event can come long after the allowance stopped applying, or not at all.

      - `"admin"`

      - `"superseded"`

      - `"unspecified"`

    - `scan_id: string`

      Identifier of the security scan whose verdict the decision applies to.

    - `skill_version: string`

      Version of the skill the decision applies to, as the security scan reported it.

    - `id: optional string`

      Unique identifier for the activity e.g. 'activity_abcd1234'

    - `allowed_at: optional string or null`

      When the allowance was recorded (on a revocation, when the revoked allowance had been recorded).

      format: date-time

    - `allowed_by_user_id: optional string or null`

      On a revocation, the administrator who had recorded the allowance; null on an allow, where the event's actor is the administrator who allowed it.

    - `created_at: optional string`

      When this activity occurred.

      format: date-time

    - `organization_id: optional string or null`

      Organization ID this activity is associated with

    - `organization_uuid: optional string or null`

      Organization UUID where the activity occurred. Null when the activity is not tied to an organization (for example, login and logout events or calls to the Compliance API).

    - `scan: optional object or null`

      A snapshot of the security scan in effect for the version at that moment; null when the version had no scan or the scan's result could not be read.

      - `assessment: "fail" or "pass" or "unknown" or 2 more`

        The Anthropic security scan's own verdict.

        - `"fail"`

        - `"pass"`

        - `"unknown"`

        - `"unspecified"`

        - `"warn"`

      - `combined_assessment: "fail" or "pass" or "unknown" or 2 more`

        The scan's overall verdict; never less strict than assessment. From least to most strict: pass, warn, unknown, fail.

        - `"fail"`

        - `"pass"`

        - `"unknown"`

        - `"unspecified"`

        - `"warn"`

      - `scan_id: string`

        Identifier of the scan described here. It differs from the event's scan_id when a newer completed scan had replaced the allowed one, or the allowed scan was no longer on record.

      - `content_hash: optional string or null`

        A fingerprint of the scanned files: scans with the same value scanned the same content. Null when the scan had not completed, or was recorded before fingerprints were kept.

      - `reason: optional string or null`

        The main reason code behind the scan's own warn or fail verdict, for example "covert-record-tampering".

      - `secondary_reasons: optional array of string`

        Further reason codes the scan reported.

    - `skill_id: optional string or null`

      Identifier of the skill; null when it could not be looked up.

    - `skill_name: optional string or null`

      Name of the skill (its SKILL.md name, as on the other skill activities).

  - `ClaudeSkillServedVersionUpdated object`

    A skill's served version, the version that members get, was updated: an administrator or the owner chose a version, a saved version became the served version, or an accepted library submission was published into the skill. A new version that is served as soon as it is saved may appear only as claude_skill_version_created.

    For a skill that works as a plugin, claude_plugin_served_version_updated is
    recorded instead.

    - `type: optional "claude_skill_served_version_updated"`

      default: claude_skill_served_version_updated

    - `actor: APIActor or UserActor or UnauthenticatedUserActor or 9 more`

      - `APIActor object`

        - `type: optional "api_actor"`

          default: api_actor

        - `api_key_id: string`

        - `ip_address: string`

        - `user_agent: string`

      - `UserActor object`

        - `type: optional "user_actor"`

          default: user_actor

        - `email_address: string`

          format: email

        - `ip_address: string`

        - `user_agent: string`

        - `user_id: string`

      - `UnauthenticatedUserActor object`

        - `type: optional "unauthenticated_user_actor"`

          default: unauthenticated_user_actor

        - `ip_address: string`

        - `user_agent: string`

        - `unauthenticated_email_address: optional string or null`

          format: email

      - `AnthropicActor object`

        - `type: optional "anthropic_actor"`

          default: anthropic_actor

        - `email_address: optional string or null`

          format: email

      - `SystemActor object`

        Automated background processing performed by Anthropic systems, acting
        without a user or customer credential.

        - `type: optional "system_actor"`

          default: system_actor

        - `service: optional string or null`

          Name of the automated process that performed the action, when known.

      - `AgentActor object`

        An agent acting under its own identity rather than a user's.

        - `type: optional "agent_actor"`

          default: agent_actor

        - `agent_id: string`

          The agent's ID, such as "cagt_01HX...".

      - `AdminAPIKeyActor object`

        - `type: optional "admin_api_key_actor"`

          default: admin_api_key_actor

        - `admin_api_key_id: string`

        - `ip_address: string`

        - `user_agent: string`

      - `ServiceAccountActor object`

        - `type: optional "service_account_actor"`

          default: service_account_actor

        - `ip_address: string`

        - `service_account_id: string`

        - `user_agent: string`

      - `ScimDirectorySyncActor object`

        - `type: optional "scim_directory_sync_actor"`

          default: scim_directory_sync_actor

        - `directory_id: string`

        - `workos_event_id: string`

        - `idp_connection_type: optional string or null`

      - `FederatedIdentityActor object`

        A federated external workload authenticated via a verified OIDC token.

        Carries the verified issuer, subject, and audience claims from the
        presented JWT.

        - `type: optional "federated_identity_actor"`

          default: federated_identity_actor

        - `issuer: string`

        - `subject: string`

        - `audience: optional array of string`

        - `ip_address: optional string or null`

        - `user_agent: optional string or null`

      - `FederatedActor object`

        An external identity asserted by a trusted provider — a cloud-provider
        gateway or a customer-registered federation issuer — acting without an
        Anthropic-provisioned account or service account.

        - `type: optional "federated_actor"`

          default: federated_actor

        - `provider: Aws or Azure or Gcp or Oidc`

          - `Aws object`

            Asserting party: the AWS account the organization is bound to.

            - `type: optional "aws"`

              default: aws

            - `account_id: string`

            - `signed_principal: string`

              The AWS-signed ARN of the IAM principal that requested the token.

          - `Azure object`

            Asserting party: the Azure subscription the organization is bound to.

            - `type: optional "azure"`

              default: azure

            - `subscription_id: string`

          - `Gcp object`

            Asserting party: the GCP project the organization is bound to.

            - `type: optional "gcp"`

              default: gcp

            - `project_number: string`

          - `Oidc object`

            Asserting party: a customer-registered OIDC federation issuer.

            - `type: optional "oidc"`

              default: oidc

            - `issuer: optional string or null`

              The federation issuer's URL. Null when the presented credential failed verification.

        - `ip_address: optional string or null`

        - `subject: optional string or null`

          The provider's verified identifier for the caller; its form depends on the provider.

        - `user_agent: optional string or null`

      - `AttestedDeviceActor object`

        An attested mobile device authenticated via Apple App Attest.

        - `type: optional "attested_device_actor"`

          default: attested_device_actor

        - `external_client_id: string`

        - `kid_hash: string`

        - `ip_address: optional string or null`

        - `user_agent: optional string or null`

    - `scope: "organization" or "personal" or "unspecified"`

      Whether the skill is the member's own or the organization's.

      - `"organization"`

      - `"personal"`

      - `"unspecified"`

    - `to_skill_version: string`

      The number of the served version after the update.

    - `trigger: "library_publish" or "manual" or "save" or "unspecified"`

      What caused the update.

      - `"library_publish"`

      - `"manual"`

      - `"save"`

      - `"unspecified"`

    - `id: optional string`

      Unique identifier for the activity e.g. 'activity_abcd1234'

    - `created_at: optional string`

      When this activity occurred.

      format: date-time

    - `from_skill_version: optional string or null`

      The number of the served version before the update; the same as to_skill_version when that version was already being served. Unset when the skill had no served version or the number could not be read.

    - `organization_id: optional string or null`

      Organization ID this activity is associated with

    - `organization_uuid: optional string or null`

      Organization UUID where the activity occurred. Null when the activity is not tied to an organization (for example, login and logout events or calls to the Compliance API).

    - `owner_user_id: optional string or null`

      The member who owns the skill; unset for an organization-owned skill.

    - `skill_id: optional string or null`

      The skill whose served version was updated.

    - `skill_name: optional string or null`

      The name of the skill whose served version was updated.

  - `ClaudeSkillVersionCreated object`

    A new version of a skill was created.

    For a skill that works as a plugin, claude_plugin_version_created is
    recorded instead.

    - `type: optional "claude_skill_version_created"`

      default: claude_skill_version_created

    - `actor: APIActor or UserActor or UnauthenticatedUserActor or 9 more`

      - `APIActor object`

        - `type: optional "api_actor"`

          default: api_actor

        - `api_key_id: string`

        - `ip_address: string`

        - `user_agent: string`

      - `UserActor object`

        - `type: optional "user_actor"`

          default: user_actor

        - `email_address: string`

          format: email

        - `ip_address: string`

        - `user_agent: string`

        - `user_id: string`

      - `UnauthenticatedUserActor object`

        - `type: optional "unauthenticated_user_actor"`

          default: unauthenticated_user_actor

        - `ip_address: string`

        - `user_agent: string`

        - `unauthenticated_email_address: optional string or null`

          format: email

      - `AnthropicActor object`

        - `type: optional "anthropic_actor"`

          default: anthropic_actor

        - `email_address: optional string or null`

          format: email

      - `SystemActor object`

        Automated background processing performed by Anthropic systems, acting
        without a user or customer credential.

        - `type: optional "system_actor"`

          default: system_actor

        - `service: optional string or null`

          Name of the automated process that performed the action, when known.

      - `AgentActor object`

        An agent acting under its own identity rather than a user's.

        - `type: optional "agent_actor"`

          default: agent_actor

        - `agent_id: string`

          The agent's ID, such as "cagt_01HX...".

      - `AdminAPIKeyActor object`

        - `type: optional "admin_api_key_actor"`

          default: admin_api_key_actor

        - `admin_api_key_id: string`

        - `ip_address: string`

        - `user_agent: string`

      - `ServiceAccountActor object`

        - `type: optional "service_account_actor"`

          default: service_account_actor

        - `ip_address: string`

        - `service_account_id: string`

        - `user_agent: string`

      - `ScimDirectorySyncActor object`

        - `type: optional "scim_directory_sync_actor"`

          default: scim_directory_sync_actor

        - `directory_id: string`

        - `workos_event_id: string`

        - `idp_connection_type: optional string or null`

      - `FederatedIdentityActor object`

        A federated external workload authenticated via a verified OIDC token.

        Carries the verified issuer, subject, and audience claims from the
        presented JWT.

        - `type: optional "federated_identity_actor"`

          default: federated_identity_actor

        - `issuer: string`

        - `subject: string`

        - `audience: optional array of string`

        - `ip_address: optional string or null`

        - `user_agent: optional string or null`

      - `FederatedActor object`

        An external identity asserted by a trusted provider — a cloud-provider
        gateway or a customer-registered federation issuer — acting without an
        Anthropic-provisioned account or service account.

        - `type: optional "federated_actor"`

          default: federated_actor

        - `provider: Aws or Azure or Gcp or Oidc`

          - `Aws object`

            Asserting party: the AWS account the organization is bound to.

            - `type: optional "aws"`

              default: aws

            - `account_id: string`

            - `signed_principal: string`

              The AWS-signed ARN of the IAM principal that requested the token.

          - `Azure object`

            Asserting party: the Azure subscription the organization is bound to.

            - `type: optional "azure"`

              default: azure

            - `subscription_id: string`

          - `Gcp object`

            Asserting party: the GCP project the organization is bound to.

            - `type: optional "gcp"`

              default: gcp

            - `project_number: string`

          - `Oidc object`

            Asserting party: a customer-registered OIDC federation issuer.

            - `type: optional "oidc"`

              default: oidc

            - `issuer: optional string or null`

              The federation issuer's URL. Null when the presented credential failed verification.

        - `ip_address: optional string or null`

        - `subject: optional string or null`

          The provider's verified identifier for the caller; its form depends on the provider.

        - `user_agent: optional string or null`

      - `AttestedDeviceActor object`

        An attested mobile device authenticated via Apple App Attest.

        - `type: optional "attested_device_actor"`

          default: attested_device_actor

        - `external_client_id: string`

        - `kid_hash: string`

        - `ip_address: optional string or null`

        - `user_agent: optional string or null`

    - `scope: "organization" or "personal" or "unspecified"`

      Whether the skill is the member's own or the organization's.

      - `"organization"`

      - `"personal"`

      - `"unspecified"`

    - `skill_version: string`

      The number of the new version.

    - `id: optional string`

      Unique identifier for the activity e.g. 'activity_abcd1234'

    - `created_at: optional string`

      When this activity occurred.

      format: date-time

    - `organization_id: optional string or null`

      Organization ID this activity is associated with

    - `organization_uuid: optional string or null`

      Organization UUID where the activity occurred. Null when the activity is not tied to an organization (for example, login and logout events or calls to the Compliance API).

    - `owner_user_id: optional string or null`

      The member who owns the skill; unset for an organization-owned skill.

    - `skill_id: optional string or null`

      The skill that gained a version.

    - `skill_name: optional string or null`

      The name of the skill that gained a version.

  - `ClaudeSurveyClosed object`

    An organization admin closed an in-app survey before its end date, ending the collection of responses; a survey that reaches its end date records no event.

    - `type: optional "claude_survey_closed"`

      default: claude_survey_closed

    - `actor: APIActor or UserActor or UnauthenticatedUserActor or 9 more`

      - `APIActor object`

        - `type: optional "api_actor"`

          default: api_actor

        - `api_key_id: string`

        - `ip_address: string`

        - `user_agent: string`

      - `UserActor object`

        - `type: optional "user_actor"`

          default: user_actor

        - `email_address: string`

          format: email

        - `ip_address: string`

        - `user_agent: string`

        - `user_id: string`

      - `UnauthenticatedUserActor object`

        - `type: optional "unauthenticated_user_actor"`

          default: unauthenticated_user_actor

        - `ip_address: string`

        - `user_agent: string`

        - `unauthenticated_email_address: optional string or null`

          format: email

      - `AnthropicActor object`

        - `type: optional "anthropic_actor"`

          default: anthropic_actor

        - `email_address: optional string or null`

          format: email

      - `SystemActor object`

        Automated background processing performed by Anthropic systems, acting
        without a user or customer credential.

        - `type: optional "system_actor"`

          default: system_actor

        - `service: optional string or null`

          Name of the automated process that performed the action, when known.

      - `AgentActor object`

        An agent acting under its own identity rather than a user's.

        - `type: optional "agent_actor"`

          default: agent_actor

        - `agent_id: string`

          The agent's ID, such as "cagt_01HX...".

      - `AdminAPIKeyActor object`

        - `type: optional "admin_api_key_actor"`

          default: admin_api_key_actor

        - `admin_api_key_id: string`

        - `ip_address: string`

        - `user_agent: string`

      - `ServiceAccountActor object`

        - `type: optional "service_account_actor"`

          default: service_account_actor

        - `ip_address: string`

        - `service_account_id: string`

        - `user_agent: string`

      - `ScimDirectorySyncActor object`

        - `type: optional "scim_directory_sync_actor"`

          default: scim_directory_sync_actor

        - `directory_id: string`

        - `workos_event_id: string`

        - `idp_connection_type: optional string or null`

      - `FederatedIdentityActor object`

        A federated external workload authenticated via a verified OIDC token.

        Carries the verified issuer, subject, and audience claims from the
        presented JWT.

        - `type: optional "federated_identity_actor"`

          default: federated_identity_actor

        - `issuer: string`

        - `subject: string`

        - `audience: optional array of string`

        - `ip_address: optional string or null`

        - `user_agent: optional string or null`

      - `FederatedActor object`

        An external identity asserted by a trusted provider — a cloud-provider
        gateway or a customer-registered federation issuer — acting without an
        Anthropic-provisioned account or service account.

        - `type: optional "federated_actor"`

          default: federated_actor

        - `provider: Aws or Azure or Gcp or Oidc`

          - `Aws object`

            Asserting party: the AWS account the organization is bound to.

            - `type: optional "aws"`

              default: aws

            - `account_id: string`

            - `signed_principal: string`

              The AWS-signed ARN of the IAM principal that requested the token.

          - `Azure object`

            Asserting party: the Azure subscription the organization is bound to.

            - `type: optional "azure"`

              default: azure

            - `subscription_id: string`

          - `Gcp object`

            Asserting party: the GCP project the organization is bound to.

            - `type: optional "gcp"`

              default: gcp

            - `project_number: string`

          - `Oidc object`

            Asserting party: a customer-registered OIDC federation issuer.

            - `type: optional "oidc"`

              default: oidc

            - `issuer: optional string or null`

              The federation issuer's URL. Null when the presented credential failed verification.

        - `ip_address: optional string or null`

        - `subject: optional string or null`

          The provider's verified identifier for the caller; its form depends on the provider.

        - `user_agent: optional string or null`

      - `AttestedDeviceActor object`

        An attested mobile device authenticated via Apple App Attest.

        - `type: optional "attested_device_actor"`

          default: attested_device_actor

        - `external_client_id: string`

        - `kid_hash: string`

        - `ip_address: optional string or null`

        - `user_agent: optional string or null`

    - `survey_id: string`

      Tagged ID of the closed survey, e.g. "srvy_01HX...".

    - `id: optional string`

      Unique identifier for the activity e.g. 'activity_abcd1234'

    - `created_at: optional string`

      When this activity occurred.

      format: date-time

    - `organization_id: optional string or null`

      Organization ID this activity is associated with

    - `organization_uuid: optional string or null`

      Organization UUID where the activity occurred. Null when the activity is not tied to an organization (for example, login and logout events or calls to the Compliance API).

  - `ClaudeSurveyCreated object`

    An organization admin launched an in-app survey to its chosen audience, opening it immediately or at a scheduled start time.

    - `type: optional "claude_survey_created"`

      default: claude_survey_created

    - `actor: APIActor or UserActor or UnauthenticatedUserActor or 9 more`

      - `APIActor object`

        - `type: optional "api_actor"`

          default: api_actor

        - `api_key_id: string`

        - `ip_address: string`

        - `user_agent: string`

      - `UserActor object`

        - `type: optional "user_actor"`

          default: user_actor

        - `email_address: string`

          format: email

        - `ip_address: string`

        - `user_agent: string`

        - `user_id: string`

      - `UnauthenticatedUserActor object`

        - `type: optional "unauthenticated_user_actor"`

          default: unauthenticated_user_actor

        - `ip_address: string`

        - `user_agent: string`

        - `unauthenticated_email_address: optional string or null`

          format: email

      - `AnthropicActor object`

        - `type: optional "anthropic_actor"`

          default: anthropic_actor

        - `email_address: optional string or null`

          format: email

      - `SystemActor object`

        Automated background processing performed by Anthropic systems, acting
        without a user or customer credential.

        - `type: optional "system_actor"`

          default: system_actor

        - `service: optional string or null`

          Name of the automated process that performed the action, when known.

      - `AgentActor object`

        An agent acting under its own identity rather than a user's.

        - `type: optional "agent_actor"`

          default: agent_actor

        - `agent_id: string`

          The agent's ID, such as "cagt_01HX...".

      - `AdminAPIKeyActor object`

        - `type: optional "admin_api_key_actor"`

          default: admin_api_key_actor

        - `admin_api_key_id: string`

        - `ip_address: string`

        - `user_agent: string`

      - `ServiceAccountActor object`

        - `type: optional "service_account_actor"`

          default: service_account_actor

        - `ip_address: string`

        - `service_account_id: string`

        - `user_agent: string`

      - `ScimDirectorySyncActor object`

        - `type: optional "scim_directory_sync_actor"`

          default: scim_directory_sync_actor

        - `directory_id: string`

        - `workos_event_id: string`

        - `idp_connection_type: optional string or null`

      - `FederatedIdentityActor object`

        A federated external workload authenticated via a verified OIDC token.

        Carries the verified issuer, subject, and audience claims from the
        presented JWT.

        - `type: optional "federated_identity_actor"`

          default: federated_identity_actor

        - `issuer: string`

        - `subject: string`

        - `audience: optional array of string`

        - `ip_address: optional string or null`

        - `user_agent: optional string or null`

      - `FederatedActor object`

        An external identity asserted by a trusted provider — a cloud-provider
        gateway or a customer-registered federation issuer — acting without an
        Anthropic-provisioned account or service account.

        - `type: optional "federated_actor"`

          default: federated_actor

        - `provider: Aws or Azure or Gcp or Oidc`

          - `Aws object`

            Asserting party: the AWS account the organization is bound to.

            - `type: optional "aws"`

              default: aws

            - `account_id: string`

            - `signed_principal: string`

              The AWS-signed ARN of the IAM principal that requested the token.

          - `Azure object`

            Asserting party: the Azure subscription the organization is bound to.

            - `type: optional "azure"`

              default: azure

            - `subscription_id: string`

          - `Gcp object`

            Asserting party: the GCP project the organization is bound to.

            - `type: optional "gcp"`

              default: gcp

            - `project_number: string`

          - `Oidc object`

            Asserting party: a customer-registered OIDC federation issuer.

            - `type: optional "oidc"`

              default: oidc

            - `issuer: optional string or null`

              The federation issuer's URL. Null when the presented credential failed verification.

        - `ip_address: optional string or null`

        - `subject: optional string or null`

          The provider's verified identifier for the caller; its form depends on the provider.

        - `user_agent: optional string or null`

      - `AttestedDeviceActor object`

        An attested mobile device authenticated via Apple App Attest.

        - `type: optional "attested_device_actor"`

          default: attested_device_actor

        - `external_client_id: string`

        - `kid_hash: string`

        - `ip_address: optional string or null`

        - `user_agent: optional string or null`

    - `all_members: boolean`

      Whether the survey was opened to every member of the organization. When false, it was opened to members who, at launch, were in any of the selected groups, departments, or cost centers.

    - `survey_id: string`

      Tagged ID of the created survey, e.g. "srvy_01HX...".

    - `id: optional string`

      Unique identifier for the activity e.g. 'activity_abcd1234'

    - `audience_cost_centers: optional array of string`

      Cost center values the admin selected, exactly as the organization's identity provider sends them through SCIM. Empty when the survey did not target by cost center.

    - `audience_departments: optional array of string`

      Department values the admin selected, exactly as the organization's identity provider sends them through SCIM. Empty when the survey did not target by department.

    - `audience_group_ids: optional array of string`

      Tagged IDs of the groups the survey was opened to, e.g. "rbac_group_01HX...".

    - `created_at: optional string`

      When this activity occurred.

      format: date-time

    - `organization_id: optional string or null`

      Organization ID this activity is associated with

    - `organization_uuid: optional string or null`

      Organization UUID where the activity occurred. Null when the activity is not tied to an organization (for example, login and logout events or calls to the Compliance API).

    - `survey_name: string`

      **Deprecated**

      Always empty: the survey's name is no longer recorded. Use `survey_id` to identify the survey.

  - `ClaudeSurveyDeleted object`

    An organization admin permanently deleted a closed in-app survey together with every response collected for it.

    - `type: optional "claude_survey_deleted"`

      default: claude_survey_deleted

    - `actor: APIActor or UserActor or UnauthenticatedUserActor or 9 more`

      - `APIActor object`

        - `type: optional "api_actor"`

          default: api_actor

        - `api_key_id: string`

        - `ip_address: string`

        - `user_agent: string`

      - `UserActor object`

        - `type: optional "user_actor"`

          default: user_actor

        - `email_address: string`

          format: email

        - `ip_address: string`

        - `user_agent: string`

        - `user_id: string`

      - `UnauthenticatedUserActor object`

        - `type: optional "unauthenticated_user_actor"`

          default: unauthenticated_user_actor

        - `ip_address: string`

        - `user_agent: string`

        - `unauthenticated_email_address: optional string or null`

          format: email

      - `AnthropicActor object`

        - `type: optional "anthropic_actor"`

          default: anthropic_actor

        - `email_address: optional string or null`

          format: email

      - `SystemActor object`

        Automated background processing performed by Anthropic systems, acting
        without a user or customer credential.

        - `type: optional "system_actor"`

          default: system_actor

        - `service: optional string or null`

          Name of the automated process that performed the action, when known.

      - `AgentActor object`

        An agent acting under its own identity rather than a user's.

        - `type: optional "agent_actor"`

          default: agent_actor

        - `agent_id: string`

          The agent's ID, such as "cagt_01HX...".

      - `AdminAPIKeyActor object`

        - `type: optional "admin_api_key_actor"`

          default: admin_api_key_actor

        - `admin_api_key_id: string`

        - `ip_address: string`

        - `user_agent: string`

      - `ServiceAccountActor object`

        - `type: optional "service_account_actor"`

          default: service_account_actor

        - `ip_address: string`

        - `service_account_id: string`

        - `user_agent: string`

      - `ScimDirectorySyncActor object`

        - `type: optional "scim_directory_sync_actor"`

          default: scim_directory_sync_actor

        - `directory_id: string`

        - `workos_event_id: string`

        - `idp_connection_type: optional string or null`

      - `FederatedIdentityActor object`

        A federated external workload authenticated via a verified OIDC token.

        Carries the verified issuer, subject, and audience claims from the
        presented JWT.

        - `type: optional "federated_identity_actor"`

          default: federated_identity_actor

        - `issuer: string`

        - `subject: string`

        - `audience: optional array of string`

        - `ip_address: optional string or null`

        - `user_agent: optional string or null`

      - `FederatedActor object`

        An external identity asserted by a trusted provider — a cloud-provider
        gateway or a customer-registered federation issuer — acting without an
        Anthropic-provisioned account or service account.

        - `type: optional "federated_actor"`

          default: federated_actor

        - `provider: Aws or Azure or Gcp or Oidc`

          - `Aws object`

            Asserting party: the AWS account the organization is bound to.

            - `type: optional "aws"`

              default: aws

            - `account_id: string`

            - `signed_principal: string`

              The AWS-signed ARN of the IAM principal that requested the token.

          - `Azure object`

            Asserting party: the Azure subscription the organization is bound to.

            - `type: optional "azure"`

              default: azure

            - `subscription_id: string`

          - `Gcp object`

            Asserting party: the GCP project the organization is bound to.

            - `type: optional "gcp"`

              default: gcp

            - `project_number: string`

          - `Oidc object`

            Asserting party: a customer-registered OIDC federation issuer.

            - `type: optional "oidc"`

              default: oidc

            - `issuer: optional string or null`

              The federation issuer's URL. Null when the presented credential failed verification.

        - `ip_address: optional string or null`

        - `subject: optional string or null`

          The provider's verified identifier for the caller; its form depends on the provider.

        - `user_agent: optional string or null`

      - `AttestedDeviceActor object`

        An attested mobile device authenticated via Apple App Attest.

        - `type: optional "attested_device_actor"`

          default: attested_device_actor

        - `external_client_id: string`

        - `kid_hash: string`

        - `ip_address: optional string or null`

        - `user_agent: optional string or null`

    - `response_count: number`

      The number of submitted responses that were deleted with the survey.

    - `survey_id: string`

      Tagged ID of the deleted survey, e.g. "srvy_01HX...".

    - `id: optional string`

      Unique identifier for the activity e.g. 'activity_abcd1234'

    - `created_at: optional string`

      When this activity occurred.

      format: date-time

    - `organization_id: optional string or null`

      Organization ID this activity is associated with

    - `organization_uuid: optional string or null`

      Organization UUID where the activity occurred. Null when the activity is not tied to an organization (for example, login and logout events or calls to the Compliance API).

  - `ClaudeSurveyResponseSubmitted object`

    A member submitted their response to an in-app survey run by their organization; the record omits the response content, and a retried submission can produce more than one record for the same response.

    - `type: optional "claude_survey_response_submitted"`

      default: claude_survey_response_submitted

    - `actor: APIActor or UserActor or UnauthenticatedUserActor or 9 more`

      - `APIActor object`

        - `type: optional "api_actor"`

          default: api_actor

        - `api_key_id: string`

        - `ip_address: string`

        - `user_agent: string`

      - `UserActor object`

        - `type: optional "user_actor"`

          default: user_actor

        - `email_address: string`

          format: email

        - `ip_address: string`

        - `user_agent: string`

        - `user_id: string`

      - `UnauthenticatedUserActor object`

        - `type: optional "unauthenticated_user_actor"`

          default: unauthenticated_user_actor

        - `ip_address: string`

        - `user_agent: string`

        - `unauthenticated_email_address: optional string or null`

          format: email

      - `AnthropicActor object`

        - `type: optional "anthropic_actor"`

          default: anthropic_actor

        - `email_address: optional string or null`

          format: email

      - `SystemActor object`

        Automated background processing performed by Anthropic systems, acting
        without a user or customer credential.

        - `type: optional "system_actor"`

          default: system_actor

        - `service: optional string or null`

          Name of the automated process that performed the action, when known.

      - `AgentActor object`

        An agent acting under its own identity rather than a user's.

        - `type: optional "agent_actor"`

          default: agent_actor

        - `agent_id: string`

          The agent's ID, such as "cagt_01HX...".

      - `AdminAPIKeyActor object`

        - `type: optional "admin_api_key_actor"`

          default: admin_api_key_actor

        - `admin_api_key_id: string`

        - `ip_address: string`

        - `user_agent: string`

      - `ServiceAccountActor object`

        - `type: optional "service_account_actor"`

          default: service_account_actor

        - `ip_address: string`

        - `service_account_id: string`

        - `user_agent: string`

      - `ScimDirectorySyncActor object`

        - `type: optional "scim_directory_sync_actor"`

          default: scim_directory_sync_actor

        - `directory_id: string`

        - `workos_event_id: string`

        - `idp_connection_type: optional string or null`

      - `FederatedIdentityActor object`

        A federated external workload authenticated via a verified OIDC token.

        Carries the verified issuer, subject, and audience claims from the
        presented JWT.

        - `type: optional "federated_identity_actor"`

          default: federated_identity_actor

        - `issuer: string`

        - `subject: string`

        - `audience: optional array of string`

        - `ip_address: optional string or null`

        - `user_agent: optional string or null`

      - `FederatedActor object`

        An external identity asserted by a trusted provider — a cloud-provider
        gateway or a customer-registered federation issuer — acting without an
        Anthropic-provisioned account or service account.

        - `type: optional "federated_actor"`

          default: federated_actor

        - `provider: Aws or Azure or Gcp or Oidc`

          - `Aws object`

            Asserting party: the AWS account the organization is bound to.

            - `type: optional "aws"`

              default: aws

            - `account_id: string`

            - `signed_principal: string`

              The AWS-signed ARN of the IAM principal that requested the token.

          - `Azure object`

            Asserting party: the Azure subscription the organization is bound to.

            - `type: optional "azure"`

              default: azure

            - `subscription_id: string`

          - `Gcp object`

            Asserting party: the GCP project the organization is bound to.

            - `type: optional "gcp"`

              default: gcp

            - `project_number: string`

          - `Oidc object`

            Asserting party: a customer-registered OIDC federation issuer.

            - `type: optional "oidc"`

              default: oidc

            - `issuer: optional string or null`

              The federation issuer's URL. Null when the presented credential failed verification.

        - `ip_address: optional string or null`

        - `subject: optional string or null`

          The provider's verified identifier for the caller; its form depends on the provider.

        - `user_agent: optional string or null`

      - `AttestedDeviceActor object`

        An attested mobile device authenticated via Apple App Attest.

        - `type: optional "attested_device_actor"`

          default: attested_device_actor

        - `external_client_id: string`

        - `kid_hash: string`

        - `ip_address: optional string or null`

        - `user_agent: optional string or null`

    - `survey_id: string`

      Tagged ID of the survey that was answered, e.g. "srvy_01HX...".

    - `id: optional string`

      Unique identifier for the activity e.g. 'activity_abcd1234'

    - `created_at: optional string`

      When this activity occurred.

      format: date-time

    - `organization_id: optional string or null`

      Organization ID this activity is associated with

    - `organization_uuid: optional string or null`

      Organization UUID where the activity occurred. Null when the activity is not tied to an organization (for example, login and logout events or calls to the Compliance API).

  - `ClaudeSurveyResponsesExported object`

    An organization admin downloaded a survey's responses as a CSV file, one row per response with the member's email address (blank if it is no longer available, for example because they left the organization), the groups, department and cost center they were invited through, the product they answered in, the submission time, and their answers.

    - `type: optional "claude_survey_responses_exported"`

      default: claude_survey_responses_exported

    - `actor: APIActor or UserActor or UnauthenticatedUserActor or 9 more`

      - `APIActor object`

        - `type: optional "api_actor"`

          default: api_actor

        - `api_key_id: string`

        - `ip_address: string`

        - `user_agent: string`

      - `UserActor object`

        - `type: optional "user_actor"`

          default: user_actor

        - `email_address: string`

          format: email

        - `ip_address: string`

        - `user_agent: string`

        - `user_id: string`

      - `UnauthenticatedUserActor object`

        - `type: optional "unauthenticated_user_actor"`

          default: unauthenticated_user_actor

        - `ip_address: string`

        - `user_agent: string`

        - `unauthenticated_email_address: optional string or null`

          format: email

      - `AnthropicActor object`

        - `type: optional "anthropic_actor"`

          default: anthropic_actor

        - `email_address: optional string or null`

          format: email

      - `SystemActor object`

        Automated background processing performed by Anthropic systems, acting
        without a user or customer credential.

        - `type: optional "system_actor"`

          default: system_actor

        - `service: optional string or null`

          Name of the automated process that performed the action, when known.

      - `AgentActor object`

        An agent acting under its own identity rather than a user's.

        - `type: optional "agent_actor"`

          default: agent_actor

        - `agent_id: string`

          The agent's ID, such as "cagt_01HX...".

      - `AdminAPIKeyActor object`

        - `type: optional "admin_api_key_actor"`

          default: admin_api_key_actor

        - `admin_api_key_id: string`

        - `ip_address: string`

        - `user_agent: string`

      - `ServiceAccountActor object`

        - `type: optional "service_account_actor"`

          default: service_account_actor

        - `ip_address: string`

        - `service_account_id: string`

        - `user_agent: string`

      - `ScimDirectorySyncActor object`

        - `type: optional "scim_directory_sync_actor"`

          default: scim_directory_sync_actor

        - `directory_id: string`

        - `workos_event_id: string`

        - `idp_connection_type: optional string or null`

      - `FederatedIdentityActor object`

        A federated external workload authenticated via a verified OIDC token.

        Carries the verified issuer, subject, and audience claims from the
        presented JWT.

        - `type: optional "federated_identity_actor"`

          default: federated_identity_actor

        - `issuer: string`

        - `subject: string`

        - `audience: optional array of string`

        - `ip_address: optional string or null`

        - `user_agent: optional string or null`

      - `FederatedActor object`

        An external identity asserted by a trusted provider — a cloud-provider
        gateway or a customer-registered federation issuer — acting without an
        Anthropic-provisioned account or service account.

        - `type: optional "federated_actor"`

          default: federated_actor

        - `provider: Aws or Azure or Gcp or Oidc`

          - `Aws object`

            Asserting party: the AWS account the organization is bound to.

            - `type: optional "aws"`

              default: aws

            - `account_id: string`

            - `signed_principal: string`

              The AWS-signed ARN of the IAM principal that requested the token.

          - `Azure object`

            Asserting party: the Azure subscription the organization is bound to.

            - `type: optional "azure"`

              default: azure

            - `subscription_id: string`

          - `Gcp object`

            Asserting party: the GCP project the organization is bound to.

            - `type: optional "gcp"`

              default: gcp

            - `project_number: string`

          - `Oidc object`

            Asserting party: a customer-registered OIDC federation issuer.

            - `type: optional "oidc"`

              default: oidc

            - `issuer: optional string or null`

              The federation issuer's URL. Null when the presented credential failed verification.

        - `ip_address: optional string or null`

        - `subject: optional string or null`

          The provider's verified identifier for the caller; its form depends on the provider.

        - `user_agent: optional string or null`

      - `AttestedDeviceActor object`

        An attested mobile device authenticated via Apple App Attest.

        - `type: optional "attested_device_actor"`

          default: attested_device_actor

        - `external_client_id: string`

        - `kid_hash: string`

        - `ip_address: optional string or null`

        - `user_agent: optional string or null`

    - `response_count: number`

      The number of submitted responses included in the export.

    - `survey_id: string`

      Tagged ID of the exported survey, e.g. "srvy_01HX...".

    - `id: optional string`

      Unique identifier for the activity e.g. 'activity_abcd1234'

    - `created_at: optional string`

      When this activity occurred.

      format: date-time

    - `organization_id: optional string or null`

      Organization ID this activity is associated with

    - `organization_uuid: optional string or null`

      Organization UUID where the activity occurred. Null when the activity is not tied to an organization (for example, login and logout events or calls to the Compliance API).

  - `ClaudeUserSeatTierUpdated object`

    An organization member's seat tier was changed. A null `previous_seat_tier` means the member previously had no seat assigned; a null `current_seat_tier` means the seat was removed.

    - `type: optional "claude_user_seat_tier_updated"`

      default: claude_user_seat_tier_updated

    - `actor: APIActor or UserActor or UnauthenticatedUserActor or 9 more`

      - `APIActor object`

        - `type: optional "api_actor"`

          default: api_actor

        - `api_key_id: string`

        - `ip_address: string`

        - `user_agent: string`

      - `UserActor object`

        - `type: optional "user_actor"`

          default: user_actor

        - `email_address: string`

          format: email

        - `ip_address: string`

        - `user_agent: string`

        - `user_id: string`

      - `UnauthenticatedUserActor object`

        - `type: optional "unauthenticated_user_actor"`

          default: unauthenticated_user_actor

        - `ip_address: string`

        - `user_agent: string`

        - `unauthenticated_email_address: optional string or null`

          format: email

      - `AnthropicActor object`

        - `type: optional "anthropic_actor"`

          default: anthropic_actor

        - `email_address: optional string or null`

          format: email

      - `SystemActor object`

        Automated background processing performed by Anthropic systems, acting
        without a user or customer credential.

        - `type: optional "system_actor"`

          default: system_actor

        - `service: optional string or null`

          Name of the automated process that performed the action, when known.

      - `AgentActor object`

        An agent acting under its own identity rather than a user's.

        - `type: optional "agent_actor"`

          default: agent_actor

        - `agent_id: string`

          The agent's ID, such as "cagt_01HX...".

      - `AdminAPIKeyActor object`

        - `type: optional "admin_api_key_actor"`

          default: admin_api_key_actor

        - `admin_api_key_id: string`

        - `ip_address: string`

        - `user_agent: string`

      - `ServiceAccountActor object`

        - `type: optional "service_account_actor"`

          default: service_account_actor

        - `ip_address: string`

        - `service_account_id: string`

        - `user_agent: string`

      - `ScimDirectorySyncActor object`

        - `type: optional "scim_directory_sync_actor"`

          default: scim_directory_sync_actor

        - `directory_id: string`

        - `workos_event_id: string`

        - `idp_connection_type: optional string or null`

      - `FederatedIdentityActor object`

        A federated external workload authenticated via a verified OIDC token.

        Carries the verified issuer, subject, and audience claims from the
        presented JWT.

        - `type: optional "federated_identity_actor"`

          default: federated_identity_actor

        - `issuer: string`

        - `subject: string`

        - `audience: optional array of string`

        - `ip_address: optional string or null`

        - `user_agent: optional string or null`

      - `FederatedActor object`

        An external identity asserted by a trusted provider — a cloud-provider
        gateway or a customer-registered federation issuer — acting without an
        Anthropic-provisioned account or service account.

        - `type: optional "federated_actor"`

          default: federated_actor

        - `provider: Aws or Azure or Gcp or Oidc`

          - `Aws object`

            Asserting party: the AWS account the organization is bound to.

            - `type: optional "aws"`

              default: aws

            - `account_id: string`

            - `signed_principal: string`

              The AWS-signed ARN of the IAM principal that requested the token.

          - `Azure object`

            Asserting party: the Azure subscription the organization is bound to.

            - `type: optional "azure"`

              default: azure

            - `subscription_id: string`

          - `Gcp object`

            Asserting party: the GCP project the organization is bound to.

            - `type: optional "gcp"`

              default: gcp

            - `project_number: string`

          - `Oidc object`

            Asserting party: a customer-registered OIDC federation issuer.

            - `type: optional "oidc"`

              default: oidc

            - `issuer: optional string or null`

              The federation issuer's URL. Null when the presented credential failed verification.

        - `ip_address: optional string or null`

        - `subject: optional string or null`

          The provider's verified identifier for the caller; its form depends on the provider.

        - `user_agent: optional string or null`

      - `AttestedDeviceActor object`

        An attested mobile device authenticated via Apple App Attest.

        - `type: optional "attested_device_actor"`

          default: attested_device_actor

        - `external_client_id: string`

        - `kid_hash: string`

        - `ip_address: optional string or null`

        - `user_agent: optional string or null`

    - `user_email: string`

      Email address of the member at the time of the change.

    - `user_id: string`

      Tagged ID of the member whose seat tier changed.

    - `id: optional string`

      Unique identifier for the activity e.g. 'activity_abcd1234'

    - `created_at: optional string`

      When this activity occurred.

      format: date-time

    - `current_seat_tier: optional string or null`

      The member's seat tier after this change, or null if the seat was removed.

    - `organization_id: optional string or null`

      Organization ID this activity is associated with

    - `organization_uuid: optional string or null`

      Organization UUID where the activity occurred. Null when the activity is not tied to an organization (for example, login and logout events or calls to the Compliance API).

    - `previous_seat_tier: optional string or null`

      The member's seat tier before this change, or null if no seat was assigned.

  - `CliPluginExecPolicyUpdated object`

    Admin set or cleared the per-op permission ceiling for a plugin CLI.

    - `type: optional "cli_plugin_exec_policy_updated"`

      default: cli_plugin_exec_policy_updated

    - `actor: APIActor or UserActor or UnauthenticatedUserActor or 9 more`

      - `APIActor object`

        - `type: optional "api_actor"`

          default: api_actor

        - `api_key_id: string`

        - `ip_address: string`

        - `user_agent: string`

      - `UserActor object`

        - `type: optional "user_actor"`

          default: user_actor

        - `email_address: string`

          format: email

        - `ip_address: string`

        - `user_agent: string`

        - `user_id: string`

      - `UnauthenticatedUserActor object`

        - `type: optional "unauthenticated_user_actor"`

          default: unauthenticated_user_actor

        - `ip_address: string`

        - `user_agent: string`

        - `unauthenticated_email_address: optional string or null`

          format: email

      - `AnthropicActor object`

        - `type: optional "anthropic_actor"`

          default: anthropic_actor

        - `email_address: optional string or null`

          format: email

      - `SystemActor object`

        Automated background processing performed by Anthropic systems, acting
        without a user or customer credential.

        - `type: optional "system_actor"`

          default: system_actor

        - `service: optional string or null`

          Name of the automated process that performed the action, when known.

      - `AgentActor object`

        An agent acting under its own identity rather than a user's.

        - `type: optional "agent_actor"`

          default: agent_actor

        - `agent_id: string`

          The agent's ID, such as "cagt_01HX...".

      - `AdminAPIKeyActor object`

        - `type: optional "admin_api_key_actor"`

          default: admin_api_key_actor

        - `admin_api_key_id: string`

        - `ip_address: string`

        - `user_agent: string`

      - `ServiceAccountActor object`

        - `type: optional "service_account_actor"`

          default: service_account_actor

        - `ip_address: string`

        - `service_account_id: string`

        - `user_agent: string`

      - `ScimDirectorySyncActor object`

        - `type: optional "scim_directory_sync_actor"`

          default: scim_directory_sync_actor

        - `directory_id: string`

        - `workos_event_id: string`

        - `idp_connection_type: optional string or null`

      - `FederatedIdentityActor object`

        A federated external workload authenticated via a verified OIDC token.

        Carries the verified issuer, subject, and audience claims from the
        presented JWT.

        - `type: optional "federated_identity_actor"`

          default: federated_identity_actor

        - `issuer: string`

        - `subject: string`

        - `audience: optional array of string`

        - `ip_address: optional string or null`

        - `user_agent: optional string or null`

      - `FederatedActor object`

        An external identity asserted by a trusted provider — a cloud-provider
        gateway or a customer-registered federation issuer — acting without an
        Anthropic-provisioned account or service account.

        - `type: optional "federated_actor"`

          default: federated_actor

        - `provider: Aws or Azure or Gcp or Oidc`

          - `Aws object`

            Asserting party: the AWS account the organization is bound to.

            - `type: optional "aws"`

              default: aws

            - `account_id: string`

            - `signed_principal: string`

              The AWS-signed ARN of the IAM principal that requested the token.

          - `Azure object`

            Asserting party: the Azure subscription the organization is bound to.

            - `type: optional "azure"`

              default: azure

            - `subscription_id: string`

          - `Gcp object`

            Asserting party: the GCP project the organization is bound to.

            - `type: optional "gcp"`

              default: gcp

            - `project_number: string`

          - `Oidc object`

            Asserting party: a customer-registered OIDC federation issuer.

            - `type: optional "oidc"`

              default: oidc

            - `issuer: optional string or null`

              The federation issuer's URL. Null when the presented credential failed verification.

        - `ip_address: optional string or null`

        - `subject: optional string or null`

          The provider's verified identifier for the caller; its form depends on the provider.

        - `user_agent: optional string or null`

      - `AttestedDeviceActor object`

        An attested mobile device authenticated via Apple App Attest.

        - `type: optional "attested_device_actor"`

          default: attested_device_actor

        - `external_client_id: string`

        - `kid_hash: string`

        - `ip_address: optional string or null`

        - `user_agent: optional string or null`

    - `cli_name: string`

      CLI name as declared by the plugin manifest

    - `marketplace_id: string`

      Marketplace ID owning the plugin

    - `op_name: string`

      Op name (or '*' for the per-CLI default)

    - `plugin_id: string`

      Plugin ID resolved from the URL

    - `plugin_name: string`

      Plugin name within its marketplace

    - `id: optional string`

      Unique identifier for the activity e.g. 'activity_abcd1234'

    - `created_at: optional string`

      When this activity occurred.

      format: date-time

    - `max_permission: optional string or null`

      New max_permission value ('allow' | 'ask' | 'blocked'), or null when cleared

    - `organization_id: optional string or null`

      Organization ID this activity is associated with

    - `organization_uuid: optional string or null`

      Organization UUID where the activity occurred. Null when the activity is not tied to an organization (for example, login and logout events or calls to the Compliance API).

    - `previous_max_permission: optional string or null`

      Max permission the op had before this change ('allow' | 'ask' | 'blocked'), or null when no policy existed for the op

  - `ClaudeCommandCreated object`

    Command was created.

    - `type: optional "claude_command_created"`

      default: claude_command_created

    - `actor: APIActor or UserActor or UnauthenticatedUserActor or 9 more`

      - `APIActor object`

        - `type: optional "api_actor"`

          default: api_actor

        - `api_key_id: string`

        - `ip_address: string`

        - `user_agent: string`

      - `UserActor object`

        - `type: optional "user_actor"`

          default: user_actor

        - `email_address: string`

          format: email

        - `ip_address: string`

        - `user_agent: string`

        - `user_id: string`

      - `UnauthenticatedUserActor object`

        - `type: optional "unauthenticated_user_actor"`

          default: unauthenticated_user_actor

        - `ip_address: string`

        - `user_agent: string`

        - `unauthenticated_email_address: optional string or null`

          format: email

      - `AnthropicActor object`

        - `type: optional "anthropic_actor"`

          default: anthropic_actor

        - `email_address: optional string or null`

          format: email

      - `SystemActor object`

        Automated background processing performed by Anthropic systems, acting
        without a user or customer credential.

        - `type: optional "system_actor"`

          default: system_actor

        - `service: optional string or null`

          Name of the automated process that performed the action, when known.

      - `AgentActor object`

        An agent acting under its own identity rather than a user's.

        - `type: optional "agent_actor"`

          default: agent_actor

        - `agent_id: string`

          The agent's ID, such as "cagt_01HX...".

      - `AdminAPIKeyActor object`

        - `type: optional "admin_api_key_actor"`

          default: admin_api_key_actor

        - `admin_api_key_id: string`

        - `ip_address: string`

        - `user_agent: string`

      - `ServiceAccountActor object`

        - `type: optional "service_account_actor"`

          default: service_account_actor

        - `ip_address: string`

        - `service_account_id: string`

        - `user_agent: string`

      - `ScimDirectorySyncActor object`

        - `type: optional "scim_directory_sync_actor"`

          default: scim_directory_sync_actor

        - `directory_id: string`

        - `workos_event_id: string`

        - `idp_connection_type: optional string or null`

      - `FederatedIdentityActor object`

        A federated external workload authenticated via a verified OIDC token.

        Carries the verified issuer, subject, and audience claims from the
        presented JWT.

        - `type: optional "federated_identity_actor"`

          default: federated_identity_actor

        - `issuer: string`

        - `subject: string`

        - `audience: optional array of string`

        - `ip_address: optional string or null`

        - `user_agent: optional string or null`

      - `FederatedActor object`

        An external identity asserted by a trusted provider — a cloud-provider
        gateway or a customer-registered federation issuer — acting without an
        Anthropic-provisioned account or service account.

        - `type: optional "federated_actor"`

          default: federated_actor

        - `provider: Aws or Azure or Gcp or Oidc`

          - `Aws object`

            Asserting party: the AWS account the organization is bound to.

            - `type: optional "aws"`

              default: aws

            - `account_id: string`

            - `signed_principal: string`

              The AWS-signed ARN of the IAM principal that requested the token.

          - `Azure object`

            Asserting party: the Azure subscription the organization is bound to.

            - `type: optional "azure"`

              default: azure

            - `subscription_id: string`

          - `Gcp object`

            Asserting party: the GCP project the organization is bound to.

            - `type: optional "gcp"`

              default: gcp

            - `project_number: string`

          - `Oidc object`

            Asserting party: a customer-registered OIDC federation issuer.

            - `type: optional "oidc"`

              default: oidc

            - `issuer: optional string or null`

              The federation issuer's URL. Null when the presented credential failed verification.

        - `ip_address: optional string or null`

        - `subject: optional string or null`

          The provider's verified identifier for the caller; its form depends on the provider.

        - `user_agent: optional string or null`

      - `AttestedDeviceActor object`

        An attested mobile device authenticated via Apple App Attest.

        - `type: optional "attested_device_actor"`

          default: attested_device_actor

        - `external_client_id: string`

        - `kid_hash: string`

        - `ip_address: optional string or null`

        - `user_agent: optional string or null`

    - `id: optional string`

      Unique identifier for the activity e.g. 'activity_abcd1234'

    - `command_id: optional string or null`

    - `command_name: optional string or null`

    - `created_at: optional string`

      When this activity occurred.

      format: date-time

    - `organization_id: optional string or null`

      Organization ID this activity is associated with

    - `organization_uuid: optional string or null`

      Organization UUID where the activity occurred. Null when the activity is not tied to an organization (for example, login and logout events or calls to the Compliance API).

  - `ClaudeCommandDeleted object`

    Command was deleted.

    - `type: optional "claude_command_deleted"`

      default: claude_command_deleted

    - `actor: APIActor or UserActor or UnauthenticatedUserActor or 9 more`

      - `APIActor object`

        - `type: optional "api_actor"`

          default: api_actor

        - `api_key_id: string`

        - `ip_address: string`

        - `user_agent: string`

      - `UserActor object`

        - `type: optional "user_actor"`

          default: user_actor

        - `email_address: string`

          format: email

        - `ip_address: string`

        - `user_agent: string`

        - `user_id: string`

      - `UnauthenticatedUserActor object`

        - `type: optional "unauthenticated_user_actor"`

          default: unauthenticated_user_actor

        - `ip_address: string`

        - `user_agent: string`

        - `unauthenticated_email_address: optional string or null`

          format: email

      - `AnthropicActor object`

        - `type: optional "anthropic_actor"`

          default: anthropic_actor

        - `email_address: optional string or null`

          format: email

      - `SystemActor object`

        Automated background processing performed by Anthropic systems, acting
        without a user or customer credential.

        - `type: optional "system_actor"`

          default: system_actor

        - `service: optional string or null`

          Name of the automated process that performed the action, when known.

      - `AgentActor object`

        An agent acting under its own identity rather than a user's.

        - `type: optional "agent_actor"`

          default: agent_actor

        - `agent_id: string`

          The agent's ID, such as "cagt_01HX...".

      - `AdminAPIKeyActor object`

        - `type: optional "admin_api_key_actor"`

          default: admin_api_key_actor

        - `admin_api_key_id: string`

        - `ip_address: string`

        - `user_agent: string`

      - `ServiceAccountActor object`

        - `type: optional "service_account_actor"`

          default: service_account_actor

        - `ip_address: string`

        - `service_account_id: string`

        - `user_agent: string`

      - `ScimDirectorySyncActor object`

        - `type: optional "scim_directory_sync_actor"`

          default: scim_directory_sync_actor

        - `directory_id: string`

        - `workos_event_id: string`

        - `idp_connection_type: optional string or null`

      - `FederatedIdentityActor object`

        A federated external workload authenticated via a verified OIDC token.

        Carries the verified issuer, subject, and audience claims from the
        presented JWT.

        - `type: optional "federated_identity_actor"`

          default: federated_identity_actor

        - `issuer: string`

        - `subject: string`

        - `audience: optional array of string`

        - `ip_address: optional string or null`

        - `user_agent: optional string or null`

      - `FederatedActor object`

        An external identity asserted by a trusted provider — a cloud-provider
        gateway or a customer-registered federation issuer — acting without an
        Anthropic-provisioned account or service account.

        - `type: optional "federated_actor"`

          default: federated_actor

        - `provider: Aws or Azure or Gcp or Oidc`

          - `Aws object`

            Asserting party: the AWS account the organization is bound to.

            - `type: optional "aws"`

              default: aws

            - `account_id: string`

            - `signed_principal: string`

              The AWS-signed ARN of the IAM principal that requested the token.

          - `Azure object`

            Asserting party: the Azure subscription the organization is bound to.

            - `type: optional "azure"`

              default: azure

            - `subscription_id: string`

          - `Gcp object`

            Asserting party: the GCP project the organization is bound to.

            - `type: optional "gcp"`

              default: gcp

            - `project_number: string`

          - `Oidc object`

            Asserting party: a customer-registered OIDC federation issuer.

            - `type: optional "oidc"`

              default: oidc

            - `issuer: optional string or null`

              The federation issuer's URL. Null when the presented credential failed verification.

        - `ip_address: optional string or null`

        - `subject: optional string or null`

          The provider's verified identifier for the caller; its form depends on the provider.

        - `user_agent: optional string or null`

      - `AttestedDeviceActor object`

        An attested mobile device authenticated via Apple App Attest.

        - `type: optional "attested_device_actor"`

          default: attested_device_actor

        - `external_client_id: string`

        - `kid_hash: string`

        - `ip_address: optional string or null`

        - `user_agent: optional string or null`

    - `id: optional string`

      Unique identifier for the activity e.g. 'activity_abcd1234'

    - `command_id: optional string or null`

    - `command_name: optional string or null`

    - `created_at: optional string`

      When this activity occurred.

      format: date-time

    - `organization_id: optional string or null`

      Organization ID this activity is associated with

    - `organization_uuid: optional string or null`

      Organization UUID where the activity occurred. Null when the activity is not tied to an organization (for example, login and logout events or calls to the Compliance API).

  - `ClaudeCommandReplaced object`

    Command was replaced.

    - `type: optional "claude_command_replaced"`

      default: claude_command_replaced

    - `actor: APIActor or UserActor or UnauthenticatedUserActor or 9 more`

      - `APIActor object`

        - `type: optional "api_actor"`

          default: api_actor

        - `api_key_id: string`

        - `ip_address: string`

        - `user_agent: string`

      - `UserActor object`

        - `type: optional "user_actor"`

          default: user_actor

        - `email_address: string`

          format: email

        - `ip_address: string`

        - `user_agent: string`

        - `user_id: string`

      - `UnauthenticatedUserActor object`

        - `type: optional "unauthenticated_user_actor"`

          default: unauthenticated_user_actor

        - `ip_address: string`

        - `user_agent: string`

        - `unauthenticated_email_address: optional string or null`

          format: email

      - `AnthropicActor object`

        - `type: optional "anthropic_actor"`

          default: anthropic_actor

        - `email_address: optional string or null`

          format: email

      - `SystemActor object`

        Automated background processing performed by Anthropic systems, acting
        without a user or customer credential.

        - `type: optional "system_actor"`

          default: system_actor

        - `service: optional string or null`

          Name of the automated process that performed the action, when known.

      - `AgentActor object`

        An agent acting under its own identity rather than a user's.

        - `type: optional "agent_actor"`

          default: agent_actor

        - `agent_id: string`

          The agent's ID, such as "cagt_01HX...".

      - `AdminAPIKeyActor object`

        - `type: optional "admin_api_key_actor"`

          default: admin_api_key_actor

        - `admin_api_key_id: string`

        - `ip_address: string`

        - `user_agent: string`

      - `ServiceAccountActor object`

        - `type: optional "service_account_actor"`

          default: service_account_actor

        - `ip_address: string`

        - `service_account_id: string`

        - `user_agent: string`

      - `ScimDirectorySyncActor object`

        - `type: optional "scim_directory_sync_actor"`

          default: scim_directory_sync_actor

        - `directory_id: string`

        - `workos_event_id: string`

        - `idp_connection_type: optional string or null`

      - `FederatedIdentityActor object`

        A federated external workload authenticated via a verified OIDC token.

        Carries the verified issuer, subject, and audience claims from the
        presented JWT.

        - `type: optional "federated_identity_actor"`

          default: federated_identity_actor

        - `issuer: string`

        - `subject: string`

        - `audience: optional array of string`

        - `ip_address: optional string or null`

        - `user_agent: optional string or null`

      - `FederatedActor object`

        An external identity asserted by a trusted provider — a cloud-provider
        gateway or a customer-registered federation issuer — acting without an
        Anthropic-provisioned account or service account.

        - `type: optional "federated_actor"`

          default: federated_actor

        - `provider: Aws or Azure or Gcp or Oidc`

          - `Aws object`

            Asserting party: the AWS account the organization is bound to.

            - `type: optional "aws"`

              default: aws

            - `account_id: string`

            - `signed_principal: string`

              The AWS-signed ARN of the IAM principal that requested the token.

          - `Azure object`

            Asserting party: the Azure subscription the organization is bound to.

            - `type: optional "azure"`

              default: azure

            - `subscription_id: string`

          - `Gcp object`

            Asserting party: the GCP project the organization is bound to.

            - `type: optional "gcp"`

              default: gcp

            - `project_number: string`

          - `Oidc object`

            Asserting party: a customer-registered OIDC federation issuer.

            - `type: optional "oidc"`

              default: oidc

            - `issuer: optional string or null`

              The federation issuer's URL. Null when the presented credential failed verification.

        - `ip_address: optional string or null`

        - `subject: optional string or null`

          The provider's verified identifier for the caller; its form depends on the provider.

        - `user_agent: optional string or null`

      - `AttestedDeviceActor object`

        An attested mobile device authenticated via Apple App Attest.

        - `type: optional "attested_device_actor"`

          default: attested_device_actor

        - `external_client_id: string`

        - `kid_hash: string`

        - `ip_address: optional string or null`

        - `user_agent: optional string or null`

    - `id: optional string`

      Unique identifier for the activity e.g. 'activity_abcd1234'

    - `command_id: optional string or null`

    - `command_name: optional string or null`

    - `created_at: optional string`

      When this activity occurred.

      format: date-time

    - `organization_id: optional string or null`

      Organization ID this activity is associated with

    - `organization_uuid: optional string or null`

      Organization UUID where the activity occurred. Null when the activity is not tied to an organization (for example, login and logout events or calls to the Compliance API).

  - `ComplianceAPIAccessed object`

    Logging event auto-generated for each compliance API request.

    - `type: optional "compliance_api_accessed"`

      default: compliance_api_accessed

    - `actor: APIActor or UserActor or UnauthenticatedUserActor or 9 more`

      - `APIActor object`

        - `type: optional "api_actor"`

          default: api_actor

        - `api_key_id: string`

        - `ip_address: string`

        - `user_agent: string`

      - `UserActor object`

        - `type: optional "user_actor"`

          default: user_actor

        - `email_address: string`

          format: email

        - `ip_address: string`

        - `user_agent: string`

        - `user_id: string`

      - `UnauthenticatedUserActor object`

        - `type: optional "unauthenticated_user_actor"`

          default: unauthenticated_user_actor

        - `ip_address: string`

        - `user_agent: string`

        - `unauthenticated_email_address: optional string or null`

          format: email

      - `AnthropicActor object`

        - `type: optional "anthropic_actor"`

          default: anthropic_actor

        - `email_address: optional string or null`

          format: email

      - `SystemActor object`

        Automated background processing performed by Anthropic systems, acting
        without a user or customer credential.

        - `type: optional "system_actor"`

          default: system_actor

        - `service: optional string or null`

          Name of the automated process that performed the action, when known.

      - `AgentActor object`

        An agent acting under its own identity rather than a user's.

        - `type: optional "agent_actor"`

          default: agent_actor

        - `agent_id: string`

          The agent's ID, such as "cagt_01HX...".

      - `AdminAPIKeyActor object`

        - `type: optional "admin_api_key_actor"`

          default: admin_api_key_actor

        - `admin_api_key_id: string`

        - `ip_address: string`

        - `user_agent: string`

      - `ServiceAccountActor object`

        - `type: optional "service_account_actor"`

          default: service_account_actor

        - `ip_address: string`

        - `service_account_id: string`

        - `user_agent: string`

      - `ScimDirectorySyncActor object`

        - `type: optional "scim_directory_sync_actor"`

          default: scim_directory_sync_actor

        - `directory_id: string`

        - `workos_event_id: string`

        - `idp_connection_type: optional string or null`

      - `FederatedIdentityActor object`

        A federated external workload authenticated via a verified OIDC token.

        Carries the verified issuer, subject, and audience claims from the
        presented JWT.

        - `type: optional "federated_identity_actor"`

          default: federated_identity_actor

        - `issuer: string`

        - `subject: string`

        - `audience: optional array of string`

        - `ip_address: optional string or null`

        - `user_agent: optional string or null`

      - `FederatedActor object`

        An external identity asserted by a trusted provider — a cloud-provider
        gateway or a customer-registered federation issuer — acting without an
        Anthropic-provisioned account or service account.

        - `type: optional "federated_actor"`

          default: federated_actor

        - `provider: Aws or Azure or Gcp or Oidc`

          - `Aws object`

            Asserting party: the AWS account the organization is bound to.

            - `type: optional "aws"`

              default: aws

            - `account_id: string`

            - `signed_principal: string`

              The AWS-signed ARN of the IAM principal that requested the token.

          - `Azure object`

            Asserting party: the Azure subscription the organization is bound to.

            - `type: optional "azure"`

              default: azure

            - `subscription_id: string`

          - `Gcp object`

            Asserting party: the GCP project the organization is bound to.

            - `type: optional "gcp"`

              default: gcp

            - `project_number: string`

          - `Oidc object`

            Asserting party: a customer-registered OIDC federation issuer.

            - `type: optional "oidc"`

              default: oidc

            - `issuer: optional string or null`

              The federation issuer's URL. Null when the presented credential failed verification.

        - `ip_address: optional string or null`

        - `subject: optional string or null`

          The provider's verified identifier for the caller; its form depends on the provider.

        - `user_agent: optional string or null`

      - `AttestedDeviceActor object`

        An attested mobile device authenticated via Apple App Attest.

        - `type: optional "attested_device_actor"`

          default: attested_device_actor

        - `external_client_id: string`

        - `kid_hash: string`

        - `ip_address: optional string or null`

        - `user_agent: optional string or null`

    - `request_id: string`

      Identifier of the request, as returned in the response's request-id header

    - `request_method: "DELETE" or "GET" or "POST" or 2 more`

      HTTP method of the request

      - `"DELETE"`

      - `"GET"`

      - `"POST"`

      - `"PUT"`

      - `"unspecified"`

    - `status_code: number`

      HTTP status code

    - `url: string`

      Full URL that was requested, including any query string. A generated file's ID is replaced with `claude_gen_file_redacted.{chat ID}.{hash}`, where the hash is the hex SHA-256 of the whole `claude_gen_file_` ID. The hash, or both parts, are left out when they cannot be read from the ID that was sent.

    - `id: optional string`

      Unique identifier for the activity e.g. 'activity_abcd1234'

    - `created_at: optional string`

      When this activity occurred.

      format: date-time

    - `organization_id: optional string or null`

      Organization ID this activity is associated with

    - `organization_uuid: optional string or null`

      Organization UUID where the activity occurred. Null when the activity is not tied to an organization (for example, login and logout events or calls to the Compliance API).

    - `request_body: optional string or null`

      Serialized JSON request body

  - `ComplianceReviewCaseResponded object`

    A customer's response closed a review case through the Compliance API.

    - `type: optional "compliance_review_case_responded"`

      default: compliance_review_case_responded

    - `actor: APIActor or UserActor or UnauthenticatedUserActor or 9 more`

      - `APIActor object`

        - `type: optional "api_actor"`

          default: api_actor

        - `api_key_id: string`

        - `ip_address: string`

        - `user_agent: string`

      - `UserActor object`

        - `type: optional "user_actor"`

          default: user_actor

        - `email_address: string`

          format: email

        - `ip_address: string`

        - `user_agent: string`

        - `user_id: string`

      - `UnauthenticatedUserActor object`

        - `type: optional "unauthenticated_user_actor"`

          default: unauthenticated_user_actor

        - `ip_address: string`

        - `user_agent: string`

        - `unauthenticated_email_address: optional string or null`

          format: email

      - `AnthropicActor object`

        - `type: optional "anthropic_actor"`

          default: anthropic_actor

        - `email_address: optional string or null`

          format: email

      - `SystemActor object`

        Automated background processing performed by Anthropic systems, acting
        without a user or customer credential.

        - `type: optional "system_actor"`

          default: system_actor

        - `service: optional string or null`

          Name of the automated process that performed the action, when known.

      - `AgentActor object`

        An agent acting under its own identity rather than a user's.

        - `type: optional "agent_actor"`

          default: agent_actor

        - `agent_id: string`

          The agent's ID, such as "cagt_01HX...".

      - `AdminAPIKeyActor object`

        - `type: optional "admin_api_key_actor"`

          default: admin_api_key_actor

        - `admin_api_key_id: string`

        - `ip_address: string`

        - `user_agent: string`

      - `ServiceAccountActor object`

        - `type: optional "service_account_actor"`

          default: service_account_actor

        - `ip_address: string`

        - `service_account_id: string`

        - `user_agent: string`

      - `ScimDirectorySyncActor object`

        - `type: optional "scim_directory_sync_actor"`

          default: scim_directory_sync_actor

        - `directory_id: string`

        - `workos_event_id: string`

        - `idp_connection_type: optional string or null`

      - `FederatedIdentityActor object`

        A federated external workload authenticated via a verified OIDC token.

        Carries the verified issuer, subject, and audience claims from the
        presented JWT.

        - `type: optional "federated_identity_actor"`

          default: federated_identity_actor

        - `issuer: string`

        - `subject: string`

        - `audience: optional array of string`

        - `ip_address: optional string or null`

        - `user_agent: optional string or null`

      - `FederatedActor object`

        An external identity asserted by a trusted provider — a cloud-provider
        gateway or a customer-registered federation issuer — acting without an
        Anthropic-provisioned account or service account.

        - `type: optional "federated_actor"`

          default: federated_actor

        - `provider: Aws or Azure or Gcp or Oidc`

          - `Aws object`

            Asserting party: the AWS account the organization is bound to.

            - `type: optional "aws"`

              default: aws

            - `account_id: string`

            - `signed_principal: string`

              The AWS-signed ARN of the IAM principal that requested the token.

          - `Azure object`

            Asserting party: the Azure subscription the organization is bound to.

            - `type: optional "azure"`

              default: azure

            - `subscription_id: string`

          - `Gcp object`

            Asserting party: the GCP project the organization is bound to.

            - `type: optional "gcp"`

              default: gcp

            - `project_number: string`

          - `Oidc object`

            Asserting party: a customer-registered OIDC federation issuer.

            - `type: optional "oidc"`

              default: oidc

            - `issuer: optional string or null`

              The federation issuer's URL. Null when the presented credential failed verification.

        - `ip_address: optional string or null`

        - `subject: optional string or null`

          The provider's verified identifier for the caller; its form depends on the provider.

        - `user_agent: optional string or null`

      - `AttestedDeviceActor object`

        An attested mobile device authenticated via Apple App Attest.

        - `type: optional "attested_device_actor"`

          default: attested_device_actor

        - `external_client_id: string`

        - `kid_hash: string`

        - `ip_address: optional string or null`

        - `user_agent: optional string or null`

    - `case_id: string`

      ID of the review case that the response closed, prefixed `rvc_`.

    - `id: optional string`

      Unique identifier for the activity e.g. 'activity_abcd1234'

    - `created_at: optional string`

      When this activity occurred.

      format: date-time

    - `determination: optional "no_violation" or "unspecified" or "violation" or null`

      The customer's conclusion on the case as a whole, or null when the response has none.

      - `"no_violation"`

      - `"unspecified"`

      - `"violation"`

    - `organization_id: optional string or null`

      Organization ID this activity is associated with

    - `organization_uuid: optional string or null`

      Organization UUID where the activity occurred. Null when the activity is not tied to an organization (for example, login and logout events or calls to the Compliance API).

  - `CoworkSessionUpdated object`

    A Cowork session was updated.

    - `type: optional "cowork_session_updated"`

      default: cowork_session_updated

    - `actor: APIActor or UserActor or UnauthenticatedUserActor or 9 more`

      - `APIActor object`

        - `type: optional "api_actor"`

          default: api_actor

        - `api_key_id: string`

        - `ip_address: string`

        - `user_agent: string`

      - `UserActor object`

        - `type: optional "user_actor"`

          default: user_actor

        - `email_address: string`

          format: email

        - `ip_address: string`

        - `user_agent: string`

        - `user_id: string`

      - `UnauthenticatedUserActor object`

        - `type: optional "unauthenticated_user_actor"`

          default: unauthenticated_user_actor

        - `ip_address: string`

        - `user_agent: string`

        - `unauthenticated_email_address: optional string or null`

          format: email

      - `AnthropicActor object`

        - `type: optional "anthropic_actor"`

          default: anthropic_actor

        - `email_address: optional string or null`

          format: email

      - `SystemActor object`

        Automated background processing performed by Anthropic systems, acting
        without a user or customer credential.

        - `type: optional "system_actor"`

          default: system_actor

        - `service: optional string or null`

          Name of the automated process that performed the action, when known.

      - `AgentActor object`

        An agent acting under its own identity rather than a user's.

        - `type: optional "agent_actor"`

          default: agent_actor

        - `agent_id: string`

          The agent's ID, such as "cagt_01HX...".

      - `AdminAPIKeyActor object`

        - `type: optional "admin_api_key_actor"`

          default: admin_api_key_actor

        - `admin_api_key_id: string`

        - `ip_address: string`

        - `user_agent: string`

      - `ServiceAccountActor object`

        - `type: optional "service_account_actor"`

          default: service_account_actor

        - `ip_address: string`

        - `service_account_id: string`

        - `user_agent: string`

      - `ScimDirectorySyncActor object`

        - `type: optional "scim_directory_sync_actor"`

          default: scim_directory_sync_actor

        - `directory_id: string`

        - `workos_event_id: string`

        - `idp_connection_type: optional string or null`

      - `FederatedIdentityActor object`

        A federated external workload authenticated via a verified OIDC token.

        Carries the verified issuer, subject, and audience claims from the
        presented JWT.

        - `type: optional "federated_identity_actor"`

          default: federated_identity_actor

        - `issuer: string`

        - `subject: string`

        - `audience: optional array of string`

        - `ip_address: optional string or null`

        - `user_agent: optional string or null`

      - `FederatedActor object`

        An external identity asserted by a trusted provider — a cloud-provider
        gateway or a customer-registered federation issuer — acting without an
        Anthropic-provisioned account or service account.

        - `type: optional "federated_actor"`

          default: federated_actor

        - `provider: Aws or Azure or Gcp or Oidc`

          - `Aws object`

            Asserting party: the AWS account the organization is bound to.

            - `type: optional "aws"`

              default: aws

            - `account_id: string`

            - `signed_principal: string`

              The AWS-signed ARN of the IAM principal that requested the token.

          - `Azure object`

            Asserting party: the Azure subscription the organization is bound to.

            - `type: optional "azure"`

              default: azure

            - `subscription_id: string`

          - `Gcp object`

            Asserting party: the GCP project the organization is bound to.

            - `type: optional "gcp"`

              default: gcp

            - `project_number: string`

          - `Oidc object`

            Asserting party: a customer-registered OIDC federation issuer.

            - `type: optional "oidc"`

              default: oidc

            - `issuer: optional string or null`

              The federation issuer's URL. Null when the presented credential failed verification.

        - `ip_address: optional string or null`

        - `subject: optional string or null`

          The provider's verified identifier for the caller; its form depends on the provider.

        - `user_agent: optional string or null`

      - `AttestedDeviceActor object`

        An attested mobile device authenticated via Apple App Attest.

        - `type: optional "attested_device_actor"`

          default: attested_device_actor

        - `external_client_id: string`

        - `kid_hash: string`

        - `ip_address: optional string or null`

        - `user_agent: optional string or null`

    - `cowork_session_id: string`

      Tagged ID of the updated session, e.g. "sess_01HX...".

    - `id: optional string`

      Unique identifier for the activity e.g. 'activity_abcd1234'

    - `claude_project_id: optional string or null`

      Tagged ID of the project the session was moved to, if any, e.g. "claude_proj_01HX...". Absent when the session was removed from its project.

    - `created_at: optional string`

      When this activity occurred.

      format: date-time

    - `organization_id: optional string or null`

      Organization ID this activity is associated with

    - `organization_uuid: optional string or null`

      Organization UUID where the activity occurred. Null when the activity is not tied to an organization (for example, login and logout events or calls to the Compliance API).

  - `DesignProjectArtifactPublished object`

    A Claude Design project's content was published as a claude.ai artifact, making a snapshot of one of its files viewable outside the project's sharing settings.

    - `type: optional "design_project_artifact_published"`

      default: design_project_artifact_published

    - `actor: APIActor or UserActor or UnauthenticatedUserActor or 9 more`

      - `APIActor object`

        - `type: optional "api_actor"`

          default: api_actor

        - `api_key_id: string`

        - `ip_address: string`

        - `user_agent: string`

      - `UserActor object`

        - `type: optional "user_actor"`

          default: user_actor

        - `email_address: string`

          format: email

        - `ip_address: string`

        - `user_agent: string`

        - `user_id: string`

      - `UnauthenticatedUserActor object`

        - `type: optional "unauthenticated_user_actor"`

          default: unauthenticated_user_actor

        - `ip_address: string`

        - `user_agent: string`

        - `unauthenticated_email_address: optional string or null`

          format: email

      - `AnthropicActor object`

        - `type: optional "anthropic_actor"`

          default: anthropic_actor

        - `email_address: optional string or null`

          format: email

      - `SystemActor object`

        Automated background processing performed by Anthropic systems, acting
        without a user or customer credential.

        - `type: optional "system_actor"`

          default: system_actor

        - `service: optional string or null`

          Name of the automated process that performed the action, when known.

      - `AgentActor object`

        An agent acting under its own identity rather than a user's.

        - `type: optional "agent_actor"`

          default: agent_actor

        - `agent_id: string`

          The agent's ID, such as "cagt_01HX...".

      - `AdminAPIKeyActor object`

        - `type: optional "admin_api_key_actor"`

          default: admin_api_key_actor

        - `admin_api_key_id: string`

        - `ip_address: string`

        - `user_agent: string`

      - `ServiceAccountActor object`

        - `type: optional "service_account_actor"`

          default: service_account_actor

        - `ip_address: string`

        - `service_account_id: string`

        - `user_agent: string`

      - `ScimDirectorySyncActor object`

        - `type: optional "scim_directory_sync_actor"`

          default: scim_directory_sync_actor

        - `directory_id: string`

        - `workos_event_id: string`

        - `idp_connection_type: optional string or null`

      - `FederatedIdentityActor object`

        A federated external workload authenticated via a verified OIDC token.

        Carries the verified issuer, subject, and audience claims from the
        presented JWT.

        - `type: optional "federated_identity_actor"`

          default: federated_identity_actor

        - `issuer: string`

        - `subject: string`

        - `audience: optional array of string`

        - `ip_address: optional string or null`

        - `user_agent: optional string or null`

      - `FederatedActor object`

        An external identity asserted by a trusted provider — a cloud-provider
        gateway or a customer-registered federation issuer — acting without an
        Anthropic-provisioned account or service account.

        - `type: optional "federated_actor"`

          default: federated_actor

        - `provider: Aws or Azure or Gcp or Oidc`

          - `Aws object`

            Asserting party: the AWS account the organization is bound to.

            - `type: optional "aws"`

              default: aws

            - `account_id: string`

            - `signed_principal: string`

              The AWS-signed ARN of the IAM principal that requested the token.

          - `Azure object`

            Asserting party: the Azure subscription the organization is bound to.

            - `type: optional "azure"`

              default: azure

            - `subscription_id: string`

          - `Gcp object`

            Asserting party: the GCP project the organization is bound to.

            - `type: optional "gcp"`

              default: gcp

            - `project_number: string`

          - `Oidc object`

            Asserting party: a customer-registered OIDC federation issuer.

            - `type: optional "oidc"`

              default: oidc

            - `issuer: optional string or null`

              The federation issuer's URL. Null when the presented credential failed verification.

        - `ip_address: optional string or null`

        - `subject: optional string or null`

          The provider's verified identifier for the caller; its form depends on the provider.

        - `user_agent: optional string or null`

      - `AttestedDeviceActor object`

        An attested mobile device authenticated via Apple App Attest.

        - `type: optional "attested_device_actor"`

          default: attested_device_actor

        - `external_client_id: string`

        - `kid_hash: string`

        - `ip_address: optional string or null`

        - `user_agent: optional string or null`

    - `design_project_id: string`

      The Design project whose content was published, e.g. "design_proj_01HX...".

    - `id: optional string`

      Unique identifier for the activity e.g. 'activity_abcd1234'

    - `created_at: optional string`

      When this activity occurred.

      format: date-time

    - `design_systems_migration_id: optional string or null`

      The migration run that published the artifact, e.g. "dsmg_01HX...". The actor is then the member who started the run, who need not be the project's owner. Omitted when no migration run published the artifact.

    - `is_public: optional boolean or null`

      True when the published artifact is publicly viewable after this call (anyone with the link). False when it is not — by default, a newly published artifact is visible only to the person who published it.

    - `organization_id: optional string or null`

      Organization ID this activity is associated with

    - `organization_uuid: optional string or null`

      Organization UUID where the activity occurred. Null when the activity is not tied to an organization (for example, login and logout events or calls to the Compliance API).

    - `project_type: optional string or null`

      The project's type: "project", "template", or "design_system".

  - `DesignProjectCreated object`

    A Claude Design project was created.

    - `type: optional "design_project_created"`

      default: design_project_created

    - `actor: APIActor or UserActor or UnauthenticatedUserActor or 9 more`

      - `APIActor object`

        - `type: optional "api_actor"`

          default: api_actor

        - `api_key_id: string`

        - `ip_address: string`

        - `user_agent: string`

      - `UserActor object`

        - `type: optional "user_actor"`

          default: user_actor

        - `email_address: string`

          format: email

        - `ip_address: string`

        - `user_agent: string`

        - `user_id: string`

      - `UnauthenticatedUserActor object`

        - `type: optional "unauthenticated_user_actor"`

          default: unauthenticated_user_actor

        - `ip_address: string`

        - `user_agent: string`

        - `unauthenticated_email_address: optional string or null`

          format: email

      - `AnthropicActor object`

        - `type: optional "anthropic_actor"`

          default: anthropic_actor

        - `email_address: optional string or null`

          format: email

      - `SystemActor object`

        Automated background processing performed by Anthropic systems, acting
        without a user or customer credential.

        - `type: optional "system_actor"`

          default: system_actor

        - `service: optional string or null`

          Name of the automated process that performed the action, when known.

      - `AgentActor object`

        An agent acting under its own identity rather than a user's.

        - `type: optional "agent_actor"`

          default: agent_actor

        - `agent_id: string`

          The agent's ID, such as "cagt_01HX...".

      - `AdminAPIKeyActor object`

        - `type: optional "admin_api_key_actor"`

          default: admin_api_key_actor

        - `admin_api_key_id: string`

        - `ip_address: string`

        - `user_agent: string`

      - `ServiceAccountActor object`

        - `type: optional "service_account_actor"`

          default: service_account_actor

        - `ip_address: string`

        - `service_account_id: string`

        - `user_agent: string`

      - `ScimDirectorySyncActor object`

        - `type: optional "scim_directory_sync_actor"`

          default: scim_directory_sync_actor

        - `directory_id: string`

        - `workos_event_id: string`

        - `idp_connection_type: optional string or null`

      - `FederatedIdentityActor object`

        A federated external workload authenticated via a verified OIDC token.

        Carries the verified issuer, subject, and audience claims from the
        presented JWT.

        - `type: optional "federated_identity_actor"`

          default: federated_identity_actor

        - `issuer: string`

        - `subject: string`

        - `audience: optional array of string`

        - `ip_address: optional string or null`

        - `user_agent: optional string or null`

      - `FederatedActor object`

        An external identity asserted by a trusted provider — a cloud-provider
        gateway or a customer-registered federation issuer — acting without an
        Anthropic-provisioned account or service account.

        - `type: optional "federated_actor"`

          default: federated_actor

        - `provider: Aws or Azure or Gcp or Oidc`

          - `Aws object`

            Asserting party: the AWS account the organization is bound to.

            - `type: optional "aws"`

              default: aws

            - `account_id: string`

            - `signed_principal: string`

              The AWS-signed ARN of the IAM principal that requested the token.

          - `Azure object`

            Asserting party: the Azure subscription the organization is bound to.

            - `type: optional "azure"`

              default: azure

            - `subscription_id: string`

          - `Gcp object`

            Asserting party: the GCP project the organization is bound to.

            - `type: optional "gcp"`

              default: gcp

            - `project_number: string`

          - `Oidc object`

            Asserting party: a customer-registered OIDC federation issuer.

            - `type: optional "oidc"`

              default: oidc

            - `issuer: optional string or null`

              The federation issuer's URL. Null when the presented credential failed verification.

        - `ip_address: optional string or null`

        - `subject: optional string or null`

          The provider's verified identifier for the caller; its form depends on the provider.

        - `user_agent: optional string or null`

      - `AttestedDeviceActor object`

        An attested mobile device authenticated via Apple App Attest.

        - `type: optional "attested_device_actor"`

          default: attested_device_actor

        - `external_client_id: string`

        - `kid_hash: string`

        - `ip_address: optional string or null`

        - `user_agent: optional string or null`

    - `creation_method: string`

      How the project was created: "direct", "duplicate", "remix", or "template_from_project".

    - `design_project_id: string`

      The Design project that was created, e.g. "design_proj_01HX...".

    - `id: optional string`

      Unique identifier for the activity e.g. 'activity_abcd1234'

    - `created_at: optional string`

      When this activity occurred.

      format: date-time

    - `organization_id: optional string or null`

      Organization ID this activity is associated with

    - `organization_uuid: optional string or null`

      Organization UUID where the activity occurred. Null when the activity is not tied to an organization (for example, login and logout events or calls to the Compliance API).

    - `project_type: optional string or null`

      The project type: "project", "template", or "design_system".

    - `source_project_id: optional string or null`

      The source project this was created from, when created via duplicate, remix, or template-from-project. Unset for direct creation.

  - `DesignProjectDeleted object`

    A Claude Design project was deleted.

    - `type: optional "design_project_deleted"`

      default: design_project_deleted

    - `actor: APIActor or UserActor or UnauthenticatedUserActor or 9 more`

      - `APIActor object`

        - `type: optional "api_actor"`

          default: api_actor

        - `api_key_id: string`

        - `ip_address: string`

        - `user_agent: string`

      - `UserActor object`

        - `type: optional "user_actor"`

          default: user_actor

        - `email_address: string`

          format: email

        - `ip_address: string`

        - `user_agent: string`

        - `user_id: string`

      - `UnauthenticatedUserActor object`

        - `type: optional "unauthenticated_user_actor"`

          default: unauthenticated_user_actor

        - `ip_address: string`

        - `user_agent: string`

        - `unauthenticated_email_address: optional string or null`

          format: email

      - `AnthropicActor object`

        - `type: optional "anthropic_actor"`

          default: anthropic_actor

        - `email_address: optional string or null`

          format: email

      - `SystemActor object`

        Automated background processing performed by Anthropic systems, acting
        without a user or customer credential.

        - `type: optional "system_actor"`

          default: system_actor

        - `service: optional string or null`

          Name of the automated process that performed the action, when known.

      - `AgentActor object`

        An agent acting under its own identity rather than a user's.

        - `type: optional "agent_actor"`

          default: agent_actor

        - `agent_id: string`

          The agent's ID, such as "cagt_01HX...".

      - `AdminAPIKeyActor object`

        - `type: optional "admin_api_key_actor"`

          default: admin_api_key_actor

        - `admin_api_key_id: string`

        - `ip_address: string`

        - `user_agent: string`

      - `ServiceAccountActor object`

        - `type: optional "service_account_actor"`

          default: service_account_actor

        - `ip_address: string`

        - `service_account_id: string`

        - `user_agent: string`

      - `ScimDirectorySyncActor object`

        - `type: optional "scim_directory_sync_actor"`

          default: scim_directory_sync_actor

        - `directory_id: string`

        - `workos_event_id: string`

        - `idp_connection_type: optional string or null`

      - `FederatedIdentityActor object`

        A federated external workload authenticated via a verified OIDC token.

        Carries the verified issuer, subject, and audience claims from the
        presented JWT.

        - `type: optional "federated_identity_actor"`

          default: federated_identity_actor

        - `issuer: string`

        - `subject: string`

        - `audience: optional array of string`

        - `ip_address: optional string or null`

        - `user_agent: optional string or null`

      - `FederatedActor object`

        An external identity asserted by a trusted provider — a cloud-provider
        gateway or a customer-registered federation issuer — acting without an
        Anthropic-provisioned account or service account.

        - `type: optional "federated_actor"`

          default: federated_actor

        - `provider: Aws or Azure or Gcp or Oidc`

          - `Aws object`

            Asserting party: the AWS account the organization is bound to.

            - `type: optional "aws"`

              default: aws

            - `account_id: string`

            - `signed_principal: string`

              The AWS-signed ARN of the IAM principal that requested the token.

          - `Azure object`

            Asserting party: the Azure subscription the organization is bound to.

            - `type: optional "azure"`

              default: azure

            - `subscription_id: string`

          - `Gcp object`

            Asserting party: the GCP project the organization is bound to.

            - `type: optional "gcp"`

              default: gcp

            - `project_number: string`

          - `Oidc object`

            Asserting party: a customer-registered OIDC federation issuer.

            - `type: optional "oidc"`

              default: oidc

            - `issuer: optional string or null`

              The federation issuer's URL. Null when the presented credential failed verification.

        - `ip_address: optional string or null`

        - `subject: optional string or null`

          The provider's verified identifier for the caller; its form depends on the provider.

        - `user_agent: optional string or null`

      - `AttestedDeviceActor object`

        An attested mobile device authenticated via Apple App Attest.

        - `type: optional "attested_device_actor"`

          default: attested_device_actor

        - `external_client_id: string`

        - `kid_hash: string`

        - `ip_address: optional string or null`

        - `user_agent: optional string or null`

    - `design_project_id: string`

      The Design project that was deleted, e.g. "design_proj_01HX...".

    - `id: optional string`

      Unique identifier for the activity e.g. 'activity_abcd1234'

    - `created_at: optional string`

      When this activity occurred.

      format: date-time

    - `organization_id: optional string or null`

      Organization ID this activity is associated with

    - `organization_uuid: optional string or null`

      Organization UUID where the activity occurred. Null when the activity is not tied to an organization (for example, login and logout events or calls to the Compliance API).

  - `DesignProjectMemberAdded object`

    A member was granted access to a Claude Design project.

    - `type: optional "design_project_member_added"`

      default: design_project_member_added

    - `actor: APIActor or UserActor or UnauthenticatedUserActor or 9 more`

      - `APIActor object`

        - `type: optional "api_actor"`

          default: api_actor

        - `api_key_id: string`

        - `ip_address: string`

        - `user_agent: string`

      - `UserActor object`

        - `type: optional "user_actor"`

          default: user_actor

        - `email_address: string`

          format: email

        - `ip_address: string`

        - `user_agent: string`

        - `user_id: string`

      - `UnauthenticatedUserActor object`

        - `type: optional "unauthenticated_user_actor"`

          default: unauthenticated_user_actor

        - `ip_address: string`

        - `user_agent: string`

        - `unauthenticated_email_address: optional string or null`

          format: email

      - `AnthropicActor object`

        - `type: optional "anthropic_actor"`

          default: anthropic_actor

        - `email_address: optional string or null`

          format: email

      - `SystemActor object`

        Automated background processing performed by Anthropic systems, acting
        without a user or customer credential.

        - `type: optional "system_actor"`

          default: system_actor

        - `service: optional string or null`

          Name of the automated process that performed the action, when known.

      - `AgentActor object`

        An agent acting under its own identity rather than a user's.

        - `type: optional "agent_actor"`

          default: agent_actor

        - `agent_id: string`

          The agent's ID, such as "cagt_01HX...".

      - `AdminAPIKeyActor object`

        - `type: optional "admin_api_key_actor"`

          default: admin_api_key_actor

        - `admin_api_key_id: string`

        - `ip_address: string`

        - `user_agent: string`

      - `ServiceAccountActor object`

        - `type: optional "service_account_actor"`

          default: service_account_actor

        - `ip_address: string`

        - `service_account_id: string`

        - `user_agent: string`

      - `ScimDirectorySyncActor object`

        - `type: optional "scim_directory_sync_actor"`

          default: scim_directory_sync_actor

        - `directory_id: string`

        - `workos_event_id: string`

        - `idp_connection_type: optional string or null`

      - `FederatedIdentityActor object`

        A federated external workload authenticated via a verified OIDC token.

        Carries the verified issuer, subject, and audience claims from the
        presented JWT.

        - `type: optional "federated_identity_actor"`

          default: federated_identity_actor

        - `issuer: string`

        - `subject: string`

        - `audience: optional array of string`

        - `ip_address: optional string or null`

        - `user_agent: optional string or null`

      - `FederatedActor object`

        An external identity asserted by a trusted provider — a cloud-provider
        gateway or a customer-registered federation issuer — acting without an
        Anthropic-provisioned account or service account.

        - `type: optional "federated_actor"`

          default: federated_actor

        - `provider: Aws or Azure or Gcp or Oidc`

          - `Aws object`

            Asserting party: the AWS account the organization is bound to.

            - `type: optional "aws"`

              default: aws

            - `account_id: string`

            - `signed_principal: string`

              The AWS-signed ARN of the IAM principal that requested the token.

          - `Azure object`

            Asserting party: the Azure subscription the organization is bound to.

            - `type: optional "azure"`

              default: azure

            - `subscription_id: string`

          - `Gcp object`

            Asserting party: the GCP project the organization is bound to.

            - `type: optional "gcp"`

              default: gcp

            - `project_number: string`

          - `Oidc object`

            Asserting party: a customer-registered OIDC federation issuer.

            - `type: optional "oidc"`

              default: oidc

            - `issuer: optional string or null`

              The federation issuer's URL. Null when the presented credential failed verification.

        - `ip_address: optional string or null`

        - `subject: optional string or null`

          The provider's verified identifier for the caller; its form depends on the provider.

        - `user_agent: optional string or null`

      - `AttestedDeviceActor object`

        An attested mobile device authenticated via Apple App Attest.

        - `type: optional "attested_device_actor"`

          default: attested_device_actor

        - `external_client_id: string`

        - `kid_hash: string`

        - `ip_address: optional string or null`

        - `user_agent: optional string or null`

    - `design_project_id: string`

      The Design project the member was added to, e.g. "design_proj_01HX...".

    - `principal_id: string`

      The member's identifier: a tagged user ID (e.g. "user_01HX...") for "account", the group's identifier for "compartment", or the service's identifier for "trusted_service".

    - `principal_type: string`

      The kind of member that was added: "account" (a user), "compartment" (a named access group), or "trusted_service" (an authorized agent).

    - `role: string`

      The role the member was granted: "viewer", "commenter", or "editor". Access-group ("compartment") members are always view-only.

    - `id: optional string`

      Unique identifier for the activity e.g. 'activity_abcd1234'

    - `created_at: optional string`

      When this activity occurred.

      format: date-time

    - `organization_id: optional string or null`

      Organization ID this activity is associated with

    - `organization_uuid: optional string or null`

      Organization UUID where the activity occurred. Null when the activity is not tied to an organization (for example, login and logout events or calls to the Compliance API).

    - `project_type: optional string or null`

      The project's type: "project", "template", or "design_system".

  - `DesignProjectMemberRemoved object`

    A member's access to a Claude Design project was revoked.

    - `type: optional "design_project_member_removed"`

      default: design_project_member_removed

    - `actor: APIActor or UserActor or UnauthenticatedUserActor or 9 more`

      - `APIActor object`

        - `type: optional "api_actor"`

          default: api_actor

        - `api_key_id: string`

        - `ip_address: string`

        - `user_agent: string`

      - `UserActor object`

        - `type: optional "user_actor"`

          default: user_actor

        - `email_address: string`

          format: email

        - `ip_address: string`

        - `user_agent: string`

        - `user_id: string`

      - `UnauthenticatedUserActor object`

        - `type: optional "unauthenticated_user_actor"`

          default: unauthenticated_user_actor

        - `ip_address: string`

        - `user_agent: string`

        - `unauthenticated_email_address: optional string or null`

          format: email

      - `AnthropicActor object`

        - `type: optional "anthropic_actor"`

          default: anthropic_actor

        - `email_address: optional string or null`

          format: email

      - `SystemActor object`

        Automated background processing performed by Anthropic systems, acting
        without a user or customer credential.

        - `type: optional "system_actor"`

          default: system_actor

        - `service: optional string or null`

          Name of the automated process that performed the action, when known.

      - `AgentActor object`

        An agent acting under its own identity rather than a user's.

        - `type: optional "agent_actor"`

          default: agent_actor

        - `agent_id: string`

          The agent's ID, such as "cagt_01HX...".

      - `AdminAPIKeyActor object`

        - `type: optional "admin_api_key_actor"`

          default: admin_api_key_actor

        - `admin_api_key_id: string`

        - `ip_address: string`

        - `user_agent: string`

      - `ServiceAccountActor object`

        - `type: optional "service_account_actor"`

          default: service_account_actor

        - `ip_address: string`

        - `service_account_id: string`

        - `user_agent: string`

      - `ScimDirectorySyncActor object`

        - `type: optional "scim_directory_sync_actor"`

          default: scim_directory_sync_actor

        - `directory_id: string`

        - `workos_event_id: string`

        - `idp_connection_type: optional string or null`

      - `FederatedIdentityActor object`

        A federated external workload authenticated via a verified OIDC token.

        Carries the verified issuer, subject, and audience claims from the
        presented JWT.

        - `type: optional "federated_identity_actor"`

          default: federated_identity_actor

        - `issuer: string`

        - `subject: string`

        - `audience: optional array of string`

        - `ip_address: optional string or null`

        - `user_agent: optional string or null`

      - `FederatedActor object`

        An external identity asserted by a trusted provider — a cloud-provider
        gateway or a customer-registered federation issuer — acting without an
        Anthropic-provisioned account or service account.

        - `type: optional "federated_actor"`

          default: federated_actor

        - `provider: Aws or Azure or Gcp or Oidc`

          - `Aws object`

            Asserting party: the AWS account the organization is bound to.

            - `type: optional "aws"`

              default: aws

            - `account_id: string`

            - `signed_principal: string`

              The AWS-signed ARN of the IAM principal that requested the token.

          - `Azure object`

            Asserting party: the Azure subscription the organization is bound to.

            - `type: optional "azure"`

              default: azure

            - `subscription_id: string`

          - `Gcp object`

            Asserting party: the GCP project the organization is bound to.

            - `type: optional "gcp"`

              default: gcp

            - `project_number: string`

          - `Oidc object`

            Asserting party: a customer-registered OIDC federation issuer.

            - `type: optional "oidc"`

              default: oidc

            - `issuer: optional string or null`

              The federation issuer's URL. Null when the presented credential failed verification.

        - `ip_address: optional string or null`

        - `subject: optional string or null`

          The provider's verified identifier for the caller; its form depends on the provider.

        - `user_agent: optional string or null`

      - `AttestedDeviceActor object`

        An attested mobile device authenticated via Apple App Attest.

        - `type: optional "attested_device_actor"`

          default: attested_device_actor

        - `external_client_id: string`

        - `kid_hash: string`

        - `ip_address: optional string or null`

        - `user_agent: optional string or null`

    - `design_project_id: string`

      The Design project the member was removed from, e.g. "design_proj_01HX...".

    - `principal_id: string`

      The member's identifier: a tagged user ID (e.g. "user_01HX...") for "account", the group's identifier for "compartment", or the service's identifier for "trusted_service".

    - `principal_type: string`

      The kind of member that was removed: "account" (a user), "compartment" (a named access group), or "trusted_service" (an authorized agent).

    - `id: optional string`

      Unique identifier for the activity e.g. 'activity_abcd1234'

    - `created_at: optional string`

      When this activity occurred.

      format: date-time

    - `organization_id: optional string or null`

      Organization ID this activity is associated with

    - `organization_uuid: optional string or null`

      Organization UUID where the activity occurred. Null when the activity is not tied to an organization (for example, login and logout events or calls to the Compliance API).

    - `project_type: optional string or null`

      The project's type: "project", "template", or "design_system".

  - `DesignProjectMemberRoleUpdated object`

    A Claude Design project member's role was changed.

    - `type: optional "design_project_member_role_updated"`

      default: design_project_member_role_updated

    - `actor: APIActor or UserActor or UnauthenticatedUserActor or 9 more`

      - `APIActor object`

        - `type: optional "api_actor"`

          default: api_actor

        - `api_key_id: string`

        - `ip_address: string`

        - `user_agent: string`

      - `UserActor object`

        - `type: optional "user_actor"`

          default: user_actor

        - `email_address: string`

          format: email

        - `ip_address: string`

        - `user_agent: string`

        - `user_id: string`

      - `UnauthenticatedUserActor object`

        - `type: optional "unauthenticated_user_actor"`

          default: unauthenticated_user_actor

        - `ip_address: string`

        - `user_agent: string`

        - `unauthenticated_email_address: optional string or null`

          format: email

      - `AnthropicActor object`

        - `type: optional "anthropic_actor"`

          default: anthropic_actor

        - `email_address: optional string or null`

          format: email

      - `SystemActor object`

        Automated background processing performed by Anthropic systems, acting
        without a user or customer credential.

        - `type: optional "system_actor"`

          default: system_actor

        - `service: optional string or null`

          Name of the automated process that performed the action, when known.

      - `AgentActor object`

        An agent acting under its own identity rather than a user's.

        - `type: optional "agent_actor"`

          default: agent_actor

        - `agent_id: string`

          The agent's ID, such as "cagt_01HX...".

      - `AdminAPIKeyActor object`

        - `type: optional "admin_api_key_actor"`

          default: admin_api_key_actor

        - `admin_api_key_id: string`

        - `ip_address: string`

        - `user_agent: string`

      - `ServiceAccountActor object`

        - `type: optional "service_account_actor"`

          default: service_account_actor

        - `ip_address: string`

        - `service_account_id: string`

        - `user_agent: string`

      - `ScimDirectorySyncActor object`

        - `type: optional "scim_directory_sync_actor"`

          default: scim_directory_sync_actor

        - `directory_id: string`

        - `workos_event_id: string`

        - `idp_connection_type: optional string or null`

      - `FederatedIdentityActor object`

        A federated external workload authenticated via a verified OIDC token.

        Carries the verified issuer, subject, and audience claims from the
        presented JWT.

        - `type: optional "federated_identity_actor"`

          default: federated_identity_actor

        - `issuer: string`

        - `subject: string`

        - `audience: optional array of string`

        - `ip_address: optional string or null`

        - `user_agent: optional string or null`

      - `FederatedActor object`

        An external identity asserted by a trusted provider — a cloud-provider
        gateway or a customer-registered federation issuer — acting without an
        Anthropic-provisioned account or service account.

        - `type: optional "federated_actor"`

          default: federated_actor

        - `provider: Aws or Azure or Gcp or Oidc`

          - `Aws object`

            Asserting party: the AWS account the organization is bound to.

            - `type: optional "aws"`

              default: aws

            - `account_id: string`

            - `signed_principal: string`

              The AWS-signed ARN of the IAM principal that requested the token.

          - `Azure object`

            Asserting party: the Azure subscription the organization is bound to.

            - `type: optional "azure"`

              default: azure

            - `subscription_id: string`

          - `Gcp object`

            Asserting party: the GCP project the organization is bound to.

            - `type: optional "gcp"`

              default: gcp

            - `project_number: string`

          - `Oidc object`

            Asserting party: a customer-registered OIDC federation issuer.

            - `type: optional "oidc"`

              default: oidc

            - `issuer: optional string or null`

              The federation issuer's URL. Null when the presented credential failed verification.

        - `ip_address: optional string or null`

        - `subject: optional string or null`

          The provider's verified identifier for the caller; its form depends on the provider.

        - `user_agent: optional string or null`

      - `AttestedDeviceActor object`

        An attested mobile device authenticated via Apple App Attest.

        - `type: optional "attested_device_actor"`

          default: attested_device_actor

        - `external_client_id: string`

        - `kid_hash: string`

        - `ip_address: optional string or null`

        - `user_agent: optional string or null`

    - `design_project_id: string`

      The Design project the member belongs to, e.g. "design_proj_01HX...".

    - `principal_id: string`

      The member's identifier: a tagged user ID (e.g. "user_01HX...") for "account", the group's identifier for "compartment", or the service's identifier for "trusted_service".

    - `principal_type: string`

      The kind of member whose role was changed: "account" (a user), "compartment" (a named access group), or "trusted_service" (an authorized agent).

    - `role: string`

      The member's role after the change: "viewer", "commenter", or "editor".

    - `id: optional string`

      Unique identifier for the activity e.g. 'activity_abcd1234'

    - `created_at: optional string`

      When this activity occurred.

      format: date-time

    - `organization_id: optional string or null`

      Organization ID this activity is associated with

    - `organization_uuid: optional string or null`

      Organization UUID where the activity occurred. Null when the activity is not tied to an organization (for example, login and logout events or calls to the Compliance API).

    - `previous_role: optional string or null`

      The member's role before the change.

    - `project_type: optional string or null`

      The project's type: "project", "template", or "design_system".

  - `DesignProjectPublished object`

    A Claude Design template or design system was published, making it discoverable by everyone in its organization.

    - `type: optional "design_project_published"`

      default: design_project_published

    - `actor: APIActor or UserActor or UnauthenticatedUserActor or 9 more`

      - `APIActor object`

        - `type: optional "api_actor"`

          default: api_actor

        - `api_key_id: string`

        - `ip_address: string`

        - `user_agent: string`

      - `UserActor object`

        - `type: optional "user_actor"`

          default: user_actor

        - `email_address: string`

          format: email

        - `ip_address: string`

        - `user_agent: string`

        - `user_id: string`

      - `UnauthenticatedUserActor object`

        - `type: optional "unauthenticated_user_actor"`

          default: unauthenticated_user_actor

        - `ip_address: string`

        - `user_agent: string`

        - `unauthenticated_email_address: optional string or null`

          format: email

      - `AnthropicActor object`

        - `type: optional "anthropic_actor"`

          default: anthropic_actor

        - `email_address: optional string or null`

          format: email

      - `SystemActor object`

        Automated background processing performed by Anthropic systems, acting
        without a user or customer credential.

        - `type: optional "system_actor"`

          default: system_actor

        - `service: optional string or null`

          Name of the automated process that performed the action, when known.

      - `AgentActor object`

        An agent acting under its own identity rather than a user's.

        - `type: optional "agent_actor"`

          default: agent_actor

        - `agent_id: string`

          The agent's ID, such as "cagt_01HX...".

      - `AdminAPIKeyActor object`

        - `type: optional "admin_api_key_actor"`

          default: admin_api_key_actor

        - `admin_api_key_id: string`

        - `ip_address: string`

        - `user_agent: string`

      - `ServiceAccountActor object`

        - `type: optional "service_account_actor"`

          default: service_account_actor

        - `ip_address: string`

        - `service_account_id: string`

        - `user_agent: string`

      - `ScimDirectorySyncActor object`

        - `type: optional "scim_directory_sync_actor"`

          default: scim_directory_sync_actor

        - `directory_id: string`

        - `workos_event_id: string`

        - `idp_connection_type: optional string or null`

      - `FederatedIdentityActor object`

        A federated external workload authenticated via a verified OIDC token.

        Carries the verified issuer, subject, and audience claims from the
        presented JWT.

        - `type: optional "federated_identity_actor"`

          default: federated_identity_actor

        - `issuer: string`

        - `subject: string`

        - `audience: optional array of string`

        - `ip_address: optional string or null`

        - `user_agent: optional string or null`

      - `FederatedActor object`

        An external identity asserted by a trusted provider — a cloud-provider
        gateway or a customer-registered federation issuer — acting without an
        Anthropic-provisioned account or service account.

        - `type: optional "federated_actor"`

          default: federated_actor

        - `provider: Aws or Azure or Gcp or Oidc`

          - `Aws object`

            Asserting party: the AWS account the organization is bound to.

            - `type: optional "aws"`

              default: aws

            - `account_id: string`

            - `signed_principal: string`

              The AWS-signed ARN of the IAM principal that requested the token.

          - `Azure object`

            Asserting party: the Azure subscription the organization is bound to.

            - `type: optional "azure"`

              default: azure

            - `subscription_id: string`

          - `Gcp object`

            Asserting party: the GCP project the organization is bound to.

            - `type: optional "gcp"`

              default: gcp

            - `project_number: string`

          - `Oidc object`

            Asserting party: a customer-registered OIDC federation issuer.

            - `type: optional "oidc"`

              default: oidc

            - `issuer: optional string or null`

              The federation issuer's URL. Null when the presented credential failed verification.

        - `ip_address: optional string or null`

        - `subject: optional string or null`

          The provider's verified identifier for the caller; its form depends on the provider.

        - `user_agent: optional string or null`

      - `AttestedDeviceActor object`

        An attested mobile device authenticated via Apple App Attest.

        - `type: optional "attested_device_actor"`

          default: attested_device_actor

        - `external_client_id: string`

        - `kid_hash: string`

        - `ip_address: optional string or null`

        - `user_agent: optional string or null`

    - `design_project_id: string`

      The Design project that was published, e.g. "design_proj_01HX...".

    - `id: optional string`

      Unique identifier for the activity e.g. 'activity_abcd1234'

    - `created_at: optional string`

      When this activity occurred.

      format: date-time

    - `organization_id: optional string or null`

      Organization ID this activity is associated with

    - `organization_uuid: optional string or null`

      Organization UUID where the activity occurred. Null when the activity is not tied to an organization (for example, login and logout events or calls to the Compliance API).

    - `project_type: optional string or null`

      The project's type: "template" or "design_system".

  - `DesignProjectSharingUpdated object`

    A Claude Design project's link-sharing settings were changed — who the project's link works for, and what people opening it through the link may do. Access granted to individual members is reported separately (see design_project_member_added).

    - `type: optional "design_project_sharing_updated"`

      default: design_project_sharing_updated

    - `actor: APIActor or UserActor or UnauthenticatedUserActor or 9 more`

      - `APIActor object`

        - `type: optional "api_actor"`

          default: api_actor

        - `api_key_id: string`

        - `ip_address: string`

        - `user_agent: string`

      - `UserActor object`

        - `type: optional "user_actor"`

          default: user_actor

        - `email_address: string`

          format: email

        - `ip_address: string`

        - `user_agent: string`

        - `user_id: string`

      - `UnauthenticatedUserActor object`

        - `type: optional "unauthenticated_user_actor"`

          default: unauthenticated_user_actor

        - `ip_address: string`

        - `user_agent: string`

        - `unauthenticated_email_address: optional string or null`

          format: email

      - `AnthropicActor object`

        - `type: optional "anthropic_actor"`

          default: anthropic_actor

        - `email_address: optional string or null`

          format: email

      - `SystemActor object`

        Automated background processing performed by Anthropic systems, acting
        without a user or customer credential.

        - `type: optional "system_actor"`

          default: system_actor

        - `service: optional string or null`

          Name of the automated process that performed the action, when known.

      - `AgentActor object`

        An agent acting under its own identity rather than a user's.

        - `type: optional "agent_actor"`

          default: agent_actor

        - `agent_id: string`

          The agent's ID, such as "cagt_01HX...".

      - `AdminAPIKeyActor object`

        - `type: optional "admin_api_key_actor"`

          default: admin_api_key_actor

        - `admin_api_key_id: string`

        - `ip_address: string`

        - `user_agent: string`

      - `ServiceAccountActor object`

        - `type: optional "service_account_actor"`

          default: service_account_actor

        - `ip_address: string`

        - `service_account_id: string`

        - `user_agent: string`

      - `ScimDirectorySyncActor object`

        - `type: optional "scim_directory_sync_actor"`

          default: scim_directory_sync_actor

        - `directory_id: string`

        - `workos_event_id: string`

        - `idp_connection_type: optional string or null`

      - `FederatedIdentityActor object`

        A federated external workload authenticated via a verified OIDC token.

        Carries the verified issuer, subject, and audience claims from the
        presented JWT.

        - `type: optional "federated_identity_actor"`

          default: federated_identity_actor

        - `issuer: string`

        - `subject: string`

        - `audience: optional array of string`

        - `ip_address: optional string or null`

        - `user_agent: optional string or null`

      - `FederatedActor object`

        An external identity asserted by a trusted provider — a cloud-provider
        gateway or a customer-registered federation issuer — acting without an
        Anthropic-provisioned account or service account.

        - `type: optional "federated_actor"`

          default: federated_actor

        - `provider: Aws or Azure or Gcp or Oidc`

          - `Aws object`

            Asserting party: the AWS account the organization is bound to.

            - `type: optional "aws"`

              default: aws

            - `account_id: string`

            - `signed_principal: string`

              The AWS-signed ARN of the IAM principal that requested the token.

          - `Azure object`

            Asserting party: the Azure subscription the organization is bound to.

            - `type: optional "azure"`

              default: azure

            - `subscription_id: string`

          - `Gcp object`

            Asserting party: the GCP project the organization is bound to.

            - `type: optional "gcp"`

              default: gcp

            - `project_number: string`

          - `Oidc object`

            Asserting party: a customer-registered OIDC federation issuer.

            - `type: optional "oidc"`

              default: oidc

            - `issuer: optional string or null`

              The federation issuer's URL. Null when the presented credential failed verification.

        - `ip_address: optional string or null`

        - `subject: optional string or null`

          The provider's verified identifier for the caller; its form depends on the provider.

        - `user_agent: optional string or null`

      - `AttestedDeviceActor object`

        An attested mobile device authenticated via Apple App Attest.

        - `type: optional "attested_device_actor"`

          default: attested_device_actor

        - `external_client_id: string`

        - `kid_hash: string`

        - `ip_address: optional string or null`

        - `user_agent: optional string or null`

    - `design_project_id: string`

      The Design project whose sharing settings changed, e.g. "design_proj_01HX...".

    - `new_link_permission: string`

      What people opening the project through its link may do after the change: "view", "comment", or "edit".

    - `new_scope: string`

      Who the project link is set to work for after the change: "invited" (only the owner and individually invited members) or "org" (anyone in the project's organization, where the organization's own sharing settings allow org-wide visibility). This records the project's stored setting as changed by the actor; organization-level settings can further restrict who the link actually admits, and changes to those settings are not project events. Projects created before link sharing was restricted may also report a legacy "public" value.

    - `id: optional string`

      Unique identifier for the activity e.g. 'activity_abcd1234'

    - `created_at: optional string`

      When this activity occurred.

      format: date-time

    - `organization_id: optional string or null`

      Organization ID this activity is associated with

    - `organization_uuid: optional string or null`

      Organization UUID where the activity occurred. Null when the activity is not tied to an organization (for example, login and logout events or calls to the Compliance API).

    - `previous_link_permission: optional string or null`

      What people opening the project through its link could do before the change.

    - `previous_scope: optional string or null`

      Who the project link was set to work for before the change — the stored setting, with the same organization-level caveat as new_scope. May include the legacy "public" value.

    - `project_type: optional string or null`

      The project's type: "project", "template", or "design_system".

  - `DesignProjectStatementAccepted object`

    A member at a HIPAA organization chose to move Claude Design projects to claude.ai artifacts after being shown a statement about the move.

    - `type: optional "design_project_statement_accepted"`

      default: design_project_statement_accepted

    - `action: "move" or "unspecified"`

      What the member chose to do.

      - `"move"`

      - `"unspecified"`

    - `actor: APIActor or UserActor or UnauthenticatedUserActor or 9 more`

      - `APIActor object`

        - `type: optional "api_actor"`

          default: api_actor

        - `api_key_id: string`

        - `ip_address: string`

        - `user_agent: string`

      - `UserActor object`

        - `type: optional "user_actor"`

          default: user_actor

        - `email_address: string`

          format: email

        - `ip_address: string`

        - `user_agent: string`

        - `user_id: string`

      - `UnauthenticatedUserActor object`

        - `type: optional "unauthenticated_user_actor"`

          default: unauthenticated_user_actor

        - `ip_address: string`

        - `user_agent: string`

        - `unauthenticated_email_address: optional string or null`

          format: email

      - `AnthropicActor object`

        - `type: optional "anthropic_actor"`

          default: anthropic_actor

        - `email_address: optional string or null`

          format: email

      - `SystemActor object`

        Automated background processing performed by Anthropic systems, acting
        without a user or customer credential.

        - `type: optional "system_actor"`

          default: system_actor

        - `service: optional string or null`

          Name of the automated process that performed the action, when known.

      - `AgentActor object`

        An agent acting under its own identity rather than a user's.

        - `type: optional "agent_actor"`

          default: agent_actor

        - `agent_id: string`

          The agent's ID, such as "cagt_01HX...".

      - `AdminAPIKeyActor object`

        - `type: optional "admin_api_key_actor"`

          default: admin_api_key_actor

        - `admin_api_key_id: string`

        - `ip_address: string`

        - `user_agent: string`

      - `ServiceAccountActor object`

        - `type: optional "service_account_actor"`

          default: service_account_actor

        - `ip_address: string`

        - `service_account_id: string`

        - `user_agent: string`

      - `ScimDirectorySyncActor object`

        - `type: optional "scim_directory_sync_actor"`

          default: scim_directory_sync_actor

        - `directory_id: string`

        - `workos_event_id: string`

        - `idp_connection_type: optional string or null`

      - `FederatedIdentityActor object`

        A federated external workload authenticated via a verified OIDC token.

        Carries the verified issuer, subject, and audience claims from the
        presented JWT.

        - `type: optional "federated_identity_actor"`

          default: federated_identity_actor

        - `issuer: string`

        - `subject: string`

        - `audience: optional array of string`

        - `ip_address: optional string or null`

        - `user_agent: optional string or null`

      - `FederatedActor object`

        An external identity asserted by a trusted provider — a cloud-provider
        gateway or a customer-registered federation issuer — acting without an
        Anthropic-provisioned account or service account.

        - `type: optional "federated_actor"`

          default: federated_actor

        - `provider: Aws or Azure or Gcp or Oidc`

          - `Aws object`

            Asserting party: the AWS account the organization is bound to.

            - `type: optional "aws"`

              default: aws

            - `account_id: string`

            - `signed_principal: string`

              The AWS-signed ARN of the IAM principal that requested the token.

          - `Azure object`

            Asserting party: the Azure subscription the organization is bound to.

            - `type: optional "azure"`

              default: azure

            - `subscription_id: string`

          - `Gcp object`

            Asserting party: the GCP project the organization is bound to.

            - `type: optional "gcp"`

              default: gcp

            - `project_number: string`

          - `Oidc object`

            Asserting party: a customer-registered OIDC federation issuer.

            - `type: optional "oidc"`

              default: oidc

            - `issuer: optional string or null`

              The federation issuer's URL. Null when the presented credential failed verification.

        - `ip_address: optional string or null`

        - `subject: optional string or null`

          The provider's verified identifier for the caller; its form depends on the provider.

        - `user_agent: optional string or null`

      - `AttestedDeviceActor object`

        An attested mobile device authenticated via Apple App Attest.

        - `type: optional "attested_device_actor"`

          default: attested_device_actor

        - `external_client_id: string`

        - `kid_hash: string`

        - `ip_address: optional string or null`

        - `user_agent: optional string or null`

    - `statement_id: string`

      Which statement it was, e.g. "one-2026-11". New wording gets a new value.

    - `id: optional string`

      Unique identifier for the activity e.g. 'activity_abcd1234'

    - `created_at: optional string`

      When this activity occurred.

      format: date-time

    - `design_project_id: optional string or null`

      The project, where the member moved one project, e.g. "design_proj_01HX...". Absent otherwise.

    - `design_systems_migration_id: optional string or null`

      The migration the member started or joined, as named by its design_systems_migration_started activity, e.g. "dsmg_01HX...". A migration that never began has no such activity. Absent otherwise.

    - `organization_id: optional string or null`

      Organization ID this activity is associated with

    - `organization_uuid: optional string or null`

      Organization UUID where the activity occurred. Null when the activity is not tied to an organization (for example, login and logout events or calls to the Compliance API).

    - `project_count: optional number or null`

      How many projects were on the migration's list when the member made that choice. Their page may have shown more. Absent where there was no list.

  - `DesignProjectUnpublished object`

    A Claude Design template or design system was unpublished, removing it from its organization's shared gallery.

    - `type: optional "design_project_unpublished"`

      default: design_project_unpublished

    - `actor: APIActor or UserActor or UnauthenticatedUserActor or 9 more`

      - `APIActor object`

        - `type: optional "api_actor"`

          default: api_actor

        - `api_key_id: string`

        - `ip_address: string`

        - `user_agent: string`

      - `UserActor object`

        - `type: optional "user_actor"`

          default: user_actor

        - `email_address: string`

          format: email

        - `ip_address: string`

        - `user_agent: string`

        - `user_id: string`

      - `UnauthenticatedUserActor object`

        - `type: optional "unauthenticated_user_actor"`

          default: unauthenticated_user_actor

        - `ip_address: string`

        - `user_agent: string`

        - `unauthenticated_email_address: optional string or null`

          format: email

      - `AnthropicActor object`

        - `type: optional "anthropic_actor"`

          default: anthropic_actor

        - `email_address: optional string or null`

          format: email

      - `SystemActor object`

        Automated background processing performed by Anthropic systems, acting
        without a user or customer credential.

        - `type: optional "system_actor"`

          default: system_actor

        - `service: optional string or null`

          Name of the automated process that performed the action, when known.

      - `AgentActor object`

        An agent acting under its own identity rather than a user's.

        - `type: optional "agent_actor"`

          default: agent_actor

        - `agent_id: string`

          The agent's ID, such as "cagt_01HX...".

      - `AdminAPIKeyActor object`

        - `type: optional "admin_api_key_actor"`

          default: admin_api_key_actor

        - `admin_api_key_id: string`

        - `ip_address: string`

        - `user_agent: string`

      - `ServiceAccountActor object`

        - `type: optional "service_account_actor"`

          default: service_account_actor

        - `ip_address: string`

        - `service_account_id: string`

        - `user_agent: string`

      - `ScimDirectorySyncActor object`

        - `type: optional "scim_directory_sync_actor"`

          default: scim_directory_sync_actor

        - `directory_id: string`

        - `workos_event_id: string`

        - `idp_connection_type: optional string or null`

      - `FederatedIdentityActor object`

        A federated external workload authenticated via a verified OIDC token.

        Carries the verified issuer, subject, and audience claims from the
        presented JWT.

        - `type: optional "federated_identity_actor"`

          default: federated_identity_actor

        - `issuer: string`

        - `subject: string`

        - `audience: optional array of string`

        - `ip_address: optional string or null`

        - `user_agent: optional string or null`

      - `FederatedActor object`

        An external identity asserted by a trusted provider — a cloud-provider
        gateway or a customer-registered federation issuer — acting without an
        Anthropic-provisioned account or service account.

        - `type: optional "federated_actor"`

          default: federated_actor

        - `provider: Aws or Azure or Gcp or Oidc`

          - `Aws object`

            Asserting party: the AWS account the organization is bound to.

            - `type: optional "aws"`

              default: aws

            - `account_id: string`

            - `signed_principal: string`

              The AWS-signed ARN of the IAM principal that requested the token.

          - `Azure object`

            Asserting party: the Azure subscription the organization is bound to.

            - `type: optional "azure"`

              default: azure

            - `subscription_id: string`

          - `Gcp object`

            Asserting party: the GCP project the organization is bound to.

            - `type: optional "gcp"`

              default: gcp

            - `project_number: string`

          - `Oidc object`

            Asserting party: a customer-registered OIDC federation issuer.

            - `type: optional "oidc"`

              default: oidc

            - `issuer: optional string or null`

              The federation issuer's URL. Null when the presented credential failed verification.

        - `ip_address: optional string or null`

        - `subject: optional string or null`

          The provider's verified identifier for the caller; its form depends on the provider.

        - `user_agent: optional string or null`

      - `AttestedDeviceActor object`

        An attested mobile device authenticated via Apple App Attest.

        - `type: optional "attested_device_actor"`

          default: attested_device_actor

        - `external_client_id: string`

        - `kid_hash: string`

        - `ip_address: optional string or null`

        - `user_agent: optional string or null`

    - `design_project_id: string`

      The Design project that was unpublished, e.g. "design_proj_01HX...".

    - `id: optional string`

      Unique identifier for the activity e.g. 'activity_abcd1234'

    - `created_at: optional string`

      When this activity occurred.

      format: date-time

    - `organization_id: optional string or null`

      Organization ID this activity is associated with

    - `organization_uuid: optional string or null`

      Organization UUID where the activity occurred. Null when the activity is not tied to an organization (for example, login and logout events or calls to the Compliance API).

    - `project_type: optional string or null`

      The project's type: "template" or "design_system".

  - `DesignProjectUpdated object`

    A Claude Design project's metadata was updated.

    - `type: optional "design_project_updated"`

      default: design_project_updated

    - `actor: APIActor or UserActor or UnauthenticatedUserActor or 9 more`

      - `APIActor object`

        - `type: optional "api_actor"`

          default: api_actor

        - `api_key_id: string`

        - `ip_address: string`

        - `user_agent: string`

      - `UserActor object`

        - `type: optional "user_actor"`

          default: user_actor

        - `email_address: string`

          format: email

        - `ip_address: string`

        - `user_agent: string`

        - `user_id: string`

      - `UnauthenticatedUserActor object`

        - `type: optional "unauthenticated_user_actor"`

          default: unauthenticated_user_actor

        - `ip_address: string`

        - `user_agent: string`

        - `unauthenticated_email_address: optional string or null`

          format: email

      - `AnthropicActor object`

        - `type: optional "anthropic_actor"`

          default: anthropic_actor

        - `email_address: optional string or null`

          format: email

      - `SystemActor object`

        Automated background processing performed by Anthropic systems, acting
        without a user or customer credential.

        - `type: optional "system_actor"`

          default: system_actor

        - `service: optional string or null`

          Name of the automated process that performed the action, when known.

      - `AgentActor object`

        An agent acting under its own identity rather than a user's.

        - `type: optional "agent_actor"`

          default: agent_actor

        - `agent_id: string`

          The agent's ID, such as "cagt_01HX...".

      - `AdminAPIKeyActor object`

        - `type: optional "admin_api_key_actor"`

          default: admin_api_key_actor

        - `admin_api_key_id: string`

        - `ip_address: string`

        - `user_agent: string`

      - `ServiceAccountActor object`

        - `type: optional "service_account_actor"`

          default: service_account_actor

        - `ip_address: string`

        - `service_account_id: string`

        - `user_agent: string`

      - `ScimDirectorySyncActor object`

        - `type: optional "scim_directory_sync_actor"`

          default: scim_directory_sync_actor

        - `directory_id: string`

        - `workos_event_id: string`

        - `idp_connection_type: optional string or null`

      - `FederatedIdentityActor object`

        A federated external workload authenticated via a verified OIDC token.

        Carries the verified issuer, subject, and audience claims from the
        presented JWT.

        - `type: optional "federated_identity_actor"`

          default: federated_identity_actor

        - `issuer: string`

        - `subject: string`

        - `audience: optional array of string`

        - `ip_address: optional string or null`

        - `user_agent: optional string or null`

      - `FederatedActor object`

        An external identity asserted by a trusted provider — a cloud-provider
        gateway or a customer-registered federation issuer — acting without an
        Anthropic-provisioned account or service account.

        - `type: optional "federated_actor"`

          default: federated_actor

        - `provider: Aws or Azure or Gcp or Oidc`

          - `Aws object`

            Asserting party: the AWS account the organization is bound to.

            - `type: optional "aws"`

              default: aws

            - `account_id: string`

            - `signed_principal: string`

              The AWS-signed ARN of the IAM principal that requested the token.

          - `Azure object`

            Asserting party: the Azure subscription the organization is bound to.

            - `type: optional "azure"`

              default: azure

            - `subscription_id: string`

          - `Gcp object`

            Asserting party: the GCP project the organization is bound to.

            - `type: optional "gcp"`

              default: gcp

            - `project_number: string`

          - `Oidc object`

            Asserting party: a customer-registered OIDC federation issuer.

            - `type: optional "oidc"`

              default: oidc

            - `issuer: optional string or null`

              The federation issuer's URL. Null when the presented credential failed verification.

        - `ip_address: optional string or null`

        - `subject: optional string or null`

          The provider's verified identifier for the caller; its form depends on the provider.

        - `user_agent: optional string or null`

      - `AttestedDeviceActor object`

        An attested mobile device authenticated via Apple App Attest.

        - `type: optional "attested_device_actor"`

          default: attested_device_actor

        - `external_client_id: string`

        - `kid_hash: string`

        - `ip_address: optional string or null`

        - `user_agent: optional string or null`

    - `design_project_id: string`

      The Design project that was updated, e.g. "design_proj_01HX...".

    - `id: optional string`

      Unique identifier for the activity e.g. 'activity_abcd1234'

    - `created_at: optional string`

      When this activity occurred.

      format: date-time

    - `organization_id: optional string or null`

      Organization ID this activity is associated with

    - `organization_uuid: optional string or null`

      Organization UUID where the activity occurred. Null when the activity is not tied to an organization (for example, login and logout events or calls to the Compliance API).

    - `project_type: optional string or null`

      The project's type after the update: "project", "template", or "design_system". Present only when the update changed it.

    - `updated_fields: optional array of string`

      Names of the fields changed by this update, e.g. "name", "description", "project_type", "design_systems".

  - `DesignProjectVersionRestored object`

    A Claude Design project's working tree was rolled back to a previously saved version, replacing its current files with that version's files.

    - `type: optional "design_project_version_restored"`

      default: design_project_version_restored

    - `actor: APIActor or UserActor or UnauthenticatedUserActor or 9 more`

      - `APIActor object`

        - `type: optional "api_actor"`

          default: api_actor

        - `api_key_id: string`

        - `ip_address: string`

        - `user_agent: string`

      - `UserActor object`

        - `type: optional "user_actor"`

          default: user_actor

        - `email_address: string`

          format: email

        - `ip_address: string`

        - `user_agent: string`

        - `user_id: string`

      - `UnauthenticatedUserActor object`

        - `type: optional "unauthenticated_user_actor"`

          default: unauthenticated_user_actor

        - `ip_address: string`

        - `user_agent: string`

        - `unauthenticated_email_address: optional string or null`

          format: email

      - `AnthropicActor object`

        - `type: optional "anthropic_actor"`

          default: anthropic_actor

        - `email_address: optional string or null`

          format: email

      - `SystemActor object`

        Automated background processing performed by Anthropic systems, acting
        without a user or customer credential.

        - `type: optional "system_actor"`

          default: system_actor

        - `service: optional string or null`

          Name of the automated process that performed the action, when known.

      - `AgentActor object`

        An agent acting under its own identity rather than a user's.

        - `type: optional "agent_actor"`

          default: agent_actor

        - `agent_id: string`

          The agent's ID, such as "cagt_01HX...".

      - `AdminAPIKeyActor object`

        - `type: optional "admin_api_key_actor"`

          default: admin_api_key_actor

        - `admin_api_key_id: string`

        - `ip_address: string`

        - `user_agent: string`

      - `ServiceAccountActor object`

        - `type: optional "service_account_actor"`

          default: service_account_actor

        - `ip_address: string`

        - `service_account_id: string`

        - `user_agent: string`

      - `ScimDirectorySyncActor object`

        - `type: optional "scim_directory_sync_actor"`

          default: scim_directory_sync_actor

        - `directory_id: string`

        - `workos_event_id: string`

        - `idp_connection_type: optional string or null`

      - `FederatedIdentityActor object`

        A federated external workload authenticated via a verified OIDC token.

        Carries the verified issuer, subject, and audience claims from the
        presented JWT.

        - `type: optional "federated_identity_actor"`

          default: federated_identity_actor

        - `issuer: string`

        - `subject: string`

        - `audience: optional array of string`

        - `ip_address: optional string or null`

        - `user_agent: optional string or null`

      - `FederatedActor object`

        An external identity asserted by a trusted provider — a cloud-provider
        gateway or a customer-registered federation issuer — acting without an
        Anthropic-provisioned account or service account.

        - `type: optional "federated_actor"`

          default: federated_actor

        - `provider: Aws or Azure or Gcp or Oidc`

          - `Aws object`

            Asserting party: the AWS account the organization is bound to.

            - `type: optional "aws"`

              default: aws

            - `account_id: string`

            - `signed_principal: string`

              The AWS-signed ARN of the IAM principal that requested the token.

          - `Azure object`

            Asserting party: the Azure subscription the organization is bound to.

            - `type: optional "azure"`

              default: azure

            - `subscription_id: string`

          - `Gcp object`

            Asserting party: the GCP project the organization is bound to.

            - `type: optional "gcp"`

              default: gcp

            - `project_number: string`

          - `Oidc object`

            Asserting party: a customer-registered OIDC federation issuer.

            - `type: optional "oidc"`

              default: oidc

            - `issuer: optional string or null`

              The federation issuer's URL. Null when the presented credential failed verification.

        - `ip_address: optional string or null`

        - `subject: optional string or null`

          The provider's verified identifier for the caller; its form depends on the provider.

        - `user_agent: optional string or null`

      - `AttestedDeviceActor object`

        An attested mobile device authenticated via Apple App Attest.

        - `type: optional "attested_device_actor"`

          default: attested_device_actor

        - `external_client_id: string`

        - `kid_hash: string`

        - `ip_address: optional string or null`

        - `user_agent: optional string or null`

    - `design_project_id: string`

      The Design project that was restored, e.g. "design_proj_01HX...".

    - `id: optional string`

      Unique identifier for the activity e.g. 'activity_abcd1234'

    - `created_at: optional string`

      When this activity occurred.

      format: date-time

    - `organization_id: optional string or null`

      Organization ID this activity is associated with

    - `organization_uuid: optional string or null`

      Organization UUID where the activity occurred. Null when the activity is not tied to an organization (for example, login and logout events or calls to the Compliance API).

    - `project_type: optional string or null`

      The project's type: "project", "template", or "design_system".

  - `DesignProjectViewed object`

    A Claude Design project's content was read. The surface field records which kind of read — a project open, a full-content read, a single-file read, a saved-version read, or an export request. The actor is the reader.

    This activity type is retired: project content reads are no longer
    recorded. Events of this type may still appear in feeds for reads that
    occurred while it was active.

    - `type: optional "design_project_viewed"`

      default: design_project_viewed

    - `actor: APIActor or UserActor or UnauthenticatedUserActor or 9 more`

      - `APIActor object`

        - `type: optional "api_actor"`

          default: api_actor

        - `api_key_id: string`

        - `ip_address: string`

        - `user_agent: string`

      - `UserActor object`

        - `type: optional "user_actor"`

          default: user_actor

        - `email_address: string`

          format: email

        - `ip_address: string`

        - `user_agent: string`

        - `user_id: string`

      - `UnauthenticatedUserActor object`

        - `type: optional "unauthenticated_user_actor"`

          default: unauthenticated_user_actor

        - `ip_address: string`

        - `user_agent: string`

        - `unauthenticated_email_address: optional string or null`

          format: email

      - `AnthropicActor object`

        - `type: optional "anthropic_actor"`

          default: anthropic_actor

        - `email_address: optional string or null`

          format: email

      - `SystemActor object`

        Automated background processing performed by Anthropic systems, acting
        without a user or customer credential.

        - `type: optional "system_actor"`

          default: system_actor

        - `service: optional string or null`

          Name of the automated process that performed the action, when known.

      - `AgentActor object`

        An agent acting under its own identity rather than a user's.

        - `type: optional "agent_actor"`

          default: agent_actor

        - `agent_id: string`

          The agent's ID, such as "cagt_01HX...".

      - `AdminAPIKeyActor object`

        - `type: optional "admin_api_key_actor"`

          default: admin_api_key_actor

        - `admin_api_key_id: string`

        - `ip_address: string`

        - `user_agent: string`

      - `ServiceAccountActor object`

        - `type: optional "service_account_actor"`

          default: service_account_actor

        - `ip_address: string`

        - `service_account_id: string`

        - `user_agent: string`

      - `ScimDirectorySyncActor object`

        - `type: optional "scim_directory_sync_actor"`

          default: scim_directory_sync_actor

        - `directory_id: string`

        - `workos_event_id: string`

        - `idp_connection_type: optional string or null`

      - `FederatedIdentityActor object`

        A federated external workload authenticated via a verified OIDC token.

        Carries the verified issuer, subject, and audience claims from the
        presented JWT.

        - `type: optional "federated_identity_actor"`

          default: federated_identity_actor

        - `issuer: string`

        - `subject: string`

        - `audience: optional array of string`

        - `ip_address: optional string or null`

        - `user_agent: optional string or null`

      - `FederatedActor object`

        An external identity asserted by a trusted provider — a cloud-provider
        gateway or a customer-registered federation issuer — acting without an
        Anthropic-provisioned account or service account.

        - `type: optional "federated_actor"`

          default: federated_actor

        - `provider: Aws or Azure or Gcp or Oidc`

          - `Aws object`

            Asserting party: the AWS account the organization is bound to.

            - `type: optional "aws"`

              default: aws

            - `account_id: string`

            - `signed_principal: string`

              The AWS-signed ARN of the IAM principal that requested the token.

          - `Azure object`

            Asserting party: the Azure subscription the organization is bound to.

            - `type: optional "azure"`

              default: azure

            - `subscription_id: string`

          - `Gcp object`

            Asserting party: the GCP project the organization is bound to.

            - `type: optional "gcp"`

              default: gcp

            - `project_number: string`

          - `Oidc object`

            Asserting party: a customer-registered OIDC federation issuer.

            - `type: optional "oidc"`

              default: oidc

            - `issuer: optional string or null`

              The federation issuer's URL. Null when the presented credential failed verification.

        - `ip_address: optional string or null`

        - `subject: optional string or null`

          The provider's verified identifier for the caller; its form depends on the provider.

        - `user_agent: optional string or null`

      - `AttestedDeviceActor object`

        An attested mobile device authenticated via Apple App Attest.

        - `type: optional "attested_device_actor"`

          default: attested_device_actor

        - `external_client_id: string`

        - `kid_hash: string`

        - `ip_address: optional string or null`

        - `user_agent: optional string or null`

    - `design_project_id: string`

      The Design project whose content was read, e.g. "design_proj_01HX...".

    - `surface: string`

      Which read surface recorded this open: "project" (the project was opened), "project_data" (the project's full contents were read or made readable — either a direct data read, which also includes the project's conversations when the reader's access extends to them, or a render-token request, which exposes the project's files for the token's lifetime; the two share this value and are not distinguished), "file" (one of the project's files was read), "version" (a saved version of the project's files, including their contents, was read — version-history browsing that lists names without contents is not recorded), or "export" (an authenticated export of the project's contents was requested).

    - `id: optional string`

      Unique identifier for the activity e.g. 'activity_abcd1234'

    - `access_via: optional string or null`

      How the viewer was authorized to open the project: "owner" (the project's owner), "member_grant" (an individually invited member), "org_link" (org-wide link sharing), "trusted_service" (an authorized agent), or "design_system_reference" (an indirect read of a design system through a project that uses it).

    - `created_at: optional string`

      When this activity occurred.

      format: date-time

    - `organization_id: optional string or null`

      Organization ID this activity is associated with

    - `organization_uuid: optional string or null`

      Organization UUID where the activity occurred. Null when the activity is not tied to an organization (for example, login and logout events or calls to the Compliance API).

    - `project_type: optional string or null`

      The project's type: "project", "template", or "design_system".

  - `DesignSystemsMigrationStarted object`

    A member started a migration run that publishes Claude Design projects, of the types listed in project_types, as claude.ai artifacts.

    - `type: optional "design_systems_migration_started"`

      default: design_systems_migration_started

    - `actor: APIActor or UserActor or UnauthenticatedUserActor or 9 more`

      - `APIActor object`

        - `type: optional "api_actor"`

          default: api_actor

        - `api_key_id: string`

        - `ip_address: string`

        - `user_agent: string`

      - `UserActor object`

        - `type: optional "user_actor"`

          default: user_actor

        - `email_address: string`

          format: email

        - `ip_address: string`

        - `user_agent: string`

        - `user_id: string`

      - `UnauthenticatedUserActor object`

        - `type: optional "unauthenticated_user_actor"`

          default: unauthenticated_user_actor

        - `ip_address: string`

        - `user_agent: string`

        - `unauthenticated_email_address: optional string or null`

          format: email

      - `AnthropicActor object`

        - `type: optional "anthropic_actor"`

          default: anthropic_actor

        - `email_address: optional string or null`

          format: email

      - `SystemActor object`

        Automated background processing performed by Anthropic systems, acting
        without a user or customer credential.

        - `type: optional "system_actor"`

          default: system_actor

        - `service: optional string or null`

          Name of the automated process that performed the action, when known.

      - `AgentActor object`

        An agent acting under its own identity rather than a user's.

        - `type: optional "agent_actor"`

          default: agent_actor

        - `agent_id: string`

          The agent's ID, such as "cagt_01HX...".

      - `AdminAPIKeyActor object`

        - `type: optional "admin_api_key_actor"`

          default: admin_api_key_actor

        - `admin_api_key_id: string`

        - `ip_address: string`

        - `user_agent: string`

      - `ServiceAccountActor object`

        - `type: optional "service_account_actor"`

          default: service_account_actor

        - `ip_address: string`

        - `service_account_id: string`

        - `user_agent: string`

      - `ScimDirectorySyncActor object`

        - `type: optional "scim_directory_sync_actor"`

          default: scim_directory_sync_actor

        - `directory_id: string`

        - `workos_event_id: string`

        - `idp_connection_type: optional string or null`

      - `FederatedIdentityActor object`

        A federated external workload authenticated via a verified OIDC token.

        Carries the verified issuer, subject, and audience claims from the
        presented JWT.

        - `type: optional "federated_identity_actor"`

          default: federated_identity_actor

        - `issuer: string`

        - `subject: string`

        - `audience: optional array of string`

        - `ip_address: optional string or null`

        - `user_agent: optional string or null`

      - `FederatedActor object`

        An external identity asserted by a trusted provider — a cloud-provider
        gateway or a customer-registered federation issuer — acting without an
        Anthropic-provisioned account or service account.

        - `type: optional "federated_actor"`

          default: federated_actor

        - `provider: Aws or Azure or Gcp or Oidc`

          - `Aws object`

            Asserting party: the AWS account the organization is bound to.

            - `type: optional "aws"`

              default: aws

            - `account_id: string`

            - `signed_principal: string`

              The AWS-signed ARN of the IAM principal that requested the token.

          - `Azure object`

            Asserting party: the Azure subscription the organization is bound to.

            - `type: optional "azure"`

              default: azure

            - `subscription_id: string`

          - `Gcp object`

            Asserting party: the GCP project the organization is bound to.

            - `type: optional "gcp"`

              default: gcp

            - `project_number: string`

          - `Oidc object`

            Asserting party: a customer-registered OIDC federation issuer.

            - `type: optional "oidc"`

              default: oidc

            - `issuer: optional string or null`

              The federation issuer's URL. Null when the presented credential failed verification.

        - `ip_address: optional string or null`

        - `subject: optional string or null`

          The provider's verified identifier for the caller; its form depends on the provider.

        - `user_agent: optional string or null`

      - `AttestedDeviceActor object`

        An attested mobile device authenticated via Apple App Attest.

        - `type: optional "attested_device_actor"`

          default: attested_device_actor

        - `external_client_id: string`

        - `kid_hash: string`

        - `ip_address: optional string or null`

        - `user_agent: optional string or null`

    - `design_systems_migration_id: string`

      The migration that was started, e.g. "dsmg_01HX...". Each design_project_artifact_published activity the migration causes carries the same value.

    - `id: optional string`

      Unique identifier for the activity e.g. 'activity_abcd1234'

    - `created_at: optional string`

      When this activity occurred.

      format: date-time

    - `omits_unsupported_files: optional boolean or null`

      True when the member who started a migration of the whole organization chose to publish projects without the files a claude.ai artifact cannot hold, where those files were all that kept a project from being published whole. Otherwise absent, including on activities recorded before this field existed. A migration can leave files out in other ways that this field does not record.

    - `organization_id: optional string or null`

      Organization ID this activity is associated with

    - `organization_uuid: optional string or null`

      Organization UUID where the activity occurred. Null when the activity is not tied to an organization (for example, login and logout events or calls to the Compliance API).

    - `project_types: optional array of string`

      The types of Claude Design project the migration covers: any of "design_system", "template" and "project". Empty on activities recorded before this field existed.

  - `DesignSystemsMigrationStopRequested object`

    A member asked to stop a migration of Claude Design projects to claude.ai artifacts before it ended: from then on the migration starts publishing no further projects and does not interrupt any it is already publishing. Only an accepted request is recorded, and at most one for each migration.

    - `type: optional "design_systems_migration_stop_requested"`

      default: design_systems_migration_stop_requested

    - `actor: APIActor or UserActor or UnauthenticatedUserActor or 9 more`

      - `APIActor object`

        - `type: optional "api_actor"`

          default: api_actor

        - `api_key_id: string`

        - `ip_address: string`

        - `user_agent: string`

      - `UserActor object`

        - `type: optional "user_actor"`

          default: user_actor

        - `email_address: string`

          format: email

        - `ip_address: string`

        - `user_agent: string`

        - `user_id: string`

      - `UnauthenticatedUserActor object`

        - `type: optional "unauthenticated_user_actor"`

          default: unauthenticated_user_actor

        - `ip_address: string`

        - `user_agent: string`

        - `unauthenticated_email_address: optional string or null`

          format: email

      - `AnthropicActor object`

        - `type: optional "anthropic_actor"`

          default: anthropic_actor

        - `email_address: optional string or null`

          format: email

      - `SystemActor object`

        Automated background processing performed by Anthropic systems, acting
        without a user or customer credential.

        - `type: optional "system_actor"`

          default: system_actor

        - `service: optional string or null`

          Name of the automated process that performed the action, when known.

      - `AgentActor object`

        An agent acting under its own identity rather than a user's.

        - `type: optional "agent_actor"`

          default: agent_actor

        - `agent_id: string`

          The agent's ID, such as "cagt_01HX...".

      - `AdminAPIKeyActor object`

        - `type: optional "admin_api_key_actor"`

          default: admin_api_key_actor

        - `admin_api_key_id: string`

        - `ip_address: string`

        - `user_agent: string`

      - `ServiceAccountActor object`

        - `type: optional "service_account_actor"`

          default: service_account_actor

        - `ip_address: string`

        - `service_account_id: string`

        - `user_agent: string`

      - `ScimDirectorySyncActor object`

        - `type: optional "scim_directory_sync_actor"`

          default: scim_directory_sync_actor

        - `directory_id: string`

        - `workos_event_id: string`

        - `idp_connection_type: optional string or null`

      - `FederatedIdentityActor object`

        A federated external workload authenticated via a verified OIDC token.

        Carries the verified issuer, subject, and audience claims from the
        presented JWT.

        - `type: optional "federated_identity_actor"`

          default: federated_identity_actor

        - `issuer: string`

        - `subject: string`

        - `audience: optional array of string`

        - `ip_address: optional string or null`

        - `user_agent: optional string or null`

      - `FederatedActor object`

        An external identity asserted by a trusted provider — a cloud-provider
        gateway or a customer-registered federation issuer — acting without an
        Anthropic-provisioned account or service account.

        - `type: optional "federated_actor"`

          default: federated_actor

        - `provider: Aws or Azure or Gcp or Oidc`

          - `Aws object`

            Asserting party: the AWS account the organization is bound to.

            - `type: optional "aws"`

              default: aws

            - `account_id: string`

            - `signed_principal: string`

              The AWS-signed ARN of the IAM principal that requested the token.

          - `Azure object`

            Asserting party: the Azure subscription the organization is bound to.

            - `type: optional "azure"`

              default: azure

            - `subscription_id: string`

          - `Gcp object`

            Asserting party: the GCP project the organization is bound to.

            - `type: optional "gcp"`

              default: gcp

            - `project_number: string`

          - `Oidc object`

            Asserting party: a customer-registered OIDC federation issuer.

            - `type: optional "oidc"`

              default: oidc

            - `issuer: optional string or null`

              The federation issuer's URL. Null when the presented credential failed verification.

        - `ip_address: optional string or null`

        - `subject: optional string or null`

          The provider's verified identifier for the caller; its form depends on the provider.

        - `user_agent: optional string or null`

      - `AttestedDeviceActor object`

        An attested mobile device authenticated via Apple App Attest.

        - `type: optional "attested_device_actor"`

          default: attested_device_actor

        - `external_client_id: string`

        - `kid_hash: string`

        - `ip_address: optional string or null`

        - `user_agent: optional string or null`

    - `design_systems_migration_id: string`

      The migration that the member asked to stop, as named by its design_systems_migration_started activity, e.g. "dsmg_01HX...".

    - `id: optional string`

      Unique identifier for the activity e.g. 'activity_abcd1234'

    - `created_at: optional string`

      When this activity occurred.

      format: date-time

    - `organization_id: optional string or null`

      Organization ID this activity is associated with

    - `organization_uuid: optional string or null`

      Organization UUID where the activity occurred. Null when the activity is not tied to an organization (for example, login and logout events or calls to the Compliance API).

  - `DesktopExtensionAllowlisted object`

    A desktop extension was added to an org's allowlist.

    - `type: optional "desktop_extension_allowlisted"`

      default: desktop_extension_allowlisted

    - `actor: APIActor or UserActor or UnauthenticatedUserActor or 9 more`

      - `APIActor object`

        - `type: optional "api_actor"`

          default: api_actor

        - `api_key_id: string`

        - `ip_address: string`

        - `user_agent: string`

      - `UserActor object`

        - `type: optional "user_actor"`

          default: user_actor

        - `email_address: string`

          format: email

        - `ip_address: string`

        - `user_agent: string`

        - `user_id: string`

      - `UnauthenticatedUserActor object`

        - `type: optional "unauthenticated_user_actor"`

          default: unauthenticated_user_actor

        - `ip_address: string`

        - `user_agent: string`

        - `unauthenticated_email_address: optional string or null`

          format: email

      - `AnthropicActor object`

        - `type: optional "anthropic_actor"`

          default: anthropic_actor

        - `email_address: optional string or null`

          format: email

      - `SystemActor object`

        Automated background processing performed by Anthropic systems, acting
        without a user or customer credential.

        - `type: optional "system_actor"`

          default: system_actor

        - `service: optional string or null`

          Name of the automated process that performed the action, when known.

      - `AgentActor object`

        An agent acting under its own identity rather than a user's.

        - `type: optional "agent_actor"`

          default: agent_actor

        - `agent_id: string`

          The agent's ID, such as "cagt_01HX...".

      - `AdminAPIKeyActor object`

        - `type: optional "admin_api_key_actor"`

          default: admin_api_key_actor

        - `admin_api_key_id: string`

        - `ip_address: string`

        - `user_agent: string`

      - `ServiceAccountActor object`

        - `type: optional "service_account_actor"`

          default: service_account_actor

        - `ip_address: string`

        - `service_account_id: string`

        - `user_agent: string`

      - `ScimDirectorySyncActor object`

        - `type: optional "scim_directory_sync_actor"`

          default: scim_directory_sync_actor

        - `directory_id: string`

        - `workos_event_id: string`

        - `idp_connection_type: optional string or null`

      - `FederatedIdentityActor object`

        A federated external workload authenticated via a verified OIDC token.

        Carries the verified issuer, subject, and audience claims from the
        presented JWT.

        - `type: optional "federated_identity_actor"`

          default: federated_identity_actor

        - `issuer: string`

        - `subject: string`

        - `audience: optional array of string`

        - `ip_address: optional string or null`

        - `user_agent: optional string or null`

      - `FederatedActor object`

        An external identity asserted by a trusted provider — a cloud-provider
        gateway or a customer-registered federation issuer — acting without an
        Anthropic-provisioned account or service account.

        - `type: optional "federated_actor"`

          default: federated_actor

        - `provider: Aws or Azure or Gcp or Oidc`

          - `Aws object`

            Asserting party: the AWS account the organization is bound to.

            - `type: optional "aws"`

              default: aws

            - `account_id: string`

            - `signed_principal: string`

              The AWS-signed ARN of the IAM principal that requested the token.

          - `Azure object`

            Asserting party: the Azure subscription the organization is bound to.

            - `type: optional "azure"`

              default: azure

            - `subscription_id: string`

          - `Gcp object`

            Asserting party: the GCP project the organization is bound to.

            - `type: optional "gcp"`

              default: gcp

            - `project_number: string`

          - `Oidc object`

            Asserting party: a customer-registered OIDC federation issuer.

            - `type: optional "oidc"`

              default: oidc

            - `issuer: optional string or null`

              The federation issuer's URL. Null when the presented credential failed verification.

        - `ip_address: optional string or null`

        - `subject: optional string or null`

          The provider's verified identifier for the caller; its form depends on the provider.

        - `user_agent: optional string or null`

      - `AttestedDeviceActor object`

        An attested mobile device authenticated via Apple App Attest.

        - `type: optional "attested_device_actor"`

          default: attested_device_actor

        - `external_client_id: string`

        - `kid_hash: string`

        - `ip_address: optional string or null`

        - `user_agent: optional string or null`

    - `extension_id: string`

      Allowlisted DXT extension ID

    - `id: optional string`

      Unique identifier for the activity e.g. 'activity_abcd1234'

    - `attestations: optional array of object`

      Legal attestations given with this change, such as "safe_for_phi"; empty when the request carried none.

      - `type: string`

        Attestation type, such as "safe_for_phi" (acceptance of the HIPAA notice shown for the change).

      - `content_hash: string`

        Digest of the legal text that was accepted, identifying its version, as the actor's client reported it (not verified against a known document).

    - `created_at: optional string`

      When this activity occurred.

      format: date-time

    - `organization_id: optional string or null`

      Organization ID this activity is associated with

    - `organization_uuid: optional string or null`

      Organization UUID where the activity occurred. Null when the activity is not tied to an organization (for example, login and logout events or calls to the Compliance API).

  - `DesktopExtensionBlocklisted object`

    A desktop extension was added to the global blocklist.

    - `type: optional "desktop_extension_blocklisted"`

      default: desktop_extension_blocklisted

    - `actor: APIActor or UserActor or UnauthenticatedUserActor or 9 more`

      - `APIActor object`

        - `type: optional "api_actor"`

          default: api_actor

        - `api_key_id: string`

        - `ip_address: string`

        - `user_agent: string`

      - `UserActor object`

        - `type: optional "user_actor"`

          default: user_actor

        - `email_address: string`

          format: email

        - `ip_address: string`

        - `user_agent: string`

        - `user_id: string`

      - `UnauthenticatedUserActor object`

        - `type: optional "unauthenticated_user_actor"`

          default: unauthenticated_user_actor

        - `ip_address: string`

        - `user_agent: string`

        - `unauthenticated_email_address: optional string or null`

          format: email

      - `AnthropicActor object`

        - `type: optional "anthropic_actor"`

          default: anthropic_actor

        - `email_address: optional string or null`

          format: email

      - `SystemActor object`

        Automated background processing performed by Anthropic systems, acting
        without a user or customer credential.

        - `type: optional "system_actor"`

          default: system_actor

        - `service: optional string or null`

          Name of the automated process that performed the action, when known.

      - `AgentActor object`

        An agent acting under its own identity rather than a user's.

        - `type: optional "agent_actor"`

          default: agent_actor

        - `agent_id: string`

          The agent's ID, such as "cagt_01HX...".

      - `AdminAPIKeyActor object`

        - `type: optional "admin_api_key_actor"`

          default: admin_api_key_actor

        - `admin_api_key_id: string`

        - `ip_address: string`

        - `user_agent: string`

      - `ServiceAccountActor object`

        - `type: optional "service_account_actor"`

          default: service_account_actor

        - `ip_address: string`

        - `service_account_id: string`

        - `user_agent: string`

      - `ScimDirectorySyncActor object`

        - `type: optional "scim_directory_sync_actor"`

          default: scim_directory_sync_actor

        - `directory_id: string`

        - `workos_event_id: string`

        - `idp_connection_type: optional string or null`

      - `FederatedIdentityActor object`

        A federated external workload authenticated via a verified OIDC token.

        Carries the verified issuer, subject, and audience claims from the
        presented JWT.

        - `type: optional "federated_identity_actor"`

          default: federated_identity_actor

        - `issuer: string`

        - `subject: string`

        - `audience: optional array of string`

        - `ip_address: optional string or null`

        - `user_agent: optional string or null`

      - `FederatedActor object`

        An external identity asserted by a trusted provider — a cloud-provider
        gateway or a customer-registered federation issuer — acting without an
        Anthropic-provisioned account or service account.

        - `type: optional "federated_actor"`

          default: federated_actor

        - `provider: Aws or Azure or Gcp or Oidc`

          - `Aws object`

            Asserting party: the AWS account the organization is bound to.

            - `type: optional "aws"`

              default: aws

            - `account_id: string`

            - `signed_principal: string`

              The AWS-signed ARN of the IAM principal that requested the token.

          - `Azure object`

            Asserting party: the Azure subscription the organization is bound to.

            - `type: optional "azure"`

              default: azure

            - `subscription_id: string`

          - `Gcp object`

            Asserting party: the GCP project the organization is bound to.

            - `type: optional "gcp"`

              default: gcp

            - `project_number: string`

          - `Oidc object`

            Asserting party: a customer-registered OIDC federation issuer.

            - `type: optional "oidc"`

              default: oidc

            - `issuer: optional string or null`

              The federation issuer's URL. Null when the presented credential failed verification.

        - `ip_address: optional string or null`

        - `subject: optional string or null`

          The provider's verified identifier for the caller; its form depends on the provider.

        - `user_agent: optional string or null`

      - `AttestedDeviceActor object`

        An attested mobile device authenticated via Apple App Attest.

        - `type: optional "attested_device_actor"`

          default: attested_device_actor

        - `external_client_id: string`

        - `kid_hash: string`

        - `ip_address: optional string or null`

        - `user_agent: optional string or null`

    - `extension_id: string`

      Blocklisted DXT extension ID

    - `id: optional string`

      Unique identifier for the activity e.g. 'activity_abcd1234'

    - `created_at: optional string`

      When this activity occurred.

      format: date-time

    - `organization_id: optional string or null`

      Organization ID this activity is associated with

    - `organization_uuid: optional string or null`

      Organization UUID where the activity occurred. Null when the activity is not tied to an organization (for example, login and logout events or calls to the Compliance API).

  - `DesktopExtensionDeleted object`

    A desktop extension was deleted, either globally by an admin or org-scoped by an org owner.

    - `type: optional "desktop_extension_deleted"`

      default: desktop_extension_deleted

    - `actor: APIActor or UserActor or UnauthenticatedUserActor or 9 more`

      - `APIActor object`

        - `type: optional "api_actor"`

          default: api_actor

        - `api_key_id: string`

        - `ip_address: string`

        - `user_agent: string`

      - `UserActor object`

        - `type: optional "user_actor"`

          default: user_actor

        - `email_address: string`

          format: email

        - `ip_address: string`

        - `user_agent: string`

        - `user_id: string`

      - `UnauthenticatedUserActor object`

        - `type: optional "unauthenticated_user_actor"`

          default: unauthenticated_user_actor

        - `ip_address: string`

        - `user_agent: string`

        - `unauthenticated_email_address: optional string or null`

          format: email

      - `AnthropicActor object`

        - `type: optional "anthropic_actor"`

          default: anthropic_actor

        - `email_address: optional string or null`

          format: email

      - `SystemActor object`

        Automated background processing performed by Anthropic systems, acting
        without a user or customer credential.

        - `type: optional "system_actor"`

          default: system_actor

        - `service: optional string or null`

          Name of the automated process that performed the action, when known.

      - `AgentActor object`

        An agent acting under its own identity rather than a user's.

        - `type: optional "agent_actor"`

          default: agent_actor

        - `agent_id: string`

          The agent's ID, such as "cagt_01HX...".

      - `AdminAPIKeyActor object`

        - `type: optional "admin_api_key_actor"`

          default: admin_api_key_actor

        - `admin_api_key_id: string`

        - `ip_address: string`

        - `user_agent: string`

      - `ServiceAccountActor object`

        - `type: optional "service_account_actor"`

          default: service_account_actor

        - `ip_address: string`

        - `service_account_id: string`

        - `user_agent: string`

      - `ScimDirectorySyncActor object`

        - `type: optional "scim_directory_sync_actor"`

          default: scim_directory_sync_actor

        - `directory_id: string`

        - `workos_event_id: string`

        - `idp_connection_type: optional string or null`

      - `FederatedIdentityActor object`

        A federated external workload authenticated via a verified OIDC token.

        Carries the verified issuer, subject, and audience claims from the
        presented JWT.

        - `type: optional "federated_identity_actor"`

          default: federated_identity_actor

        - `issuer: string`

        - `subject: string`

        - `audience: optional array of string`

        - `ip_address: optional string or null`

        - `user_agent: optional string or null`

      - `FederatedActor object`

        An external identity asserted by a trusted provider — a cloud-provider
        gateway or a customer-registered federation issuer — acting without an
        Anthropic-provisioned account or service account.

        - `type: optional "federated_actor"`

          default: federated_actor

        - `provider: Aws or Azure or Gcp or Oidc`

          - `Aws object`

            Asserting party: the AWS account the organization is bound to.

            - `type: optional "aws"`

              default: aws

            - `account_id: string`

            - `signed_principal: string`

              The AWS-signed ARN of the IAM principal that requested the token.

          - `Azure object`

            Asserting party: the Azure subscription the organization is bound to.

            - `type: optional "azure"`

              default: azure

            - `subscription_id: string`

          - `Gcp object`

            Asserting party: the GCP project the organization is bound to.

            - `type: optional "gcp"`

              default: gcp

            - `project_number: string`

          - `Oidc object`

            Asserting party: a customer-registered OIDC federation issuer.

            - `type: optional "oidc"`

              default: oidc

            - `issuer: optional string or null`

              The federation issuer's URL. Null when the presented credential failed verification.

        - `ip_address: optional string or null`

        - `subject: optional string or null`

          The provider's verified identifier for the caller; its form depends on the provider.

        - `user_agent: optional string or null`

      - `AttestedDeviceActor object`

        An attested mobile device authenticated via Apple App Attest.

        - `type: optional "attested_device_actor"`

          default: attested_device_actor

        - `external_client_id: string`

        - `kid_hash: string`

        - `ip_address: optional string or null`

        - `user_agent: optional string or null`

    - `extension_id: string`

      DXT extension ID

    - `id: optional string`

      Unique identifier for the activity e.g. 'activity_abcd1234'

    - `created_at: optional string`

      When this activity occurred.

      format: date-time

    - `organization_id: optional string or null`

      Organization ID this activity is associated with

    - `organization_uuid: optional string or null`

      Organization UUID where the activity occurred. Null when the activity is not tied to an organization (for example, login and logout events or calls to the Compliance API).

    - `version: optional string or null`

      Specific version deleted (null if all versions)

  - `DesktopExtensionRemovedFromAllowlist object`

    A desktop extension was removed from an org's allowlist.

    - `type: optional "desktop_extension_removed_from_allowlist"`

      default: desktop_extension_removed_from_allowlist

    - `actor: APIActor or UserActor or UnauthenticatedUserActor or 9 more`

      - `APIActor object`

        - `type: optional "api_actor"`

          default: api_actor

        - `api_key_id: string`

        - `ip_address: string`

        - `user_agent: string`

      - `UserActor object`

        - `type: optional "user_actor"`

          default: user_actor

        - `email_address: string`

          format: email

        - `ip_address: string`

        - `user_agent: string`

        - `user_id: string`

      - `UnauthenticatedUserActor object`

        - `type: optional "unauthenticated_user_actor"`

          default: unauthenticated_user_actor

        - `ip_address: string`

        - `user_agent: string`

        - `unauthenticated_email_address: optional string or null`

          format: email

      - `AnthropicActor object`

        - `type: optional "anthropic_actor"`

          default: anthropic_actor

        - `email_address: optional string or null`

          format: email

      - `SystemActor object`

        Automated background processing performed by Anthropic systems, acting
        without a user or customer credential.

        - `type: optional "system_actor"`

          default: system_actor

        - `service: optional string or null`

          Name of the automated process that performed the action, when known.

      - `AgentActor object`

        An agent acting under its own identity rather than a user's.

        - `type: optional "agent_actor"`

          default: agent_actor

        - `agent_id: string`

          The agent's ID, such as "cagt_01HX...".

      - `AdminAPIKeyActor object`

        - `type: optional "admin_api_key_actor"`

          default: admin_api_key_actor

        - `admin_api_key_id: string`

        - `ip_address: string`

        - `user_agent: string`

      - `ServiceAccountActor object`

        - `type: optional "service_account_actor"`

          default: service_account_actor

        - `ip_address: string`

        - `service_account_id: string`

        - `user_agent: string`

      - `ScimDirectorySyncActor object`

        - `type: optional "scim_directory_sync_actor"`

          default: scim_directory_sync_actor

        - `directory_id: string`

        - `workos_event_id: string`

        - `idp_connection_type: optional string or null`

      - `FederatedIdentityActor object`

        A federated external workload authenticated via a verified OIDC token.

        Carries the verified issuer, subject, and audience claims from the
        presented JWT.

        - `type: optional "federated_identity_actor"`

          default: federated_identity_actor

        - `issuer: string`

        - `subject: string`

        - `audience: optional array of string`

        - `ip_address: optional string or null`

        - `user_agent: optional string or null`

      - `FederatedActor object`

        An external identity asserted by a trusted provider — a cloud-provider
        gateway or a customer-registered federation issuer — acting without an
        Anthropic-provisioned account or service account.

        - `type: optional "federated_actor"`

          default: federated_actor

        - `provider: Aws or Azure or Gcp or Oidc`

          - `Aws object`

            Asserting party: the AWS account the organization is bound to.

            - `type: optional "aws"`

              default: aws

            - `account_id: string`

            - `signed_principal: string`

              The AWS-signed ARN of the IAM principal that requested the token.

          - `Azure object`

            Asserting party: the Azure subscription the organization is bound to.

            - `type: optional "azure"`

              default: azure

            - `subscription_id: string`

          - `Gcp object`

            Asserting party: the GCP project the organization is bound to.

            - `type: optional "gcp"`

              default: gcp

            - `project_number: string`

          - `Oidc object`

            Asserting party: a customer-registered OIDC federation issuer.

            - `type: optional "oidc"`

              default: oidc

            - `issuer: optional string or null`

              The federation issuer's URL. Null when the presented credential failed verification.

        - `ip_address: optional string or null`

        - `subject: optional string or null`

          The provider's verified identifier for the caller; its form depends on the provider.

        - `user_agent: optional string or null`

      - `AttestedDeviceActor object`

        An attested mobile device authenticated via Apple App Attest.

        - `type: optional "attested_device_actor"`

          default: attested_device_actor

        - `external_client_id: string`

        - `kid_hash: string`

        - `ip_address: optional string or null`

        - `user_agent: optional string or null`

    - `extension_id: string`

      DXT extension ID removed from allowlist

    - `id: optional string`

      Unique identifier for the activity e.g. 'activity_abcd1234'

    - `created_at: optional string`

      When this activity occurred.

      format: date-time

    - `organization_id: optional string or null`

      Organization ID this activity is associated with

    - `organization_uuid: optional string or null`

      Organization UUID where the activity occurred. Null when the activity is not tied to an organization (for example, login and logout events or calls to the Compliance API).

  - `DesktopExtensionUnblocked object`

    A desktop extension was removed from the global blocklist.

    - `type: optional "desktop_extension_unblocked"`

      default: desktop_extension_unblocked

    - `actor: APIActor or UserActor or UnauthenticatedUserActor or 9 more`

      - `APIActor object`

        - `type: optional "api_actor"`

          default: api_actor

        - `api_key_id: string`

        - `ip_address: string`

        - `user_agent: string`

      - `UserActor object`

        - `type: optional "user_actor"`

          default: user_actor

        - `email_address: string`

          format: email

        - `ip_address: string`

        - `user_agent: string`

        - `user_id: string`

      - `UnauthenticatedUserActor object`

        - `type: optional "unauthenticated_user_actor"`

          default: unauthenticated_user_actor

        - `ip_address: string`

        - `user_agent: string`

        - `unauthenticated_email_address: optional string or null`

          format: email

      - `AnthropicActor object`

        - `type: optional "anthropic_actor"`

          default: anthropic_actor

        - `email_address: optional string or null`

          format: email

      - `SystemActor object`

        Automated background processing performed by Anthropic systems, acting
        without a user or customer credential.

        - `type: optional "system_actor"`

          default: system_actor

        - `service: optional string or null`

          Name of the automated process that performed the action, when known.

      - `AgentActor object`

        An agent acting under its own identity rather than a user's.

        - `type: optional "agent_actor"`

          default: agent_actor

        - `agent_id: string`

          The agent's ID, such as "cagt_01HX...".

      - `AdminAPIKeyActor object`

        - `type: optional "admin_api_key_actor"`

          default: admin_api_key_actor

        - `admin_api_key_id: string`

        - `ip_address: string`

        - `user_agent: string`

      - `ServiceAccountActor object`

        - `type: optional "service_account_actor"`

          default: service_account_actor

        - `ip_address: string`

        - `service_account_id: string`

        - `user_agent: string`

      - `ScimDirectorySyncActor object`

        - `type: optional "scim_directory_sync_actor"`

          default: scim_directory_sync_actor

        - `directory_id: string`

        - `workos_event_id: string`

        - `idp_connection_type: optional string or null`

      - `FederatedIdentityActor object`

        A federated external workload authenticated via a verified OIDC token.

        Carries the verified issuer, subject, and audience claims from the
        presented JWT.

        - `type: optional "federated_identity_actor"`

          default: federated_identity_actor

        - `issuer: string`

        - `subject: string`

        - `audience: optional array of string`

        - `ip_address: optional string or null`

        - `user_agent: optional string or null`

      - `FederatedActor object`

        An external identity asserted by a trusted provider — a cloud-provider
        gateway or a customer-registered federation issuer — acting without an
        Anthropic-provisioned account or service account.

        - `type: optional "federated_actor"`

          default: federated_actor

        - `provider: Aws or Azure or Gcp or Oidc`

          - `Aws object`

            Asserting party: the AWS account the organization is bound to.

            - `type: optional "aws"`

              default: aws

            - `account_id: string`

            - `signed_principal: string`

              The AWS-signed ARN of the IAM principal that requested the token.

          - `Azure object`

            Asserting party: the Azure subscription the organization is bound to.

            - `type: optional "azure"`

              default: azure

            - `subscription_id: string`

          - `Gcp object`

            Asserting party: the GCP project the organization is bound to.

            - `type: optional "gcp"`

              default: gcp

            - `project_number: string`

          - `Oidc object`

            Asserting party: a customer-registered OIDC federation issuer.

            - `type: optional "oidc"`

              default: oidc

            - `issuer: optional string or null`

              The federation issuer's URL. Null when the presented credential failed verification.

        - `ip_address: optional string or null`

        - `subject: optional string or null`

          The provider's verified identifier for the caller; its form depends on the provider.

        - `user_agent: optional string or null`

      - `AttestedDeviceActor object`

        An attested mobile device authenticated via Apple App Attest.

        - `type: optional "attested_device_actor"`

          default: attested_device_actor

        - `external_client_id: string`

        - `kid_hash: string`

        - `ip_address: optional string or null`

        - `user_agent: optional string or null`

    - `extension_id: string`

      Unblocked DXT extension ID

    - `id: optional string`

      Unique identifier for the activity e.g. 'activity_abcd1234'

    - `created_at: optional string`

      When this activity occurred.

      format: date-time

    - `organization_id: optional string or null`

      Organization ID this activity is associated with

    - `organization_uuid: optional string or null`

      Organization UUID where the activity occurred. Null when the activity is not tied to an organization (for example, login and logout events or calls to the Compliance API).

  - `DesktopExtensionUploaded object`

    A desktop extension was uploaded, either globally by an admin or org-scoped by an org owner.

    - `type: optional "desktop_extension_uploaded"`

      default: desktop_extension_uploaded

    - `actor: APIActor or UserActor or UnauthenticatedUserActor or 9 more`

      - `APIActor object`

        - `type: optional "api_actor"`

          default: api_actor

        - `api_key_id: string`

        - `ip_address: string`

        - `user_agent: string`

      - `UserActor object`

        - `type: optional "user_actor"`

          default: user_actor

        - `email_address: string`

          format: email

        - `ip_address: string`

        - `user_agent: string`

        - `user_id: string`

      - `UnauthenticatedUserActor object`

        - `type: optional "unauthenticated_user_actor"`

          default: unauthenticated_user_actor

        - `ip_address: string`

        - `user_agent: string`

        - `unauthenticated_email_address: optional string or null`

          format: email

      - `AnthropicActor object`

        - `type: optional "anthropic_actor"`

          default: anthropic_actor

        - `email_address: optional string or null`

          format: email

      - `SystemActor object`

        Automated background processing performed by Anthropic systems, acting
        without a user or customer credential.

        - `type: optional "system_actor"`

          default: system_actor

        - `service: optional string or null`

          Name of the automated process that performed the action, when known.

      - `AgentActor object`

        An agent acting under its own identity rather than a user's.

        - `type: optional "agent_actor"`

          default: agent_actor

        - `agent_id: string`

          The agent's ID, such as "cagt_01HX...".

      - `AdminAPIKeyActor object`

        - `type: optional "admin_api_key_actor"`

          default: admin_api_key_actor

        - `admin_api_key_id: string`

        - `ip_address: string`

        - `user_agent: string`

      - `ServiceAccountActor object`

        - `type: optional "service_account_actor"`

          default: service_account_actor

        - `ip_address: string`

        - `service_account_id: string`

        - `user_agent: string`

      - `ScimDirectorySyncActor object`

        - `type: optional "scim_directory_sync_actor"`

          default: scim_directory_sync_actor

        - `directory_id: string`

        - `workos_event_id: string`

        - `idp_connection_type: optional string or null`

      - `FederatedIdentityActor object`

        A federated external workload authenticated via a verified OIDC token.

        Carries the verified issuer, subject, and audience claims from the
        presented JWT.

        - `type: optional "federated_identity_actor"`

          default: federated_identity_actor

        - `issuer: string`

        - `subject: string`

        - `audience: optional array of string`

        - `ip_address: optional string or null`

        - `user_agent: optional string or null`

      - `FederatedActor object`

        An external identity asserted by a trusted provider — a cloud-provider
        gateway or a customer-registered federation issuer — acting without an
        Anthropic-provisioned account or service account.

        - `type: optional "federated_actor"`

          default: federated_actor

        - `provider: Aws or Azure or Gcp or Oidc`

          - `Aws object`

            Asserting party: the AWS account the organization is bound to.

            - `type: optional "aws"`

              default: aws

            - `account_id: string`

            - `signed_principal: string`

              The AWS-signed ARN of the IAM principal that requested the token.

          - `Azure object`

            Asserting party: the Azure subscription the organization is bound to.

            - `type: optional "azure"`

              default: azure

            - `subscription_id: string`

          - `Gcp object`

            Asserting party: the GCP project the organization is bound to.

            - `type: optional "gcp"`

              default: gcp

            - `project_number: string`

          - `Oidc object`

            Asserting party: a customer-registered OIDC federation issuer.

            - `type: optional "oidc"`

              default: oidc

            - `issuer: optional string or null`

              The federation issuer's URL. Null when the presented credential failed verification.

        - `ip_address: optional string or null`

        - `subject: optional string or null`

          The provider's verified identifier for the caller; its form depends on the provider.

        - `user_agent: optional string or null`

      - `AttestedDeviceActor object`

        An attested mobile device authenticated via Apple App Attest.

        - `type: optional "attested_device_actor"`

          default: attested_device_actor

        - `external_client_id: string`

        - `kid_hash: string`

        - `ip_address: optional string or null`

        - `user_agent: optional string or null`

    - `extension_id: string`

      DXT extension ID

    - `version: string`

      Version string from the manifest

    - `id: optional string`

      Unique identifier for the activity e.g. 'activity_abcd1234'

    - `attestations: optional array of object`

      Legal attestations given with this change, such as "safe_for_phi"; empty when the request carried none.

      - `type: string`

        Attestation type, such as "safe_for_phi" (acceptance of the HIPAA notice shown for the change).

      - `content_hash: string`

        Digest of the legal text that was accepted, identifying its version, as the actor's client reported it (not verified against a known document).

    - `created_at: optional string`

      When this activity occurred.

      format: date-time

    - `organization_id: optional string or null`

      Organization ID this activity is associated with

    - `organization_uuid: optional string or null`

      Organization UUID where the activity occurred. Null when the activity is not tied to an organization (for example, login and logout events or calls to the Compliance API).

  - `DesktopExtensionVersionUploaded object`

    A new version of an existing org-owned desktop extension was uploaded.

    - `type: optional "desktop_extension_version_uploaded"`

      default: desktop_extension_version_uploaded

    - `actor: APIActor or UserActor or UnauthenticatedUserActor or 9 more`

      - `APIActor object`

        - `type: optional "api_actor"`

          default: api_actor

        - `api_key_id: string`

        - `ip_address: string`

        - `user_agent: string`

      - `UserActor object`

        - `type: optional "user_actor"`

          default: user_actor

        - `email_address: string`

          format: email

        - `ip_address: string`

        - `user_agent: string`

        - `user_id: string`

      - `UnauthenticatedUserActor object`

        - `type: optional "unauthenticated_user_actor"`

          default: unauthenticated_user_actor

        - `ip_address: string`

        - `user_agent: string`

        - `unauthenticated_email_address: optional string or null`

          format: email

      - `AnthropicActor object`

        - `type: optional "anthropic_actor"`

          default: anthropic_actor

        - `email_address: optional string or null`

          format: email

      - `SystemActor object`

        Automated background processing performed by Anthropic systems, acting
        without a user or customer credential.

        - `type: optional "system_actor"`

          default: system_actor

        - `service: optional string or null`

          Name of the automated process that performed the action, when known.

      - `AgentActor object`

        An agent acting under its own identity rather than a user's.

        - `type: optional "agent_actor"`

          default: agent_actor

        - `agent_id: string`

          The agent's ID, such as "cagt_01HX...".

      - `AdminAPIKeyActor object`

        - `type: optional "admin_api_key_actor"`

          default: admin_api_key_actor

        - `admin_api_key_id: string`

        - `ip_address: string`

        - `user_agent: string`

      - `ServiceAccountActor object`

        - `type: optional "service_account_actor"`

          default: service_account_actor

        - `ip_address: string`

        - `service_account_id: string`

        - `user_agent: string`

      - `ScimDirectorySyncActor object`

        - `type: optional "scim_directory_sync_actor"`

          default: scim_directory_sync_actor

        - `directory_id: string`

        - `workos_event_id: string`

        - `idp_connection_type: optional string or null`

      - `FederatedIdentityActor object`

        A federated external workload authenticated via a verified OIDC token.

        Carries the verified issuer, subject, and audience claims from the
        presented JWT.

        - `type: optional "federated_identity_actor"`

          default: federated_identity_actor

        - `issuer: string`

        - `subject: string`

        - `audience: optional array of string`

        - `ip_address: optional string or null`

        - `user_agent: optional string or null`

      - `FederatedActor object`

        An external identity asserted by a trusted provider — a cloud-provider
        gateway or a customer-registered federation issuer — acting without an
        Anthropic-provisioned account or service account.

        - `type: optional "federated_actor"`

          default: federated_actor

        - `provider: Aws or Azure or Gcp or Oidc`

          - `Aws object`

            Asserting party: the AWS account the organization is bound to.

            - `type: optional "aws"`

              default: aws

            - `account_id: string`

            - `signed_principal: string`

              The AWS-signed ARN of the IAM principal that requested the token.

          - `Azure object`

            Asserting party: the Azure subscription the organization is bound to.

            - `type: optional "azure"`

              default: azure

            - `subscription_id: string`

          - `Gcp object`

            Asserting party: the GCP project the organization is bound to.

            - `type: optional "gcp"`

              default: gcp

            - `project_number: string`

          - `Oidc object`

            Asserting party: a customer-registered OIDC federation issuer.

            - `type: optional "oidc"`

              default: oidc

            - `issuer: optional string or null`

              The federation issuer's URL. Null when the presented credential failed verification.

        - `ip_address: optional string or null`

        - `subject: optional string or null`

          The provider's verified identifier for the caller; its form depends on the provider.

        - `user_agent: optional string or null`

      - `AttestedDeviceActor object`

        An attested mobile device authenticated via Apple App Attest.

        - `type: optional "attested_device_actor"`

          default: attested_device_actor

        - `external_client_id: string`

        - `kid_hash: string`

        - `ip_address: optional string or null`

        - `user_agent: optional string or null`

    - `extension_id: string`

      DXT extension ID

    - `version: string`

      Version string from the manifest

    - `id: optional string`

      Unique identifier for the activity e.g. 'activity_abcd1234'

    - `attestations: optional array of object`

      Legal attestations given with this change, such as "safe_for_phi"; empty when the request carried none.

      - `type: string`

        Attestation type, such as "safe_for_phi" (acceptance of the HIPAA notice shown for the change).

      - `content_hash: string`

        Digest of the legal text that was accepted, identifying its version, as the actor's client reported it (not verified against a known document).

    - `created_at: optional string`

      When this activity occurred.

      format: date-time

    - `organization_id: optional string or null`

      Organization ID this activity is associated with

    - `organization_uuid: optional string or null`

      Organization UUID where the activity occurred. Null when the activity is not tied to an organization (for example, login and logout events or calls to the Compliance API).

  - `InferenceHooksConfigDeleted object`

    Inference hooks configuration was removed for the organization.

    - `type: optional "inference_hooks_config_deleted"`

      default: inference_hooks_config_deleted

    - `actor: APIActor or UserActor or UnauthenticatedUserActor or 9 more`

      - `APIActor object`

        - `type: optional "api_actor"`

          default: api_actor

        - `api_key_id: string`

        - `ip_address: string`

        - `user_agent: string`

      - `UserActor object`

        - `type: optional "user_actor"`

          default: user_actor

        - `email_address: string`

          format: email

        - `ip_address: string`

        - `user_agent: string`

        - `user_id: string`

      - `UnauthenticatedUserActor object`

        - `type: optional "unauthenticated_user_actor"`

          default: unauthenticated_user_actor

        - `ip_address: string`

        - `user_agent: string`

        - `unauthenticated_email_address: optional string or null`

          format: email

      - `AnthropicActor object`

        - `type: optional "anthropic_actor"`

          default: anthropic_actor

        - `email_address: optional string or null`

          format: email

      - `SystemActor object`

        Automated background processing performed by Anthropic systems, acting
        without a user or customer credential.

        - `type: optional "system_actor"`

          default: system_actor

        - `service: optional string or null`

          Name of the automated process that performed the action, when known.

      - `AgentActor object`

        An agent acting under its own identity rather than a user's.

        - `type: optional "agent_actor"`

          default: agent_actor

        - `agent_id: string`

          The agent's ID, such as "cagt_01HX...".

      - `AdminAPIKeyActor object`

        - `type: optional "admin_api_key_actor"`

          default: admin_api_key_actor

        - `admin_api_key_id: string`

        - `ip_address: string`

        - `user_agent: string`

      - `ServiceAccountActor object`

        - `type: optional "service_account_actor"`

          default: service_account_actor

        - `ip_address: string`

        - `service_account_id: string`

        - `user_agent: string`

      - `ScimDirectorySyncActor object`

        - `type: optional "scim_directory_sync_actor"`

          default: scim_directory_sync_actor

        - `directory_id: string`

        - `workos_event_id: string`

        - `idp_connection_type: optional string or null`

      - `FederatedIdentityActor object`

        A federated external workload authenticated via a verified OIDC token.

        Carries the verified issuer, subject, and audience claims from the
        presented JWT.

        - `type: optional "federated_identity_actor"`

          default: federated_identity_actor

        - `issuer: string`

        - `subject: string`

        - `audience: optional array of string`

        - `ip_address: optional string or null`

        - `user_agent: optional string or null`

      - `FederatedActor object`

        An external identity asserted by a trusted provider — a cloud-provider
        gateway or a customer-registered federation issuer — acting without an
        Anthropic-provisioned account or service account.

        - `type: optional "federated_actor"`

          default: federated_actor

        - `provider: Aws or Azure or Gcp or Oidc`

          - `Aws object`

            Asserting party: the AWS account the organization is bound to.

            - `type: optional "aws"`

              default: aws

            - `account_id: string`

            - `signed_principal: string`

              The AWS-signed ARN of the IAM principal that requested the token.

          - `Azure object`

            Asserting party: the Azure subscription the organization is bound to.

            - `type: optional "azure"`

              default: azure

            - `subscription_id: string`

          - `Gcp object`

            Asserting party: the GCP project the organization is bound to.

            - `type: optional "gcp"`

              default: gcp

            - `project_number: string`

          - `Oidc object`

            Asserting party: a customer-registered OIDC federation issuer.

            - `type: optional "oidc"`

              default: oidc

            - `issuer: optional string or null`

              The federation issuer's URL. Null when the presented credential failed verification.

        - `ip_address: optional string or null`

        - `subject: optional string or null`

          The provider's verified identifier for the caller; its form depends on the provider.

        - `user_agent: optional string or null`

      - `AttestedDeviceActor object`

        An attested mobile device authenticated via Apple App Attest.

        - `type: optional "attested_device_actor"`

          default: attested_device_actor

        - `external_client_id: string`

        - `kid_hash: string`

        - `ip_address: optional string or null`

        - `user_agent: optional string or null`

    - `id: optional string`

      Unique identifier for the activity e.g. 'activity_abcd1234'

    - `created_at: optional string`

      When this activity occurred.

      format: date-time

    - `organization_id: optional string or null`

      Organization ID this activity is associated with

    - `organization_uuid: optional string or null`

      Organization UUID where the activity occurred. Null when the activity is not tied to an organization (for example, login and logout events or calls to the Compliance API).

  - `InferenceHooksConfigUpdated object`

    Inference hooks configuration was created or updated for the organization.

    - `type: optional "inference_hooks_config_updated"`

      default: inference_hooks_config_updated

    - `actor: APIActor or UserActor or UnauthenticatedUserActor or 9 more`

      - `APIActor object`

        - `type: optional "api_actor"`

          default: api_actor

        - `api_key_id: string`

        - `ip_address: string`

        - `user_agent: string`

      - `UserActor object`

        - `type: optional "user_actor"`

          default: user_actor

        - `email_address: string`

          format: email

        - `ip_address: string`

        - `user_agent: string`

        - `user_id: string`

      - `UnauthenticatedUserActor object`

        - `type: optional "unauthenticated_user_actor"`

          default: unauthenticated_user_actor

        - `ip_address: string`

        - `user_agent: string`

        - `unauthenticated_email_address: optional string or null`

          format: email

      - `AnthropicActor object`

        - `type: optional "anthropic_actor"`

          default: anthropic_actor

        - `email_address: optional string or null`

          format: email

      - `SystemActor object`

        Automated background processing performed by Anthropic systems, acting
        without a user or customer credential.

        - `type: optional "system_actor"`

          default: system_actor

        - `service: optional string or null`

          Name of the automated process that performed the action, when known.

      - `AgentActor object`

        An agent acting under its own identity rather than a user's.

        - `type: optional "agent_actor"`

          default: agent_actor

        - `agent_id: string`

          The agent's ID, such as "cagt_01HX...".

      - `AdminAPIKeyActor object`

        - `type: optional "admin_api_key_actor"`

          default: admin_api_key_actor

        - `admin_api_key_id: string`

        - `ip_address: string`

        - `user_agent: string`

      - `ServiceAccountActor object`

        - `type: optional "service_account_actor"`

          default: service_account_actor

        - `ip_address: string`

        - `service_account_id: string`

        - `user_agent: string`

      - `ScimDirectorySyncActor object`

        - `type: optional "scim_directory_sync_actor"`

          default: scim_directory_sync_actor

        - `directory_id: string`

        - `workos_event_id: string`

        - `idp_connection_type: optional string or null`

      - `FederatedIdentityActor object`

        A federated external workload authenticated via a verified OIDC token.

        Carries the verified issuer, subject, and audience claims from the
        presented JWT.

        - `type: optional "federated_identity_actor"`

          default: federated_identity_actor

        - `issuer: string`

        - `subject: string`

        - `audience: optional array of string`

        - `ip_address: optional string or null`

        - `user_agent: optional string or null`

      - `FederatedActor object`

        An external identity asserted by a trusted provider — a cloud-provider
        gateway or a customer-registered federation issuer — acting without an
        Anthropic-provisioned account or service account.

        - `type: optional "federated_actor"`

          default: federated_actor

        - `provider: Aws or Azure or Gcp or Oidc`

          - `Aws object`

            Asserting party: the AWS account the organization is bound to.

            - `type: optional "aws"`

              default: aws

            - `account_id: string`

            - `signed_principal: string`

              The AWS-signed ARN of the IAM principal that requested the token.

          - `Azure object`

            Asserting party: the Azure subscription the organization is bound to.

            - `type: optional "azure"`

              default: azure

            - `subscription_id: string`

          - `Gcp object`

            Asserting party: the GCP project the organization is bound to.

            - `type: optional "gcp"`

              default: gcp

            - `project_number: string`

          - `Oidc object`

            Asserting party: a customer-registered OIDC federation issuer.

            - `type: optional "oidc"`

              default: oidc

            - `issuer: optional string or null`

              The federation issuer's URL. Null when the presented credential failed verification.

        - `ip_address: optional string or null`

        - `subject: optional string or null`

          The provider's verified identifier for the caller; its form depends on the provider.

        - `user_agent: optional string or null`

      - `AttestedDeviceActor object`

        An attested mobile device authenticated via Apple App Attest.

        - `type: optional "attested_device_actor"`

          default: attested_device_actor

        - `external_client_id: string`

        - `kid_hash: string`

        - `ip_address: optional string or null`

        - `user_agent: optional string or null`

    - `enabled: boolean`

      Whether Inference hooks enforcement is enabled after this change.

    - `enforcement_mode: string`

      Whether Inference hooks inspects both prompts and responses (prompt_and_response) or prompts only (prompt_only).

    - `fail_mode: string`

      Whether requests are allowed (fail_open) or blocked (fail_closed) when the Inference hooks endpoint cannot be reached.

    - `final_verdict_timeout_ms: number`

      Milliseconds inference waits for the Inference hooks verdict on the response.

    - `prompt_verdict_timeout_ms: number`

      Milliseconds inference waits for the Inference hooks verdict on the prompt.

    - `webhook_url: string`

      Scheme and host of the endpoint that Inference hooks sends prompts, responses and files or their details to after this change, for example `https://hooks.example.com`; the port, path and query are never included. Empty when the address cannot be shown safely, and on activities recorded before this field was limited to scheme and host.

    - `id: optional string`

      Unique identifier for the activity e.g. 'activity_abcd1234'

    - `allow_files_over_limit: optional boolean or null`

      Whether a file over the size limit is accepted with no file validation, as configured after this change. On a save of these settings, null or absent when the save left the setting out and it is not available to the organization. On the record written when the organization's Inference hooks setting was turned on, which sets enabled to false: null or absent unless file validation was on.

    - `created_at: optional string`

      When this activity occurred.

      format: date-time

    - `deny_message: optional string or null`

      Administrator-written text shown to users at the end of the error message when a request is blocked by the organization's Inference hooks policy, as configured after this change. Null when the built-in default message is in effect; an empty string when the administrator configured an empty message, in which case no text is appended.

    - `deny_message_enabled: optional boolean or null`

      Whether the organization has the appended deny message turned on, as configured after this change. When on, the administrator-written message (or the built-in default, when none is configured) is appended to the error users see when a request is blocked by the organization's Inference hooks policy; no text is appended when the administrator-written message is empty, or when this is off.

    - `extra_header_names: optional array of string or null`

      Names of the custom HTTP headers attached to every Inference hooks request after this change, or null when this update did not change headers. Header values are write-only and are not recorded.

    - `file_upload_max_bytes: optional number or null`

      Size limit of file validation, in bytes, as configured after this change. On a save of these settings, null or absent when the save left the setting out and it is not available to the organization. On the record written when the organization's Inference hooks setting was turned on, which sets enabled to false: null or absent unless file validation was on.

    - `file_upload_verdict_timeout_ms: optional number or null`

      Milliseconds a file upload waits for the Inference hooks verdict, as configured after this change. On a save of these settings, null or absent when the save left the setting out and it is not available to the organization. On the record written when the organization's Inference hooks setting was turned on, which sets enabled to false: null or absent unless file validation was on.

    - `organization_id: optional string or null`

      Organization ID this activity is associated with

    - `organization_uuid: optional string or null`

      Organization UUID where the activity occurred. Null when the activity is not tied to an organization (for example, login and logout events or calls to the Compliance API).

    - `rbac_inclusion_enabled: optional boolean or null`

      Whether Inference hooks apply only to members whose role grants the Inference hooks inspection permission, as configured after this change. Null means the setting is off: either nothing has been saved for it, or it is not available to the organization. When on, requests from members whose roles do not grant that permission are not sent to the organization's endpoint. Only a custom role that this permission was added to grants it; setting a role's "Capability access" to "All capabilities" or "All generally available" does not grant it. Members on one of the organization's built-in roles (such as User, Admin, or Owner) rather than a custom role never have this permission. Requests not tied to a member, such as those made with an API key, are not sent either, and neither are requests from Claude in Slack conversations.

    - `reset_circuit_breaker: optional boolean or null`

      Whether this update carried an explicit request to clear the circuit breaker. A tripped breaker otherwise survives configuration updates; it also clears whenever an update enables enforcement.

    - `rollout_percentage: optional number or null`

      Percentage of requests and uploads (0-100) inspected by Inference hooks after this change, or null when this update did not change it. 0 disables inspection.

    - `send_file_content: optional boolean or null`

      Whether the organization's endpoint gets file content as well as metadata, as configured after this change. On a save of these settings, null or absent when the save left the setting out and it is not available to the organization. On the record written when the organization's Inference hooks setting was turned on, which sets enabled to false: null or absent unless file validation was on.

    - `shadow_mode: optional boolean or null`

      Whether the organization's Inference hooks run in shadow mode after this change, or null when this update did not change it. In shadow mode, prompts and files or their details are still sent to the organization's endpoint, but no verdict blocks a request or an upload.

    - `validate_file_uploads: optional boolean or null`

      Whether Inference hooks validate file uploads, as configured after this change. On a save of these settings, null or absent when the save left the setting out and it is not available to the organization. On the record written when the organization's Inference hooks setting was turned on, which sets enabled to false: null or absent unless file validation was on.

    - `validate_prompts: optional boolean or null`

      Whether Inference hooks validate prompts and tool calls, as configured after this change. When off, prompts and tool calls are not sent to the organization's endpoint. On a save of these settings, null or absent when all of these hold: the save left the setting out, prompt validation is on, and the setting is not available to the organization. On the record written when the organization's Inference hooks setting was turned on, which sets enabled to false: null or absent unless prompt validation was off or file validation was on.

    - `validate_tool_calls: optional boolean or null`

      Whether Inference hooks validate tool calls, as configured after this change. Null means tool calls are not validated: either nothing has been saved for this setting, as in a configuration created before the setting became available, or the setting is not yet available to the organization. A configuration created once the setting is available starts with it on by default. When on, tool calls the model requests are also sent to the organization's endpoint before they run, and its verdict is applied as it is for prompts.

    - `webhook_url_changed: optional boolean or null`

      Whether this update changed the endpoint address, including a port, path or query that webhook_url does not show. Null or absent on the record written when the organization's Inference hooks setting was turned on, which sets enabled to false and changes no address, and on activities recorded before this field was set on every save.

  - `InferenceHooksSigningSecretGenerated object`

    A request signing secret was generated for the organization's Inference hooks configuration.

    - `type: optional "inference_hooks_signing_secret_generated"`

      default: inference_hooks_signing_secret_generated

    - `actor: APIActor or UserActor or UnauthenticatedUserActor or 9 more`

      - `APIActor object`

        - `type: optional "api_actor"`

          default: api_actor

        - `api_key_id: string`

        - `ip_address: string`

        - `user_agent: string`

      - `UserActor object`

        - `type: optional "user_actor"`

          default: user_actor

        - `email_address: string`

          format: email

        - `ip_address: string`

        - `user_agent: string`

        - `user_id: string`

      - `UnauthenticatedUserActor object`

        - `type: optional "unauthenticated_user_actor"`

          default: unauthenticated_user_actor

        - `ip_address: string`

        - `user_agent: string`

        - `unauthenticated_email_address: optional string or null`

          format: email

      - `AnthropicActor object`

        - `type: optional "anthropic_actor"`

          default: anthropic_actor

        - `email_address: optional string or null`

          format: email

      - `SystemActor object`

        Automated background processing performed by Anthropic systems, acting
        without a user or customer credential.

        - `type: optional "system_actor"`

          default: system_actor

        - `service: optional string or null`

          Name of the automated process that performed the action, when known.

      - `AgentActor object`

        An agent acting under its own identity rather than a user's.

        - `type: optional "agent_actor"`

          default: agent_actor

        - `agent_id: string`

          The agent's ID, such as "cagt_01HX...".

      - `AdminAPIKeyActor object`

        - `type: optional "admin_api_key_actor"`

          default: admin_api_key_actor

        - `admin_api_key_id: string`

        - `ip_address: string`

        - `user_agent: string`

      - `ServiceAccountActor object`

        - `type: optional "service_account_actor"`

          default: service_account_actor

        - `ip_address: string`

        - `service_account_id: string`

        - `user_agent: string`

      - `ScimDirectorySyncActor object`

        - `type: optional "scim_directory_sync_actor"`

          default: scim_directory_sync_actor

        - `directory_id: string`

        - `workos_event_id: string`

        - `idp_connection_type: optional string or null`

      - `FederatedIdentityActor object`

        A federated external workload authenticated via a verified OIDC token.

        Carries the verified issuer, subject, and audience claims from the
        presented JWT.

        - `type: optional "federated_identity_actor"`

          default: federated_identity_actor

        - `issuer: string`

        - `subject: string`

        - `audience: optional array of string`

        - `ip_address: optional string or null`

        - `user_agent: optional string or null`

      - `FederatedActor object`

        An external identity asserted by a trusted provider — a cloud-provider
        gateway or a customer-registered federation issuer — acting without an
        Anthropic-provisioned account or service account.

        - `type: optional "federated_actor"`

          default: federated_actor

        - `provider: Aws or Azure or Gcp or Oidc`

          - `Aws object`

            Asserting party: the AWS account the organization is bound to.

            - `type: optional "aws"`

              default: aws

            - `account_id: string`

            - `signed_principal: string`

              The AWS-signed ARN of the IAM principal that requested the token.

          - `Azure object`

            Asserting party: the Azure subscription the organization is bound to.

            - `type: optional "azure"`

              default: azure

            - `subscription_id: string`

          - `Gcp object`

            Asserting party: the GCP project the organization is bound to.

            - `type: optional "gcp"`

              default: gcp

            - `project_number: string`

          - `Oidc object`

            Asserting party: a customer-registered OIDC federation issuer.

            - `type: optional "oidc"`

              default: oidc

            - `issuer: optional string or null`

              The federation issuer's URL. Null when the presented credential failed verification.

        - `ip_address: optional string or null`

        - `subject: optional string or null`

          The provider's verified identifier for the caller; its form depends on the provider.

        - `user_agent: optional string or null`

      - `AttestedDeviceActor object`

        An attested mobile device authenticated via Apple App Attest.

        - `type: optional "attested_device_actor"`

          default: attested_device_actor

        - `external_client_id: string`

        - `kid_hash: string`

        - `ip_address: optional string or null`

        - `user_agent: optional string or null`

    - `rotated: boolean`

      Whether this generation replaced an existing signing secret (true) or created the organization's first one (false). Replacing a secret invalidates the previous one immediately.

    - `id: optional string`

      Unique identifier for the activity e.g. 'activity_abcd1234'

    - `created_at: optional string`

      When this activity occurred.

      format: date-time

    - `organization_id: optional string or null`

      Organization ID this activity is associated with

    - `organization_uuid: optional string or null`

      Organization UUID where the activity occurred. Null when the activity is not tied to an organization (for example, login and logout events or calls to the Compliance API).

  - `DomainClaimCancelled object`

    A pending domain claim was cancelled before it took effect, so the personal accounts on the claimed domains will no longer be migrated or deactivated at its deadline.

    - `type: optional "domain_claim_cancelled"`

      default: domain_claim_cancelled

    - `actor: APIActor or UserActor or UnauthenticatedUserActor or 9 more`

      - `APIActor object`

        - `type: optional "api_actor"`

          default: api_actor

        - `api_key_id: string`

        - `ip_address: string`

        - `user_agent: string`

      - `UserActor object`

        - `type: optional "user_actor"`

          default: user_actor

        - `email_address: string`

          format: email

        - `ip_address: string`

        - `user_agent: string`

        - `user_id: string`

      - `UnauthenticatedUserActor object`

        - `type: optional "unauthenticated_user_actor"`

          default: unauthenticated_user_actor

        - `ip_address: string`

        - `user_agent: string`

        - `unauthenticated_email_address: optional string or null`

          format: email

      - `AnthropicActor object`

        - `type: optional "anthropic_actor"`

          default: anthropic_actor

        - `email_address: optional string or null`

          format: email

      - `SystemActor object`

        Automated background processing performed by Anthropic systems, acting
        without a user or customer credential.

        - `type: optional "system_actor"`

          default: system_actor

        - `service: optional string or null`

          Name of the automated process that performed the action, when known.

      - `AgentActor object`

        An agent acting under its own identity rather than a user's.

        - `type: optional "agent_actor"`

          default: agent_actor

        - `agent_id: string`

          The agent's ID, such as "cagt_01HX...".

      - `AdminAPIKeyActor object`

        - `type: optional "admin_api_key_actor"`

          default: admin_api_key_actor

        - `admin_api_key_id: string`

        - `ip_address: string`

        - `user_agent: string`

      - `ServiceAccountActor object`

        - `type: optional "service_account_actor"`

          default: service_account_actor

        - `ip_address: string`

        - `service_account_id: string`

        - `user_agent: string`

      - `ScimDirectorySyncActor object`

        - `type: optional "scim_directory_sync_actor"`

          default: scim_directory_sync_actor

        - `directory_id: string`

        - `workos_event_id: string`

        - `idp_connection_type: optional string or null`

      - `FederatedIdentityActor object`

        A federated external workload authenticated via a verified OIDC token.

        Carries the verified issuer, subject, and audience claims from the
        presented JWT.

        - `type: optional "federated_identity_actor"`

          default: federated_identity_actor

        - `issuer: string`

        - `subject: string`

        - `audience: optional array of string`

        - `ip_address: optional string or null`

        - `user_agent: optional string or null`

      - `FederatedActor object`

        An external identity asserted by a trusted provider — a cloud-provider
        gateway or a customer-registered federation issuer — acting without an
        Anthropic-provisioned account or service account.

        - `type: optional "federated_actor"`

          default: federated_actor

        - `provider: Aws or Azure or Gcp or Oidc`

          - `Aws object`

            Asserting party: the AWS account the organization is bound to.

            - `type: optional "aws"`

              default: aws

            - `account_id: string`

            - `signed_principal: string`

              The AWS-signed ARN of the IAM principal that requested the token.

          - `Azure object`

            Asserting party: the Azure subscription the organization is bound to.

            - `type: optional "azure"`

              default: azure

            - `subscription_id: string`

          - `Gcp object`

            Asserting party: the GCP project the organization is bound to.

            - `type: optional "gcp"`

              default: gcp

            - `project_number: string`

          - `Oidc object`

            Asserting party: a customer-registered OIDC federation issuer.

            - `type: optional "oidc"`

              default: oidc

            - `issuer: optional string or null`

              The federation issuer's URL. Null when the presented credential failed verification.

        - `ip_address: optional string or null`

        - `subject: optional string or null`

          The provider's verified identifier for the caller; its form depends on the provider.

        - `user_agent: optional string or null`

      - `AttestedDeviceActor object`

        An attested mobile device authenticated via Apple App Attest.

        - `type: optional "attested_device_actor"`

          default: attested_device_actor

        - `external_client_id: string`

        - `kid_hash: string`

        - `ip_address: optional string or null`

        - `user_agent: optional string or null`

    - `domain_claim_id: string`

      The domain claim that was cancelled, e.g. "dclm_01Ab...".

    - `id: optional string`

      Unique identifier for the activity e.g. 'activity_abcd1234'

    - `created_at: optional string`

      When this activity occurred.

      format: date-time

    - `organization_id: optional string or null`

      Organization ID this activity is associated with

    - `organization_uuid: optional string or null`

      Organization UUID where the activity occurred. Null when the activity is not tied to an organization (for example, login and logout events or calls to the Compliance API).

  - `DomainClaimDeadlineUpdated object`

    The migration deadline of a pending domain claim was moved to a later or an earlier date by Anthropic staff or an automated process.

    - `type: optional "domain_claim_deadline_updated"`

      default: domain_claim_deadline_updated

    - `action: "extended" or "shortened" or "unspecified"`

      Whether the deadline was extended (moved later) or shortened (moved earlier).

      - `"extended"`

      - `"shortened"`

      - `"unspecified"`

    - `actor: APIActor or UserActor or UnauthenticatedUserActor or 9 more`

      - `APIActor object`

        - `type: optional "api_actor"`

          default: api_actor

        - `api_key_id: string`

        - `ip_address: string`

        - `user_agent: string`

      - `UserActor object`

        - `type: optional "user_actor"`

          default: user_actor

        - `email_address: string`

          format: email

        - `ip_address: string`

        - `user_agent: string`

        - `user_id: string`

      - `UnauthenticatedUserActor object`

        - `type: optional "unauthenticated_user_actor"`

          default: unauthenticated_user_actor

        - `ip_address: string`

        - `user_agent: string`

        - `unauthenticated_email_address: optional string or null`

          format: email

      - `AnthropicActor object`

        - `type: optional "anthropic_actor"`

          default: anthropic_actor

        - `email_address: optional string or null`

          format: email

      - `SystemActor object`

        Automated background processing performed by Anthropic systems, acting
        without a user or customer credential.

        - `type: optional "system_actor"`

          default: system_actor

        - `service: optional string or null`

          Name of the automated process that performed the action, when known.

      - `AgentActor object`

        An agent acting under its own identity rather than a user's.

        - `type: optional "agent_actor"`

          default: agent_actor

        - `agent_id: string`

          The agent's ID, such as "cagt_01HX...".

      - `AdminAPIKeyActor object`

        - `type: optional "admin_api_key_actor"`

          default: admin_api_key_actor

        - `admin_api_key_id: string`

        - `ip_address: string`

        - `user_agent: string`

      - `ServiceAccountActor object`

        - `type: optional "service_account_actor"`

          default: service_account_actor

        - `ip_address: string`

        - `service_account_id: string`

        - `user_agent: string`

      - `ScimDirectorySyncActor object`

        - `type: optional "scim_directory_sync_actor"`

          default: scim_directory_sync_actor

        - `directory_id: string`

        - `workos_event_id: string`

        - `idp_connection_type: optional string or null`

      - `FederatedIdentityActor object`

        A federated external workload authenticated via a verified OIDC token.

        Carries the verified issuer, subject, and audience claims from the
        presented JWT.

        - `type: optional "federated_identity_actor"`

          default: federated_identity_actor

        - `issuer: string`

        - `subject: string`

        - `audience: optional array of string`

        - `ip_address: optional string or null`

        - `user_agent: optional string or null`

      - `FederatedActor object`

        An external identity asserted by a trusted provider — a cloud-provider
        gateway or a customer-registered federation issuer — acting without an
        Anthropic-provisioned account or service account.

        - `type: optional "federated_actor"`

          default: federated_actor

        - `provider: Aws or Azure or Gcp or Oidc`

          - `Aws object`

            Asserting party: the AWS account the organization is bound to.

            - `type: optional "aws"`

              default: aws

            - `account_id: string`

            - `signed_principal: string`

              The AWS-signed ARN of the IAM principal that requested the token.

          - `Azure object`

            Asserting party: the Azure subscription the organization is bound to.

            - `type: optional "azure"`

              default: azure

            - `subscription_id: string`

          - `Gcp object`

            Asserting party: the GCP project the organization is bound to.

            - `type: optional "gcp"`

              default: gcp

            - `project_number: string`

          - `Oidc object`

            Asserting party: a customer-registered OIDC federation issuer.

            - `type: optional "oidc"`

              default: oidc

            - `issuer: optional string or null`

              The federation issuer's URL. Null when the presented credential failed verification.

        - `ip_address: optional string or null`

        - `subject: optional string or null`

          The provider's verified identifier for the caller; its form depends on the provider.

        - `user_agent: optional string or null`

      - `AttestedDeviceActor object`

        An attested mobile device authenticated via Apple App Attest.

        - `type: optional "attested_device_actor"`

          default: attested_device_actor

        - `external_client_id: string`

        - `kid_hash: string`

        - `ip_address: optional string or null`

        - `user_agent: optional string or null`

    - `domain_claim_id: string`

      The domain claim whose deadline was moved, e.g. "dclm_01Ab...".

    - `id: optional string`

      Unique identifier for the activity e.g. 'activity_abcd1234'

    - `created_at: optional string`

      When this activity occurred.

      format: date-time

    - `deadline_at: optional string or null`

      The deadline after the change.

      format: date-time

    - `organization_id: optional string or null`

      Organization ID this activity is associated with

    - `organization_uuid: optional string or null`

      Organization UUID where the activity occurred. Null when the activity is not tied to an organization (for example, login and logout events or calls to the Compliance API).

    - `previous_deadline_at: optional string or null`

      The deadline before the change.

      format: date-time

  - `DomainClaimInitiated object`

    Domain capture claim initiated over personal accounts on verified domains.

    - `type: optional "domain_claim_initiated"`

      default: domain_claim_initiated

    - `actor: APIActor or UserActor or UnauthenticatedUserActor or 9 more`

      - `APIActor object`

        - `type: optional "api_actor"`

          default: api_actor

        - `api_key_id: string`

        - `ip_address: string`

        - `user_agent: string`

      - `UserActor object`

        - `type: optional "user_actor"`

          default: user_actor

        - `email_address: string`

          format: email

        - `ip_address: string`

        - `user_agent: string`

        - `user_id: string`

      - `UnauthenticatedUserActor object`

        - `type: optional "unauthenticated_user_actor"`

          default: unauthenticated_user_actor

        - `ip_address: string`

        - `user_agent: string`

        - `unauthenticated_email_address: optional string or null`

          format: email

      - `AnthropicActor object`

        - `type: optional "anthropic_actor"`

          default: anthropic_actor

        - `email_address: optional string or null`

          format: email

      - `SystemActor object`

        Automated background processing performed by Anthropic systems, acting
        without a user or customer credential.

        - `type: optional "system_actor"`

          default: system_actor

        - `service: optional string or null`

          Name of the automated process that performed the action, when known.

      - `AgentActor object`

        An agent acting under its own identity rather than a user's.

        - `type: optional "agent_actor"`

          default: agent_actor

        - `agent_id: string`

          The agent's ID, such as "cagt_01HX...".

      - `AdminAPIKeyActor object`

        - `type: optional "admin_api_key_actor"`

          default: admin_api_key_actor

        - `admin_api_key_id: string`

        - `ip_address: string`

        - `user_agent: string`

      - `ServiceAccountActor object`

        - `type: optional "service_account_actor"`

          default: service_account_actor

        - `ip_address: string`

        - `service_account_id: string`

        - `user_agent: string`

      - `ScimDirectorySyncActor object`

        - `type: optional "scim_directory_sync_actor"`

          default: scim_directory_sync_actor

        - `directory_id: string`

        - `workos_event_id: string`

        - `idp_connection_type: optional string or null`

      - `FederatedIdentityActor object`

        A federated external workload authenticated via a verified OIDC token.

        Carries the verified issuer, subject, and audience claims from the
        presented JWT.

        - `type: optional "federated_identity_actor"`

          default: federated_identity_actor

        - `issuer: string`

        - `subject: string`

        - `audience: optional array of string`

        - `ip_address: optional string or null`

        - `user_agent: optional string or null`

      - `FederatedActor object`

        An external identity asserted by a trusted provider — a cloud-provider
        gateway or a customer-registered federation issuer — acting without an
        Anthropic-provisioned account or service account.

        - `type: optional "federated_actor"`

          default: federated_actor

        - `provider: Aws or Azure or Gcp or Oidc`

          - `Aws object`

            Asserting party: the AWS account the organization is bound to.

            - `type: optional "aws"`

              default: aws

            - `account_id: string`

            - `signed_principal: string`

              The AWS-signed ARN of the IAM principal that requested the token.

          - `Azure object`

            Asserting party: the Azure subscription the organization is bound to.

            - `type: optional "azure"`

              default: azure

            - `subscription_id: string`

          - `Gcp object`

            Asserting party: the GCP project the organization is bound to.

            - `type: optional "gcp"`

              default: gcp

            - `project_number: string`

          - `Oidc object`

            Asserting party: a customer-registered OIDC federation issuer.

            - `type: optional "oidc"`

              default: oidc

            - `issuer: optional string or null`

              The federation issuer's URL. Null when the presented credential failed verification.

        - `ip_address: optional string or null`

        - `subject: optional string or null`

          The provider's verified identifier for the caller; its form depends on the provider.

        - `user_agent: optional string or null`

      - `AttestedDeviceActor object`

        An attested mobile device authenticated via Apple App Attest.

        - `type: optional "attested_device_actor"`

          default: attested_device_actor

        - `external_client_id: string`

        - `kid_hash: string`

        - `ip_address: optional string or null`

        - `user_agent: optional string or null`

    - `id: optional string`

      Unique identifier for the activity e.g. 'activity_abcd1234'

    - `created_at: optional string`

      When this activity occurred.

      format: date-time

    - `organization_id: optional string or null`

      Organization ID this activity is associated with

    - `organization_uuid: optional string or null`

      Organization UUID where the activity occurred. Null when the activity is not tied to an organization (for example, login and logout events or calls to the Compliance API).

  - `EndUserInviteRequested object`

    Non-admin member submitted an invite request for a new org member.

    - `type: optional "end_user_invite_requested"`

      default: end_user_invite_requested

    - `actor: APIActor or UserActor or UnauthenticatedUserActor or 9 more`

      - `APIActor object`

        - `type: optional "api_actor"`

          default: api_actor

        - `api_key_id: string`

        - `ip_address: string`

        - `user_agent: string`

      - `UserActor object`

        - `type: optional "user_actor"`

          default: user_actor

        - `email_address: string`

          format: email

        - `ip_address: string`

        - `user_agent: string`

        - `user_id: string`

      - `UnauthenticatedUserActor object`

        - `type: optional "unauthenticated_user_actor"`

          default: unauthenticated_user_actor

        - `ip_address: string`

        - `user_agent: string`

        - `unauthenticated_email_address: optional string or null`

          format: email

      - `AnthropicActor object`

        - `type: optional "anthropic_actor"`

          default: anthropic_actor

        - `email_address: optional string or null`

          format: email

      - `SystemActor object`

        Automated background processing performed by Anthropic systems, acting
        without a user or customer credential.

        - `type: optional "system_actor"`

          default: system_actor

        - `service: optional string or null`

          Name of the automated process that performed the action, when known.

      - `AgentActor object`

        An agent acting under its own identity rather than a user's.

        - `type: optional "agent_actor"`

          default: agent_actor

        - `agent_id: string`

          The agent's ID, such as "cagt_01HX...".

      - `AdminAPIKeyActor object`

        - `type: optional "admin_api_key_actor"`

          default: admin_api_key_actor

        - `admin_api_key_id: string`

        - `ip_address: string`

        - `user_agent: string`

      - `ServiceAccountActor object`

        - `type: optional "service_account_actor"`

          default: service_account_actor

        - `ip_address: string`

        - `service_account_id: string`

        - `user_agent: string`

      - `ScimDirectorySyncActor object`

        - `type: optional "scim_directory_sync_actor"`

          default: scim_directory_sync_actor

        - `directory_id: string`

        - `workos_event_id: string`

        - `idp_connection_type: optional string or null`

      - `FederatedIdentityActor object`

        A federated external workload authenticated via a verified OIDC token.

        Carries the verified issuer, subject, and audience claims from the
        presented JWT.

        - `type: optional "federated_identity_actor"`

          default: federated_identity_actor

        - `issuer: string`

        - `subject: string`

        - `audience: optional array of string`

        - `ip_address: optional string or null`

        - `user_agent: optional string or null`

      - `FederatedActor object`

        An external identity asserted by a trusted provider — a cloud-provider
        gateway or a customer-registered federation issuer — acting without an
        Anthropic-provisioned account or service account.

        - `type: optional "federated_actor"`

          default: federated_actor

        - `provider: Aws or Azure or Gcp or Oidc`

          - `Aws object`

            Asserting party: the AWS account the organization is bound to.

            - `type: optional "aws"`

              default: aws

            - `account_id: string`

            - `signed_principal: string`

              The AWS-signed ARN of the IAM principal that requested the token.

          - `Azure object`

            Asserting party: the Azure subscription the organization is bound to.

            - `type: optional "azure"`

              default: azure

            - `subscription_id: string`

          - `Gcp object`

            Asserting party: the GCP project the organization is bound to.

            - `type: optional "gcp"`

              default: gcp

            - `project_number: string`

          - `Oidc object`

            Asserting party: a customer-registered OIDC federation issuer.

            - `type: optional "oidc"`

              default: oidc

            - `issuer: optional string or null`

              The federation issuer's URL. Null when the presented credential failed verification.

        - `ip_address: optional string or null`

        - `subject: optional string or null`

          The provider's verified identifier for the caller; its form depends on the provider.

        - `user_agent: optional string or null`

      - `AttestedDeviceActor object`

        An attested mobile device authenticated via Apple App Attest.

        - `type: optional "attested_device_actor"`

          default: attested_device_actor

        - `external_client_id: string`

        - `kid_hash: string`

        - `ip_address: optional string or null`

        - `user_agent: optional string or null`

    - `invitee_email: string`

    - `id: optional string`

      Unique identifier for the activity e.g. 'activity_abcd1234'

    - `created_at: optional string`

      When this activity occurred.

      format: date-time

    - `organization_id: optional string or null`

      Organization ID this activity is associated with

    - `organization_uuid: optional string or null`

      Organization UUID where the activity occurred. Null when the activity is not tied to an organization (for example, login and logout events or calls to the Compliance API).

  - `EnvironmentArchived object`

    An environment was archived.

    - `type: optional "environment_archived"`

      default: environment_archived

    - `actor: APIActor or UserActor or UnauthenticatedUserActor or 9 more`

      - `APIActor object`

        - `type: optional "api_actor"`

          default: api_actor

        - `api_key_id: string`

        - `ip_address: string`

        - `user_agent: string`

      - `UserActor object`

        - `type: optional "user_actor"`

          default: user_actor

        - `email_address: string`

          format: email

        - `ip_address: string`

        - `user_agent: string`

        - `user_id: string`

      - `UnauthenticatedUserActor object`

        - `type: optional "unauthenticated_user_actor"`

          default: unauthenticated_user_actor

        - `ip_address: string`

        - `user_agent: string`

        - `unauthenticated_email_address: optional string or null`

          format: email

      - `AnthropicActor object`

        - `type: optional "anthropic_actor"`

          default: anthropic_actor

        - `email_address: optional string or null`

          format: email

      - `SystemActor object`

        Automated background processing performed by Anthropic systems, acting
        without a user or customer credential.

        - `type: optional "system_actor"`

          default: system_actor

        - `service: optional string or null`

          Name of the automated process that performed the action, when known.

      - `AgentActor object`

        An agent acting under its own identity rather than a user's.

        - `type: optional "agent_actor"`

          default: agent_actor

        - `agent_id: string`

          The agent's ID, such as "cagt_01HX...".

      - `AdminAPIKeyActor object`

        - `type: optional "admin_api_key_actor"`

          default: admin_api_key_actor

        - `admin_api_key_id: string`

        - `ip_address: string`

        - `user_agent: string`

      - `ServiceAccountActor object`

        - `type: optional "service_account_actor"`

          default: service_account_actor

        - `ip_address: string`

        - `service_account_id: string`

        - `user_agent: string`

      - `ScimDirectorySyncActor object`

        - `type: optional "scim_directory_sync_actor"`

          default: scim_directory_sync_actor

        - `directory_id: string`

        - `workos_event_id: string`

        - `idp_connection_type: optional string or null`

      - `FederatedIdentityActor object`

        A federated external workload authenticated via a verified OIDC token.

        Carries the verified issuer, subject, and audience claims from the
        presented JWT.

        - `type: optional "federated_identity_actor"`

          default: federated_identity_actor

        - `issuer: string`

        - `subject: string`

        - `audience: optional array of string`

        - `ip_address: optional string or null`

        - `user_agent: optional string or null`

      - `FederatedActor object`

        An external identity asserted by a trusted provider — a cloud-provider
        gateway or a customer-registered federation issuer — acting without an
        Anthropic-provisioned account or service account.

        - `type: optional "federated_actor"`

          default: federated_actor

        - `provider: Aws or Azure or Gcp or Oidc`

          - `Aws object`

            Asserting party: the AWS account the organization is bound to.

            - `type: optional "aws"`

              default: aws

            - `account_id: string`

            - `signed_principal: string`

              The AWS-signed ARN of the IAM principal that requested the token.

          - `Azure object`

            Asserting party: the Azure subscription the organization is bound to.

            - `type: optional "azure"`

              default: azure

            - `subscription_id: string`

          - `Gcp object`

            Asserting party: the GCP project the organization is bound to.

            - `type: optional "gcp"`

              default: gcp

            - `project_number: string`

          - `Oidc object`

            Asserting party: a customer-registered OIDC federation issuer.

            - `type: optional "oidc"`

              default: oidc

            - `issuer: optional string or null`

              The federation issuer's URL. Null when the presented credential failed verification.

        - `ip_address: optional string or null`

        - `subject: optional string or null`

          The provider's verified identifier for the caller; its form depends on the provider.

        - `user_agent: optional string or null`

      - `AttestedDeviceActor object`

        An attested mobile device authenticated via Apple App Attest.

        - `type: optional "attested_device_actor"`

          default: attested_device_actor

        - `external_client_id: string`

        - `kid_hash: string`

        - `ip_address: optional string or null`

        - `user_agent: optional string or null`

    - `environment_id: string`

      Tagged ID of the archived environment

    - `id: optional string`

      Unique identifier for the activity e.g. 'activity_abcd1234'

    - `created_at: optional string`

      When this activity occurred.

      format: date-time

    - `organization_id: optional string or null`

      Organization ID this activity is associated with

    - `organization_uuid: optional string or null`

      Organization UUID where the activity occurred. Null when the activity is not tied to an organization (for example, login and logout events or calls to the Compliance API).

  - `EnvironmentCreated object`

    An environment was created.

    - `type: optional "environment_created"`

      default: environment_created

    - `actor: APIActor or UserActor or UnauthenticatedUserActor or 9 more`

      - `APIActor object`

        - `type: optional "api_actor"`

          default: api_actor

        - `api_key_id: string`

        - `ip_address: string`

        - `user_agent: string`

      - `UserActor object`

        - `type: optional "user_actor"`

          default: user_actor

        - `email_address: string`

          format: email

        - `ip_address: string`

        - `user_agent: string`

        - `user_id: string`

      - `UnauthenticatedUserActor object`

        - `type: optional "unauthenticated_user_actor"`

          default: unauthenticated_user_actor

        - `ip_address: string`

        - `user_agent: string`

        - `unauthenticated_email_address: optional string or null`

          format: email

      - `AnthropicActor object`

        - `type: optional "anthropic_actor"`

          default: anthropic_actor

        - `email_address: optional string or null`

          format: email

      - `SystemActor object`

        Automated background processing performed by Anthropic systems, acting
        without a user or customer credential.

        - `type: optional "system_actor"`

          default: system_actor

        - `service: optional string or null`

          Name of the automated process that performed the action, when known.

      - `AgentActor object`

        An agent acting under its own identity rather than a user's.

        - `type: optional "agent_actor"`

          default: agent_actor

        - `agent_id: string`

          The agent's ID, such as "cagt_01HX...".

      - `AdminAPIKeyActor object`

        - `type: optional "admin_api_key_actor"`

          default: admin_api_key_actor

        - `admin_api_key_id: string`

        - `ip_address: string`

        - `user_agent: string`

      - `ServiceAccountActor object`

        - `type: optional "service_account_actor"`

          default: service_account_actor

        - `ip_address: string`

        - `service_account_id: string`

        - `user_agent: string`

      - `ScimDirectorySyncActor object`

        - `type: optional "scim_directory_sync_actor"`

          default: scim_directory_sync_actor

        - `directory_id: string`

        - `workos_event_id: string`

        - `idp_connection_type: optional string or null`

      - `FederatedIdentityActor object`

        A federated external workload authenticated via a verified OIDC token.

        Carries the verified issuer, subject, and audience claims from the
        presented JWT.

        - `type: optional "federated_identity_actor"`

          default: federated_identity_actor

        - `issuer: string`

        - `subject: string`

        - `audience: optional array of string`

        - `ip_address: optional string or null`

        - `user_agent: optional string or null`

      - `FederatedActor object`

        An external identity asserted by a trusted provider — a cloud-provider
        gateway or a customer-registered federation issuer — acting without an
        Anthropic-provisioned account or service account.

        - `type: optional "federated_actor"`

          default: federated_actor

        - `provider: Aws or Azure or Gcp or Oidc`

          - `Aws object`

            Asserting party: the AWS account the organization is bound to.

            - `type: optional "aws"`

              default: aws

            - `account_id: string`

            - `signed_principal: string`

              The AWS-signed ARN of the IAM principal that requested the token.

          - `Azure object`

            Asserting party: the Azure subscription the organization is bound to.

            - `type: optional "azure"`

              default: azure

            - `subscription_id: string`

          - `Gcp object`

            Asserting party: the GCP project the organization is bound to.

            - `type: optional "gcp"`

              default: gcp

            - `project_number: string`

          - `Oidc object`

            Asserting party: a customer-registered OIDC federation issuer.

            - `type: optional "oidc"`

              default: oidc

            - `issuer: optional string or null`

              The federation issuer's URL. Null when the presented credential failed verification.

        - `ip_address: optional string or null`

        - `subject: optional string or null`

          The provider's verified identifier for the caller; its form depends on the provider.

        - `user_agent: optional string or null`

      - `AttestedDeviceActor object`

        An attested mobile device authenticated via Apple App Attest.

        - `type: optional "attested_device_actor"`

          default: attested_device_actor

        - `external_client_id: string`

        - `kid_hash: string`

        - `ip_address: optional string or null`

        - `user_agent: optional string or null`

    - `config: AnthropicCloud or Byoc or Bridge`

      Summary of the configuration the environment was created with

      - `AnthropicCloud object`

        An environment hosted by Anthropic (type `cloud` in the Claude API, a cloud environment in Claude Code): its networking mode, the size of its host allowlist, the size and SHA-256 digest of its init script, and how many environment variables and packages it sets.

        - `type: optional "anthropic_cloud"`

          default: anthropic_cloud

        - `networking_type: "custom_only" or "limited" or "package_managers_and_custom" or 2 more`

          Networking mode. Older records may say `package_managers_and_custom` or `custom_only`, earlier forms of `limited`.

          - `"custom_only"`

          - `"limited"`

          - `"package_managers_and_custom"`

          - `"unrestricted"`

          - `"unspecified"`

        - `init_script_sha256: optional string or null`

          SHA-256 digest (lowercase hex) of the init script's UTF-8 bytes; the digest of the empty string when no script is set. Lets an auditor match the event to the live script; the script itself is never recorded. May be absent on activities recorded before this field was introduced.

        - `init_script_size_bytes: optional number or null`

          Size of the init script (the setup script in Claude Code) in bytes; 0 when no script is set. May be absent on activities recorded before this field was introduced.

        - `num_allowed_hosts: optional number or null`

          Number of hosts on the environment's allowlist; unset when the networking mode carries no allowlist.

        - `num_environment_variables: optional number or null`

          Number of environment variables set. Variable names and values are never recorded. May be absent on activities recorded before this field was introduced.

        - `num_packages: optional number or null`

          Number of distinct package specs to install, counted across every package manager. Package specs are never recorded. May be absent on activities recorded before this field was introduced.

      - `Byoc object`

        A self-hosted environment, run on the customer's own infrastructure (type `self_hosted` in the Claude API).

        - `type: optional "byoc"`

          default: byoc

      - `Bridge object`

        An environment that represents a machine the customer runs, such as a laptop.

        - `type: optional "bridge"`

          default: bridge

    - `environment_id: string`

      Tagged ID of the created environment

    - `id: optional string`

      Unique identifier for the activity e.g. 'activity_abcd1234'

    - `created_at: optional string`

      When this activity occurred.

      format: date-time

    - `organization_id: optional string or null`

      Organization ID this activity is associated with

    - `organization_uuid: optional string or null`

      Organization UUID where the activity occurred. Null when the activity is not tied to an organization (for example, login and logout events or calls to the Compliance API).

  - `EnvironmentDeleted object`

    An environment was deleted.

    - `type: optional "environment_deleted"`

      default: environment_deleted

    - `actor: APIActor or UserActor or UnauthenticatedUserActor or 9 more`

      - `APIActor object`

        - `type: optional "api_actor"`

          default: api_actor

        - `api_key_id: string`

        - `ip_address: string`

        - `user_agent: string`

      - `UserActor object`

        - `type: optional "user_actor"`

          default: user_actor

        - `email_address: string`

          format: email

        - `ip_address: string`

        - `user_agent: string`

        - `user_id: string`

      - `UnauthenticatedUserActor object`

        - `type: optional "unauthenticated_user_actor"`

          default: unauthenticated_user_actor

        - `ip_address: string`

        - `user_agent: string`

        - `unauthenticated_email_address: optional string or null`

          format: email

      - `AnthropicActor object`

        - `type: optional "anthropic_actor"`

          default: anthropic_actor

        - `email_address: optional string or null`

          format: email

      - `SystemActor object`

        Automated background processing performed by Anthropic systems, acting
        without a user or customer credential.

        - `type: optional "system_actor"`

          default: system_actor

        - `service: optional string or null`

          Name of the automated process that performed the action, when known.

      - `AgentActor object`

        An agent acting under its own identity rather than a user's.

        - `type: optional "agent_actor"`

          default: agent_actor

        - `agent_id: string`

          The agent's ID, such as "cagt_01HX...".

      - `AdminAPIKeyActor object`

        - `type: optional "admin_api_key_actor"`

          default: admin_api_key_actor

        - `admin_api_key_id: string`

        - `ip_address: string`

        - `user_agent: string`

      - `ServiceAccountActor object`

        - `type: optional "service_account_actor"`

          default: service_account_actor

        - `ip_address: string`

        - `service_account_id: string`

        - `user_agent: string`

      - `ScimDirectorySyncActor object`

        - `type: optional "scim_directory_sync_actor"`

          default: scim_directory_sync_actor

        - `directory_id: string`

        - `workos_event_id: string`

        - `idp_connection_type: optional string or null`

      - `FederatedIdentityActor object`

        A federated external workload authenticated via a verified OIDC token.

        Carries the verified issuer, subject, and audience claims from the
        presented JWT.

        - `type: optional "federated_identity_actor"`

          default: federated_identity_actor

        - `issuer: string`

        - `subject: string`

        - `audience: optional array of string`

        - `ip_address: optional string or null`

        - `user_agent: optional string or null`

      - `FederatedActor object`

        An external identity asserted by a trusted provider — a cloud-provider
        gateway or a customer-registered federation issuer — acting without an
        Anthropic-provisioned account or service account.

        - `type: optional "federated_actor"`

          default: federated_actor

        - `provider: Aws or Azure or Gcp or Oidc`

          - `Aws object`

            Asserting party: the AWS account the organization is bound to.

            - `type: optional "aws"`

              default: aws

            - `account_id: string`

            - `signed_principal: string`

              The AWS-signed ARN of the IAM principal that requested the token.

          - `Azure object`

            Asserting party: the Azure subscription the organization is bound to.

            - `type: optional "azure"`

              default: azure

            - `subscription_id: string`

          - `Gcp object`

            Asserting party: the GCP project the organization is bound to.

            - `type: optional "gcp"`

              default: gcp

            - `project_number: string`

          - `Oidc object`

            Asserting party: a customer-registered OIDC federation issuer.

            - `type: optional "oidc"`

              default: oidc

            - `issuer: optional string or null`

              The federation issuer's URL. Null when the presented credential failed verification.

        - `ip_address: optional string or null`

        - `subject: optional string or null`

          The provider's verified identifier for the caller; its form depends on the provider.

        - `user_agent: optional string or null`

      - `AttestedDeviceActor object`

        An attested mobile device authenticated via Apple App Attest.

        - `type: optional "attested_device_actor"`

          default: attested_device_actor

        - `external_client_id: string`

        - `kid_hash: string`

        - `ip_address: optional string or null`

        - `user_agent: optional string or null`

    - `config: AnthropicCloud or Byoc or Bridge`

      Summary of the configuration the environment had when it was deleted

      - `AnthropicCloud object`

        An environment hosted by Anthropic (type `cloud` in the Claude API, a cloud environment in Claude Code): its networking mode, the size of its host allowlist, the size and SHA-256 digest of its init script, and how many environment variables and packages it sets.

        - `type: optional "anthropic_cloud"`

          default: anthropic_cloud

        - `networking_type: "custom_only" or "limited" or "package_managers_and_custom" or 2 more`

          Networking mode. Older records may say `package_managers_and_custom` or `custom_only`, earlier forms of `limited`.

          - `"custom_only"`

          - `"limited"`

          - `"package_managers_and_custom"`

          - `"unrestricted"`

          - `"unspecified"`

        - `init_script_sha256: optional string or null`

          SHA-256 digest (lowercase hex) of the init script's UTF-8 bytes; the digest of the empty string when no script is set. Lets an auditor match the event to the live script; the script itself is never recorded. May be absent on activities recorded before this field was introduced.

        - `init_script_size_bytes: optional number or null`

          Size of the init script (the setup script in Claude Code) in bytes; 0 when no script is set. May be absent on activities recorded before this field was introduced.

        - `num_allowed_hosts: optional number or null`

          Number of hosts on the environment's allowlist; unset when the networking mode carries no allowlist.

        - `num_environment_variables: optional number or null`

          Number of environment variables set. Variable names and values are never recorded. May be absent on activities recorded before this field was introduced.

        - `num_packages: optional number or null`

          Number of distinct package specs to install, counted across every package manager. Package specs are never recorded. May be absent on activities recorded before this field was introduced.

      - `Byoc object`

        A self-hosted environment, run on the customer's own infrastructure (type `self_hosted` in the Claude API).

        - `type: optional "byoc"`

          default: byoc

      - `Bridge object`

        An environment that represents a machine the customer runs, such as a laptop.

        - `type: optional "bridge"`

          default: bridge

    - `environment_id: string`

      Tagged ID of the deleted environment

    - `id: optional string`

      Unique identifier for the activity e.g. 'activity_abcd1234'

    - `created_at: optional string`

      When this activity occurred.

      format: date-time

    - `organization_id: optional string or null`

      Organization ID this activity is associated with

    - `organization_uuid: optional string or null`

      Organization UUID where the activity occurred. Null when the activity is not tied to an organization (for example, login and logout events or calls to the Compliance API).

  - `EnvironmentTokenMinted object`

    An environment access token, which the Claude Console calls an environment key, was generated.

    - `type: optional "environment_token_minted"`

      default: environment_token_minted

    - `actor: APIActor or UserActor or UnauthenticatedUserActor or 9 more`

      - `APIActor object`

        - `type: optional "api_actor"`

          default: api_actor

        - `api_key_id: string`

        - `ip_address: string`

        - `user_agent: string`

      - `UserActor object`

        - `type: optional "user_actor"`

          default: user_actor

        - `email_address: string`

          format: email

        - `ip_address: string`

        - `user_agent: string`

        - `user_id: string`

      - `UnauthenticatedUserActor object`

        - `type: optional "unauthenticated_user_actor"`

          default: unauthenticated_user_actor

        - `ip_address: string`

        - `user_agent: string`

        - `unauthenticated_email_address: optional string or null`

          format: email

      - `AnthropicActor object`

        - `type: optional "anthropic_actor"`

          default: anthropic_actor

        - `email_address: optional string or null`

          format: email

      - `SystemActor object`

        Automated background processing performed by Anthropic systems, acting
        without a user or customer credential.

        - `type: optional "system_actor"`

          default: system_actor

        - `service: optional string or null`

          Name of the automated process that performed the action, when known.

      - `AgentActor object`

        An agent acting under its own identity rather than a user's.

        - `type: optional "agent_actor"`

          default: agent_actor

        - `agent_id: string`

          The agent's ID, such as "cagt_01HX...".

      - `AdminAPIKeyActor object`

        - `type: optional "admin_api_key_actor"`

          default: admin_api_key_actor

        - `admin_api_key_id: string`

        - `ip_address: string`

        - `user_agent: string`

      - `ServiceAccountActor object`

        - `type: optional "service_account_actor"`

          default: service_account_actor

        - `ip_address: string`

        - `service_account_id: string`

        - `user_agent: string`

      - `ScimDirectorySyncActor object`

        - `type: optional "scim_directory_sync_actor"`

          default: scim_directory_sync_actor

        - `directory_id: string`

        - `workos_event_id: string`

        - `idp_connection_type: optional string or null`

      - `FederatedIdentityActor object`

        A federated external workload authenticated via a verified OIDC token.

        Carries the verified issuer, subject, and audience claims from the
        presented JWT.

        - `type: optional "federated_identity_actor"`

          default: federated_identity_actor

        - `issuer: string`

        - `subject: string`

        - `audience: optional array of string`

        - `ip_address: optional string or null`

        - `user_agent: optional string or null`

      - `FederatedActor object`

        An external identity asserted by a trusted provider — a cloud-provider
        gateway or a customer-registered federation issuer — acting without an
        Anthropic-provisioned account or service account.

        - `type: optional "federated_actor"`

          default: federated_actor

        - `provider: Aws or Azure or Gcp or Oidc`

          - `Aws object`

            Asserting party: the AWS account the organization is bound to.

            - `type: optional "aws"`

              default: aws

            - `account_id: string`

            - `signed_principal: string`

              The AWS-signed ARN of the IAM principal that requested the token.

          - `Azure object`

            Asserting party: the Azure subscription the organization is bound to.

            - `type: optional "azure"`

              default: azure

            - `subscription_id: string`

          - `Gcp object`

            Asserting party: the GCP project the organization is bound to.

            - `type: optional "gcp"`

              default: gcp

            - `project_number: string`

          - `Oidc object`

            Asserting party: a customer-registered OIDC federation issuer.

            - `type: optional "oidc"`

              default: oidc

            - `issuer: optional string or null`

              The federation issuer's URL. Null when the presented credential failed verification.

        - `ip_address: optional string or null`

        - `subject: optional string or null`

          The provider's verified identifier for the caller; its form depends on the provider.

        - `user_agent: optional string or null`

      - `AttestedDeviceActor object`

        An attested mobile device authenticated via Apple App Attest.

        - `type: optional "attested_device_actor"`

          default: attested_device_actor

        - `external_client_id: string`

        - `kid_hash: string`

        - `ip_address: optional string or null`

        - `user_agent: optional string or null`

    - `environment_id: string`

      Tagged ID of the environment the token grants access to

    - `token_id: string`

      Tagged ID of the generated token

    - `id: optional string`

      Unique identifier for the activity e.g. 'activity_abcd1234'

    - `created_at: optional string`

      When this activity occurred.

      format: date-time

    - `organization_id: optional string or null`

      Organization ID this activity is associated with

    - `organization_uuid: optional string or null`

      Organization UUID where the activity occurred. Null when the activity is not tied to an organization (for example, login and logout events or calls to the Compliance API).

    - `token_name: optional string or null`

      Name given to the token when it was generated, if any

    - `workspace_id: optional string or null`

      Tagged ID of the workspace given when the token was generated; unset when none was given, which means the organization's default workspace, if any

  - `EnvironmentTokenRevoked object`

    An environment access token, which the Claude Console calls an environment key, was revoked.

    - `type: optional "environment_token_revoked"`

      default: environment_token_revoked

    - `actor: APIActor or UserActor or UnauthenticatedUserActor or 9 more`

      - `APIActor object`

        - `type: optional "api_actor"`

          default: api_actor

        - `api_key_id: string`

        - `ip_address: string`

        - `user_agent: string`

      - `UserActor object`

        - `type: optional "user_actor"`

          default: user_actor

        - `email_address: string`

          format: email

        - `ip_address: string`

        - `user_agent: string`

        - `user_id: string`

      - `UnauthenticatedUserActor object`

        - `type: optional "unauthenticated_user_actor"`

          default: unauthenticated_user_actor

        - `ip_address: string`

        - `user_agent: string`

        - `unauthenticated_email_address: optional string or null`

          format: email

      - `AnthropicActor object`

        - `type: optional "anthropic_actor"`

          default: anthropic_actor

        - `email_address: optional string or null`

          format: email

      - `SystemActor object`

        Automated background processing performed by Anthropic systems, acting
        without a user or customer credential.

        - `type: optional "system_actor"`

          default: system_actor

        - `service: optional string or null`

          Name of the automated process that performed the action, when known.

      - `AgentActor object`

        An agent acting under its own identity rather than a user's.

        - `type: optional "agent_actor"`

          default: agent_actor

        - `agent_id: string`

          The agent's ID, such as "cagt_01HX...".

      - `AdminAPIKeyActor object`

        - `type: optional "admin_api_key_actor"`

          default: admin_api_key_actor

        - `admin_api_key_id: string`

        - `ip_address: string`

        - `user_agent: string`

      - `ServiceAccountActor object`

        - `type: optional "service_account_actor"`

          default: service_account_actor

        - `ip_address: string`

        - `service_account_id: string`

        - `user_agent: string`

      - `ScimDirectorySyncActor object`

        - `type: optional "scim_directory_sync_actor"`

          default: scim_directory_sync_actor

        - `directory_id: string`

        - `workos_event_id: string`

        - `idp_connection_type: optional string or null`

      - `FederatedIdentityActor object`

        A federated external workload authenticated via a verified OIDC token.

        Carries the verified issuer, subject, and audience claims from the
        presented JWT.

        - `type: optional "federated_identity_actor"`

          default: federated_identity_actor

        - `issuer: string`

        - `subject: string`

        - `audience: optional array of string`

        - `ip_address: optional string or null`

        - `user_agent: optional string or null`

      - `FederatedActor object`

        An external identity asserted by a trusted provider — a cloud-provider
        gateway or a customer-registered federation issuer — acting without an
        Anthropic-provisioned account or service account.

        - `type: optional "federated_actor"`

          default: federated_actor

        - `provider: Aws or Azure or Gcp or Oidc`

          - `Aws object`

            Asserting party: the AWS account the organization is bound to.

            - `type: optional "aws"`

              default: aws

            - `account_id: string`

            - `signed_principal: string`

              The AWS-signed ARN of the IAM principal that requested the token.

          - `Azure object`

            Asserting party: the Azure subscription the organization is bound to.

            - `type: optional "azure"`

              default: azure

            - `subscription_id: string`

          - `Gcp object`

            Asserting party: the GCP project the organization is bound to.

            - `type: optional "gcp"`

              default: gcp

            - `project_number: string`

          - `Oidc object`

            Asserting party: a customer-registered OIDC federation issuer.

            - `type: optional "oidc"`

              default: oidc

            - `issuer: optional string or null`

              The federation issuer's URL. Null when the presented credential failed verification.

        - `ip_address: optional string or null`

        - `subject: optional string or null`

          The provider's verified identifier for the caller; its form depends on the provider.

        - `user_agent: optional string or null`

      - `AttestedDeviceActor object`

        An attested mobile device authenticated via Apple App Attest.

        - `type: optional "attested_device_actor"`

          default: attested_device_actor

        - `external_client_id: string`

        - `kid_hash: string`

        - `ip_address: optional string or null`

        - `user_agent: optional string or null`

    - `environment_id: string`

      Tagged ID of the environment the token granted access to

    - `token_id: string`

      Tagged ID of the revoked token

    - `id: optional string`

      Unique identifier for the activity e.g. 'activity_abcd1234'

    - `created_at: optional string`

      When this activity occurred.

      format: date-time

    - `organization_id: optional string or null`

      Organization ID this activity is associated with

    - `organization_uuid: optional string or null`

      Organization UUID where the activity occurred. Null when the activity is not tied to an organization (for example, login and logout events or calls to the Compliance API).

    - `workspace_id: optional string or null`

      Tagged ID of the workspace given when the token was revoked; unset when none was given, which means the organization's default workspace, if any

  - `EnvironmentUpdated object`

    An environment was updated.

    - `type: optional "environment_updated"`

      default: environment_updated

    - `actor: APIActor or UserActor or UnauthenticatedUserActor or 9 more`

      - `APIActor object`

        - `type: optional "api_actor"`

          default: api_actor

        - `api_key_id: string`

        - `ip_address: string`

        - `user_agent: string`

      - `UserActor object`

        - `type: optional "user_actor"`

          default: user_actor

        - `email_address: string`

          format: email

        - `ip_address: string`

        - `user_agent: string`

        - `user_id: string`

      - `UnauthenticatedUserActor object`

        - `type: optional "unauthenticated_user_actor"`

          default: unauthenticated_user_actor

        - `ip_address: string`

        - `user_agent: string`

        - `unauthenticated_email_address: optional string or null`

          format: email

      - `AnthropicActor object`

        - `type: optional "anthropic_actor"`

          default: anthropic_actor

        - `email_address: optional string or null`

          format: email

      - `SystemActor object`

        Automated background processing performed by Anthropic systems, acting
        without a user or customer credential.

        - `type: optional "system_actor"`

          default: system_actor

        - `service: optional string or null`

          Name of the automated process that performed the action, when known.

      - `AgentActor object`

        An agent acting under its own identity rather than a user's.

        - `type: optional "agent_actor"`

          default: agent_actor

        - `agent_id: string`

          The agent's ID, such as "cagt_01HX...".

      - `AdminAPIKeyActor object`

        - `type: optional "admin_api_key_actor"`

          default: admin_api_key_actor

        - `admin_api_key_id: string`

        - `ip_address: string`

        - `user_agent: string`

      - `ServiceAccountActor object`

        - `type: optional "service_account_actor"`

          default: service_account_actor

        - `ip_address: string`

        - `service_account_id: string`

        - `user_agent: string`

      - `ScimDirectorySyncActor object`

        - `type: optional "scim_directory_sync_actor"`

          default: scim_directory_sync_actor

        - `directory_id: string`

        - `workos_event_id: string`

        - `idp_connection_type: optional string or null`

      - `FederatedIdentityActor object`

        A federated external workload authenticated via a verified OIDC token.

        Carries the verified issuer, subject, and audience claims from the
        presented JWT.

        - `type: optional "federated_identity_actor"`

          default: federated_identity_actor

        - `issuer: string`

        - `subject: string`

        - `audience: optional array of string`

        - `ip_address: optional string or null`

        - `user_agent: optional string or null`

      - `FederatedActor object`

        An external identity asserted by a trusted provider — a cloud-provider
        gateway or a customer-registered federation issuer — acting without an
        Anthropic-provisioned account or service account.

        - `type: optional "federated_actor"`

          default: federated_actor

        - `provider: Aws or Azure or Gcp or Oidc`

          - `Aws object`

            Asserting party: the AWS account the organization is bound to.

            - `type: optional "aws"`

              default: aws

            - `account_id: string`

            - `signed_principal: string`

              The AWS-signed ARN of the IAM principal that requested the token.

          - `Azure object`

            Asserting party: the Azure subscription the organization is bound to.

            - `type: optional "azure"`

              default: azure

            - `subscription_id: string`

          - `Gcp object`

            Asserting party: the GCP project the organization is bound to.

            - `type: optional "gcp"`

              default: gcp

            - `project_number: string`

          - `Oidc object`

            Asserting party: a customer-registered OIDC federation issuer.

            - `type: optional "oidc"`

              default: oidc

            - `issuer: optional string or null`

              The federation issuer's URL. Null when the presented credential failed verification.

        - `ip_address: optional string or null`

        - `subject: optional string or null`

          The provider's verified identifier for the caller; its form depends on the provider.

        - `user_agent: optional string or null`

      - `AttestedDeviceActor object`

        An attested mobile device authenticated via Apple App Attest.

        - `type: optional "attested_device_actor"`

          default: attested_device_actor

        - `external_client_id: string`

        - `kid_hash: string`

        - `ip_address: optional string or null`

        - `user_agent: optional string or null`

    - `environment_id: string`

      Tagged ID of the updated environment

    - `updates: array of Name or Description or Visibility or 6 more`

      The field-level changes applied in this update

      - `Name object`

        The environment's name was changed; the name itself is never recorded.

        - `type: optional "name"`

          default: name

      - `Description object`

        The environment's description was changed; the description itself is never recorded.

        - `type: optional "description"`

          default: description

      - `Visibility object`

        The environment's visibility scope was changed.

        - `type: optional "visibility"`

          default: visibility

        - `current_scope: optional "account" or "organization" or "unspecified" or null`

          Visibility scope after the change.

          - `"account"`

          - `"organization"`

          - `"unspecified"`

        - `previous_scope: optional "account" or "organization" or "unspecified" or null`

          Visibility scope before the change.

          - `"account"`

          - `"organization"`

          - `"unspecified"`

      - `Network object`

        The environment's networking settings were changed: its mode, its host allowlist, or whether package-manager or MCP server egress is allowed. On older records the mode may be `package_managers_and_custom` or `custom_only`, earlier forms of `limited`.

        - `type: optional "network"`

          default: network

        - `current_value: "custom_only" or "limited" or "package_managers_and_custom" or 2 more`

          Networking mode after the change.

          - `"custom_only"`

          - `"limited"`

          - `"package_managers_and_custom"`

          - `"unrestricted"`

          - `"unspecified"`

        - `previous_value: "custom_only" or "limited" or "package_managers_and_custom" or 2 more`

          Networking mode before the change.

          - `"custom_only"`

          - `"limited"`

          - `"package_managers_and_custom"`

          - `"unrestricted"`

          - `"unspecified"`

        - `current_allow_mcp_servers: optional boolean or null`

          Whether MCP server egress is allowed after the change; unset when the new networking mode has no such setting.

        - `current_allow_package_managers: optional boolean or null`

          Whether package-manager egress is allowed after the change; unset when the new networking mode has no such setting.

        - `current_num_allowed_hosts: optional number or null`

          Number of allowlisted hosts after the change; unset when the new networking mode carries no allowlist.

        - `num_added_hosts: optional number or null`

          Number of hosts added to the allowlist; unset when either side of the change carried no allowlist.

        - `num_removed_hosts: optional number or null`

          Number of hosts removed from the allowlist; unset when either side of the change carried no allowlist.

        - `previous_allow_mcp_servers: optional boolean or null`

          Whether MCP server egress was allowed before the change; unset when the previous networking mode has no such setting.

        - `previous_allow_package_managers: optional boolean or null`

          Whether package-manager egress was allowed before the change; unset when the previous networking mode has no such setting.

        - `previous_num_allowed_hosts: optional number or null`

          Number of allowlisted hosts before the change; unset when the previous networking mode carried no allowlist.

      - `Metadata object`

        The environment's metadata was changed; only the number of keys is recorded.

        - `type: optional "metadata"`

          default: metadata

        - `current_num_keys: number`

          Number of metadata keys after the change.

        - `previous_num_keys: number`

          Number of metadata keys before the change.

      - `InitScript object`

        The environment's init script (the setup script in Claude Code) was changed; only its size and SHA-256 digest before and after are recorded.

        - `type: optional "init_script"`

          default: init_script

        - `current_sha256: string`

          SHA-256 digest (lowercase hex) of the init script's UTF-8 bytes after the change; the digest of the empty string when no script is set.

        - `current_size_bytes: number`

          Size of the init script in bytes after the change; 0 when no script is set.

        - `previous_sha256: string`

          SHA-256 digest (lowercase hex) of the init script's UTF-8 bytes before the change; the digest of the empty string when no script was set. Lets an auditor match an event to the live script and detect a swap to a different script of the same length; the script itself is never recorded.

        - `previous_size_bytes: number`

          Size of the init script in bytes before the change; 0 when no script was set.

      - `EnvironmentVariables object`

        The environment variables were changed; only key counts are recorded, never variable names or values.

        - `type: optional "environment_variables"`

          default: environment_variables

        - `current_num_keys: number`

          Number of environment variables after the change.

        - `num_added_keys: number`

          Number of environment variables added.

        - `num_changed_keys: number`

          Number of environment variables whose value changed.

        - `num_removed_keys: number`

          Number of environment variables removed.

        - `previous_num_keys: number`

          Number of environment variables before the change.

      - `Packages object`

        The environment's packages to install were changed; only distinct-spec counts across every package manager are recorded, never the specs. A version change counts as one removed and one added.

        - `type: optional "packages"`

          default: packages

        - `current_num_packages: number`

          Number of distinct package specs to install after the change.

        - `num_added_packages: number`

          Number of package specs added under any package manager.

        - `num_removed_packages: number`

          Number of package specs removed under any package manager.

        - `previous_num_packages: number`

          Number of distinct package specs to install before the change, counted across every package manager.

      - `Products object`

        The products that may start new sessions in the environment were set, or may have been where the outcome of a failed change is not known. The earlier list is not recorded.

        - `type: optional "products"`

          default: products

        - `current_products: optional array of string`

          Names of the products that may start new sessions in the environment after the change, such as `claude_tag`; empty when every product may.

    - `id: optional string`

      Unique identifier for the activity e.g. 'activity_abcd1234'

    - `created_at: optional string`

      When this activity occurred.

      format: date-time

    - `organization_id: optional string or null`

      Organization ID this activity is associated with

    - `organization_uuid: optional string or null`

      Organization UUID where the activity occurred. Null when the activity is not tied to an organization (for example, login and logout events or calls to the Compliance API).

  - `ExtraUsageBillingEnabled object`

    Usage credit billing was enabled for an organization.

    - `type: optional "extra_usage_billing_enabled"`

      default: extra_usage_billing_enabled

    - `actor: APIActor or UserActor or UnauthenticatedUserActor or 9 more`

      - `APIActor object`

        - `type: optional "api_actor"`

          default: api_actor

        - `api_key_id: string`

        - `ip_address: string`

        - `user_agent: string`

      - `UserActor object`

        - `type: optional "user_actor"`

          default: user_actor

        - `email_address: string`

          format: email

        - `ip_address: string`

        - `user_agent: string`

        - `user_id: string`

      - `UnauthenticatedUserActor object`

        - `type: optional "unauthenticated_user_actor"`

          default: unauthenticated_user_actor

        - `ip_address: string`

        - `user_agent: string`

        - `unauthenticated_email_address: optional string or null`

          format: email

      - `AnthropicActor object`

        - `type: optional "anthropic_actor"`

          default: anthropic_actor

        - `email_address: optional string or null`

          format: email

      - `SystemActor object`

        Automated background processing performed by Anthropic systems, acting
        without a user or customer credential.

        - `type: optional "system_actor"`

          default: system_actor

        - `service: optional string or null`

          Name of the automated process that performed the action, when known.

      - `AgentActor object`

        An agent acting under its own identity rather than a user's.

        - `type: optional "agent_actor"`

          default: agent_actor

        - `agent_id: string`

          The agent's ID, such as "cagt_01HX...".

      - `AdminAPIKeyActor object`

        - `type: optional "admin_api_key_actor"`

          default: admin_api_key_actor

        - `admin_api_key_id: string`

        - `ip_address: string`

        - `user_agent: string`

      - `ServiceAccountActor object`

        - `type: optional "service_account_actor"`

          default: service_account_actor

        - `ip_address: string`

        - `service_account_id: string`

        - `user_agent: string`

      - `ScimDirectorySyncActor object`

        - `type: optional "scim_directory_sync_actor"`

          default: scim_directory_sync_actor

        - `directory_id: string`

        - `workos_event_id: string`

        - `idp_connection_type: optional string or null`

      - `FederatedIdentityActor object`

        A federated external workload authenticated via a verified OIDC token.

        Carries the verified issuer, subject, and audience claims from the
        presented JWT.

        - `type: optional "federated_identity_actor"`

          default: federated_identity_actor

        - `issuer: string`

        - `subject: string`

        - `audience: optional array of string`

        - `ip_address: optional string or null`

        - `user_agent: optional string or null`

      - `FederatedActor object`

        An external identity asserted by a trusted provider — a cloud-provider
        gateway or a customer-registered federation issuer — acting without an
        Anthropic-provisioned account or service account.

        - `type: optional "federated_actor"`

          default: federated_actor

        - `provider: Aws or Azure or Gcp or Oidc`

          - `Aws object`

            Asserting party: the AWS account the organization is bound to.

            - `type: optional "aws"`

              default: aws

            - `account_id: string`

            - `signed_principal: string`

              The AWS-signed ARN of the IAM principal that requested the token.

          - `Azure object`

            Asserting party: the Azure subscription the organization is bound to.

            - `type: optional "azure"`

              default: azure

            - `subscription_id: string`

          - `Gcp object`

            Asserting party: the GCP project the organization is bound to.

            - `type: optional "gcp"`

              default: gcp

            - `project_number: string`

          - `Oidc object`

            Asserting party: a customer-registered OIDC federation issuer.

            - `type: optional "oidc"`

              default: oidc

            - `issuer: optional string or null`

              The federation issuer's URL. Null when the presented credential failed verification.

        - `ip_address: optional string or null`

        - `subject: optional string or null`

          The provider's verified identifier for the caller; its form depends on the provider.

        - `user_agent: optional string or null`

      - `AttestedDeviceActor object`

        An attested mobile device authenticated via Apple App Attest.

        - `type: optional "attested_device_actor"`

          default: attested_device_actor

        - `external_client_id: string`

        - `kid_hash: string`

        - `ip_address: optional string or null`

        - `user_agent: optional string or null`

    - `id: optional string`

      Unique identifier for the activity e.g. 'activity_abcd1234'

    - `created_at: optional string`

      When this activity occurred.

      format: date-time

    - `organization_id: optional string or null`

      Organization ID this activity is associated with

    - `organization_uuid: optional string or null`

      Organization UUID where the activity occurred. Null when the activity is not tied to an organization (for example, login and logout events or calls to the Compliance API).

  - `ExtraUsageCreditGranted object`

    A promotional usage credit grant was claimed.

    - `type: optional "extra_usage_credit_granted"`

      default: extra_usage_credit_granted

    - `actor: APIActor or UserActor or UnauthenticatedUserActor or 9 more`

      - `APIActor object`

        - `type: optional "api_actor"`

          default: api_actor

        - `api_key_id: string`

        - `ip_address: string`

        - `user_agent: string`

      - `UserActor object`

        - `type: optional "user_actor"`

          default: user_actor

        - `email_address: string`

          format: email

        - `ip_address: string`

        - `user_agent: string`

        - `user_id: string`

      - `UnauthenticatedUserActor object`

        - `type: optional "unauthenticated_user_actor"`

          default: unauthenticated_user_actor

        - `ip_address: string`

        - `user_agent: string`

        - `unauthenticated_email_address: optional string or null`

          format: email

      - `AnthropicActor object`

        - `type: optional "anthropic_actor"`

          default: anthropic_actor

        - `email_address: optional string or null`

          format: email

      - `SystemActor object`

        Automated background processing performed by Anthropic systems, acting
        without a user or customer credential.

        - `type: optional "system_actor"`

          default: system_actor

        - `service: optional string or null`

          Name of the automated process that performed the action, when known.

      - `AgentActor object`

        An agent acting under its own identity rather than a user's.

        - `type: optional "agent_actor"`

          default: agent_actor

        - `agent_id: string`

          The agent's ID, such as "cagt_01HX...".

      - `AdminAPIKeyActor object`

        - `type: optional "admin_api_key_actor"`

          default: admin_api_key_actor

        - `admin_api_key_id: string`

        - `ip_address: string`

        - `user_agent: string`

      - `ServiceAccountActor object`

        - `type: optional "service_account_actor"`

          default: service_account_actor

        - `ip_address: string`

        - `service_account_id: string`

        - `user_agent: string`

      - `ScimDirectorySyncActor object`

        - `type: optional "scim_directory_sync_actor"`

          default: scim_directory_sync_actor

        - `directory_id: string`

        - `workos_event_id: string`

        - `idp_connection_type: optional string or null`

      - `FederatedIdentityActor object`

        A federated external workload authenticated via a verified OIDC token.

        Carries the verified issuer, subject, and audience claims from the
        presented JWT.

        - `type: optional "federated_identity_actor"`

          default: federated_identity_actor

        - `issuer: string`

        - `subject: string`

        - `audience: optional array of string`

        - `ip_address: optional string or null`

        - `user_agent: optional string or null`

      - `FederatedActor object`

        An external identity asserted by a trusted provider — a cloud-provider
        gateway or a customer-registered federation issuer — acting without an
        Anthropic-provisioned account or service account.

        - `type: optional "federated_actor"`

          default: federated_actor

        - `provider: Aws or Azure or Gcp or Oidc`

          - `Aws object`

            Asserting party: the AWS account the organization is bound to.

            - `type: optional "aws"`

              default: aws

            - `account_id: string`

            - `signed_principal: string`

              The AWS-signed ARN of the IAM principal that requested the token.

          - `Azure object`

            Asserting party: the Azure subscription the organization is bound to.

            - `type: optional "azure"`

              default: azure

            - `subscription_id: string`

          - `Gcp object`

            Asserting party: the GCP project the organization is bound to.

            - `type: optional "gcp"`

              default: gcp

            - `project_number: string`

          - `Oidc object`

            Asserting party: a customer-registered OIDC federation issuer.

            - `type: optional "oidc"`

              default: oidc

            - `issuer: optional string or null`

              The federation issuer's URL. Null when the presented credential failed verification.

        - `ip_address: optional string or null`

        - `subject: optional string or null`

          The provider's verified identifier for the caller; its form depends on the provider.

        - `user_agent: optional string or null`

      - `AttestedDeviceActor object`

        An attested mobile device authenticated via Apple App Attest.

        - `type: optional "attested_device_actor"`

          default: attested_device_actor

        - `external_client_id: string`

        - `kid_hash: string`

        - `ip_address: optional string or null`

        - `user_agent: optional string or null`

    - `id: optional string`

      Unique identifier for the activity e.g. 'activity_abcd1234'

    - `created_at: optional string`

      When this activity occurred.

      format: date-time

    - `organization_id: optional string or null`

      Organization ID this activity is associated with

    - `organization_uuid: optional string or null`

      Organization UUID where the activity occurred. Null when the activity is not tied to an organization (for example, login and logout events or calls to the Compliance API).

  - `ExtraUsageSpendLimitCreated object`

    Usage credit spend limit was created.

    - `type: optional "extra_usage_spend_limit_created"`

      default: extra_usage_spend_limit_created

    - `actor: APIActor or UserActor or UnauthenticatedUserActor or 9 more`

      - `APIActor object`

        - `type: optional "api_actor"`

          default: api_actor

        - `api_key_id: string`

        - `ip_address: string`

        - `user_agent: string`

      - `UserActor object`

        - `type: optional "user_actor"`

          default: user_actor

        - `email_address: string`

          format: email

        - `ip_address: string`

        - `user_agent: string`

        - `user_id: string`

      - `UnauthenticatedUserActor object`

        - `type: optional "unauthenticated_user_actor"`

          default: unauthenticated_user_actor

        - `ip_address: string`

        - `user_agent: string`

        - `unauthenticated_email_address: optional string or null`

          format: email

      - `AnthropicActor object`

        - `type: optional "anthropic_actor"`

          default: anthropic_actor

        - `email_address: optional string or null`

          format: email

      - `SystemActor object`

        Automated background processing performed by Anthropic systems, acting
        without a user or customer credential.

        - `type: optional "system_actor"`

          default: system_actor

        - `service: optional string or null`

          Name of the automated process that performed the action, when known.

      - `AgentActor object`

        An agent acting under its own identity rather than a user's.

        - `type: optional "agent_actor"`

          default: agent_actor

        - `agent_id: string`

          The agent's ID, such as "cagt_01HX...".

      - `AdminAPIKeyActor object`

        - `type: optional "admin_api_key_actor"`

          default: admin_api_key_actor

        - `admin_api_key_id: string`

        - `ip_address: string`

        - `user_agent: string`

      - `ServiceAccountActor object`

        - `type: optional "service_account_actor"`

          default: service_account_actor

        - `ip_address: string`

        - `service_account_id: string`

        - `user_agent: string`

      - `ScimDirectorySyncActor object`

        - `type: optional "scim_directory_sync_actor"`

          default: scim_directory_sync_actor

        - `directory_id: string`

        - `workos_event_id: string`

        - `idp_connection_type: optional string or null`

      - `FederatedIdentityActor object`

        A federated external workload authenticated via a verified OIDC token.

        Carries the verified issuer, subject, and audience claims from the
        presented JWT.

        - `type: optional "federated_identity_actor"`

          default: federated_identity_actor

        - `issuer: string`

        - `subject: string`

        - `audience: optional array of string`

        - `ip_address: optional string or null`

        - `user_agent: optional string or null`

      - `FederatedActor object`

        An external identity asserted by a trusted provider — a cloud-provider
        gateway or a customer-registered federation issuer — acting without an
        Anthropic-provisioned account or service account.

        - `type: optional "federated_actor"`

          default: federated_actor

        - `provider: Aws or Azure or Gcp or Oidc`

          - `Aws object`

            Asserting party: the AWS account the organization is bound to.

            - `type: optional "aws"`

              default: aws

            - `account_id: string`

            - `signed_principal: string`

              The AWS-signed ARN of the IAM principal that requested the token.

          - `Azure object`

            Asserting party: the Azure subscription the organization is bound to.

            - `type: optional "azure"`

              default: azure

            - `subscription_id: string`

          - `Gcp object`

            Asserting party: the GCP project the organization is bound to.

            - `type: optional "gcp"`

              default: gcp

            - `project_number: string`

          - `Oidc object`

            Asserting party: a customer-registered OIDC federation issuer.

            - `type: optional "oidc"`

              default: oidc

            - `issuer: optional string or null`

              The federation issuer's URL. Null when the presented credential failed verification.

        - `ip_address: optional string or null`

        - `subject: optional string or null`

          The provider's verified identifier for the caller; its form depends on the provider.

        - `user_agent: optional string or null`

      - `AttestedDeviceActor object`

        An attested mobile device authenticated via Apple App Attest.

        - `type: optional "attested_device_actor"`

          default: attested_device_actor

        - `external_client_id: string`

        - `kid_hash: string`

        - `ip_address: optional string or null`

        - `user_agent: optional string or null`

    - `id: optional string`

      Unique identifier for the activity e.g. 'activity_abcd1234'

    - `amount: optional number or null`

      The monthly credit limit amount in minor units (e.g. cents).

    - `created_at: optional string`

      When this activity occurred.

      format: date-time

    - `is_enabled: optional boolean or null`

      Whether the spend limit is enabled.

    - `limit_type: optional string or null`

      The type of spend limit created (e.g. organization, seat_tier, member, service, group).

    - `organization_id: optional string or null`

      Organization ID this activity is associated with

    - `organization_uuid: optional string or null`

      Organization UUID where the activity occurred. Null when the activity is not tied to an organization (for example, login and logout events or calls to the Compliance API).

    - `spend_limit_id: optional string or null`

      Tagged ID of the spend limit.

    - `user_id: optional string or null`

      **Deprecated**

      Deprecated. Tagged ID of the admin who performed the action — not the target member. Use `spend_limit_id` to look up the target member.

  - `ExtraUsageSpendLimitDeleted object`

    Usage credit spend limit was deleted.

    - `type: optional "extra_usage_spend_limit_deleted"`

      default: extra_usage_spend_limit_deleted

    - `actor: APIActor or UserActor or UnauthenticatedUserActor or 9 more`

      - `APIActor object`

        - `type: optional "api_actor"`

          default: api_actor

        - `api_key_id: string`

        - `ip_address: string`

        - `user_agent: string`

      - `UserActor object`

        - `type: optional "user_actor"`

          default: user_actor

        - `email_address: string`

          format: email

        - `ip_address: string`

        - `user_agent: string`

        - `user_id: string`

      - `UnauthenticatedUserActor object`

        - `type: optional "unauthenticated_user_actor"`

          default: unauthenticated_user_actor

        - `ip_address: string`

        - `user_agent: string`

        - `unauthenticated_email_address: optional string or null`

          format: email

      - `AnthropicActor object`

        - `type: optional "anthropic_actor"`

          default: anthropic_actor

        - `email_address: optional string or null`

          format: email

      - `SystemActor object`

        Automated background processing performed by Anthropic systems, acting
        without a user or customer credential.

        - `type: optional "system_actor"`

          default: system_actor

        - `service: optional string or null`

          Name of the automated process that performed the action, when known.

      - `AgentActor object`

        An agent acting under its own identity rather than a user's.

        - `type: optional "agent_actor"`

          default: agent_actor

        - `agent_id: string`

          The agent's ID, such as "cagt_01HX...".

      - `AdminAPIKeyActor object`

        - `type: optional "admin_api_key_actor"`

          default: admin_api_key_actor

        - `admin_api_key_id: string`

        - `ip_address: string`

        - `user_agent: string`

      - `ServiceAccountActor object`

        - `type: optional "service_account_actor"`

          default: service_account_actor

        - `ip_address: string`

        - `service_account_id: string`

        - `user_agent: string`

      - `ScimDirectorySyncActor object`

        - `type: optional "scim_directory_sync_actor"`

          default: scim_directory_sync_actor

        - `directory_id: string`

        - `workos_event_id: string`

        - `idp_connection_type: optional string or null`

      - `FederatedIdentityActor object`

        A federated external workload authenticated via a verified OIDC token.

        Carries the verified issuer, subject, and audience claims from the
        presented JWT.

        - `type: optional "federated_identity_actor"`

          default: federated_identity_actor

        - `issuer: string`

        - `subject: string`

        - `audience: optional array of string`

        - `ip_address: optional string or null`

        - `user_agent: optional string or null`

      - `FederatedActor object`

        An external identity asserted by a trusted provider — a cloud-provider
        gateway or a customer-registered federation issuer — acting without an
        Anthropic-provisioned account or service account.

        - `type: optional "federated_actor"`

          default: federated_actor

        - `provider: Aws or Azure or Gcp or Oidc`

          - `Aws object`

            Asserting party: the AWS account the organization is bound to.

            - `type: optional "aws"`

              default: aws

            - `account_id: string`

            - `signed_principal: string`

              The AWS-signed ARN of the IAM principal that requested the token.

          - `Azure object`

            Asserting party: the Azure subscription the organization is bound to.

            - `type: optional "azure"`

              default: azure

            - `subscription_id: string`

          - `Gcp object`

            Asserting party: the GCP project the organization is bound to.

            - `type: optional "gcp"`

              default: gcp

            - `project_number: string`

          - `Oidc object`

            Asserting party: a customer-registered OIDC federation issuer.

            - `type: optional "oidc"`

              default: oidc

            - `issuer: optional string or null`

              The federation issuer's URL. Null when the presented credential failed verification.

        - `ip_address: optional string or null`

        - `subject: optional string or null`

          The provider's verified identifier for the caller; its form depends on the provider.

        - `user_agent: optional string or null`

      - `AttestedDeviceActor object`

        An attested mobile device authenticated via Apple App Attest.

        - `type: optional "attested_device_actor"`

          default: attested_device_actor

        - `external_client_id: string`

        - `kid_hash: string`

        - `ip_address: optional string or null`

        - `user_agent: optional string or null`

    - `id: optional string`

      Unique identifier for the activity e.g. 'activity_abcd1234'

    - `created_at: optional string`

      When this activity occurred.

      format: date-time

    - `organization_id: optional string or null`

      Organization ID this activity is associated with

    - `organization_uuid: optional string or null`

      Organization UUID where the activity occurred. Null when the activity is not tied to an organization (for example, login and logout events or calls to the Compliance API).

    - `spend_limit_id: optional string or null`

      Tagged ID of the spend limit.

    - `user_id: optional string or null`

      **Deprecated**

      Deprecated. Tagged ID of the admin who performed the action — not the target member. Use `spend_limit_id` to look up the target member.

  - `ExtraUsageSpendLimitIncreaseRequestApproved object`

    A usage credit spend limit increase request was approved.

    - `type: optional "extra_usage_spend_limit_increase_request_approved"`

      default: extra_usage_spend_limit_increase_request_approved

    - `actor: APIActor or UserActor or UnauthenticatedUserActor or 9 more`

      - `APIActor object`

        - `type: optional "api_actor"`

          default: api_actor

        - `api_key_id: string`

        - `ip_address: string`

        - `user_agent: string`

      - `UserActor object`

        - `type: optional "user_actor"`

          default: user_actor

        - `email_address: string`

          format: email

        - `ip_address: string`

        - `user_agent: string`

        - `user_id: string`

      - `UnauthenticatedUserActor object`

        - `type: optional "unauthenticated_user_actor"`

          default: unauthenticated_user_actor

        - `ip_address: string`

        - `user_agent: string`

        - `unauthenticated_email_address: optional string or null`

          format: email

      - `AnthropicActor object`

        - `type: optional "anthropic_actor"`

          default: anthropic_actor

        - `email_address: optional string or null`

          format: email

      - `SystemActor object`

        Automated background processing performed by Anthropic systems, acting
        without a user or customer credential.

        - `type: optional "system_actor"`

          default: system_actor

        - `service: optional string or null`

          Name of the automated process that performed the action, when known.

      - `AgentActor object`

        An agent acting under its own identity rather than a user's.

        - `type: optional "agent_actor"`

          default: agent_actor

        - `agent_id: string`

          The agent's ID, such as "cagt_01HX...".

      - `AdminAPIKeyActor object`

        - `type: optional "admin_api_key_actor"`

          default: admin_api_key_actor

        - `admin_api_key_id: string`

        - `ip_address: string`

        - `user_agent: string`

      - `ServiceAccountActor object`

        - `type: optional "service_account_actor"`

          default: service_account_actor

        - `ip_address: string`

        - `service_account_id: string`

        - `user_agent: string`

      - `ScimDirectorySyncActor object`

        - `type: optional "scim_directory_sync_actor"`

          default: scim_directory_sync_actor

        - `directory_id: string`

        - `workos_event_id: string`

        - `idp_connection_type: optional string or null`

      - `FederatedIdentityActor object`

        A federated external workload authenticated via a verified OIDC token.

        Carries the verified issuer, subject, and audience claims from the
        presented JWT.

        - `type: optional "federated_identity_actor"`

          default: federated_identity_actor

        - `issuer: string`

        - `subject: string`

        - `audience: optional array of string`

        - `ip_address: optional string or null`

        - `user_agent: optional string or null`

      - `FederatedActor object`

        An external identity asserted by a trusted provider — a cloud-provider
        gateway or a customer-registered federation issuer — acting without an
        Anthropic-provisioned account or service account.

        - `type: optional "federated_actor"`

          default: federated_actor

        - `provider: Aws or Azure or Gcp or Oidc`

          - `Aws object`

            Asserting party: the AWS account the organization is bound to.

            - `type: optional "aws"`

              default: aws

            - `account_id: string`

            - `signed_principal: string`

              The AWS-signed ARN of the IAM principal that requested the token.

          - `Azure object`

            Asserting party: the Azure subscription the organization is bound to.

            - `type: optional "azure"`

              default: azure

            - `subscription_id: string`

          - `Gcp object`

            Asserting party: the GCP project the organization is bound to.

            - `type: optional "gcp"`

              default: gcp

            - `project_number: string`

          - `Oidc object`

            Asserting party: a customer-registered OIDC federation issuer.

            - `type: optional "oidc"`

              default: oidc

            - `issuer: optional string or null`

              The federation issuer's URL. Null when the presented credential failed verification.

        - `ip_address: optional string or null`

        - `subject: optional string or null`

          The provider's verified identifier for the caller; its form depends on the provider.

        - `user_agent: optional string or null`

      - `AttestedDeviceActor object`

        An attested mobile device authenticated via Apple App Attest.

        - `type: optional "attested_device_actor"`

          default: attested_device_actor

        - `external_client_id: string`

        - `kid_hash: string`

        - `ip_address: optional string or null`

        - `user_agent: optional string or null`

    - `id: optional string`

      Unique identifier for the activity e.g. 'activity_abcd1234'

    - `amount: optional number or null`

      The approved spend limit amount in minor units (e.g. cents).

    - `created_at: optional string`

      When this activity occurred.

      format: date-time

    - `organization_id: optional string or null`

      Organization ID this activity is associated with

    - `organization_uuid: optional string or null`

      Organization UUID where the activity occurred. Null when the activity is not tied to an organization (for example, login and logout events or calls to the Compliance API).

    - `requester_user_id: optional string or null`

      Tagged ID of the member who requested the increase, e.g. "user_01HX...".

    - `spend_limit_id: optional string or null`

      Tagged ID of the member's spend limit that the approval created or updated.

    - `spend_limit_increase_request_id: optional string or null`

      Tagged ID of the spend limit increase request that was approved.

  - `ExtraUsageSpendLimitIncreaseRequestDenied object`

    A usage credit spend limit increase request was denied.

    - `type: optional "extra_usage_spend_limit_increase_request_denied"`

      default: extra_usage_spend_limit_increase_request_denied

    - `actor: APIActor or UserActor or UnauthenticatedUserActor or 9 more`

      - `APIActor object`

        - `type: optional "api_actor"`

          default: api_actor

        - `api_key_id: string`

        - `ip_address: string`

        - `user_agent: string`

      - `UserActor object`

        - `type: optional "user_actor"`

          default: user_actor

        - `email_address: string`

          format: email

        - `ip_address: string`

        - `user_agent: string`

        - `user_id: string`

      - `UnauthenticatedUserActor object`

        - `type: optional "unauthenticated_user_actor"`

          default: unauthenticated_user_actor

        - `ip_address: string`

        - `user_agent: string`

        - `unauthenticated_email_address: optional string or null`

          format: email

      - `AnthropicActor object`

        - `type: optional "anthropic_actor"`

          default: anthropic_actor

        - `email_address: optional string or null`

          format: email

      - `SystemActor object`

        Automated background processing performed by Anthropic systems, acting
        without a user or customer credential.

        - `type: optional "system_actor"`

          default: system_actor

        - `service: optional string or null`

          Name of the automated process that performed the action, when known.

      - `AgentActor object`

        An agent acting under its own identity rather than a user's.

        - `type: optional "agent_actor"`

          default: agent_actor

        - `agent_id: string`

          The agent's ID, such as "cagt_01HX...".

      - `AdminAPIKeyActor object`

        - `type: optional "admin_api_key_actor"`

          default: admin_api_key_actor

        - `admin_api_key_id: string`

        - `ip_address: string`

        - `user_agent: string`

      - `ServiceAccountActor object`

        - `type: optional "service_account_actor"`

          default: service_account_actor

        - `ip_address: string`

        - `service_account_id: string`

        - `user_agent: string`

      - `ScimDirectorySyncActor object`

        - `type: optional "scim_directory_sync_actor"`

          default: scim_directory_sync_actor

        - `directory_id: string`

        - `workos_event_id: string`

        - `idp_connection_type: optional string or null`

      - `FederatedIdentityActor object`

        A federated external workload authenticated via a verified OIDC token.

        Carries the verified issuer, subject, and audience claims from the
        presented JWT.

        - `type: optional "federated_identity_actor"`

          default: federated_identity_actor

        - `issuer: string`

        - `subject: string`

        - `audience: optional array of string`

        - `ip_address: optional string or null`

        - `user_agent: optional string or null`

      - `FederatedActor object`

        An external identity asserted by a trusted provider — a cloud-provider
        gateway or a customer-registered federation issuer — acting without an
        Anthropic-provisioned account or service account.

        - `type: optional "federated_actor"`

          default: federated_actor

        - `provider: Aws or Azure or Gcp or Oidc`

          - `Aws object`

            Asserting party: the AWS account the organization is bound to.

            - `type: optional "aws"`

              default: aws

            - `account_id: string`

            - `signed_principal: string`

              The AWS-signed ARN of the IAM principal that requested the token.

          - `Azure object`

            Asserting party: the Azure subscription the organization is bound to.

            - `type: optional "azure"`

              default: azure

            - `subscription_id: string`

          - `Gcp object`

            Asserting party: the GCP project the organization is bound to.

            - `type: optional "gcp"`

              default: gcp

            - `project_number: string`

          - `Oidc object`

            Asserting party: a customer-registered OIDC federation issuer.

            - `type: optional "oidc"`

              default: oidc

            - `issuer: optional string or null`

              The federation issuer's URL. Null when the presented credential failed verification.

        - `ip_address: optional string or null`

        - `subject: optional string or null`

          The provider's verified identifier for the caller; its form depends on the provider.

        - `user_agent: optional string or null`

      - `AttestedDeviceActor object`

        An attested mobile device authenticated via Apple App Attest.

        - `type: optional "attested_device_actor"`

          default: attested_device_actor

        - `external_client_id: string`

        - `kid_hash: string`

        - `ip_address: optional string or null`

        - `user_agent: optional string or null`

    - `id: optional string`

      Unique identifier for the activity e.g. 'activity_abcd1234'

    - `created_at: optional string`

      When this activity occurred.

      format: date-time

    - `organization_id: optional string or null`

      Organization ID this activity is associated with

    - `organization_uuid: optional string or null`

      Organization UUID where the activity occurred. Null when the activity is not tied to an organization (for example, login and logout events or calls to the Compliance API).

    - `requester_user_id: optional string or null`

      Tagged ID of the member who requested the increase, e.g. "user_01HX...".

    - `spend_limit_increase_request_id: optional string or null`

      Tagged ID of the spend limit increase request that was denied.

  - `ExtraUsageSpendLimitUpdated object`

    Usage credit spend limit was updated.

    - `type: optional "extra_usage_spend_limit_updated"`

      default: extra_usage_spend_limit_updated

    - `actor: APIActor or UserActor or UnauthenticatedUserActor or 9 more`

      - `APIActor object`

        - `type: optional "api_actor"`

          default: api_actor

        - `api_key_id: string`

        - `ip_address: string`

        - `user_agent: string`

      - `UserActor object`

        - `type: optional "user_actor"`

          default: user_actor

        - `email_address: string`

          format: email

        - `ip_address: string`

        - `user_agent: string`

        - `user_id: string`

      - `UnauthenticatedUserActor object`

        - `type: optional "unauthenticated_user_actor"`

          default: unauthenticated_user_actor

        - `ip_address: string`

        - `user_agent: string`

        - `unauthenticated_email_address: optional string or null`

          format: email

      - `AnthropicActor object`

        - `type: optional "anthropic_actor"`

          default: anthropic_actor

        - `email_address: optional string or null`

          format: email

      - `SystemActor object`

        Automated background processing performed by Anthropic systems, acting
        without a user or customer credential.

        - `type: optional "system_actor"`

          default: system_actor

        - `service: optional string or null`

          Name of the automated process that performed the action, when known.

      - `AgentActor object`

        An agent acting under its own identity rather than a user's.

        - `type: optional "agent_actor"`

          default: agent_actor

        - `agent_id: string`

          The agent's ID, such as "cagt_01HX...".

      - `AdminAPIKeyActor object`

        - `type: optional "admin_api_key_actor"`

          default: admin_api_key_actor

        - `admin_api_key_id: string`

        - `ip_address: string`

        - `user_agent: string`

      - `ServiceAccountActor object`

        - `type: optional "service_account_actor"`

          default: service_account_actor

        - `ip_address: string`

        - `service_account_id: string`

        - `user_agent: string`

      - `ScimDirectorySyncActor object`

        - `type: optional "scim_directory_sync_actor"`

          default: scim_directory_sync_actor

        - `directory_id: string`

        - `workos_event_id: string`

        - `idp_connection_type: optional string or null`

      - `FederatedIdentityActor object`

        A federated external workload authenticated via a verified OIDC token.

        Carries the verified issuer, subject, and audience claims from the
        presented JWT.

        - `type: optional "federated_identity_actor"`

          default: federated_identity_actor

        - `issuer: string`

        - `subject: string`

        - `audience: optional array of string`

        - `ip_address: optional string or null`

        - `user_agent: optional string or null`

      - `FederatedActor object`

        An external identity asserted by a trusted provider — a cloud-provider
        gateway or a customer-registered federation issuer — acting without an
        Anthropic-provisioned account or service account.

        - `type: optional "federated_actor"`

          default: federated_actor

        - `provider: Aws or Azure or Gcp or Oidc`

          - `Aws object`

            Asserting party: the AWS account the organization is bound to.

            - `type: optional "aws"`

              default: aws

            - `account_id: string`

            - `signed_principal: string`

              The AWS-signed ARN of the IAM principal that requested the token.

          - `Azure object`

            Asserting party: the Azure subscription the organization is bound to.

            - `type: optional "azure"`

              default: azure

            - `subscription_id: string`

          - `Gcp object`

            Asserting party: the GCP project the organization is bound to.

            - `type: optional "gcp"`

              default: gcp

            - `project_number: string`

          - `Oidc object`

            Asserting party: a customer-registered OIDC federation issuer.

            - `type: optional "oidc"`

              default: oidc

            - `issuer: optional string or null`

              The federation issuer's URL. Null when the presented credential failed verification.

        - `ip_address: optional string or null`

        - `subject: optional string or null`

          The provider's verified identifier for the caller; its form depends on the provider.

        - `user_agent: optional string or null`

      - `AttestedDeviceActor object`

        An attested mobile device authenticated via Apple App Attest.

        - `type: optional "attested_device_actor"`

          default: attested_device_actor

        - `external_client_id: string`

        - `kid_hash: string`

        - `ip_address: optional string or null`

        - `user_agent: optional string or null`

    - `id: optional string`

      Unique identifier for the activity e.g. 'activity_abcd1234'

    - `amount: optional number or null`

      The new monthly credit limit amount in minor units (e.g. cents).

    - `created_at: optional string`

      When this activity occurred.

      format: date-time

    - `is_enabled: optional boolean or null`

      Whether the spend limit is enabled.

    - `limit_type: optional string or null`

      The type of spend limit updated (e.g. organization, seat_tier, member, service, group).

    - `organization_id: optional string or null`

      Organization ID this activity is associated with

    - `organization_uuid: optional string or null`

      Organization UUID where the activity occurred. Null when the activity is not tied to an organization (for example, login and logout events or calls to the Compliance API).

    - `spend_limit_id: optional string or null`

      Tagged ID of the spend limit.

    - `user_id: optional string or null`

      **Deprecated**

      Deprecated. Tagged ID of the admin who performed the action — not the target member. Use `spend_limit_id` to look up the target member.

  - `ClaudeFileDeleted object`

    A file was deleted.

    - `type: optional "claude_file_deleted"`

      default: claude_file_deleted

    - `actor: APIActor or UserActor or UnauthenticatedUserActor or 9 more`

      - `APIActor object`

        - `type: optional "api_actor"`

          default: api_actor

        - `api_key_id: string`

        - `ip_address: string`

        - `user_agent: string`

      - `UserActor object`

        - `type: optional "user_actor"`

          default: user_actor

        - `email_address: string`

          format: email

        - `ip_address: string`

        - `user_agent: string`

        - `user_id: string`

      - `UnauthenticatedUserActor object`

        - `type: optional "unauthenticated_user_actor"`

          default: unauthenticated_user_actor

        - `ip_address: string`

        - `user_agent: string`

        - `unauthenticated_email_address: optional string or null`

          format: email

      - `AnthropicActor object`

        - `type: optional "anthropic_actor"`

          default: anthropic_actor

        - `email_address: optional string or null`

          format: email

      - `SystemActor object`

        Automated background processing performed by Anthropic systems, acting
        without a user or customer credential.

        - `type: optional "system_actor"`

          default: system_actor

        - `service: optional string or null`

          Name of the automated process that performed the action, when known.

      - `AgentActor object`

        An agent acting under its own identity rather than a user's.

        - `type: optional "agent_actor"`

          default: agent_actor

        - `agent_id: string`

          The agent's ID, such as "cagt_01HX...".

      - `AdminAPIKeyActor object`

        - `type: optional "admin_api_key_actor"`

          default: admin_api_key_actor

        - `admin_api_key_id: string`

        - `ip_address: string`

        - `user_agent: string`

      - `ServiceAccountActor object`

        - `type: optional "service_account_actor"`

          default: service_account_actor

        - `ip_address: string`

        - `service_account_id: string`

        - `user_agent: string`

      - `ScimDirectorySyncActor object`

        - `type: optional "scim_directory_sync_actor"`

          default: scim_directory_sync_actor

        - `directory_id: string`

        - `workos_event_id: string`

        - `idp_connection_type: optional string or null`

      - `FederatedIdentityActor object`

        A federated external workload authenticated via a verified OIDC token.

        Carries the verified issuer, subject, and audience claims from the
        presented JWT.

        - `type: optional "federated_identity_actor"`

          default: federated_identity_actor

        - `issuer: string`

        - `subject: string`

        - `audience: optional array of string`

        - `ip_address: optional string or null`

        - `user_agent: optional string or null`

      - `FederatedActor object`

        An external identity asserted by a trusted provider — a cloud-provider
        gateway or a customer-registered federation issuer — acting without an
        Anthropic-provisioned account or service account.

        - `type: optional "federated_actor"`

          default: federated_actor

        - `provider: Aws or Azure or Gcp or Oidc`

          - `Aws object`

            Asserting party: the AWS account the organization is bound to.

            - `type: optional "aws"`

              default: aws

            - `account_id: string`

            - `signed_principal: string`

              The AWS-signed ARN of the IAM principal that requested the token.

          - `Azure object`

            Asserting party: the Azure subscription the organization is bound to.

            - `type: optional "azure"`

              default: azure

            - `subscription_id: string`

          - `Gcp object`

            Asserting party: the GCP project the organization is bound to.

            - `type: optional "gcp"`

              default: gcp

            - `project_number: string`

          - `Oidc object`

            Asserting party: a customer-registered OIDC federation issuer.

            - `type: optional "oidc"`

              default: oidc

            - `issuer: optional string or null`

              The federation issuer's URL. Null when the presented credential failed verification.

        - `ip_address: optional string or null`

        - `subject: optional string or null`

          The provider's verified identifier for the caller; its form depends on the provider.

        - `user_agent: optional string or null`

      - `AttestedDeviceActor object`

        An attested mobile device authenticated via Apple App Attest.

        - `type: optional "attested_device_actor"`

          default: attested_device_actor

        - `external_client_id: string`

        - `kid_hash: string`

        - `ip_address: optional string or null`

        - `user_agent: optional string or null`

    - `claude_file_id: string`

      Tagged ID of the file that was deleted, e.g. "claude_file_01HX...".

    - `id: optional string`

      Unique identifier for the activity e.g. 'activity_abcd1234'

    - `created_at: optional string`

      When this activity occurred.

      format: date-time

    - `organization_id: optional string or null`

      Organization ID this activity is associated with

    - `organization_uuid: optional string or null`

      Organization UUID where the activity occurred. Null when the activity is not tied to an organization (for example, login and logout events or calls to the Compliance API).

    - `filename: optional string or null`

      **Deprecated**

      No longer populated. The name can't be looked up once the file is deleted.

  - `ClaudeFileUploaded object`

    A file was uploaded.

    - `type: optional "claude_file_uploaded"`

      default: claude_file_uploaded

    - `actor: APIActor or UserActor or UnauthenticatedUserActor or 9 more`

      - `APIActor object`

        - `type: optional "api_actor"`

          default: api_actor

        - `api_key_id: string`

        - `ip_address: string`

        - `user_agent: string`

      - `UserActor object`

        - `type: optional "user_actor"`

          default: user_actor

        - `email_address: string`

          format: email

        - `ip_address: string`

        - `user_agent: string`

        - `user_id: string`

      - `UnauthenticatedUserActor object`

        - `type: optional "unauthenticated_user_actor"`

          default: unauthenticated_user_actor

        - `ip_address: string`

        - `user_agent: string`

        - `unauthenticated_email_address: optional string or null`

          format: email

      - `AnthropicActor object`

        - `type: optional "anthropic_actor"`

          default: anthropic_actor

        - `email_address: optional string or null`

          format: email

      - `SystemActor object`

        Automated background processing performed by Anthropic systems, acting
        without a user or customer credential.

        - `type: optional "system_actor"`

          default: system_actor

        - `service: optional string or null`

          Name of the automated process that performed the action, when known.

      - `AgentActor object`

        An agent acting under its own identity rather than a user's.

        - `type: optional "agent_actor"`

          default: agent_actor

        - `agent_id: string`

          The agent's ID, such as "cagt_01HX...".

      - `AdminAPIKeyActor object`

        - `type: optional "admin_api_key_actor"`

          default: admin_api_key_actor

        - `admin_api_key_id: string`

        - `ip_address: string`

        - `user_agent: string`

      - `ServiceAccountActor object`

        - `type: optional "service_account_actor"`

          default: service_account_actor

        - `ip_address: string`

        - `service_account_id: string`

        - `user_agent: string`

      - `ScimDirectorySyncActor object`

        - `type: optional "scim_directory_sync_actor"`

          default: scim_directory_sync_actor

        - `directory_id: string`

        - `workos_event_id: string`

        - `idp_connection_type: optional string or null`

      - `FederatedIdentityActor object`

        A federated external workload authenticated via a verified OIDC token.

        Carries the verified issuer, subject, and audience claims from the
        presented JWT.

        - `type: optional "federated_identity_actor"`

          default: federated_identity_actor

        - `issuer: string`

        - `subject: string`

        - `audience: optional array of string`

        - `ip_address: optional string or null`

        - `user_agent: optional string or null`

      - `FederatedActor object`

        An external identity asserted by a trusted provider — a cloud-provider
        gateway or a customer-registered federation issuer — acting without an
        Anthropic-provisioned account or service account.

        - `type: optional "federated_actor"`

          default: federated_actor

        - `provider: Aws or Azure or Gcp or Oidc`

          - `Aws object`

            Asserting party: the AWS account the organization is bound to.

            - `type: optional "aws"`

              default: aws

            - `account_id: string`

            - `signed_principal: string`

              The AWS-signed ARN of the IAM principal that requested the token.

          - `Azure object`

            Asserting party: the Azure subscription the organization is bound to.

            - `type: optional "azure"`

              default: azure

            - `subscription_id: string`

          - `Gcp object`

            Asserting party: the GCP project the organization is bound to.

            - `type: optional "gcp"`

              default: gcp

            - `project_number: string`

          - `Oidc object`

            Asserting party: a customer-registered OIDC federation issuer.

            - `type: optional "oidc"`

              default: oidc

            - `issuer: optional string or null`

              The federation issuer's URL. Null when the presented credential failed verification.

        - `ip_address: optional string or null`

        - `subject: optional string or null`

          The provider's verified identifier for the caller; its form depends on the provider.

        - `user_agent: optional string or null`

      - `AttestedDeviceActor object`

        An attested mobile device authenticated via Apple App Attest.

        - `type: optional "attested_device_actor"`

          default: attested_device_actor

        - `external_client_id: string`

        - `kid_hash: string`

        - `ip_address: optional string or null`

        - `user_agent: optional string or null`

    - `claude_file_id: string`

      Tagged ID of the file that was uploaded, e.g. "claude_file_01HX...".

    - `id: optional string`

      Unique identifier for the activity e.g. 'activity_abcd1234'

    - `claude_chat_id: optional string or null`

      Chat ID if known at upload time (null for the upload-then-attach flow). To find which chats a file was later attached to, use `GET /v1/compliance/apps/chats/files/{claude_file_id}`.

    - `claude_project_id: optional string or null`

      Project ID if file was uploaded to a project

    - `created_at: optional string`

      When this activity occurred.

      format: date-time

    - `inference_hooks_not_checked_reason: optional "circuit_breaker_tripped" or "failed_open" or "unspecified" or null`

      Why this file was stored with no verdict from the Inference hooks endpoint. Absent when the file was checked. Absence does not prove that a check ran. The field is also absent in shadow mode, when the Inference hooks rollout percentage left the file out, where no check applies to this upload, and on records from before this field existed.

      - `"circuit_breaker_tripped"`

      - `"failed_open"`

      - `"unspecified"`

    - `organization_id: optional string or null`

      Organization ID this activity is associated with

    - `organization_uuid: optional string or null`

      Organization UUID where the activity occurred. Null when the activity is not tied to an organization (for example, login and logout events or calls to the Compliance API).

    - `purview_sensitivity_labels: optional Found or NotApplicable or Unreadable or NotChecked or null`

      The Microsoft Purview sensitivity labels that the file had when it was uploaded. Null or absent when no answer was recorded, for example because Anthropic had not enabled this field for the organization when the file was uploaded. An absent value does not show that the field was off. Only `found` with an empty `labels` means that the file had no label. `found` alone does not mean that the file had one, so a rule that looks for labeled files must test the entries of `labels` and not only `type`. Treat a `type` that you do not recognize as an answer that is not known. The values come from unsigned text inside the file, so they are a signal to alert on and not proof of how the file is classified. They are not encrypted with the organization's customer-managed key, if it has one.

      - `Found object`

        The file's labels were read. If `labels` is empty, every place where a file of this type can store a label was read, and the file has no label other than ones marked disabled or removed.

        - `type: optional "found"`

          default: found

        - `labels: optional array of object`

          The labels that the file applies, in no particular order: at most 16, and no two with the same `label_id` and `entra_tenant_id`. If there is at least one, others may exist, because part of the file could not be read, the file names more than 16, or an ID in it is not a GUID.

          - `label_id: string`

            ID of the label in Microsoft Purview, a lowercase GUID.

          - `entra_tenant_id: optional string or null`

            Directory (tenant) ID of the Microsoft Entra tenant that the label belongs to, a lowercase GUID. Null or absent when the file does not name exactly one tenant for the label, or names something that is not a GUID.

          - `has_protection: optional boolean or null`

            Whether the file says that the label encrypts it. Null or absent when the file does not say.

          - `label_name: optional string or null`

            The name that the file gives the label, at most 256 characters. Returned only in file metadata and on the files of chat messages, not in the Activity Feed. It can differ from the label's display name in Microsoft Purview, so use `label_id` to look that up. Null or absent when no name was recorded, for example because the file stores no usable name or was uploaded before Anthropic began recording names.

          - `set_at: optional string or null`

            When the file says the label was applied, in UTC and whole seconds. Null or absent when it gives no time that can be read.

            format: date-time

      - `NotApplicable object`

        Labels are not read from files of this type, whether or not such a file could hold one.

        - `type: optional "not_applicable"`

          default: not_applicable

      - `Unreadable object`

        No label could be read because of the file itself, for example because it is damaged or in an older Office format such as .doc.

        - `type: optional "unreadable"`

          default: unreadable

      - `NotChecked object`

        The read was not made or not completed for a reason that has nothing to do with the file's content, such as a timeout.

        - `type: optional "not_checked"`

          default: not_checked

    - `filename: optional string or null`

      **Deprecated**

      No longer populated: the feed carries the object id; resolve the name via the Compliance API.

  - `GheConfigurationCreated object`

    Admin created a GHE configuration.

    - `type: optional "ghe_configuration_created"`

      default: ghe_configuration_created

    - `actor: APIActor or UserActor or UnauthenticatedUserActor or 9 more`

      - `APIActor object`

        - `type: optional "api_actor"`

          default: api_actor

        - `api_key_id: string`

        - `ip_address: string`

        - `user_agent: string`

      - `UserActor object`

        - `type: optional "user_actor"`

          default: user_actor

        - `email_address: string`

          format: email

        - `ip_address: string`

        - `user_agent: string`

        - `user_id: string`

      - `UnauthenticatedUserActor object`

        - `type: optional "unauthenticated_user_actor"`

          default: unauthenticated_user_actor

        - `ip_address: string`

        - `user_agent: string`

        - `unauthenticated_email_address: optional string or null`

          format: email

      - `AnthropicActor object`

        - `type: optional "anthropic_actor"`

          default: anthropic_actor

        - `email_address: optional string or null`

          format: email

      - `SystemActor object`

        Automated background processing performed by Anthropic systems, acting
        without a user or customer credential.

        - `type: optional "system_actor"`

          default: system_actor

        - `service: optional string or null`

          Name of the automated process that performed the action, when known.

      - `AgentActor object`

        An agent acting under its own identity rather than a user's.

        - `type: optional "agent_actor"`

          default: agent_actor

        - `agent_id: string`

          The agent's ID, such as "cagt_01HX...".

      - `AdminAPIKeyActor object`

        - `type: optional "admin_api_key_actor"`

          default: admin_api_key_actor

        - `admin_api_key_id: string`

        - `ip_address: string`

        - `user_agent: string`

      - `ServiceAccountActor object`

        - `type: optional "service_account_actor"`

          default: service_account_actor

        - `ip_address: string`

        - `service_account_id: string`

        - `user_agent: string`

      - `ScimDirectorySyncActor object`

        - `type: optional "scim_directory_sync_actor"`

          default: scim_directory_sync_actor

        - `directory_id: string`

        - `workos_event_id: string`

        - `idp_connection_type: optional string or null`

      - `FederatedIdentityActor object`

        A federated external workload authenticated via a verified OIDC token.

        Carries the verified issuer, subject, and audience claims from the
        presented JWT.

        - `type: optional "federated_identity_actor"`

          default: federated_identity_actor

        - `issuer: string`

        - `subject: string`

        - `audience: optional array of string`

        - `ip_address: optional string or null`

        - `user_agent: optional string or null`

      - `FederatedActor object`

        An external identity asserted by a trusted provider — a cloud-provider
        gateway or a customer-registered federation issuer — acting without an
        Anthropic-provisioned account or service account.

        - `type: optional "federated_actor"`

          default: federated_actor

        - `provider: Aws or Azure or Gcp or Oidc`

          - `Aws object`

            Asserting party: the AWS account the organization is bound to.

            - `type: optional "aws"`

              default: aws

            - `account_id: string`

            - `signed_principal: string`

              The AWS-signed ARN of the IAM principal that requested the token.

          - `Azure object`

            Asserting party: the Azure subscription the organization is bound to.

            - `type: optional "azure"`

              default: azure

            - `subscription_id: string`

          - `Gcp object`

            Asserting party: the GCP project the organization is bound to.

            - `type: optional "gcp"`

              default: gcp

            - `project_number: string`

          - `Oidc object`

            Asserting party: a customer-registered OIDC federation issuer.

            - `type: optional "oidc"`

              default: oidc

            - `issuer: optional string or null`

              The federation issuer's URL. Null when the presented credential failed verification.

        - `ip_address: optional string or null`

        - `subject: optional string or null`

          The provider's verified identifier for the caller; its form depends on the provider.

        - `user_agent: optional string or null`

      - `AttestedDeviceActor object`

        An attested mobile device authenticated via Apple App Attest.

        - `type: optional "attested_device_actor"`

          default: attested_device_actor

        - `external_client_id: string`

        - `kid_hash: string`

        - `ip_address: optional string or null`

        - `user_agent: optional string or null`

    - `ghe_configuration_id: string`

      ID of the GHE configuration

    - `id: optional string`

      Unique identifier for the activity e.g. 'activity_abcd1234'

    - `created_at: optional string`

      When this activity occurred.

      format: date-time

    - `display_name: optional string or null`

      Display name given to the configuration

    - `hostname: optional string or null`

      Hostname of the GitHub Enterprise instance

    - `organization_id: optional string or null`

      Organization ID this activity is associated with

    - `organization_uuid: optional string or null`

      Organization UUID where the activity occurred. Null when the activity is not tied to an organization (for example, login and logout events or calls to the Compliance API).

    - `port: optional number or null`

      Custom port, if not the HTTPS default

  - `GheConfigurationDeleted object`

    Admin deleted a GHE configuration.

    - `type: optional "ghe_configuration_deleted"`

      default: ghe_configuration_deleted

    - `actor: APIActor or UserActor or UnauthenticatedUserActor or 9 more`

      - `APIActor object`

        - `type: optional "api_actor"`

          default: api_actor

        - `api_key_id: string`

        - `ip_address: string`

        - `user_agent: string`

      - `UserActor object`

        - `type: optional "user_actor"`

          default: user_actor

        - `email_address: string`

          format: email

        - `ip_address: string`

        - `user_agent: string`

        - `user_id: string`

      - `UnauthenticatedUserActor object`

        - `type: optional "unauthenticated_user_actor"`

          default: unauthenticated_user_actor

        - `ip_address: string`

        - `user_agent: string`

        - `unauthenticated_email_address: optional string or null`

          format: email

      - `AnthropicActor object`

        - `type: optional "anthropic_actor"`

          default: anthropic_actor

        - `email_address: optional string or null`

          format: email

      - `SystemActor object`

        Automated background processing performed by Anthropic systems, acting
        without a user or customer credential.

        - `type: optional "system_actor"`

          default: system_actor

        - `service: optional string or null`

          Name of the automated process that performed the action, when known.

      - `AgentActor object`

        An agent acting under its own identity rather than a user's.

        - `type: optional "agent_actor"`

          default: agent_actor

        - `agent_id: string`

          The agent's ID, such as "cagt_01HX...".

      - `AdminAPIKeyActor object`

        - `type: optional "admin_api_key_actor"`

          default: admin_api_key_actor

        - `admin_api_key_id: string`

        - `ip_address: string`

        - `user_agent: string`

      - `ServiceAccountActor object`

        - `type: optional "service_account_actor"`

          default: service_account_actor

        - `ip_address: string`

        - `service_account_id: string`

        - `user_agent: string`

      - `ScimDirectorySyncActor object`

        - `type: optional "scim_directory_sync_actor"`

          default: scim_directory_sync_actor

        - `directory_id: string`

        - `workos_event_id: string`

        - `idp_connection_type: optional string or null`

      - `FederatedIdentityActor object`

        A federated external workload authenticated via a verified OIDC token.

        Carries the verified issuer, subject, and audience claims from the
        presented JWT.

        - `type: optional "federated_identity_actor"`

          default: federated_identity_actor

        - `issuer: string`

        - `subject: string`

        - `audience: optional array of string`

        - `ip_address: optional string or null`

        - `user_agent: optional string or null`

      - `FederatedActor object`

        An external identity asserted by a trusted provider — a cloud-provider
        gateway or a customer-registered federation issuer — acting without an
        Anthropic-provisioned account or service account.

        - `type: optional "federated_actor"`

          default: federated_actor

        - `provider: Aws or Azure or Gcp or Oidc`

          - `Aws object`

            Asserting party: the AWS account the organization is bound to.

            - `type: optional "aws"`

              default: aws

            - `account_id: string`

            - `signed_principal: string`

              The AWS-signed ARN of the IAM principal that requested the token.

          - `Azure object`

            Asserting party: the Azure subscription the organization is bound to.

            - `type: optional "azure"`

              default: azure

            - `subscription_id: string`

          - `Gcp object`

            Asserting party: the GCP project the organization is bound to.

            - `type: optional "gcp"`

              default: gcp

            - `project_number: string`

          - `Oidc object`

            Asserting party: a customer-registered OIDC federation issuer.

            - `type: optional "oidc"`

              default: oidc

            - `issuer: optional string or null`

              The federation issuer's URL. Null when the presented credential failed verification.

        - `ip_address: optional string or null`

        - `subject: optional string or null`

          The provider's verified identifier for the caller; its form depends on the provider.

        - `user_agent: optional string or null`

      - `AttestedDeviceActor object`

        An attested mobile device authenticated via Apple App Attest.

        - `type: optional "attested_device_actor"`

          default: attested_device_actor

        - `external_client_id: string`

        - `kid_hash: string`

        - `ip_address: optional string or null`

        - `user_agent: optional string or null`

    - `ghe_configuration_id: string`

      ID of the GHE configuration

    - `id: optional string`

      Unique identifier for the activity e.g. 'activity_abcd1234'

    - `created_at: optional string`

      When this activity occurred.

      format: date-time

    - `display_name: optional string or null`

      Display name the configuration had when deleted

    - `hostname: optional string or null`

      Hostname of the GitHub Enterprise instance

    - `organization_id: optional string or null`

      Organization ID this activity is associated with

    - `organization_uuid: optional string or null`

      Organization UUID where the activity occurred. Null when the activity is not tied to an organization (for example, login and logout events or calls to the Compliance API).

    - `port: optional number or null`

      Custom port, if not the HTTPS default

  - `GheConfigurationUpdated object`

    Admin updated a GHE configuration. Previous/new field pairs are recorded only for settings that changed in the update; secret credentials are never recorded, only whether they were replaced.

    - `type: optional "ghe_configuration_updated"`

      default: ghe_configuration_updated

    - `actor: APIActor or UserActor or UnauthenticatedUserActor or 9 more`

      - `APIActor object`

        - `type: optional "api_actor"`

          default: api_actor

        - `api_key_id: string`

        - `ip_address: string`

        - `user_agent: string`

      - `UserActor object`

        - `type: optional "user_actor"`

          default: user_actor

        - `email_address: string`

          format: email

        - `ip_address: string`

        - `user_agent: string`

        - `user_id: string`

      - `UnauthenticatedUserActor object`

        - `type: optional "unauthenticated_user_actor"`

          default: unauthenticated_user_actor

        - `ip_address: string`

        - `user_agent: string`

        - `unauthenticated_email_address: optional string or null`

          format: email

      - `AnthropicActor object`

        - `type: optional "anthropic_actor"`

          default: anthropic_actor

        - `email_address: optional string or null`

          format: email

      - `SystemActor object`

        Automated background processing performed by Anthropic systems, acting
        without a user or customer credential.

        - `type: optional "system_actor"`

          default: system_actor

        - `service: optional string or null`

          Name of the automated process that performed the action, when known.

      - `AgentActor object`

        An agent acting under its own identity rather than a user's.

        - `type: optional "agent_actor"`

          default: agent_actor

        - `agent_id: string`

          The agent's ID, such as "cagt_01HX...".

      - `AdminAPIKeyActor object`

        - `type: optional "admin_api_key_actor"`

          default: admin_api_key_actor

        - `admin_api_key_id: string`

        - `ip_address: string`

        - `user_agent: string`

      - `ServiceAccountActor object`

        - `type: optional "service_account_actor"`

          default: service_account_actor

        - `ip_address: string`

        - `service_account_id: string`

        - `user_agent: string`

      - `ScimDirectorySyncActor object`

        - `type: optional "scim_directory_sync_actor"`

          default: scim_directory_sync_actor

        - `directory_id: string`

        - `workos_event_id: string`

        - `idp_connection_type: optional string or null`

      - `FederatedIdentityActor object`

        A federated external workload authenticated via a verified OIDC token.

        Carries the verified issuer, subject, and audience claims from the
        presented JWT.

        - `type: optional "federated_identity_actor"`

          default: federated_identity_actor

        - `issuer: string`

        - `subject: string`

        - `audience: optional array of string`

        - `ip_address: optional string or null`

        - `user_agent: optional string or null`

      - `FederatedActor object`

        An external identity asserted by a trusted provider — a cloud-provider
        gateway or a customer-registered federation issuer — acting without an
        Anthropic-provisioned account or service account.

        - `type: optional "federated_actor"`

          default: federated_actor

        - `provider: Aws or Azure or Gcp or Oidc`

          - `Aws object`

            Asserting party: the AWS account the organization is bound to.

            - `type: optional "aws"`

              default: aws

            - `account_id: string`

            - `signed_principal: string`

              The AWS-signed ARN of the IAM principal that requested the token.

          - `Azure object`

            Asserting party: the Azure subscription the organization is bound to.

            - `type: optional "azure"`

              default: azure

            - `subscription_id: string`

          - `Gcp object`

            Asserting party: the GCP project the organization is bound to.

            - `type: optional "gcp"`

              default: gcp

            - `project_number: string`

          - `Oidc object`

            Asserting party: a customer-registered OIDC federation issuer.

            - `type: optional "oidc"`

              default: oidc

            - `issuer: optional string or null`

              The federation issuer's URL. Null when the presented credential failed verification.

        - `ip_address: optional string or null`

        - `subject: optional string or null`

          The provider's verified identifier for the caller; its form depends on the provider.

        - `user_agent: optional string or null`

      - `AttestedDeviceActor object`

        An attested mobile device authenticated via Apple App Attest.

        - `type: optional "attested_device_actor"`

          default: attested_device_actor

        - `external_client_id: string`

        - `kid_hash: string`

        - `ip_address: optional string or null`

        - `user_agent: optional string or null`

    - `ghe_configuration_id: string`

      ID of the GHE configuration

    - `id: optional string`

      Unique identifier for the activity e.g. 'activity_abcd1234'

    - `created_at: optional string`

      When this activity occurred.

      format: date-time

    - `custom_ca_certificate_updated: optional boolean or null`

      Whether the custom CA certificate was replaced in this update

    - `display_name: optional string or null`

      New display name, when it changed

    - `github_app_client_id: optional string or null`

      New GitHub App client ID, when it changed

    - `github_app_client_secret_updated: optional boolean or null`

      Whether the GitHub App client secret was replaced in this update

    - `github_app_id: optional number or null`

      New GitHub App ID, when it changed

    - `github_app_private_key_updated: optional boolean or null`

      Whether the GitHub App private key was replaced in this update

    - `hostname: optional string or null`

      Hostname of the GitHub Enterprise instance (immutable; included for context)

    - `is_active: optional boolean or null`

      New active state, when it changed

    - `organization_id: optional string or null`

      Organization ID this activity is associated with

    - `organization_uuid: optional string or null`

      Organization UUID where the activity occurred. Null when the activity is not tied to an organization (for example, login and logout events or calls to the Compliance API).

    - `port: optional number or null`

      New port, when it changed

    - `previous_display_name: optional string or null`

      Display name before the change, when it changed

    - `previous_github_app_client_id: optional string or null`

      GitHub App client ID before the change, when it changed

    - `previous_github_app_id: optional number or null`

      GitHub App ID before the change, when it changed

    - `previous_is_active: optional boolean or null`

      Active state before the change, when it changed

    - `previous_port: optional number or null`

      Port before the change, when it changed

    - `read_replica_hostnames_updated: optional boolean or null`

      Whether the read replica hostnames were replaced in this update

    - `webhook_secret_updated: optional boolean or null`

      Whether the webhook secret was replaced in this update

  - `GheUserConnected object`

    User connected to a GHE instance.

    - `type: optional "ghe_user_connected"`

      default: ghe_user_connected

    - `actor: APIActor or UserActor or UnauthenticatedUserActor or 9 more`

      - `APIActor object`

        - `type: optional "api_actor"`

          default: api_actor

        - `api_key_id: string`

        - `ip_address: string`

        - `user_agent: string`

      - `UserActor object`

        - `type: optional "user_actor"`

          default: user_actor

        - `email_address: string`

          format: email

        - `ip_address: string`

        - `user_agent: string`

        - `user_id: string`

      - `UnauthenticatedUserActor object`

        - `type: optional "unauthenticated_user_actor"`

          default: unauthenticated_user_actor

        - `ip_address: string`

        - `user_agent: string`

        - `unauthenticated_email_address: optional string or null`

          format: email

      - `AnthropicActor object`

        - `type: optional "anthropic_actor"`

          default: anthropic_actor

        - `email_address: optional string or null`

          format: email

      - `SystemActor object`

        Automated background processing performed by Anthropic systems, acting
        without a user or customer credential.

        - `type: optional "system_actor"`

          default: system_actor

        - `service: optional string or null`

          Name of the automated process that performed the action, when known.

      - `AgentActor object`

        An agent acting under its own identity rather than a user's.

        - `type: optional "agent_actor"`

          default: agent_actor

        - `agent_id: string`

          The agent's ID, such as "cagt_01HX...".

      - `AdminAPIKeyActor object`

        - `type: optional "admin_api_key_actor"`

          default: admin_api_key_actor

        - `admin_api_key_id: string`

        - `ip_address: string`

        - `user_agent: string`

      - `ServiceAccountActor object`

        - `type: optional "service_account_actor"`

          default: service_account_actor

        - `ip_address: string`

        - `service_account_id: string`

        - `user_agent: string`

      - `ScimDirectorySyncActor object`

        - `type: optional "scim_directory_sync_actor"`

          default: scim_directory_sync_actor

        - `directory_id: string`

        - `workos_event_id: string`

        - `idp_connection_type: optional string or null`

      - `FederatedIdentityActor object`

        A federated external workload authenticated via a verified OIDC token.

        Carries the verified issuer, subject, and audience claims from the
        presented JWT.

        - `type: optional "federated_identity_actor"`

          default: federated_identity_actor

        - `issuer: string`

        - `subject: string`

        - `audience: optional array of string`

        - `ip_address: optional string or null`

        - `user_agent: optional string or null`

      - `FederatedActor object`

        An external identity asserted by a trusted provider — a cloud-provider
        gateway or a customer-registered federation issuer — acting without an
        Anthropic-provisioned account or service account.

        - `type: optional "federated_actor"`

          default: federated_actor

        - `provider: Aws or Azure or Gcp or Oidc`

          - `Aws object`

            Asserting party: the AWS account the organization is bound to.

            - `type: optional "aws"`

              default: aws

            - `account_id: string`

            - `signed_principal: string`

              The AWS-signed ARN of the IAM principal that requested the token.

          - `Azure object`

            Asserting party: the Azure subscription the organization is bound to.

            - `type: optional "azure"`

              default: azure

            - `subscription_id: string`

          - `Gcp object`

            Asserting party: the GCP project the organization is bound to.

            - `type: optional "gcp"`

              default: gcp

            - `project_number: string`

          - `Oidc object`

            Asserting party: a customer-registered OIDC federation issuer.

            - `type: optional "oidc"`

              default: oidc

            - `issuer: optional string or null`

              The federation issuer's URL. Null when the presented credential failed verification.

        - `ip_address: optional string or null`

        - `subject: optional string or null`

          The provider's verified identifier for the caller; its form depends on the provider.

        - `user_agent: optional string or null`

      - `AttestedDeviceActor object`

        An attested mobile device authenticated via Apple App Attest.

        - `type: optional "attested_device_actor"`

          default: attested_device_actor

        - `external_client_id: string`

        - `kid_hash: string`

        - `ip_address: optional string or null`

        - `user_agent: optional string or null`

    - `id: optional string`

      Unique identifier for the activity e.g. 'activity_abcd1234'

    - `created_at: optional string`

      When this activity occurred.

      format: date-time

    - `ghe_configuration_id: optional string or null`

      ID of the GHE configuration

    - `organization_id: optional string or null`

      Organization ID this activity is associated with

    - `organization_uuid: optional string or null`

      Organization UUID where the activity occurred. Null when the activity is not tied to an organization (for example, login and logout events or calls to the Compliance API).

  - `GheUserDisconnected object`

    User disconnected from a GHE instance.

    - `type: optional "ghe_user_disconnected"`

      default: ghe_user_disconnected

    - `actor: APIActor or UserActor or UnauthenticatedUserActor or 9 more`

      - `APIActor object`

        - `type: optional "api_actor"`

          default: api_actor

        - `api_key_id: string`

        - `ip_address: string`

        - `user_agent: string`

      - `UserActor object`

        - `type: optional "user_actor"`

          default: user_actor

        - `email_address: string`

          format: email

        - `ip_address: string`

        - `user_agent: string`

        - `user_id: string`

      - `UnauthenticatedUserActor object`

        - `type: optional "unauthenticated_user_actor"`

          default: unauthenticated_user_actor

        - `ip_address: string`

        - `user_agent: string`

        - `unauthenticated_email_address: optional string or null`

          format: email

      - `AnthropicActor object`

        - `type: optional "anthropic_actor"`

          default: anthropic_actor

        - `email_address: optional string or null`

          format: email

      - `SystemActor object`

        Automated background processing performed by Anthropic systems, acting
        without a user or customer credential.

        - `type: optional "system_actor"`

          default: system_actor

        - `service: optional string or null`

          Name of the automated process that performed the action, when known.

      - `AgentActor object`

        An agent acting under its own identity rather than a user's.

        - `type: optional "agent_actor"`

          default: agent_actor

        - `agent_id: string`

          The agent's ID, such as "cagt_01HX...".

      - `AdminAPIKeyActor object`

        - `type: optional "admin_api_key_actor"`

          default: admin_api_key_actor

        - `admin_api_key_id: string`

        - `ip_address: string`

        - `user_agent: string`

      - `ServiceAccountActor object`

        - `type: optional "service_account_actor"`

          default: service_account_actor

        - `ip_address: string`

        - `service_account_id: string`

        - `user_agent: string`

      - `ScimDirectorySyncActor object`

        - `type: optional "scim_directory_sync_actor"`

          default: scim_directory_sync_actor

        - `directory_id: string`

        - `workos_event_id: string`

        - `idp_connection_type: optional string or null`

      - `FederatedIdentityActor object`

        A federated external workload authenticated via a verified OIDC token.

        Carries the verified issuer, subject, and audience claims from the
        presented JWT.

        - `type: optional "federated_identity_actor"`

          default: federated_identity_actor

        - `issuer: string`

        - `subject: string`

        - `audience: optional array of string`

        - `ip_address: optional string or null`

        - `user_agent: optional string or null`

      - `FederatedActor object`

        An external identity asserted by a trusted provider — a cloud-provider
        gateway or a customer-registered federation issuer — acting without an
        Anthropic-provisioned account or service account.

        - `type: optional "federated_actor"`

          default: federated_actor

        - `provider: Aws or Azure or Gcp or Oidc`

          - `Aws object`

            Asserting party: the AWS account the organization is bound to.

            - `type: optional "aws"`

              default: aws

            - `account_id: string`

            - `signed_principal: string`

              The AWS-signed ARN of the IAM principal that requested the token.

          - `Azure object`

            Asserting party: the Azure subscription the organization is bound to.

            - `type: optional "azure"`

              default: azure

            - `subscription_id: string`

          - `Gcp object`

            Asserting party: the GCP project the organization is bound to.

            - `type: optional "gcp"`

              default: gcp

            - `project_number: string`

          - `Oidc object`

            Asserting party: a customer-registered OIDC federation issuer.

            - `type: optional "oidc"`

              default: oidc

            - `issuer: optional string or null`

              The federation issuer's URL. Null when the presented credential failed verification.

        - `ip_address: optional string or null`

        - `subject: optional string or null`

          The provider's verified identifier for the caller; its form depends on the provider.

        - `user_agent: optional string or null`

      - `AttestedDeviceActor object`

        An attested mobile device authenticated via Apple App Attest.

        - `type: optional "attested_device_actor"`

          default: attested_device_actor

        - `external_client_id: string`

        - `kid_hash: string`

        - `ip_address: optional string or null`

        - `user_agent: optional string or null`

    - `id: optional string`

      Unique identifier for the activity e.g. 'activity_abcd1234'

    - `created_at: optional string`

      When this activity occurred.

      format: date-time

    - `ghe_configuration_id: optional string or null`

      ID of the GHE configuration

    - `organization_id: optional string or null`

      Organization ID this activity is associated with

    - `organization_uuid: optional string or null`

      Organization UUID where the activity occurred. Null when the activity is not tied to an organization (for example, login and logout events or calls to the Compliance API).

  - `GheWebhookSignatureInvalid object`

    Webhook signature validation failed.

    - `type: optional "ghe_webhook_signature_invalid"`

      default: ghe_webhook_signature_invalid

    - `actor: APIActor or UserActor or UnauthenticatedUserActor or 9 more`

      - `APIActor object`

        - `type: optional "api_actor"`

          default: api_actor

        - `api_key_id: string`

        - `ip_address: string`

        - `user_agent: string`

      - `UserActor object`

        - `type: optional "user_actor"`

          default: user_actor

        - `email_address: string`

          format: email

        - `ip_address: string`

        - `user_agent: string`

        - `user_id: string`

      - `UnauthenticatedUserActor object`

        - `type: optional "unauthenticated_user_actor"`

          default: unauthenticated_user_actor

        - `ip_address: string`

        - `user_agent: string`

        - `unauthenticated_email_address: optional string or null`

          format: email

      - `AnthropicActor object`

        - `type: optional "anthropic_actor"`

          default: anthropic_actor

        - `email_address: optional string or null`

          format: email

      - `SystemActor object`

        Automated background processing performed by Anthropic systems, acting
        without a user or customer credential.

        - `type: optional "system_actor"`

          default: system_actor

        - `service: optional string or null`

          Name of the automated process that performed the action, when known.

      - `AgentActor object`

        An agent acting under its own identity rather than a user's.

        - `type: optional "agent_actor"`

          default: agent_actor

        - `agent_id: string`

          The agent's ID, such as "cagt_01HX...".

      - `AdminAPIKeyActor object`

        - `type: optional "admin_api_key_actor"`

          default: admin_api_key_actor

        - `admin_api_key_id: string`

        - `ip_address: string`

        - `user_agent: string`

      - `ServiceAccountActor object`

        - `type: optional "service_account_actor"`

          default: service_account_actor

        - `ip_address: string`

        - `service_account_id: string`

        - `user_agent: string`

      - `ScimDirectorySyncActor object`

        - `type: optional "scim_directory_sync_actor"`

          default: scim_directory_sync_actor

        - `directory_id: string`

        - `workos_event_id: string`

        - `idp_connection_type: optional string or null`

      - `FederatedIdentityActor object`

        A federated external workload authenticated via a verified OIDC token.

        Carries the verified issuer, subject, and audience claims from the
        presented JWT.

        - `type: optional "federated_identity_actor"`

          default: federated_identity_actor

        - `issuer: string`

        - `subject: string`

        - `audience: optional array of string`

        - `ip_address: optional string or null`

        - `user_agent: optional string or null`

      - `FederatedActor object`

        An external identity asserted by a trusted provider — a cloud-provider
        gateway or a customer-registered federation issuer — acting without an
        Anthropic-provisioned account or service account.

        - `type: optional "federated_actor"`

          default: federated_actor

        - `provider: Aws or Azure or Gcp or Oidc`

          - `Aws object`

            Asserting party: the AWS account the organization is bound to.

            - `type: optional "aws"`

              default: aws

            - `account_id: string`

            - `signed_principal: string`

              The AWS-signed ARN of the IAM principal that requested the token.

          - `Azure object`

            Asserting party: the Azure subscription the organization is bound to.

            - `type: optional "azure"`

              default: azure

            - `subscription_id: string`

          - `Gcp object`

            Asserting party: the GCP project the organization is bound to.

            - `type: optional "gcp"`

              default: gcp

            - `project_number: string`

          - `Oidc object`

            Asserting party: a customer-registered OIDC federation issuer.

            - `type: optional "oidc"`

              default: oidc

            - `issuer: optional string or null`

              The federation issuer's URL. Null when the presented credential failed verification.

        - `ip_address: optional string or null`

        - `subject: optional string or null`

          The provider's verified identifier for the caller; its form depends on the provider.

        - `user_agent: optional string or null`

      - `AttestedDeviceActor object`

        An attested mobile device authenticated via Apple App Attest.

        - `type: optional "attested_device_actor"`

          default: attested_device_actor

        - `external_client_id: string`

        - `kid_hash: string`

        - `ip_address: optional string or null`

        - `user_agent: optional string or null`

    - `ghe_configuration_id: string`

      ID of the GHE configuration

    - `id: optional string`

      Unique identifier for the activity e.g. 'activity_abcd1234'

    - `created_at: optional string`

      When this activity occurred.

      format: date-time

    - `organization_id: optional string or null`

      Organization ID this activity is associated with

    - `organization_uuid: optional string or null`

      Organization UUID where the activity occurred. Null when the activity is not tied to an organization (for example, login and logout events or calls to the Compliance API).

  - `ClaudeGitHubIntegrationCreated object`

    A GitHub integration was enabled for the organization.

    - `type: optional "claude_github_integration_created"`

      default: claude_github_integration_created

    - `actor: APIActor or UserActor or UnauthenticatedUserActor or 9 more`

      - `APIActor object`

        - `type: optional "api_actor"`

          default: api_actor

        - `api_key_id: string`

        - `ip_address: string`

        - `user_agent: string`

      - `UserActor object`

        - `type: optional "user_actor"`

          default: user_actor

        - `email_address: string`

          format: email

        - `ip_address: string`

        - `user_agent: string`

        - `user_id: string`

      - `UnauthenticatedUserActor object`

        - `type: optional "unauthenticated_user_actor"`

          default: unauthenticated_user_actor

        - `ip_address: string`

        - `user_agent: string`

        - `unauthenticated_email_address: optional string or null`

          format: email

      - `AnthropicActor object`

        - `type: optional "anthropic_actor"`

          default: anthropic_actor

        - `email_address: optional string or null`

          format: email

      - `SystemActor object`

        Automated background processing performed by Anthropic systems, acting
        without a user or customer credential.

        - `type: optional "system_actor"`

          default: system_actor

        - `service: optional string or null`

          Name of the automated process that performed the action, when known.

      - `AgentActor object`

        An agent acting under its own identity rather than a user's.

        - `type: optional "agent_actor"`

          default: agent_actor

        - `agent_id: string`

          The agent's ID, such as "cagt_01HX...".

      - `AdminAPIKeyActor object`

        - `type: optional "admin_api_key_actor"`

          default: admin_api_key_actor

        - `admin_api_key_id: string`

        - `ip_address: string`

        - `user_agent: string`

      - `ServiceAccountActor object`

        - `type: optional "service_account_actor"`

          default: service_account_actor

        - `ip_address: string`

        - `service_account_id: string`

        - `user_agent: string`

      - `ScimDirectorySyncActor object`

        - `type: optional "scim_directory_sync_actor"`

          default: scim_directory_sync_actor

        - `directory_id: string`

        - `workos_event_id: string`

        - `idp_connection_type: optional string or null`

      - `FederatedIdentityActor object`

        A federated external workload authenticated via a verified OIDC token.

        Carries the verified issuer, subject, and audience claims from the
        presented JWT.

        - `type: optional "federated_identity_actor"`

          default: federated_identity_actor

        - `issuer: string`

        - `subject: string`

        - `audience: optional array of string`

        - `ip_address: optional string or null`

        - `user_agent: optional string or null`

      - `FederatedActor object`

        An external identity asserted by a trusted provider — a cloud-provider
        gateway or a customer-registered federation issuer — acting without an
        Anthropic-provisioned account or service account.

        - `type: optional "federated_actor"`

          default: federated_actor

        - `provider: Aws or Azure or Gcp or Oidc`

          - `Aws object`

            Asserting party: the AWS account the organization is bound to.

            - `type: optional "aws"`

              default: aws

            - `account_id: string`

            - `signed_principal: string`

              The AWS-signed ARN of the IAM principal that requested the token.

          - `Azure object`

            Asserting party: the Azure subscription the organization is bound to.

            - `type: optional "azure"`

              default: azure

            - `subscription_id: string`

          - `Gcp object`

            Asserting party: the GCP project the organization is bound to.

            - `type: optional "gcp"`

              default: gcp

            - `project_number: string`

          - `Oidc object`

            Asserting party: a customer-registered OIDC federation issuer.

            - `type: optional "oidc"`

              default: oidc

            - `issuer: optional string or null`

              The federation issuer's URL. Null when the presented credential failed verification.

        - `ip_address: optional string or null`

        - `subject: optional string or null`

          The provider's verified identifier for the caller; its form depends on the provider.

        - `user_agent: optional string or null`

      - `AttestedDeviceActor object`

        An attested mobile device authenticated via Apple App Attest.

        - `type: optional "attested_device_actor"`

          default: attested_device_actor

        - `external_client_id: string`

        - `kid_hash: string`

        - `ip_address: optional string or null`

        - `user_agent: optional string or null`

    - `integration_id: string`

      Tagged ID of the GitHub integration, e.g. "claude_sync_source_01HX...".

    - `id: optional string`

      Unique identifier for the activity e.g. 'activity_abcd1234'

    - `attestations: optional array of object`

      Legal attestations given with this change, such as "safe_for_phi"; empty when the request carried none.

      - `type: string`

        Attestation type, such as "safe_for_phi" (acceptance of the HIPAA notice shown for the change).

      - `content_hash: string`

        Digest of the legal text that was accepted, identifying its version, as the actor's client reported it (not verified against a known document).

    - `created_at: optional string`

      When this activity occurred.

      format: date-time

    - `enabled: optional boolean or null`

      Whether the integration is enabled after this change.

    - `organization_id: optional string or null`

      Organization ID this activity is associated with

    - `organization_name: optional string or null`

      Name of the GitHub organization the integration is connected to, when known.

    - `organization_uuid: optional string or null`

      Organization UUID where the activity occurred. Null when the activity is not tied to an organization (for example, login and logout events or calls to the Compliance API).

    - `previous_enabled: optional boolean or null`

      Whether the integration was enabled before this change; null when the integration had never been configured.

    - `repository_name: optional string or null`

      Name of the GitHub repository the integration is connected to, when known.

  - `ClaudeGitHubIntegrationDeleted object`

    A GitHub integration was disabled for the organization.

    - `type: optional "claude_github_integration_deleted"`

      default: claude_github_integration_deleted

    - `actor: APIActor or UserActor or UnauthenticatedUserActor or 9 more`

      - `APIActor object`

        - `type: optional "api_actor"`

          default: api_actor

        - `api_key_id: string`

        - `ip_address: string`

        - `user_agent: string`

      - `UserActor object`

        - `type: optional "user_actor"`

          default: user_actor

        - `email_address: string`

          format: email

        - `ip_address: string`

        - `user_agent: string`

        - `user_id: string`

      - `UnauthenticatedUserActor object`

        - `type: optional "unauthenticated_user_actor"`

          default: unauthenticated_user_actor

        - `ip_address: string`

        - `user_agent: string`

        - `unauthenticated_email_address: optional string or null`

          format: email

      - `AnthropicActor object`

        - `type: optional "anthropic_actor"`

          default: anthropic_actor

        - `email_address: optional string or null`

          format: email

      - `SystemActor object`

        Automated background processing performed by Anthropic systems, acting
        without a user or customer credential.

        - `type: optional "system_actor"`

          default: system_actor

        - `service: optional string or null`

          Name of the automated process that performed the action, when known.

      - `AgentActor object`

        An agent acting under its own identity rather than a user's.

        - `type: optional "agent_actor"`

          default: agent_actor

        - `agent_id: string`

          The agent's ID, such as "cagt_01HX...".

      - `AdminAPIKeyActor object`

        - `type: optional "admin_api_key_actor"`

          default: admin_api_key_actor

        - `admin_api_key_id: string`

        - `ip_address: string`

        - `user_agent: string`

      - `ServiceAccountActor object`

        - `type: optional "service_account_actor"`

          default: service_account_actor

        - `ip_address: string`

        - `service_account_id: string`

        - `user_agent: string`

      - `ScimDirectorySyncActor object`

        - `type: optional "scim_directory_sync_actor"`

          default: scim_directory_sync_actor

        - `directory_id: string`

        - `workos_event_id: string`

        - `idp_connection_type: optional string or null`

      - `FederatedIdentityActor object`

        A federated external workload authenticated via a verified OIDC token.

        Carries the verified issuer, subject, and audience claims from the
        presented JWT.

        - `type: optional "federated_identity_actor"`

          default: federated_identity_actor

        - `issuer: string`

        - `subject: string`

        - `audience: optional array of string`

        - `ip_address: optional string or null`

        - `user_agent: optional string or null`

      - `FederatedActor object`

        An external identity asserted by a trusted provider — a cloud-provider
        gateway or a customer-registered federation issuer — acting without an
        Anthropic-provisioned account or service account.

        - `type: optional "federated_actor"`

          default: federated_actor

        - `provider: Aws or Azure or Gcp or Oidc`

          - `Aws object`

            Asserting party: the AWS account the organization is bound to.

            - `type: optional "aws"`

              default: aws

            - `account_id: string`

            - `signed_principal: string`

              The AWS-signed ARN of the IAM principal that requested the token.

          - `Azure object`

            Asserting party: the Azure subscription the organization is bound to.

            - `type: optional "azure"`

              default: azure

            - `subscription_id: string`

          - `Gcp object`

            Asserting party: the GCP project the organization is bound to.

            - `type: optional "gcp"`

              default: gcp

            - `project_number: string`

          - `Oidc object`

            Asserting party: a customer-registered OIDC federation issuer.

            - `type: optional "oidc"`

              default: oidc

            - `issuer: optional string or null`

              The federation issuer's URL. Null when the presented credential failed verification.

        - `ip_address: optional string or null`

        - `subject: optional string or null`

          The provider's verified identifier for the caller; its form depends on the provider.

        - `user_agent: optional string or null`

      - `AttestedDeviceActor object`

        An attested mobile device authenticated via Apple App Attest.

        - `type: optional "attested_device_actor"`

          default: attested_device_actor

        - `external_client_id: string`

        - `kid_hash: string`

        - `ip_address: optional string or null`

        - `user_agent: optional string or null`

    - `integration_id: string`

      Tagged ID of the GitHub integration, e.g. "claude_sync_source_01HX...".

    - `id: optional string`

      Unique identifier for the activity e.g. 'activity_abcd1234'

    - `created_at: optional string`

      When this activity occurred.

      format: date-time

    - `enabled: optional boolean or null`

      Whether the integration is enabled after this change.

    - `organization_id: optional string or null`

      Organization ID this activity is associated with

    - `organization_name: optional string or null`

      Name of the GitHub organization the integration was connected to, when known.

    - `organization_uuid: optional string or null`

      Organization UUID where the activity occurred. Null when the activity is not tied to an organization (for example, login and logout events or calls to the Compliance API).

    - `previous_enabled: optional boolean or null`

      Whether the integration was enabled before this change; null when the integration had never been configured.

    - `repository_name: optional string or null`

      Name of the GitHub repository the integration was connected to, when known.

  - `ClaudeGitHubIntegrationUpdated object`

    A GitHub integration's configuration was updated.

    - `type: optional "claude_github_integration_updated"`

      default: claude_github_integration_updated

    - `actor: APIActor or UserActor or UnauthenticatedUserActor or 9 more`

      - `APIActor object`

        - `type: optional "api_actor"`

          default: api_actor

        - `api_key_id: string`

        - `ip_address: string`

        - `user_agent: string`

      - `UserActor object`

        - `type: optional "user_actor"`

          default: user_actor

        - `email_address: string`

          format: email

        - `ip_address: string`

        - `user_agent: string`

        - `user_id: string`

      - `UnauthenticatedUserActor object`

        - `type: optional "unauthenticated_user_actor"`

          default: unauthenticated_user_actor

        - `ip_address: string`

        - `user_agent: string`

        - `unauthenticated_email_address: optional string or null`

          format: email

      - `AnthropicActor object`

        - `type: optional "anthropic_actor"`

          default: anthropic_actor

        - `email_address: optional string or null`

          format: email

      - `SystemActor object`

        Automated background processing performed by Anthropic systems, acting
        without a user or customer credential.

        - `type: optional "system_actor"`

          default: system_actor

        - `service: optional string or null`

          Name of the automated process that performed the action, when known.

      - `AgentActor object`

        An agent acting under its own identity rather than a user's.

        - `type: optional "agent_actor"`

          default: agent_actor

        - `agent_id: string`

          The agent's ID, such as "cagt_01HX...".

      - `AdminAPIKeyActor object`

        - `type: optional "admin_api_key_actor"`

          default: admin_api_key_actor

        - `admin_api_key_id: string`

        - `ip_address: string`

        - `user_agent: string`

      - `ServiceAccountActor object`

        - `type: optional "service_account_actor"`

          default: service_account_actor

        - `ip_address: string`

        - `service_account_id: string`

        - `user_agent: string`

      - `ScimDirectorySyncActor object`

        - `type: optional "scim_directory_sync_actor"`

          default: scim_directory_sync_actor

        - `directory_id: string`

        - `workos_event_id: string`

        - `idp_connection_type: optional string or null`

      - `FederatedIdentityActor object`

        A federated external workload authenticated via a verified OIDC token.

        Carries the verified issuer, subject, and audience claims from the
        presented JWT.

        - `type: optional "federated_identity_actor"`

          default: federated_identity_actor

        - `issuer: string`

        - `subject: string`

        - `audience: optional array of string`

        - `ip_address: optional string or null`

        - `user_agent: optional string or null`

      - `FederatedActor object`

        An external identity asserted by a trusted provider — a cloud-provider
        gateway or a customer-registered federation issuer — acting without an
        Anthropic-provisioned account or service account.

        - `type: optional "federated_actor"`

          default: federated_actor

        - `provider: Aws or Azure or Gcp or Oidc`

          - `Aws object`

            Asserting party: the AWS account the organization is bound to.

            - `type: optional "aws"`

              default: aws

            - `account_id: string`

            - `signed_principal: string`

              The AWS-signed ARN of the IAM principal that requested the token.

          - `Azure object`

            Asserting party: the Azure subscription the organization is bound to.

            - `type: optional "azure"`

              default: azure

            - `subscription_id: string`

          - `Gcp object`

            Asserting party: the GCP project the organization is bound to.

            - `type: optional "gcp"`

              default: gcp

            - `project_number: string`

          - `Oidc object`

            Asserting party: a customer-registered OIDC federation issuer.

            - `type: optional "oidc"`

              default: oidc

            - `issuer: optional string or null`

              The federation issuer's URL. Null when the presented credential failed verification.

        - `ip_address: optional string or null`

        - `subject: optional string or null`

          The provider's verified identifier for the caller; its form depends on the provider.

        - `user_agent: optional string or null`

      - `AttestedDeviceActor object`

        An attested mobile device authenticated via Apple App Attest.

        - `type: optional "attested_device_actor"`

          default: attested_device_actor

        - `external_client_id: string`

        - `kid_hash: string`

        - `ip_address: optional string or null`

        - `user_agent: optional string or null`

    - `integration_id: string`

      Tagged ID of the GitHub integration, e.g. "claude_sync_source_01HX...".

    - `id: optional string`

      Unique identifier for the activity e.g. 'activity_abcd1234'

    - `created_at: optional string`

      When this activity occurred.

      format: date-time

    - `organization_id: optional string or null`

      Organization ID this activity is associated with

    - `organization_name: optional string or null`

      Name of the GitHub organization the integration is connected to, when known.

    - `organization_uuid: optional string or null`

      Organization UUID where the activity occurred. Null when the activity is not tied to an organization (for example, login and logout events or calls to the Compliance API).

    - `repository_name: optional string or null`

      Name of the GitHub repository the integration is connected to, when known.

  - `GitHubAppInstallationLinked object`

    An installation of the Claude GitHub App or the Claude Approvals GitHub App (a GitHub organization or user account where the App is installed) was linked to the organization, letting the organization's Claude Code features act on that GitHub account's repositories through it.

    - `type: optional "github_app_installation_linked"`

      default: github_app_installation_linked

    - `actor: APIActor or UserActor or UnauthenticatedUserActor or 9 more`

      - `APIActor object`

        - `type: optional "api_actor"`

          default: api_actor

        - `api_key_id: string`

        - `ip_address: string`

        - `user_agent: string`

      - `UserActor object`

        - `type: optional "user_actor"`

          default: user_actor

        - `email_address: string`

          format: email

        - `ip_address: string`

        - `user_agent: string`

        - `user_id: string`

      - `UnauthenticatedUserActor object`

        - `type: optional "unauthenticated_user_actor"`

          default: unauthenticated_user_actor

        - `ip_address: string`

        - `user_agent: string`

        - `unauthenticated_email_address: optional string or null`

          format: email

      - `AnthropicActor object`

        - `type: optional "anthropic_actor"`

          default: anthropic_actor

        - `email_address: optional string or null`

          format: email

      - `SystemActor object`

        Automated background processing performed by Anthropic systems, acting
        without a user or customer credential.

        - `type: optional "system_actor"`

          default: system_actor

        - `service: optional string or null`

          Name of the automated process that performed the action, when known.

      - `AgentActor object`

        An agent acting under its own identity rather than a user's.

        - `type: optional "agent_actor"`

          default: agent_actor

        - `agent_id: string`

          The agent's ID, such as "cagt_01HX...".

      - `AdminAPIKeyActor object`

        - `type: optional "admin_api_key_actor"`

          default: admin_api_key_actor

        - `admin_api_key_id: string`

        - `ip_address: string`

        - `user_agent: string`

      - `ServiceAccountActor object`

        - `type: optional "service_account_actor"`

          default: service_account_actor

        - `ip_address: string`

        - `service_account_id: string`

        - `user_agent: string`

      - `ScimDirectorySyncActor object`

        - `type: optional "scim_directory_sync_actor"`

          default: scim_directory_sync_actor

        - `directory_id: string`

        - `workos_event_id: string`

        - `idp_connection_type: optional string or null`

      - `FederatedIdentityActor object`

        A federated external workload authenticated via a verified OIDC token.

        Carries the verified issuer, subject, and audience claims from the
        presented JWT.

        - `type: optional "federated_identity_actor"`

          default: federated_identity_actor

        - `issuer: string`

        - `subject: string`

        - `audience: optional array of string`

        - `ip_address: optional string or null`

        - `user_agent: optional string or null`

      - `FederatedActor object`

        An external identity asserted by a trusted provider — a cloud-provider
        gateway or a customer-registered federation issuer — acting without an
        Anthropic-provisioned account or service account.

        - `type: optional "federated_actor"`

          default: federated_actor

        - `provider: Aws or Azure or Gcp or Oidc`

          - `Aws object`

            Asserting party: the AWS account the organization is bound to.

            - `type: optional "aws"`

              default: aws

            - `account_id: string`

            - `signed_principal: string`

              The AWS-signed ARN of the IAM principal that requested the token.

          - `Azure object`

            Asserting party: the Azure subscription the organization is bound to.

            - `type: optional "azure"`

              default: azure

            - `subscription_id: string`

          - `Gcp object`

            Asserting party: the GCP project the organization is bound to.

            - `type: optional "gcp"`

              default: gcp

            - `project_number: string`

          - `Oidc object`

            Asserting party: a customer-registered OIDC federation issuer.

            - `type: optional "oidc"`

              default: oidc

            - `issuer: optional string or null`

              The federation issuer's URL. Null when the presented credential failed verification.

        - `ip_address: optional string or null`

        - `subject: optional string or null`

          The provider's verified identifier for the caller; its form depends on the provider.

        - `user_agent: optional string or null`

      - `AttestedDeviceActor object`

        An attested mobile device authenticated via Apple App Attest.

        - `type: optional "attested_device_actor"`

          default: attested_device_actor

        - `external_client_id: string`

        - `kid_hash: string`

        - `ip_address: optional string or null`

        - `user_agent: optional string or null`

    - `github_installation_id: number`

      Numeric GitHub ID of the installation that was linked

    - `id: optional string`

      Unique identifier for the activity e.g. 'activity_abcd1234'

    - `created_at: optional string`

      When this activity occurred.

      format: date-time

    - `github_account_login: optional string or null`

      Login of the GitHub organization or user account the App is installed on

    - `github_account_type: optional string or null`

      Whether that GitHub account is an organization or a user account, as reported by GitHub ("Organization" or "User")

    - `github_app: optional "claude_approvals" or "unspecified" or null`

      Which GitHub App the installation belongs to. Set only for the Claude Approvals GitHub App (`claude_approvals`); when absent, the installation belongs to the Claude GitHub App.

      - `"claude_approvals"`

      - `"unspecified"`

    - `organization_id: optional string or null`

      Organization ID this activity is associated with

    - `organization_uuid: optional string or null`

      Organization UUID where the activity occurred. Null when the activity is not tied to an organization (for example, login and logout events or calls to the Compliance API).

  - `GitHubAppInstallationUnlinked object`

    An installation of the Claude GitHub App or the Claude Approvals GitHub App was unlinked from the organization, so the organization's Claude Code features can no longer act on that GitHub account's repositories through it.

    - `type: optional "github_app_installation_unlinked"`

      default: github_app_installation_unlinked

    - `actor: APIActor or UserActor or UnauthenticatedUserActor or 9 more`

      - `APIActor object`

        - `type: optional "api_actor"`

          default: api_actor

        - `api_key_id: string`

        - `ip_address: string`

        - `user_agent: string`

      - `UserActor object`

        - `type: optional "user_actor"`

          default: user_actor

        - `email_address: string`

          format: email

        - `ip_address: string`

        - `user_agent: string`

        - `user_id: string`

      - `UnauthenticatedUserActor object`

        - `type: optional "unauthenticated_user_actor"`

          default: unauthenticated_user_actor

        - `ip_address: string`

        - `user_agent: string`

        - `unauthenticated_email_address: optional string or null`

          format: email

      - `AnthropicActor object`

        - `type: optional "anthropic_actor"`

          default: anthropic_actor

        - `email_address: optional string or null`

          format: email

      - `SystemActor object`

        Automated background processing performed by Anthropic systems, acting
        without a user or customer credential.

        - `type: optional "system_actor"`

          default: system_actor

        - `service: optional string or null`

          Name of the automated process that performed the action, when known.

      - `AgentActor object`

        An agent acting under its own identity rather than a user's.

        - `type: optional "agent_actor"`

          default: agent_actor

        - `agent_id: string`

          The agent's ID, such as "cagt_01HX...".

      - `AdminAPIKeyActor object`

        - `type: optional "admin_api_key_actor"`

          default: admin_api_key_actor

        - `admin_api_key_id: string`

        - `ip_address: string`

        - `user_agent: string`

      - `ServiceAccountActor object`

        - `type: optional "service_account_actor"`

          default: service_account_actor

        - `ip_address: string`

        - `service_account_id: string`

        - `user_agent: string`

      - `ScimDirectorySyncActor object`

        - `type: optional "scim_directory_sync_actor"`

          default: scim_directory_sync_actor

        - `directory_id: string`

        - `workos_event_id: string`

        - `idp_connection_type: optional string or null`

      - `FederatedIdentityActor object`

        A federated external workload authenticated via a verified OIDC token.

        Carries the verified issuer, subject, and audience claims from the
        presented JWT.

        - `type: optional "federated_identity_actor"`

          default: federated_identity_actor

        - `issuer: string`

        - `subject: string`

        - `audience: optional array of string`

        - `ip_address: optional string or null`

        - `user_agent: optional string or null`

      - `FederatedActor object`

        An external identity asserted by a trusted provider — a cloud-provider
        gateway or a customer-registered federation issuer — acting without an
        Anthropic-provisioned account or service account.

        - `type: optional "federated_actor"`

          default: federated_actor

        - `provider: Aws or Azure or Gcp or Oidc`

          - `Aws object`

            Asserting party: the AWS account the organization is bound to.

            - `type: optional "aws"`

              default: aws

            - `account_id: string`

            - `signed_principal: string`

              The AWS-signed ARN of the IAM principal that requested the token.

          - `Azure object`

            Asserting party: the Azure subscription the organization is bound to.

            - `type: optional "azure"`

              default: azure

            - `subscription_id: string`

          - `Gcp object`

            Asserting party: the GCP project the organization is bound to.

            - `type: optional "gcp"`

              default: gcp

            - `project_number: string`

          - `Oidc object`

            Asserting party: a customer-registered OIDC federation issuer.

            - `type: optional "oidc"`

              default: oidc

            - `issuer: optional string or null`

              The federation issuer's URL. Null when the presented credential failed verification.

        - `ip_address: optional string or null`

        - `subject: optional string or null`

          The provider's verified identifier for the caller; its form depends on the provider.

        - `user_agent: optional string or null`

      - `AttestedDeviceActor object`

        An attested mobile device authenticated via Apple App Attest.

        - `type: optional "attested_device_actor"`

          default: attested_device_actor

        - `external_client_id: string`

        - `kid_hash: string`

        - `ip_address: optional string or null`

        - `user_agent: optional string or null`

    - `github_installation_id: number`

      Numeric GitHub ID of the installation that was unlinked

    - `id: optional string`

      Unique identifier for the activity e.g. 'activity_abcd1234'

    - `created_at: optional string`

      When this activity occurred.

      format: date-time

    - `github_account_login: optional string or null`

      Login of the GitHub organization or user account the App is installed on

    - `github_account_type: optional string or null`

      Whether that GitHub account is an organization or a user account, as reported by GitHub ("Organization" or "User")

    - `github_app: optional "claude_approvals" or "unspecified" or null`

      Which GitHub App the installation belongs to. Set only for the Claude Approvals GitHub App (`claude_approvals`); when absent, the installation belongs to the Claude GitHub App.

      - `"claude_approvals"`

      - `"unspecified"`

    - `organization_id: optional string or null`

      Organization ID this activity is associated with

    - `organization_uuid: optional string or null`

      Organization UUID where the activity occurred. Null when the activity is not tied to an organization (for example, login and logout events or calls to the Compliance API).

  - `GitHubAppLinkAllowlistUpdated object`

    The organization's allowlist of GitHub accounts for the Claude GitHub App was turned on or off, or the accounts on it were changed.

    - `type: optional "github_app_link_allowlist_updated"`

      default: github_app_link_allowlist_updated

    - `actor: APIActor or UserActor or UnauthenticatedUserActor or 9 more`

      - `APIActor object`

        - `type: optional "api_actor"`

          default: api_actor

        - `api_key_id: string`

        - `ip_address: string`

        - `user_agent: string`

      - `UserActor object`

        - `type: optional "user_actor"`

          default: user_actor

        - `email_address: string`

          format: email

        - `ip_address: string`

        - `user_agent: string`

        - `user_id: string`

      - `UnauthenticatedUserActor object`

        - `type: optional "unauthenticated_user_actor"`

          default: unauthenticated_user_actor

        - `ip_address: string`

        - `user_agent: string`

        - `unauthenticated_email_address: optional string or null`

          format: email

      - `AnthropicActor object`

        - `type: optional "anthropic_actor"`

          default: anthropic_actor

        - `email_address: optional string or null`

          format: email

      - `SystemActor object`

        Automated background processing performed by Anthropic systems, acting
        without a user or customer credential.

        - `type: optional "system_actor"`

          default: system_actor

        - `service: optional string or null`

          Name of the automated process that performed the action, when known.

      - `AgentActor object`

        An agent acting under its own identity rather than a user's.

        - `type: optional "agent_actor"`

          default: agent_actor

        - `agent_id: string`

          The agent's ID, such as "cagt_01HX...".

      - `AdminAPIKeyActor object`

        - `type: optional "admin_api_key_actor"`

          default: admin_api_key_actor

        - `admin_api_key_id: string`

        - `ip_address: string`

        - `user_agent: string`

      - `ServiceAccountActor object`

        - `type: optional "service_account_actor"`

          default: service_account_actor

        - `ip_address: string`

        - `service_account_id: string`

        - `user_agent: string`

      - `ScimDirectorySyncActor object`

        - `type: optional "scim_directory_sync_actor"`

          default: scim_directory_sync_actor

        - `directory_id: string`

        - `workos_event_id: string`

        - `idp_connection_type: optional string or null`

      - `FederatedIdentityActor object`

        A federated external workload authenticated via a verified OIDC token.

        Carries the verified issuer, subject, and audience claims from the
        presented JWT.

        - `type: optional "federated_identity_actor"`

          default: federated_identity_actor

        - `issuer: string`

        - `subject: string`

        - `audience: optional array of string`

        - `ip_address: optional string or null`

        - `user_agent: optional string or null`

      - `FederatedActor object`

        An external identity asserted by a trusted provider — a cloud-provider
        gateway or a customer-registered federation issuer — acting without an
        Anthropic-provisioned account or service account.

        - `type: optional "federated_actor"`

          default: federated_actor

        - `provider: Aws or Azure or Gcp or Oidc`

          - `Aws object`

            Asserting party: the AWS account the organization is bound to.

            - `type: optional "aws"`

              default: aws

            - `account_id: string`

            - `signed_principal: string`

              The AWS-signed ARN of the IAM principal that requested the token.

          - `Azure object`

            Asserting party: the Azure subscription the organization is bound to.

            - `type: optional "azure"`

              default: azure

            - `subscription_id: string`

          - `Gcp object`

            Asserting party: the GCP project the organization is bound to.

            - `type: optional "gcp"`

              default: gcp

            - `project_number: string`

          - `Oidc object`

            Asserting party: a customer-registered OIDC federation issuer.

            - `type: optional "oidc"`

              default: oidc

            - `issuer: optional string or null`

              The federation issuer's URL. Null when the presented credential failed verification.

        - `ip_address: optional string or null`

        - `subject: optional string or null`

          The provider's verified identifier for the caller; its form depends on the provider.

        - `user_agent: optional string or null`

      - `AttestedDeviceActor object`

        An attested mobile device authenticated via Apple App Attest.

        - `type: optional "attested_device_actor"`

          default: attested_device_actor

        - `external_client_id: string`

        - `kid_hash: string`

        - `ip_address: optional string or null`

        - `user_agent: optional string or null`

    - `enabled: boolean`

      Whether the allowlist is on after the update.

    - `id: optional string`

      Unique identifier for the activity e.g. 'activity_abcd1234'

    - `created_at: optional string`

      When this activity occurred.

      format: date-time

    - `github_account_ids_added: optional array of number`

      Numeric GitHub IDs of the organization or user accounts that the update added to the allowlist. At most 1,000 entries.

    - `github_account_ids_removed: optional array of number`

      Numeric GitHub IDs of the organization or user accounts that the update removed from the allowlist. At most 1,000 entries.

    - `organization_id: optional string or null`

      Organization ID this activity is associated with

    - `organization_uuid: optional string or null`

      Organization UUID where the activity occurred. Null when the activity is not tied to an organization (for example, login and logout events or calls to the Compliance API).

  - `GitHubTokenImport object`

    A user attempted to import a personal GitHub access token for use with Claude Code. The `result` field indicates the outcome of the import (imported, rejected, or failed).

    - `type: optional "github_token_import"`

      default: github_token_import

    - `actor: APIActor or UserActor or UnauthenticatedUserActor or 9 more`

      - `APIActor object`

        - `type: optional "api_actor"`

          default: api_actor

        - `api_key_id: string`

        - `ip_address: string`

        - `user_agent: string`

      - `UserActor object`

        - `type: optional "user_actor"`

          default: user_actor

        - `email_address: string`

          format: email

        - `ip_address: string`

        - `user_agent: string`

        - `user_id: string`

      - `UnauthenticatedUserActor object`

        - `type: optional "unauthenticated_user_actor"`

          default: unauthenticated_user_actor

        - `ip_address: string`

        - `user_agent: string`

        - `unauthenticated_email_address: optional string or null`

          format: email

      - `AnthropicActor object`

        - `type: optional "anthropic_actor"`

          default: anthropic_actor

        - `email_address: optional string or null`

          format: email

      - `SystemActor object`

        Automated background processing performed by Anthropic systems, acting
        without a user or customer credential.

        - `type: optional "system_actor"`

          default: system_actor

        - `service: optional string or null`

          Name of the automated process that performed the action, when known.

      - `AgentActor object`

        An agent acting under its own identity rather than a user's.

        - `type: optional "agent_actor"`

          default: agent_actor

        - `agent_id: string`

          The agent's ID, such as "cagt_01HX...".

      - `AdminAPIKeyActor object`

        - `type: optional "admin_api_key_actor"`

          default: admin_api_key_actor

        - `admin_api_key_id: string`

        - `ip_address: string`

        - `user_agent: string`

      - `ServiceAccountActor object`

        - `type: optional "service_account_actor"`

          default: service_account_actor

        - `ip_address: string`

        - `service_account_id: string`

        - `user_agent: string`

      - `ScimDirectorySyncActor object`

        - `type: optional "scim_directory_sync_actor"`

          default: scim_directory_sync_actor

        - `directory_id: string`

        - `workos_event_id: string`

        - `idp_connection_type: optional string or null`

      - `FederatedIdentityActor object`

        A federated external workload authenticated via a verified OIDC token.

        Carries the verified issuer, subject, and audience claims from the
        presented JWT.

        - `type: optional "federated_identity_actor"`

          default: federated_identity_actor

        - `issuer: string`

        - `subject: string`

        - `audience: optional array of string`

        - `ip_address: optional string or null`

        - `user_agent: optional string or null`

      - `FederatedActor object`

        An external identity asserted by a trusted provider — a cloud-provider
        gateway or a customer-registered federation issuer — acting without an
        Anthropic-provisioned account or service account.

        - `type: optional "federated_actor"`

          default: federated_actor

        - `provider: Aws or Azure or Gcp or Oidc`

          - `Aws object`

            Asserting party: the AWS account the organization is bound to.

            - `type: optional "aws"`

              default: aws

            - `account_id: string`

            - `signed_principal: string`

              The AWS-signed ARN of the IAM principal that requested the token.

          - `Azure object`

            Asserting party: the Azure subscription the organization is bound to.

            - `type: optional "azure"`

              default: azure

            - `subscription_id: string`

          - `Gcp object`

            Asserting party: the GCP project the organization is bound to.

            - `type: optional "gcp"`

              default: gcp

            - `project_number: string`

          - `Oidc object`

            Asserting party: a customer-registered OIDC federation issuer.

            - `type: optional "oidc"`

              default: oidc

            - `issuer: optional string or null`

              The federation issuer's URL. Null when the presented credential failed verification.

        - `ip_address: optional string or null`

        - `subject: optional string or null`

          The provider's verified identifier for the caller; its form depends on the provider.

        - `user_agent: optional string or null`

      - `AttestedDeviceActor object`

        An attested mobile device authenticated via Apple App Attest.

        - `type: optional "attested_device_actor"`

          default: attested_device_actor

        - `external_client_id: string`

        - `kid_hash: string`

        - `ip_address: optional string or null`

        - `user_agent: optional string or null`

    - `result: "failed_internal" or "imported" or "rejected_feature_disabled" or 5 more`

      The outcome of the import.

      - `"failed_internal"`

      - `"imported"`

      - `"rejected_feature_disabled"`

      - `"rejected_invalid_credential"`

      - `"rejected_missing_repo_scope"`

      - `"rejected_tenant_not_ready"`

      - `"rejected_zdr_policy"`

      - `"unspecified"`

    - `source: string`

      How the token was imported.

    - `id: optional string`

      Unique identifier for the activity e.g. 'activity_abcd1234'

    - `created_at: optional string`

      When this activity occurred.

      format: date-time

    - `github_username: optional string or null`

      The GitHub username the imported token authenticates as, when known.

    - `granted_scopes: optional string or null`

      The scopes granted to the imported token, when available.

    - `organization_id: optional string or null`

      Organization ID this activity is associated with

    - `organization_uuid: optional string or null`

      Organization UUID where the activity occurred. Null when the activity is not tied to an organization (for example, login and logout events or calls to the Compliance API).

    - `token_fingerprint_sha256: optional string or null`

      Not populated.

  - `GitlabConfigurationCreated object`

    An organization admin created a self-managed GitLab configuration for syncing plugin marketplaces.

    - `type: optional "gitlab_configuration_created"`

      default: gitlab_configuration_created

    - `actor: APIActor or UserActor or UnauthenticatedUserActor or 9 more`

      - `APIActor object`

        - `type: optional "api_actor"`

          default: api_actor

        - `api_key_id: string`

        - `ip_address: string`

        - `user_agent: string`

      - `UserActor object`

        - `type: optional "user_actor"`

          default: user_actor

        - `email_address: string`

          format: email

        - `ip_address: string`

        - `user_agent: string`

        - `user_id: string`

      - `UnauthenticatedUserActor object`

        - `type: optional "unauthenticated_user_actor"`

          default: unauthenticated_user_actor

        - `ip_address: string`

        - `user_agent: string`

        - `unauthenticated_email_address: optional string or null`

          format: email

      - `AnthropicActor object`

        - `type: optional "anthropic_actor"`

          default: anthropic_actor

        - `email_address: optional string or null`

          format: email

      - `SystemActor object`

        Automated background processing performed by Anthropic systems, acting
        without a user or customer credential.

        - `type: optional "system_actor"`

          default: system_actor

        - `service: optional string or null`

          Name of the automated process that performed the action, when known.

      - `AgentActor object`

        An agent acting under its own identity rather than a user's.

        - `type: optional "agent_actor"`

          default: agent_actor

        - `agent_id: string`

          The agent's ID, such as "cagt_01HX...".

      - `AdminAPIKeyActor object`

        - `type: optional "admin_api_key_actor"`

          default: admin_api_key_actor

        - `admin_api_key_id: string`

        - `ip_address: string`

        - `user_agent: string`

      - `ServiceAccountActor object`

        - `type: optional "service_account_actor"`

          default: service_account_actor

        - `ip_address: string`

        - `service_account_id: string`

        - `user_agent: string`

      - `ScimDirectorySyncActor object`

        - `type: optional "scim_directory_sync_actor"`

          default: scim_directory_sync_actor

        - `directory_id: string`

        - `workos_event_id: string`

        - `idp_connection_type: optional string or null`

      - `FederatedIdentityActor object`

        A federated external workload authenticated via a verified OIDC token.

        Carries the verified issuer, subject, and audience claims from the
        presented JWT.

        - `type: optional "federated_identity_actor"`

          default: federated_identity_actor

        - `issuer: string`

        - `subject: string`

        - `audience: optional array of string`

        - `ip_address: optional string or null`

        - `user_agent: optional string or null`

      - `FederatedActor object`

        An external identity asserted by a trusted provider — a cloud-provider
        gateway or a customer-registered federation issuer — acting without an
        Anthropic-provisioned account or service account.

        - `type: optional "federated_actor"`

          default: federated_actor

        - `provider: Aws or Azure or Gcp or Oidc`

          - `Aws object`

            Asserting party: the AWS account the organization is bound to.

            - `type: optional "aws"`

              default: aws

            - `account_id: string`

            - `signed_principal: string`

              The AWS-signed ARN of the IAM principal that requested the token.

          - `Azure object`

            Asserting party: the Azure subscription the organization is bound to.

            - `type: optional "azure"`

              default: azure

            - `subscription_id: string`

          - `Gcp object`

            Asserting party: the GCP project the organization is bound to.

            - `type: optional "gcp"`

              default: gcp

            - `project_number: string`

          - `Oidc object`

            Asserting party: a customer-registered OIDC federation issuer.

            - `type: optional "oidc"`

              default: oidc

            - `issuer: optional string or null`

              The federation issuer's URL. Null when the presented credential failed verification.

        - `ip_address: optional string or null`

        - `subject: optional string or null`

          The provider's verified identifier for the caller; its form depends on the provider.

        - `user_agent: optional string or null`

      - `AttestedDeviceActor object`

        An attested mobile device authenticated via Apple App Attest.

        - `type: optional "attested_device_actor"`

          default: attested_device_actor

        - `external_client_id: string`

        - `kid_hash: string`

        - `ip_address: optional string or null`

        - `user_agent: optional string or null`

    - `gitlab_configuration_id: string`

      ID of the GitLab configuration

    - `id: optional string`

      Unique identifier for the activity e.g. 'activity_abcd1234'

    - `created_at: optional string`

      When this activity occurred.

      format: date-time

    - `display_name: optional string or null`

      Display name given to the configuration

    - `hostname: optional string or null`

      Hostname of the GitLab instance

    - `organization_id: optional string or null`

      Organization ID this activity is associated with

    - `organization_uuid: optional string or null`

      Organization UUID where the activity occurred. Null when the activity is not tied to an organization (for example, login and logout events or calls to the Compliance API).

    - `port: optional number or null`

      Custom port, if not the HTTPS default

  - `GitlabConfigurationDeleted object`

    An organization admin deleted a self-managed GitLab configuration.

    - `type: optional "gitlab_configuration_deleted"`

      default: gitlab_configuration_deleted

    - `actor: APIActor or UserActor or UnauthenticatedUserActor or 9 more`

      - `APIActor object`

        - `type: optional "api_actor"`

          default: api_actor

        - `api_key_id: string`

        - `ip_address: string`

        - `user_agent: string`

      - `UserActor object`

        - `type: optional "user_actor"`

          default: user_actor

        - `email_address: string`

          format: email

        - `ip_address: string`

        - `user_agent: string`

        - `user_id: string`

      - `UnauthenticatedUserActor object`

        - `type: optional "unauthenticated_user_actor"`

          default: unauthenticated_user_actor

        - `ip_address: string`

        - `user_agent: string`

        - `unauthenticated_email_address: optional string or null`

          format: email

      - `AnthropicActor object`

        - `type: optional "anthropic_actor"`

          default: anthropic_actor

        - `email_address: optional string or null`

          format: email

      - `SystemActor object`

        Automated background processing performed by Anthropic systems, acting
        without a user or customer credential.

        - `type: optional "system_actor"`

          default: system_actor

        - `service: optional string or null`

          Name of the automated process that performed the action, when known.

      - `AgentActor object`

        An agent acting under its own identity rather than a user's.

        - `type: optional "agent_actor"`

          default: agent_actor

        - `agent_id: string`

          The agent's ID, such as "cagt_01HX...".

      - `AdminAPIKeyActor object`

        - `type: optional "admin_api_key_actor"`

          default: admin_api_key_actor

        - `admin_api_key_id: string`

        - `ip_address: string`

        - `user_agent: string`

      - `ServiceAccountActor object`

        - `type: optional "service_account_actor"`

          default: service_account_actor

        - `ip_address: string`

        - `service_account_id: string`

        - `user_agent: string`

      - `ScimDirectorySyncActor object`

        - `type: optional "scim_directory_sync_actor"`

          default: scim_directory_sync_actor

        - `directory_id: string`

        - `workos_event_id: string`

        - `idp_connection_type: optional string or null`

      - `FederatedIdentityActor object`

        A federated external workload authenticated via a verified OIDC token.

        Carries the verified issuer, subject, and audience claims from the
        presented JWT.

        - `type: optional "federated_identity_actor"`

          default: federated_identity_actor

        - `issuer: string`

        - `subject: string`

        - `audience: optional array of string`

        - `ip_address: optional string or null`

        - `user_agent: optional string or null`

      - `FederatedActor object`

        An external identity asserted by a trusted provider — a cloud-provider
        gateway or a customer-registered federation issuer — acting without an
        Anthropic-provisioned account or service account.

        - `type: optional "federated_actor"`

          default: federated_actor

        - `provider: Aws or Azure or Gcp or Oidc`

          - `Aws object`

            Asserting party: the AWS account the organization is bound to.

            - `type: optional "aws"`

              default: aws

            - `account_id: string`

            - `signed_principal: string`

              The AWS-signed ARN of the IAM principal that requested the token.

          - `Azure object`

            Asserting party: the Azure subscription the organization is bound to.

            - `type: optional "azure"`

              default: azure

            - `subscription_id: string`

          - `Gcp object`

            Asserting party: the GCP project the organization is bound to.

            - `type: optional "gcp"`

              default: gcp

            - `project_number: string`

          - `Oidc object`

            Asserting party: a customer-registered OIDC federation issuer.

            - `type: optional "oidc"`

              default: oidc

            - `issuer: optional string or null`

              The federation issuer's URL. Null when the presented credential failed verification.

        - `ip_address: optional string or null`

        - `subject: optional string or null`

          The provider's verified identifier for the caller; its form depends on the provider.

        - `user_agent: optional string or null`

      - `AttestedDeviceActor object`

        An attested mobile device authenticated via Apple App Attest.

        - `type: optional "attested_device_actor"`

          default: attested_device_actor

        - `external_client_id: string`

        - `kid_hash: string`

        - `ip_address: optional string or null`

        - `user_agent: optional string or null`

    - `gitlab_configuration_id: string`

      ID of the GitLab configuration

    - `id: optional string`

      Unique identifier for the activity e.g. 'activity_abcd1234'

    - `created_at: optional string`

      When this activity occurred.

      format: date-time

    - `display_name: optional string or null`

      Display name the configuration had when deleted

    - `hostname: optional string or null`

      Hostname of the GitLab instance

    - `organization_id: optional string or null`

      Organization ID this activity is associated with

    - `organization_uuid: optional string or null`

      Organization UUID where the activity occurred. Null when the activity is not tied to an organization (for example, login and logout events or calls to the Compliance API).

    - `port: optional number or null`

      Custom port, if not the HTTPS default

  - `GitlabConfigurationUpdated object`

    An organization admin updated a self-managed GitLab configuration. Previous/new field pairs are recorded only for settings that changed in the update; secret credentials are never recorded, only whether they were replaced.

    - `type: optional "gitlab_configuration_updated"`

      default: gitlab_configuration_updated

    - `actor: APIActor or UserActor or UnauthenticatedUserActor or 9 more`

      - `APIActor object`

        - `type: optional "api_actor"`

          default: api_actor

        - `api_key_id: string`

        - `ip_address: string`

        - `user_agent: string`

      - `UserActor object`

        - `type: optional "user_actor"`

          default: user_actor

        - `email_address: string`

          format: email

        - `ip_address: string`

        - `user_agent: string`

        - `user_id: string`

      - `UnauthenticatedUserActor object`

        - `type: optional "unauthenticated_user_actor"`

          default: unauthenticated_user_actor

        - `ip_address: string`

        - `user_agent: string`

        - `unauthenticated_email_address: optional string or null`

          format: email

      - `AnthropicActor object`

        - `type: optional "anthropic_actor"`

          default: anthropic_actor

        - `email_address: optional string or null`

          format: email

      - `SystemActor object`

        Automated background processing performed by Anthropic systems, acting
        without a user or customer credential.

        - `type: optional "system_actor"`

          default: system_actor

        - `service: optional string or null`

          Name of the automated process that performed the action, when known.

      - `AgentActor object`

        An agent acting under its own identity rather than a user's.

        - `type: optional "agent_actor"`

          default: agent_actor

        - `agent_id: string`

          The agent's ID, such as "cagt_01HX...".

      - `AdminAPIKeyActor object`

        - `type: optional "admin_api_key_actor"`

          default: admin_api_key_actor

        - `admin_api_key_id: string`

        - `ip_address: string`

        - `user_agent: string`

      - `ServiceAccountActor object`

        - `type: optional "service_account_actor"`

          default: service_account_actor

        - `ip_address: string`

        - `service_account_id: string`

        - `user_agent: string`

      - `ScimDirectorySyncActor object`

        - `type: optional "scim_directory_sync_actor"`

          default: scim_directory_sync_actor

        - `directory_id: string`

        - `workos_event_id: string`

        - `idp_connection_type: optional string or null`

      - `FederatedIdentityActor object`

        A federated external workload authenticated via a verified OIDC token.

        Carries the verified issuer, subject, and audience claims from the
        presented JWT.

        - `type: optional "federated_identity_actor"`

          default: federated_identity_actor

        - `issuer: string`

        - `subject: string`

        - `audience: optional array of string`

        - `ip_address: optional string or null`

        - `user_agent: optional string or null`

      - `FederatedActor object`

        An external identity asserted by a trusted provider — a cloud-provider
        gateway or a customer-registered federation issuer — acting without an
        Anthropic-provisioned account or service account.

        - `type: optional "federated_actor"`

          default: federated_actor

        - `provider: Aws or Azure or Gcp or Oidc`

          - `Aws object`

            Asserting party: the AWS account the organization is bound to.

            - `type: optional "aws"`

              default: aws

            - `account_id: string`

            - `signed_principal: string`

              The AWS-signed ARN of the IAM principal that requested the token.

          - `Azure object`

            Asserting party: the Azure subscription the organization is bound to.

            - `type: optional "azure"`

              default: azure

            - `subscription_id: string`

          - `Gcp object`

            Asserting party: the GCP project the organization is bound to.

            - `type: optional "gcp"`

              default: gcp

            - `project_number: string`

          - `Oidc object`

            Asserting party: a customer-registered OIDC federation issuer.

            - `type: optional "oidc"`

              default: oidc

            - `issuer: optional string or null`

              The federation issuer's URL. Null when the presented credential failed verification.

        - `ip_address: optional string or null`

        - `subject: optional string or null`

          The provider's verified identifier for the caller; its form depends on the provider.

        - `user_agent: optional string or null`

      - `AttestedDeviceActor object`

        An attested mobile device authenticated via Apple App Attest.

        - `type: optional "attested_device_actor"`

          default: attested_device_actor

        - `external_client_id: string`

        - `kid_hash: string`

        - `ip_address: optional string or null`

        - `user_agent: optional string or null`

    - `gitlab_configuration_id: string`

      ID of the GitLab configuration

    - `id: optional string`

      Unique identifier for the activity e.g. 'activity_abcd1234'

    - `access_token_updated: optional boolean or null`

      Whether the access token was replaced in this update

    - `created_at: optional string`

      When this activity occurred.

      format: date-time

    - `custom_ca_certificate_updated: optional boolean or null`

      Whether the custom CA certificate was replaced in this update

    - `display_name: optional string or null`

      New display name, when it changed

    - `hostname: optional string or null`

      Hostname of the GitLab instance (immutable; included for context)

    - `is_active: optional boolean or null`

      New active state, when it changed

    - `organization_id: optional string or null`

      Organization ID this activity is associated with

    - `organization_uuid: optional string or null`

      Organization UUID where the activity occurred. Null when the activity is not tied to an organization (for example, login and logout events or calls to the Compliance API).

    - `port: optional number or null`

      New port, when it changed

    - `previous_display_name: optional string or null`

      Display name before the change, when it changed

    - `previous_is_active: optional boolean or null`

      Active state before the change, when it changed

    - `previous_port: optional number or null`

      Port before the change, when it changed

  - `ClaudeGdriveIntegrationCreated object`

    A Google Drive integration was enabled for the organization.

    - `type: optional "claude_gdrive_integration_created"`

      default: claude_gdrive_integration_created

    - `actor: APIActor or UserActor or UnauthenticatedUserActor or 9 more`

      - `APIActor object`

        - `type: optional "api_actor"`

          default: api_actor

        - `api_key_id: string`

        - `ip_address: string`

        - `user_agent: string`

      - `UserActor object`

        - `type: optional "user_actor"`

          default: user_actor

        - `email_address: string`

          format: email

        - `ip_address: string`

        - `user_agent: string`

        - `user_id: string`

      - `UnauthenticatedUserActor object`

        - `type: optional "unauthenticated_user_actor"`

          default: unauthenticated_user_actor

        - `ip_address: string`

        - `user_agent: string`

        - `unauthenticated_email_address: optional string or null`

          format: email

      - `AnthropicActor object`

        - `type: optional "anthropic_actor"`

          default: anthropic_actor

        - `email_address: optional string or null`

          format: email

      - `SystemActor object`

        Automated background processing performed by Anthropic systems, acting
        without a user or customer credential.

        - `type: optional "system_actor"`

          default: system_actor

        - `service: optional string or null`

          Name of the automated process that performed the action, when known.

      - `AgentActor object`

        An agent acting under its own identity rather than a user's.

        - `type: optional "agent_actor"`

          default: agent_actor

        - `agent_id: string`

          The agent's ID, such as "cagt_01HX...".

      - `AdminAPIKeyActor object`

        - `type: optional "admin_api_key_actor"`

          default: admin_api_key_actor

        - `admin_api_key_id: string`

        - `ip_address: string`

        - `user_agent: string`

      - `ServiceAccountActor object`

        - `type: optional "service_account_actor"`

          default: service_account_actor

        - `ip_address: string`

        - `service_account_id: string`

        - `user_agent: string`

      - `ScimDirectorySyncActor object`

        - `type: optional "scim_directory_sync_actor"`

          default: scim_directory_sync_actor

        - `directory_id: string`

        - `workos_event_id: string`

        - `idp_connection_type: optional string or null`

      - `FederatedIdentityActor object`

        A federated external workload authenticated via a verified OIDC token.

        Carries the verified issuer, subject, and audience claims from the
        presented JWT.

        - `type: optional "federated_identity_actor"`

          default: federated_identity_actor

        - `issuer: string`

        - `subject: string`

        - `audience: optional array of string`

        - `ip_address: optional string or null`

        - `user_agent: optional string or null`

      - `FederatedActor object`

        An external identity asserted by a trusted provider — a cloud-provider
        gateway or a customer-registered federation issuer — acting without an
        Anthropic-provisioned account or service account.

        - `type: optional "federated_actor"`

          default: federated_actor

        - `provider: Aws or Azure or Gcp or Oidc`

          - `Aws object`

            Asserting party: the AWS account the organization is bound to.

            - `type: optional "aws"`

              default: aws

            - `account_id: string`

            - `signed_principal: string`

              The AWS-signed ARN of the IAM principal that requested the token.

          - `Azure object`

            Asserting party: the Azure subscription the organization is bound to.

            - `type: optional "azure"`

              default: azure

            - `subscription_id: string`

          - `Gcp object`

            Asserting party: the GCP project the organization is bound to.

            - `type: optional "gcp"`

              default: gcp

            - `project_number: string`

          - `Oidc object`

            Asserting party: a customer-registered OIDC federation issuer.

            - `type: optional "oidc"`

              default: oidc

            - `issuer: optional string or null`

              The federation issuer's URL. Null when the presented credential failed verification.

        - `ip_address: optional string or null`

        - `subject: optional string or null`

          The provider's verified identifier for the caller; its form depends on the provider.

        - `user_agent: optional string or null`

      - `AttestedDeviceActor object`

        An attested mobile device authenticated via Apple App Attest.

        - `type: optional "attested_device_actor"`

          default: attested_device_actor

        - `external_client_id: string`

        - `kid_hash: string`

        - `ip_address: optional string or null`

        - `user_agent: optional string or null`

    - `integration_id: string`

      Tagged ID of the Google Drive integration, e.g. "claude_sync_source_01HX...".

    - `id: optional string`

      Unique identifier for the activity e.g. 'activity_abcd1234'

    - `attestations: optional array of object`

      Legal attestations given with this change, such as "safe_for_phi"; empty when the request carried none.

      - `type: string`

        Attestation type, such as "safe_for_phi" (acceptance of the HIPAA notice shown for the change).

      - `content_hash: string`

        Digest of the legal text that was accepted, identifying its version, as the actor's client reported it (not verified against a known document).

    - `created_at: optional string`

      When this activity occurred.

      format: date-time

    - `folder_id: optional string or null`

      Identifier of the Google Drive folder the integration is connected to, when known.

    - `organization_id: optional string or null`

      Organization ID this activity is associated with

    - `organization_uuid: optional string or null`

      Organization UUID where the activity occurred. Null when the activity is not tied to an organization (for example, login and logout events or calls to the Compliance API).

  - `ClaudeGdriveIntegrationDeleted object`

    A Google Drive integration was disabled for the organization.

    - `type: optional "claude_gdrive_integration_deleted"`

      default: claude_gdrive_integration_deleted

    - `actor: APIActor or UserActor or UnauthenticatedUserActor or 9 more`

      - `APIActor object`

        - `type: optional "api_actor"`

          default: api_actor

        - `api_key_id: string`

        - `ip_address: string`

        - `user_agent: string`

      - `UserActor object`

        - `type: optional "user_actor"`

          default: user_actor

        - `email_address: string`

          format: email

        - `ip_address: string`

        - `user_agent: string`

        - `user_id: string`

      - `UnauthenticatedUserActor object`

        - `type: optional "unauthenticated_user_actor"`

          default: unauthenticated_user_actor

        - `ip_address: string`

        - `user_agent: string`

        - `unauthenticated_email_address: optional string or null`

          format: email

      - `AnthropicActor object`

        - `type: optional "anthropic_actor"`

          default: anthropic_actor

        - `email_address: optional string or null`

          format: email

      - `SystemActor object`

        Automated background processing performed by Anthropic systems, acting
        without a user or customer credential.

        - `type: optional "system_actor"`

          default: system_actor

        - `service: optional string or null`

          Name of the automated process that performed the action, when known.

      - `AgentActor object`

        An agent acting under its own identity rather than a user's.

        - `type: optional "agent_actor"`

          default: agent_actor

        - `agent_id: string`

          The agent's ID, such as "cagt_01HX...".

      - `AdminAPIKeyActor object`

        - `type: optional "admin_api_key_actor"`

          default: admin_api_key_actor

        - `admin_api_key_id: string`

        - `ip_address: string`

        - `user_agent: string`

      - `ServiceAccountActor object`

        - `type: optional "service_account_actor"`

          default: service_account_actor

        - `ip_address: string`

        - `service_account_id: string`

        - `user_agent: string`

      - `ScimDirectorySyncActor object`

        - `type: optional "scim_directory_sync_actor"`

          default: scim_directory_sync_actor

        - `directory_id: string`

        - `workos_event_id: string`

        - `idp_connection_type: optional string or null`

      - `FederatedIdentityActor object`

        A federated external workload authenticated via a verified OIDC token.

        Carries the verified issuer, subject, and audience claims from the
        presented JWT.

        - `type: optional "federated_identity_actor"`

          default: federated_identity_actor

        - `issuer: string`

        - `subject: string`

        - `audience: optional array of string`

        - `ip_address: optional string or null`

        - `user_agent: optional string or null`

      - `FederatedActor object`

        An external identity asserted by a trusted provider — a cloud-provider
        gateway or a customer-registered federation issuer — acting without an
        Anthropic-provisioned account or service account.

        - `type: optional "federated_actor"`

          default: federated_actor

        - `provider: Aws or Azure or Gcp or Oidc`

          - `Aws object`

            Asserting party: the AWS account the organization is bound to.

            - `type: optional "aws"`

              default: aws

            - `account_id: string`

            - `signed_principal: string`

              The AWS-signed ARN of the IAM principal that requested the token.

          - `Azure object`

            Asserting party: the Azure subscription the organization is bound to.

            - `type: optional "azure"`

              default: azure

            - `subscription_id: string`

          - `Gcp object`

            Asserting party: the GCP project the organization is bound to.

            - `type: optional "gcp"`

              default: gcp

            - `project_number: string`

          - `Oidc object`

            Asserting party: a customer-registered OIDC federation issuer.

            - `type: optional "oidc"`

              default: oidc

            - `issuer: optional string or null`

              The federation issuer's URL. Null when the presented credential failed verification.

        - `ip_address: optional string or null`

        - `subject: optional string or null`

          The provider's verified identifier for the caller; its form depends on the provider.

        - `user_agent: optional string or null`

      - `AttestedDeviceActor object`

        An attested mobile device authenticated via Apple App Attest.

        - `type: optional "attested_device_actor"`

          default: attested_device_actor

        - `external_client_id: string`

        - `kid_hash: string`

        - `ip_address: optional string or null`

        - `user_agent: optional string or null`

    - `integration_id: string`

      Tagged ID of the Google Drive integration, e.g. "claude_sync_source_01HX...".

    - `id: optional string`

      Unique identifier for the activity e.g. 'activity_abcd1234'

    - `created_at: optional string`

      When this activity occurred.

      format: date-time

    - `folder_id: optional string or null`

      Identifier of the Google Drive folder the integration was connected to, when known.

    - `organization_id: optional string or null`

      Organization ID this activity is associated with

    - `organization_uuid: optional string or null`

      Organization UUID where the activity occurred. Null when the activity is not tied to an organization (for example, login and logout events or calls to the Compliance API).

  - `ClaudeGdriveIntegrationUpdated object`

    A Google Drive integration's configuration was updated.

    - `type: optional "claude_gdrive_integration_updated"`

      default: claude_gdrive_integration_updated

    - `actor: APIActor or UserActor or UnauthenticatedUserActor or 9 more`

      - `APIActor object`

        - `type: optional "api_actor"`

          default: api_actor

        - `api_key_id: string`

        - `ip_address: string`

        - `user_agent: string`

      - `UserActor object`

        - `type: optional "user_actor"`

          default: user_actor

        - `email_address: string`

          format: email

        - `ip_address: string`

        - `user_agent: string`

        - `user_id: string`

      - `UnauthenticatedUserActor object`

        - `type: optional "unauthenticated_user_actor"`

          default: unauthenticated_user_actor

        - `ip_address: string`

        - `user_agent: string`

        - `unauthenticated_email_address: optional string or null`

          format: email

      - `AnthropicActor object`

        - `type: optional "anthropic_actor"`

          default: anthropic_actor

        - `email_address: optional string or null`

          format: email

      - `SystemActor object`

        Automated background processing performed by Anthropic systems, acting
        without a user or customer credential.

        - `type: optional "system_actor"`

          default: system_actor

        - `service: optional string or null`

          Name of the automated process that performed the action, when known.

      - `AgentActor object`

        An agent acting under its own identity rather than a user's.

        - `type: optional "agent_actor"`

          default: agent_actor

        - `agent_id: string`

          The agent's ID, such as "cagt_01HX...".

      - `AdminAPIKeyActor object`

        - `type: optional "admin_api_key_actor"`

          default: admin_api_key_actor

        - `admin_api_key_id: string`

        - `ip_address: string`

        - `user_agent: string`

      - `ServiceAccountActor object`

        - `type: optional "service_account_actor"`

          default: service_account_actor

        - `ip_address: string`

        - `service_account_id: string`

        - `user_agent: string`

      - `ScimDirectorySyncActor object`

        - `type: optional "scim_directory_sync_actor"`

          default: scim_directory_sync_actor

        - `directory_id: string`

        - `workos_event_id: string`

        - `idp_connection_type: optional string or null`

      - `FederatedIdentityActor object`

        A federated external workload authenticated via a verified OIDC token.

        Carries the verified issuer, subject, and audience claims from the
        presented JWT.

        - `type: optional "federated_identity_actor"`

          default: federated_identity_actor

        - `issuer: string`

        - `subject: string`

        - `audience: optional array of string`

        - `ip_address: optional string or null`

        - `user_agent: optional string or null`

      - `FederatedActor object`

        An external identity asserted by a trusted provider — a cloud-provider
        gateway or a customer-registered federation issuer — acting without an
        Anthropic-provisioned account or service account.

        - `type: optional "federated_actor"`

          default: federated_actor

        - `provider: Aws or Azure or Gcp or Oidc`

          - `Aws object`

            Asserting party: the AWS account the organization is bound to.

            - `type: optional "aws"`

              default: aws

            - `account_id: string`

            - `signed_principal: string`

              The AWS-signed ARN of the IAM principal that requested the token.

          - `Azure object`

            Asserting party: the Azure subscription the organization is bound to.

            - `type: optional "azure"`

              default: azure

            - `subscription_id: string`

          - `Gcp object`

            Asserting party: the GCP project the organization is bound to.

            - `type: optional "gcp"`

              default: gcp

            - `project_number: string`

          - `Oidc object`

            Asserting party: a customer-registered OIDC federation issuer.

            - `type: optional "oidc"`

              default: oidc

            - `issuer: optional string or null`

              The federation issuer's URL. Null when the presented credential failed verification.

        - `ip_address: optional string or null`

        - `subject: optional string or null`

          The provider's verified identifier for the caller; its form depends on the provider.

        - `user_agent: optional string or null`

      - `AttestedDeviceActor object`

        An attested mobile device authenticated via Apple App Attest.

        - `type: optional "attested_device_actor"`

          default: attested_device_actor

        - `external_client_id: string`

        - `kid_hash: string`

        - `ip_address: optional string or null`

        - `user_agent: optional string or null`

    - `integration_id: string`

      Tagged ID of the Google Drive integration, e.g. "claude_sync_source_01HX...".

    - `id: optional string`

      Unique identifier for the activity e.g. 'activity_abcd1234'

    - `created_at: optional string`

      When this activity occurred.

      format: date-time

    - `folder_id: optional string or null`

      Identifier of the Google Drive folder the integration is connected to, when known.

    - `organization_id: optional string or null`

      Organization ID this activity is associated with

    - `organization_uuid: optional string or null`

      Organization UUID where the activity occurred. Null when the activity is not tied to an organization (for example, login and logout events or calls to the Compliance API).

  - `GroupCreated object`

    A group was created (RBAC admin or SCIM provisioning).

    - `type: optional "group_created"`

      default: group_created

    - `actor: APIActor or UserActor or UnauthenticatedUserActor or 9 more`

      - `APIActor object`

        - `type: optional "api_actor"`

          default: api_actor

        - `api_key_id: string`

        - `ip_address: string`

        - `user_agent: string`

      - `UserActor object`

        - `type: optional "user_actor"`

          default: user_actor

        - `email_address: string`

          format: email

        - `ip_address: string`

        - `user_agent: string`

        - `user_id: string`

      - `UnauthenticatedUserActor object`

        - `type: optional "unauthenticated_user_actor"`

          default: unauthenticated_user_actor

        - `ip_address: string`

        - `user_agent: string`

        - `unauthenticated_email_address: optional string or null`

          format: email

      - `AnthropicActor object`

        - `type: optional "anthropic_actor"`

          default: anthropic_actor

        - `email_address: optional string or null`

          format: email

      - `SystemActor object`

        Automated background processing performed by Anthropic systems, acting
        without a user or customer credential.

        - `type: optional "system_actor"`

          default: system_actor

        - `service: optional string or null`

          Name of the automated process that performed the action, when known.

      - `AgentActor object`

        An agent acting under its own identity rather than a user's.

        - `type: optional "agent_actor"`

          default: agent_actor

        - `agent_id: string`

          The agent's ID, such as "cagt_01HX...".

      - `AdminAPIKeyActor object`

        - `type: optional "admin_api_key_actor"`

          default: admin_api_key_actor

        - `admin_api_key_id: string`

        - `ip_address: string`

        - `user_agent: string`

      - `ServiceAccountActor object`

        - `type: optional "service_account_actor"`

          default: service_account_actor

        - `ip_address: string`

        - `service_account_id: string`

        - `user_agent: string`

      - `ScimDirectorySyncActor object`

        - `type: optional "scim_directory_sync_actor"`

          default: scim_directory_sync_actor

        - `directory_id: string`

        - `workos_event_id: string`

        - `idp_connection_type: optional string or null`

      - `FederatedIdentityActor object`

        A federated external workload authenticated via a verified OIDC token.

        Carries the verified issuer, subject, and audience claims from the
        presented JWT.

        - `type: optional "federated_identity_actor"`

          default: federated_identity_actor

        - `issuer: string`

        - `subject: string`

        - `audience: optional array of string`

        - `ip_address: optional string or null`

        - `user_agent: optional string or null`

      - `FederatedActor object`

        An external identity asserted by a trusted provider — a cloud-provider
        gateway or a customer-registered federation issuer — acting without an
        Anthropic-provisioned account or service account.

        - `type: optional "federated_actor"`

          default: federated_actor

        - `provider: Aws or Azure or Gcp or Oidc`

          - `Aws object`

            Asserting party: the AWS account the organization is bound to.

            - `type: optional "aws"`

              default: aws

            - `account_id: string`

            - `signed_principal: string`

              The AWS-signed ARN of the IAM principal that requested the token.

          - `Azure object`

            Asserting party: the Azure subscription the organization is bound to.

            - `type: optional "azure"`

              default: azure

            - `subscription_id: string`

          - `Gcp object`

            Asserting party: the GCP project the organization is bound to.

            - `type: optional "gcp"`

              default: gcp

            - `project_number: string`

          - `Oidc object`

            Asserting party: a customer-registered OIDC federation issuer.

            - `type: optional "oidc"`

              default: oidc

            - `issuer: optional string or null`

              The federation issuer's URL. Null when the presented credential failed verification.

        - `ip_address: optional string or null`

        - `subject: optional string or null`

          The provider's verified identifier for the caller; its form depends on the provider.

        - `user_agent: optional string or null`

      - `AttestedDeviceActor object`

        An attested mobile device authenticated via Apple App Attest.

        - `type: optional "attested_device_actor"`

          default: attested_device_actor

        - `external_client_id: string`

        - `kid_hash: string`

        - `ip_address: optional string or null`

        - `user_agent: optional string or null`

    - `group_id: string`

      Tagged ID of the created group

    - `group_name: string`

      Name of the created group

    - `id: optional string`

      Unique identifier for the activity e.g. 'activity_abcd1234'

    - `created_at: optional string`

      When this activity occurred.

      format: date-time

    - `organization_id: optional string or null`

      Organization ID this activity is associated with

    - `organization_uuid: optional string or null`

      Organization UUID where the activity occurred. Null when the activity is not tied to an organization (for example, login and logout events or calls to the Compliance API).

  - `GroupDeleted object`

    A group was deleted (RBAC admin or SCIM provisioning).

    - `type: optional "group_deleted"`

      default: group_deleted

    - `actor: APIActor or UserActor or UnauthenticatedUserActor or 9 more`

      - `APIActor object`

        - `type: optional "api_actor"`

          default: api_actor

        - `api_key_id: string`

        - `ip_address: string`

        - `user_agent: string`

      - `UserActor object`

        - `type: optional "user_actor"`

          default: user_actor

        - `email_address: string`

          format: email

        - `ip_address: string`

        - `user_agent: string`

        - `user_id: string`

      - `UnauthenticatedUserActor object`

        - `type: optional "unauthenticated_user_actor"`

          default: unauthenticated_user_actor

        - `ip_address: string`

        - `user_agent: string`

        - `unauthenticated_email_address: optional string or null`

          format: email

      - `AnthropicActor object`

        - `type: optional "anthropic_actor"`

          default: anthropic_actor

        - `email_address: optional string or null`

          format: email

      - `SystemActor object`

        Automated background processing performed by Anthropic systems, acting
        without a user or customer credential.

        - `type: optional "system_actor"`

          default: system_actor

        - `service: optional string or null`

          Name of the automated process that performed the action, when known.

      - `AgentActor object`

        An agent acting under its own identity rather than a user's.

        - `type: optional "agent_actor"`

          default: agent_actor

        - `agent_id: string`

          The agent's ID, such as "cagt_01HX...".

      - `AdminAPIKeyActor object`

        - `type: optional "admin_api_key_actor"`

          default: admin_api_key_actor

        - `admin_api_key_id: string`

        - `ip_address: string`

        - `user_agent: string`

      - `ServiceAccountActor object`

        - `type: optional "service_account_actor"`

          default: service_account_actor

        - `ip_address: string`

        - `service_account_id: string`

        - `user_agent: string`

      - `ScimDirectorySyncActor object`

        - `type: optional "scim_directory_sync_actor"`

          default: scim_directory_sync_actor

        - `directory_id: string`

        - `workos_event_id: string`

        - `idp_connection_type: optional string or null`

      - `FederatedIdentityActor object`

        A federated external workload authenticated via a verified OIDC token.

        Carries the verified issuer, subject, and audience claims from the
        presented JWT.

        - `type: optional "federated_identity_actor"`

          default: federated_identity_actor

        - `issuer: string`

        - `subject: string`

        - `audience: optional array of string`

        - `ip_address: optional string or null`

        - `user_agent: optional string or null`

      - `FederatedActor object`

        An external identity asserted by a trusted provider — a cloud-provider
        gateway or a customer-registered federation issuer — acting without an
        Anthropic-provisioned account or service account.

        - `type: optional "federated_actor"`

          default: federated_actor

        - `provider: Aws or Azure or Gcp or Oidc`

          - `Aws object`

            Asserting party: the AWS account the organization is bound to.

            - `type: optional "aws"`

              default: aws

            - `account_id: string`

            - `signed_principal: string`

              The AWS-signed ARN of the IAM principal that requested the token.

          - `Azure object`

            Asserting party: the Azure subscription the organization is bound to.

            - `type: optional "azure"`

              default: azure

            - `subscription_id: string`

          - `Gcp object`

            Asserting party: the GCP project the organization is bound to.

            - `type: optional "gcp"`

              default: gcp

            - `project_number: string`

          - `Oidc object`

            Asserting party: a customer-registered OIDC federation issuer.

            - `type: optional "oidc"`

              default: oidc

            - `issuer: optional string or null`

              The federation issuer's URL. Null when the presented credential failed verification.

        - `ip_address: optional string or null`

        - `subject: optional string or null`

          The provider's verified identifier for the caller; its form depends on the provider.

        - `user_agent: optional string or null`

      - `AttestedDeviceActor object`

        An attested mobile device authenticated via Apple App Attest.

        - `type: optional "attested_device_actor"`

          default: attested_device_actor

        - `external_client_id: string`

        - `kid_hash: string`

        - `ip_address: optional string or null`

        - `user_agent: optional string or null`

    - `group_id: string`

      Tagged ID of the deleted group

    - `id: optional string`

      Unique identifier for the activity e.g. 'activity_abcd1234'

    - `created_at: optional string`

      When this activity occurred.

      format: date-time

    - `organization_id: optional string or null`

      Organization ID this activity is associated with

    - `organization_uuid: optional string or null`

      Organization UUID where the activity occurred. Null when the activity is not tied to an organization (for example, login and logout events or calls to the Compliance API).

  - `GroupListViewed object`

    Admin viewed the list of RBAC groups.

    - `type: optional "group_list_viewed"`

      default: group_list_viewed

    - `actor: APIActor or UserActor or UnauthenticatedUserActor or 9 more`

      - `APIActor object`

        - `type: optional "api_actor"`

          default: api_actor

        - `api_key_id: string`

        - `ip_address: string`

        - `user_agent: string`

      - `UserActor object`

        - `type: optional "user_actor"`

          default: user_actor

        - `email_address: string`

          format: email

        - `ip_address: string`

        - `user_agent: string`

        - `user_id: string`

      - `UnauthenticatedUserActor object`

        - `type: optional "unauthenticated_user_actor"`

          default: unauthenticated_user_actor

        - `ip_address: string`

        - `user_agent: string`

        - `unauthenticated_email_address: optional string or null`

          format: email

      - `AnthropicActor object`

        - `type: optional "anthropic_actor"`

          default: anthropic_actor

        - `email_address: optional string or null`

          format: email

      - `SystemActor object`

        Automated background processing performed by Anthropic systems, acting
        without a user or customer credential.

        - `type: optional "system_actor"`

          default: system_actor

        - `service: optional string or null`

          Name of the automated process that performed the action, when known.

      - `AgentActor object`

        An agent acting under its own identity rather than a user's.

        - `type: optional "agent_actor"`

          default: agent_actor

        - `agent_id: string`

          The agent's ID, such as "cagt_01HX...".

      - `AdminAPIKeyActor object`

        - `type: optional "admin_api_key_actor"`

          default: admin_api_key_actor

        - `admin_api_key_id: string`

        - `ip_address: string`

        - `user_agent: string`

      - `ServiceAccountActor object`

        - `type: optional "service_account_actor"`

          default: service_account_actor

        - `ip_address: string`

        - `service_account_id: string`

        - `user_agent: string`

      - `ScimDirectorySyncActor object`

        - `type: optional "scim_directory_sync_actor"`

          default: scim_directory_sync_actor

        - `directory_id: string`

        - `workos_event_id: string`

        - `idp_connection_type: optional string or null`

      - `FederatedIdentityActor object`

        A federated external workload authenticated via a verified OIDC token.

        Carries the verified issuer, subject, and audience claims from the
        presented JWT.

        - `type: optional "federated_identity_actor"`

          default: federated_identity_actor

        - `issuer: string`

        - `subject: string`

        - `audience: optional array of string`

        - `ip_address: optional string or null`

        - `user_agent: optional string or null`

      - `FederatedActor object`

        An external identity asserted by a trusted provider — a cloud-provider
        gateway or a customer-registered federation issuer — acting without an
        Anthropic-provisioned account or service account.

        - `type: optional "federated_actor"`

          default: federated_actor

        - `provider: Aws or Azure or Gcp or Oidc`

          - `Aws object`

            Asserting party: the AWS account the organization is bound to.

            - `type: optional "aws"`

              default: aws

            - `account_id: string`

            - `signed_principal: string`

              The AWS-signed ARN of the IAM principal that requested the token.

          - `Azure object`

            Asserting party: the Azure subscription the organization is bound to.

            - `type: optional "azure"`

              default: azure

            - `subscription_id: string`

          - `Gcp object`

            Asserting party: the GCP project the organization is bound to.

            - `type: optional "gcp"`

              default: gcp

            - `project_number: string`

          - `Oidc object`

            Asserting party: a customer-registered OIDC federation issuer.

            - `type: optional "oidc"`

              default: oidc

            - `issuer: optional string or null`

              The federation issuer's URL. Null when the presented credential failed verification.

        - `ip_address: optional string or null`

        - `subject: optional string or null`

          The provider's verified identifier for the caller; its form depends on the provider.

        - `user_agent: optional string or null`

      - `AttestedDeviceActor object`

        An attested mobile device authenticated via Apple App Attest.

        - `type: optional "attested_device_actor"`

          default: attested_device_actor

        - `external_client_id: string`

        - `kid_hash: string`

        - `ip_address: optional string or null`

        - `user_agent: optional string or null`

    - `id: optional string`

      Unique identifier for the activity e.g. 'activity_abcd1234'

    - `created_at: optional string`

      When this activity occurred.

      format: date-time

    - `organization_id: optional string or null`

      Organization ID this activity is associated with

    - `organization_uuid: optional string or null`

      Organization UUID where the activity occurred. Null when the activity is not tied to an organization (for example, login and logout events or calls to the Compliance API).

  - `GroupMemberAdded object`

    One or more members were added to a group.

    - `type: optional "group_member_added"`

      default: group_member_added

    - `actor: APIActor or UserActor or UnauthenticatedUserActor or 9 more`

      - `APIActor object`

        - `type: optional "api_actor"`

          default: api_actor

        - `api_key_id: string`

        - `ip_address: string`

        - `user_agent: string`

      - `UserActor object`

        - `type: optional "user_actor"`

          default: user_actor

        - `email_address: string`

          format: email

        - `ip_address: string`

        - `user_agent: string`

        - `user_id: string`

      - `UnauthenticatedUserActor object`

        - `type: optional "unauthenticated_user_actor"`

          default: unauthenticated_user_actor

        - `ip_address: string`

        - `user_agent: string`

        - `unauthenticated_email_address: optional string or null`

          format: email

      - `AnthropicActor object`

        - `type: optional "anthropic_actor"`

          default: anthropic_actor

        - `email_address: optional string or null`

          format: email

      - `SystemActor object`

        Automated background processing performed by Anthropic systems, acting
        without a user or customer credential.

        - `type: optional "system_actor"`

          default: system_actor

        - `service: optional string or null`

          Name of the automated process that performed the action, when known.

      - `AgentActor object`

        An agent acting under its own identity rather than a user's.

        - `type: optional "agent_actor"`

          default: agent_actor

        - `agent_id: string`

          The agent's ID, such as "cagt_01HX...".

      - `AdminAPIKeyActor object`

        - `type: optional "admin_api_key_actor"`

          default: admin_api_key_actor

        - `admin_api_key_id: string`

        - `ip_address: string`

        - `user_agent: string`

      - `ServiceAccountActor object`

        - `type: optional "service_account_actor"`

          default: service_account_actor

        - `ip_address: string`

        - `service_account_id: string`

        - `user_agent: string`

      - `ScimDirectorySyncActor object`

        - `type: optional "scim_directory_sync_actor"`

          default: scim_directory_sync_actor

        - `directory_id: string`

        - `workos_event_id: string`

        - `idp_connection_type: optional string or null`

      - `FederatedIdentityActor object`

        A federated external workload authenticated via a verified OIDC token.

        Carries the verified issuer, subject, and audience claims from the
        presented JWT.

        - `type: optional "federated_identity_actor"`

          default: federated_identity_actor

        - `issuer: string`

        - `subject: string`

        - `audience: optional array of string`

        - `ip_address: optional string or null`

        - `user_agent: optional string or null`

      - `FederatedActor object`

        An external identity asserted by a trusted provider — a cloud-provider
        gateway or a customer-registered federation issuer — acting without an
        Anthropic-provisioned account or service account.

        - `type: optional "federated_actor"`

          default: federated_actor

        - `provider: Aws or Azure or Gcp or Oidc`

          - `Aws object`

            Asserting party: the AWS account the organization is bound to.

            - `type: optional "aws"`

              default: aws

            - `account_id: string`

            - `signed_principal: string`

              The AWS-signed ARN of the IAM principal that requested the token.

          - `Azure object`

            Asserting party: the Azure subscription the organization is bound to.

            - `type: optional "azure"`

              default: azure

            - `subscription_id: string`

          - `Gcp object`

            Asserting party: the GCP project the organization is bound to.

            - `type: optional "gcp"`

              default: gcp

            - `project_number: string`

          - `Oidc object`

            Asserting party: a customer-registered OIDC federation issuer.

            - `type: optional "oidc"`

              default: oidc

            - `issuer: optional string or null`

              The federation issuer's URL. Null when the presented credential failed verification.

        - `ip_address: optional string or null`

        - `subject: optional string or null`

          The provider's verified identifier for the caller; its form depends on the provider.

        - `user_agent: optional string or null`

      - `AttestedDeviceActor object`

        An attested mobile device authenticated via Apple App Attest.

        - `type: optional "attested_device_actor"`

          default: attested_device_actor

        - `external_client_id: string`

        - `kid_hash: string`

        - `ip_address: optional string or null`

        - `user_agent: optional string or null`

    - `group_id: string`

      Tagged ID of the group

    - `id: optional string`

      Unique identifier for the activity e.g. 'activity_abcd1234'

    - `created_at: optional string`

      When this activity occurred.

      format: date-time

    - `member_ids: optional array of string`

      Tagged IDs of the members added: user IDs, or service account IDs (svac_...) when a service account was added

    - `organization_id: optional string or null`

      Organization ID this activity is associated with

    - `organization_uuid: optional string or null`

      Organization UUID where the activity occurred. Null when the activity is not tied to an organization (for example, login and logout events or calls to the Compliance API).

  - `GroupMemberAdditionFailed object`

    A request to add members to a group failed. Some of the requested members may have been added before the failure.

    - `type: optional "group_member_addition_failed"`

      default: group_member_addition_failed

    - `actor: APIActor or UserActor or UnauthenticatedUserActor or 9 more`

      - `APIActor object`

        - `type: optional "api_actor"`

          default: api_actor

        - `api_key_id: string`

        - `ip_address: string`

        - `user_agent: string`

      - `UserActor object`

        - `type: optional "user_actor"`

          default: user_actor

        - `email_address: string`

          format: email

        - `ip_address: string`

        - `user_agent: string`

        - `user_id: string`

      - `UnauthenticatedUserActor object`

        - `type: optional "unauthenticated_user_actor"`

          default: unauthenticated_user_actor

        - `ip_address: string`

        - `user_agent: string`

        - `unauthenticated_email_address: optional string or null`

          format: email

      - `AnthropicActor object`

        - `type: optional "anthropic_actor"`

          default: anthropic_actor

        - `email_address: optional string or null`

          format: email

      - `SystemActor object`

        Automated background processing performed by Anthropic systems, acting
        without a user or customer credential.

        - `type: optional "system_actor"`

          default: system_actor

        - `service: optional string or null`

          Name of the automated process that performed the action, when known.

      - `AgentActor object`

        An agent acting under its own identity rather than a user's.

        - `type: optional "agent_actor"`

          default: agent_actor

        - `agent_id: string`

          The agent's ID, such as "cagt_01HX...".

      - `AdminAPIKeyActor object`

        - `type: optional "admin_api_key_actor"`

          default: admin_api_key_actor

        - `admin_api_key_id: string`

        - `ip_address: string`

        - `user_agent: string`

      - `ServiceAccountActor object`

        - `type: optional "service_account_actor"`

          default: service_account_actor

        - `ip_address: string`

        - `service_account_id: string`

        - `user_agent: string`

      - `ScimDirectorySyncActor object`

        - `type: optional "scim_directory_sync_actor"`

          default: scim_directory_sync_actor

        - `directory_id: string`

        - `workos_event_id: string`

        - `idp_connection_type: optional string or null`

      - `FederatedIdentityActor object`

        A federated external workload authenticated via a verified OIDC token.

        Carries the verified issuer, subject, and audience claims from the
        presented JWT.

        - `type: optional "federated_identity_actor"`

          default: federated_identity_actor

        - `issuer: string`

        - `subject: string`

        - `audience: optional array of string`

        - `ip_address: optional string or null`

        - `user_agent: optional string or null`

      - `FederatedActor object`

        An external identity asserted by a trusted provider — a cloud-provider
        gateway or a customer-registered federation issuer — acting without an
        Anthropic-provisioned account or service account.

        - `type: optional "federated_actor"`

          default: federated_actor

        - `provider: Aws or Azure or Gcp or Oidc`

          - `Aws object`

            Asserting party: the AWS account the organization is bound to.

            - `type: optional "aws"`

              default: aws

            - `account_id: string`

            - `signed_principal: string`

              The AWS-signed ARN of the IAM principal that requested the token.

          - `Azure object`

            Asserting party: the Azure subscription the organization is bound to.

            - `type: optional "azure"`

              default: azure

            - `subscription_id: string`

          - `Gcp object`

            Asserting party: the GCP project the organization is bound to.

            - `type: optional "gcp"`

              default: gcp

            - `project_number: string`

          - `Oidc object`

            Asserting party: a customer-registered OIDC federation issuer.

            - `type: optional "oidc"`

              default: oidc

            - `issuer: optional string or null`

              The federation issuer's URL. Null when the presented credential failed verification.

        - `ip_address: optional string or null`

        - `subject: optional string or null`

          The provider's verified identifier for the caller; its form depends on the provider.

        - `user_agent: optional string or null`

      - `AttestedDeviceActor object`

        An attested mobile device authenticated via Apple App Attest.

        - `type: optional "attested_device_actor"`

          default: attested_device_actor

        - `external_client_id: string`

        - `kid_hash: string`

        - `ip_address: optional string or null`

        - `user_agent: optional string or null`

    - `group_id: string`

      Tagged ID of the group

    - `id: optional string`

      Unique identifier for the activity e.g. 'activity_abcd1234'

    - `created_at: optional string`

      When this activity occurred.

      format: date-time

    - `member_ids: optional array of string`

      Tagged IDs of the members the request attempted to add

    - `organization_id: optional string or null`

      Organization ID this activity is associated with

    - `organization_uuid: optional string or null`

      Organization UUID where the activity occurred. Null when the activity is not tied to an organization (for example, login and logout events or calls to the Compliance API).

  - `GroupMemberListViewed object`

    Admin viewed the members of an RBAC group.

    - `type: optional "group_member_list_viewed"`

      default: group_member_list_viewed

    - `actor: APIActor or UserActor or UnauthenticatedUserActor or 9 more`

      - `APIActor object`

        - `type: optional "api_actor"`

          default: api_actor

        - `api_key_id: string`

        - `ip_address: string`

        - `user_agent: string`

      - `UserActor object`

        - `type: optional "user_actor"`

          default: user_actor

        - `email_address: string`

          format: email

        - `ip_address: string`

        - `user_agent: string`

        - `user_id: string`

      - `UnauthenticatedUserActor object`

        - `type: optional "unauthenticated_user_actor"`

          default: unauthenticated_user_actor

        - `ip_address: string`

        - `user_agent: string`

        - `unauthenticated_email_address: optional string or null`

          format: email

      - `AnthropicActor object`

        - `type: optional "anthropic_actor"`

          default: anthropic_actor

        - `email_address: optional string or null`

          format: email

      - `SystemActor object`

        Automated background processing performed by Anthropic systems, acting
        without a user or customer credential.

        - `type: optional "system_actor"`

          default: system_actor

        - `service: optional string or null`

          Name of the automated process that performed the action, when known.

      - `AgentActor object`

        An agent acting under its own identity rather than a user's.

        - `type: optional "agent_actor"`

          default: agent_actor

        - `agent_id: string`

          The agent's ID, such as "cagt_01HX...".

      - `AdminAPIKeyActor object`

        - `type: optional "admin_api_key_actor"`

          default: admin_api_key_actor

        - `admin_api_key_id: string`

        - `ip_address: string`

        - `user_agent: string`

      - `ServiceAccountActor object`

        - `type: optional "service_account_actor"`

          default: service_account_actor

        - `ip_address: string`

        - `service_account_id: string`

        - `user_agent: string`

      - `ScimDirectorySyncActor object`

        - `type: optional "scim_directory_sync_actor"`

          default: scim_directory_sync_actor

        - `directory_id: string`

        - `workos_event_id: string`

        - `idp_connection_type: optional string or null`

      - `FederatedIdentityActor object`

        A federated external workload authenticated via a verified OIDC token.

        Carries the verified issuer, subject, and audience claims from the
        presented JWT.

        - `type: optional "federated_identity_actor"`

          default: federated_identity_actor

        - `issuer: string`

        - `subject: string`

        - `audience: optional array of string`

        - `ip_address: optional string or null`

        - `user_agent: optional string or null`

      - `FederatedActor object`

        An external identity asserted by a trusted provider — a cloud-provider
        gateway or a customer-registered federation issuer — acting without an
        Anthropic-provisioned account or service account.

        - `type: optional "federated_actor"`

          default: federated_actor

        - `provider: Aws or Azure or Gcp or Oidc`

          - `Aws object`

            Asserting party: the AWS account the organization is bound to.

            - `type: optional "aws"`

              default: aws

            - `account_id: string`

            - `signed_principal: string`

              The AWS-signed ARN of the IAM principal that requested the token.

          - `Azure object`

            Asserting party: the Azure subscription the organization is bound to.

            - `type: optional "azure"`

              default: azure

            - `subscription_id: string`

          - `Gcp object`

            Asserting party: the GCP project the organization is bound to.

            - `type: optional "gcp"`

              default: gcp

            - `project_number: string`

          - `Oidc object`

            Asserting party: a customer-registered OIDC federation issuer.

            - `type: optional "oidc"`

              default: oidc

            - `issuer: optional string or null`

              The federation issuer's URL. Null when the presented credential failed verification.

        - `ip_address: optional string or null`

        - `subject: optional string or null`

          The provider's verified identifier for the caller; its form depends on the provider.

        - `user_agent: optional string or null`

      - `AttestedDeviceActor object`

        An attested mobile device authenticated via Apple App Attest.

        - `type: optional "attested_device_actor"`

          default: attested_device_actor

        - `external_client_id: string`

        - `kid_hash: string`

        - `ip_address: optional string or null`

        - `user_agent: optional string or null`

    - `group_id: string`

      Tagged ID of the group

    - `id: optional string`

      Unique identifier for the activity e.g. 'activity_abcd1234'

    - `created_at: optional string`

      When this activity occurred.

      format: date-time

    - `organization_id: optional string or null`

      Organization ID this activity is associated with

    - `organization_uuid: optional string or null`

      Organization UUID where the activity occurred. Null when the activity is not tied to an organization (for example, login and logout events or calls to the Compliance API).

  - `GroupMemberRemovalFailed object`

    A request to remove members from a group failed. Some of the requested members may have been removed before the failure.

    - `type: optional "group_member_removal_failed"`

      default: group_member_removal_failed

    - `actor: APIActor or UserActor or UnauthenticatedUserActor or 9 more`

      - `APIActor object`

        - `type: optional "api_actor"`

          default: api_actor

        - `api_key_id: string`

        - `ip_address: string`

        - `user_agent: string`

      - `UserActor object`

        - `type: optional "user_actor"`

          default: user_actor

        - `email_address: string`

          format: email

        - `ip_address: string`

        - `user_agent: string`

        - `user_id: string`

      - `UnauthenticatedUserActor object`

        - `type: optional "unauthenticated_user_actor"`

          default: unauthenticated_user_actor

        - `ip_address: string`

        - `user_agent: string`

        - `unauthenticated_email_address: optional string or null`

          format: email

      - `AnthropicActor object`

        - `type: optional "anthropic_actor"`

          default: anthropic_actor

        - `email_address: optional string or null`

          format: email

      - `SystemActor object`

        Automated background processing performed by Anthropic systems, acting
        without a user or customer credential.

        - `type: optional "system_actor"`

          default: system_actor

        - `service: optional string or null`

          Name of the automated process that performed the action, when known.

      - `AgentActor object`

        An agent acting under its own identity rather than a user's.

        - `type: optional "agent_actor"`

          default: agent_actor

        - `agent_id: string`

          The agent's ID, such as "cagt_01HX...".

      - `AdminAPIKeyActor object`

        - `type: optional "admin_api_key_actor"`

          default: admin_api_key_actor

        - `admin_api_key_id: string`

        - `ip_address: string`

        - `user_agent: string`

      - `ServiceAccountActor object`

        - `type: optional "service_account_actor"`

          default: service_account_actor

        - `ip_address: string`

        - `service_account_id: string`

        - `user_agent: string`

      - `ScimDirectorySyncActor object`

        - `type: optional "scim_directory_sync_actor"`

          default: scim_directory_sync_actor

        - `directory_id: string`

        - `workos_event_id: string`

        - `idp_connection_type: optional string or null`

      - `FederatedIdentityActor object`

        A federated external workload authenticated via a verified OIDC token.

        Carries the verified issuer, subject, and audience claims from the
        presented JWT.

        - `type: optional "federated_identity_actor"`

          default: federated_identity_actor

        - `issuer: string`

        - `subject: string`

        - `audience: optional array of string`

        - `ip_address: optional string or null`

        - `user_agent: optional string or null`

      - `FederatedActor object`

        An external identity asserted by a trusted provider — a cloud-provider
        gateway or a customer-registered federation issuer — acting without an
        Anthropic-provisioned account or service account.

        - `type: optional "federated_actor"`

          default: federated_actor

        - `provider: Aws or Azure or Gcp or Oidc`

          - `Aws object`

            Asserting party: the AWS account the organization is bound to.

            - `type: optional "aws"`

              default: aws

            - `account_id: string`

            - `signed_principal: string`

              The AWS-signed ARN of the IAM principal that requested the token.

          - `Azure object`

            Asserting party: the Azure subscription the organization is bound to.

            - `type: optional "azure"`

              default: azure

            - `subscription_id: string`

          - `Gcp object`

            Asserting party: the GCP project the organization is bound to.

            - `type: optional "gcp"`

              default: gcp

            - `project_number: string`

          - `Oidc object`

            Asserting party: a customer-registered OIDC federation issuer.

            - `type: optional "oidc"`

              default: oidc

            - `issuer: optional string or null`

              The federation issuer's URL. Null when the presented credential failed verification.

        - `ip_address: optional string or null`

        - `subject: optional string or null`

          The provider's verified identifier for the caller; its form depends on the provider.

        - `user_agent: optional string or null`

      - `AttestedDeviceActor object`

        An attested mobile device authenticated via Apple App Attest.

        - `type: optional "attested_device_actor"`

          default: attested_device_actor

        - `external_client_id: string`

        - `kid_hash: string`

        - `ip_address: optional string or null`

        - `user_agent: optional string or null`

    - `group_id: string`

      Tagged ID of the group

    - `id: optional string`

      Unique identifier for the activity e.g. 'activity_abcd1234'

    - `created_at: optional string`

      When this activity occurred.

      format: date-time

    - `member_ids: optional array of string`

      Tagged IDs of the members the request attempted to remove. These are always recorded as user IDs, since whether a member was a service account is only established once its removal succeeds

    - `organization_id: optional string or null`

      Organization ID this activity is associated with

    - `organization_uuid: optional string or null`

      Organization UUID where the activity occurred. Null when the activity is not tied to an organization (for example, login and logout events or calls to the Compliance API).

  - `GroupMemberRemoved object`

    One or more members were removed from a group.

    - `type: optional "group_member_removed"`

      default: group_member_removed

    - `actor: APIActor or UserActor or UnauthenticatedUserActor or 9 more`

      - `APIActor object`

        - `type: optional "api_actor"`

          default: api_actor

        - `api_key_id: string`

        - `ip_address: string`

        - `user_agent: string`

      - `UserActor object`

        - `type: optional "user_actor"`

          default: user_actor

        - `email_address: string`

          format: email

        - `ip_address: string`

        - `user_agent: string`

        - `user_id: string`

      - `UnauthenticatedUserActor object`

        - `type: optional "unauthenticated_user_actor"`

          default: unauthenticated_user_actor

        - `ip_address: string`

        - `user_agent: string`

        - `unauthenticated_email_address: optional string or null`

          format: email

      - `AnthropicActor object`

        - `type: optional "anthropic_actor"`

          default: anthropic_actor

        - `email_address: optional string or null`

          format: email

      - `SystemActor object`

        Automated background processing performed by Anthropic systems, acting
        without a user or customer credential.

        - `type: optional "system_actor"`

          default: system_actor

        - `service: optional string or null`

          Name of the automated process that performed the action, when known.

      - `AgentActor object`

        An agent acting under its own identity rather than a user's.

        - `type: optional "agent_actor"`

          default: agent_actor

        - `agent_id: string`

          The agent's ID, such as "cagt_01HX...".

      - `AdminAPIKeyActor object`

        - `type: optional "admin_api_key_actor"`

          default: admin_api_key_actor

        - `admin_api_key_id: string`

        - `ip_address: string`

        - `user_agent: string`

      - `ServiceAccountActor object`

        - `type: optional "service_account_actor"`

          default: service_account_actor

        - `ip_address: string`

        - `service_account_id: string`

        - `user_agent: string`

      - `ScimDirectorySyncActor object`

        - `type: optional "scim_directory_sync_actor"`

          default: scim_directory_sync_actor

        - `directory_id: string`

        - `workos_event_id: string`

        - `idp_connection_type: optional string or null`

      - `FederatedIdentityActor object`

        A federated external workload authenticated via a verified OIDC token.

        Carries the verified issuer, subject, and audience claims from the
        presented JWT.

        - `type: optional "federated_identity_actor"`

          default: federated_identity_actor

        - `issuer: string`

        - `subject: string`

        - `audience: optional array of string`

        - `ip_address: optional string or null`

        - `user_agent: optional string or null`

      - `FederatedActor object`

        An external identity asserted by a trusted provider — a cloud-provider
        gateway or a customer-registered federation issuer — acting without an
        Anthropic-provisioned account or service account.

        - `type: optional "federated_actor"`

          default: federated_actor

        - `provider: Aws or Azure or Gcp or Oidc`

          - `Aws object`

            Asserting party: the AWS account the organization is bound to.

            - `type: optional "aws"`

              default: aws

            - `account_id: string`

            - `signed_principal: string`

              The AWS-signed ARN of the IAM principal that requested the token.

          - `Azure object`

            Asserting party: the Azure subscription the organization is bound to.

            - `type: optional "azure"`

              default: azure

            - `subscription_id: string`

          - `Gcp object`

            Asserting party: the GCP project the organization is bound to.

            - `type: optional "gcp"`

              default: gcp

            - `project_number: string`

          - `Oidc object`

            Asserting party: a customer-registered OIDC federation issuer.

            - `type: optional "oidc"`

              default: oidc

            - `issuer: optional string or null`

              The federation issuer's URL. Null when the presented credential failed verification.

        - `ip_address: optional string or null`

        - `subject: optional string or null`

          The provider's verified identifier for the caller; its form depends on the provider.

        - `user_agent: optional string or null`

      - `AttestedDeviceActor object`

        An attested mobile device authenticated via Apple App Attest.

        - `type: optional "attested_device_actor"`

          default: attested_device_actor

        - `external_client_id: string`

        - `kid_hash: string`

        - `ip_address: optional string or null`

        - `user_agent: optional string or null`

    - `group_id: string`

      Tagged ID of the group

    - `id: optional string`

      Unique identifier for the activity e.g. 'activity_abcd1234'

    - `created_at: optional string`

      When this activity occurred.

      format: date-time

    - `member_ids: optional array of string`

      Tagged IDs of the members removed: user IDs, or service account IDs (svac_...) when a service account was removed. A requested member that was not in the group is listed as a user ID

    - `organization_id: optional string or null`

      Organization ID this activity is associated with

    - `organization_uuid: optional string or null`

      Organization UUID where the activity occurred. Null when the activity is not tied to an organization (for example, login and logout events or calls to the Compliance API).

  - `GroupProjectSharesRevoked object`

    An RBAC group's project shares in one organization were revoked in bulk.

    - `type: optional "group_project_shares_revoked"`

      default: group_project_shares_revoked

    - `actor: APIActor or UserActor or UnauthenticatedUserActor or 9 more`

      - `APIActor object`

        - `type: optional "api_actor"`

          default: api_actor

        - `api_key_id: string`

        - `ip_address: string`

        - `user_agent: string`

      - `UserActor object`

        - `type: optional "user_actor"`

          default: user_actor

        - `email_address: string`

          format: email

        - `ip_address: string`

        - `user_agent: string`

        - `user_id: string`

      - `UnauthenticatedUserActor object`

        - `type: optional "unauthenticated_user_actor"`

          default: unauthenticated_user_actor

        - `ip_address: string`

        - `user_agent: string`

        - `unauthenticated_email_address: optional string or null`

          format: email

      - `AnthropicActor object`

        - `type: optional "anthropic_actor"`

          default: anthropic_actor

        - `email_address: optional string or null`

          format: email

      - `SystemActor object`

        Automated background processing performed by Anthropic systems, acting
        without a user or customer credential.

        - `type: optional "system_actor"`

          default: system_actor

        - `service: optional string or null`

          Name of the automated process that performed the action, when known.

      - `AgentActor object`

        An agent acting under its own identity rather than a user's.

        - `type: optional "agent_actor"`

          default: agent_actor

        - `agent_id: string`

          The agent's ID, such as "cagt_01HX...".

      - `AdminAPIKeyActor object`

        - `type: optional "admin_api_key_actor"`

          default: admin_api_key_actor

        - `admin_api_key_id: string`

        - `ip_address: string`

        - `user_agent: string`

      - `ServiceAccountActor object`

        - `type: optional "service_account_actor"`

          default: service_account_actor

        - `ip_address: string`

        - `service_account_id: string`

        - `user_agent: string`

      - `ScimDirectorySyncActor object`

        - `type: optional "scim_directory_sync_actor"`

          default: scim_directory_sync_actor

        - `directory_id: string`

        - `workos_event_id: string`

        - `idp_connection_type: optional string or null`

      - `FederatedIdentityActor object`

        A federated external workload authenticated via a verified OIDC token.

        Carries the verified issuer, subject, and audience claims from the
        presented JWT.

        - `type: optional "federated_identity_actor"`

          default: federated_identity_actor

        - `issuer: string`

        - `subject: string`

        - `audience: optional array of string`

        - `ip_address: optional string or null`

        - `user_agent: optional string or null`

      - `FederatedActor object`

        An external identity asserted by a trusted provider — a cloud-provider
        gateway or a customer-registered federation issuer — acting without an
        Anthropic-provisioned account or service account.

        - `type: optional "federated_actor"`

          default: federated_actor

        - `provider: Aws or Azure or Gcp or Oidc`

          - `Aws object`

            Asserting party: the AWS account the organization is bound to.

            - `type: optional "aws"`

              default: aws

            - `account_id: string`

            - `signed_principal: string`

              The AWS-signed ARN of the IAM principal that requested the token.

          - `Azure object`

            Asserting party: the Azure subscription the organization is bound to.

            - `type: optional "azure"`

              default: azure

            - `subscription_id: string`

          - `Gcp object`

            Asserting party: the GCP project the organization is bound to.

            - `type: optional "gcp"`

              default: gcp

            - `project_number: string`

          - `Oidc object`

            Asserting party: a customer-registered OIDC federation issuer.

            - `type: optional "oidc"`

              default: oidc

            - `issuer: optional string or null`

              The federation issuer's URL. Null when the presented credential failed verification.

        - `ip_address: optional string or null`

        - `subject: optional string or null`

          The provider's verified identifier for the caller; its form depends on the provider.

        - `user_agent: optional string or null`

      - `AttestedDeviceActor object`

        An attested mobile device authenticated via Apple App Attest.

        - `type: optional "attested_device_actor"`

          default: attested_device_actor

        - `external_client_id: string`

        - `kid_hash: string`

        - `ip_address: optional string or null`

        - `user_agent: optional string or null`

    - `group_id: string`

      Tagged ID of the group whose project shares were revoked.

    - `revoked_count: number`

      Number of distinct projects whose share with this group was revoked.

    - `id: optional string`

      Unique identifier for the activity e.g. 'activity_abcd1234'

    - `claude_project_ids: optional array of string`

      Tagged IDs of the projects whose share with this group was revoked.

    - `created_at: optional string`

      When this activity occurred.

      format: date-time

    - `organization_id: optional string or null`

      Organization ID this activity is associated with

    - `organization_uuid: optional string or null`

      Organization UUID where the activity occurred. Null when the activity is not tied to an organization (for example, login and logout events or calls to the Compliance API).

  - `GroupSkillSharesRevoked object`

    An RBAC group's skill shares in one organization were revoked in bulk.

    - `type: optional "group_skill_shares_revoked"`

      default: group_skill_shares_revoked

    - `actor: APIActor or UserActor or UnauthenticatedUserActor or 9 more`

      - `APIActor object`

        - `type: optional "api_actor"`

          default: api_actor

        - `api_key_id: string`

        - `ip_address: string`

        - `user_agent: string`

      - `UserActor object`

        - `type: optional "user_actor"`

          default: user_actor

        - `email_address: string`

          format: email

        - `ip_address: string`

        - `user_agent: string`

        - `user_id: string`

      - `UnauthenticatedUserActor object`

        - `type: optional "unauthenticated_user_actor"`

          default: unauthenticated_user_actor

        - `ip_address: string`

        - `user_agent: string`

        - `unauthenticated_email_address: optional string or null`

          format: email

      - `AnthropicActor object`

        - `type: optional "anthropic_actor"`

          default: anthropic_actor

        - `email_address: optional string or null`

          format: email

      - `SystemActor object`

        Automated background processing performed by Anthropic systems, acting
        without a user or customer credential.

        - `type: optional "system_actor"`

          default: system_actor

        - `service: optional string or null`

          Name of the automated process that performed the action, when known.

      - `AgentActor object`

        An agent acting under its own identity rather than a user's.

        - `type: optional "agent_actor"`

          default: agent_actor

        - `agent_id: string`

          The agent's ID, such as "cagt_01HX...".

      - `AdminAPIKeyActor object`

        - `type: optional "admin_api_key_actor"`

          default: admin_api_key_actor

        - `admin_api_key_id: string`

        - `ip_address: string`

        - `user_agent: string`

      - `ServiceAccountActor object`

        - `type: optional "service_account_actor"`

          default: service_account_actor

        - `ip_address: string`

        - `service_account_id: string`

        - `user_agent: string`

      - `ScimDirectorySyncActor object`

        - `type: optional "scim_directory_sync_actor"`

          default: scim_directory_sync_actor

        - `directory_id: string`

        - `workos_event_id: string`

        - `idp_connection_type: optional string or null`

      - `FederatedIdentityActor object`

        A federated external workload authenticated via a verified OIDC token.

        Carries the verified issuer, subject, and audience claims from the
        presented JWT.

        - `type: optional "federated_identity_actor"`

          default: federated_identity_actor

        - `issuer: string`

        - `subject: string`

        - `audience: optional array of string`

        - `ip_address: optional string or null`

        - `user_agent: optional string or null`

      - `FederatedActor object`

        An external identity asserted by a trusted provider — a cloud-provider
        gateway or a customer-registered federation issuer — acting without an
        Anthropic-provisioned account or service account.

        - `type: optional "federated_actor"`

          default: federated_actor

        - `provider: Aws or Azure or Gcp or Oidc`

          - `Aws object`

            Asserting party: the AWS account the organization is bound to.

            - `type: optional "aws"`

              default: aws

            - `account_id: string`

            - `signed_principal: string`

              The AWS-signed ARN of the IAM principal that requested the token.

          - `Azure object`

            Asserting party: the Azure subscription the organization is bound to.

            - `type: optional "azure"`

              default: azure

            - `subscription_id: string`

          - `Gcp object`

            Asserting party: the GCP project the organization is bound to.

            - `type: optional "gcp"`

              default: gcp

            - `project_number: string`

          - `Oidc object`

            Asserting party: a customer-registered OIDC federation issuer.

            - `type: optional "oidc"`

              default: oidc

            - `issuer: optional string or null`

              The federation issuer's URL. Null when the presented credential failed verification.

        - `ip_address: optional string or null`

        - `subject: optional string or null`

          The provider's verified identifier for the caller; its form depends on the provider.

        - `user_agent: optional string or null`

      - `AttestedDeviceActor object`

        An attested mobile device authenticated via Apple App Attest.

        - `type: optional "attested_device_actor"`

          default: attested_device_actor

        - `external_client_id: string`

        - `kid_hash: string`

        - `ip_address: optional string or null`

        - `user_agent: optional string or null`

    - `group_id: string`

      Tagged ID of the group whose skill shares were revoked.

    - `revoked_count: number`

      Number of distinct skills and plugins whose share with this group was revoked: the combined size of `skill_ids` and `plugin_ids`.

    - `id: optional string`

      Unique identifier for the activity e.g. 'activity_abcd1234'

    - `created_at: optional string`

      When this activity occurred.

      format: date-time

    - `organization_id: optional string or null`

      Organization ID this activity is associated with

    - `organization_uuid: optional string or null`

      Organization UUID where the activity occurred. Null when the activity is not tied to an organization (for example, login and logout events or calls to the Compliance API).

    - `plugin_ids: optional array of string`

      Tagged IDs of the plugins whose share with this group was revoked.

    - `skill_ids: optional array of string`

      Tagged IDs of the skills whose share with this group was revoked.

  - `GroupUpdated object`

    A group was updated (RBAC admin or SCIM provisioning).

    - `type: optional "group_updated"`

      default: group_updated

    - `actor: APIActor or UserActor or UnauthenticatedUserActor or 9 more`

      - `APIActor object`

        - `type: optional "api_actor"`

          default: api_actor

        - `api_key_id: string`

        - `ip_address: string`

        - `user_agent: string`

      - `UserActor object`

        - `type: optional "user_actor"`

          default: user_actor

        - `email_address: string`

          format: email

        - `ip_address: string`

        - `user_agent: string`

        - `user_id: string`

      - `UnauthenticatedUserActor object`

        - `type: optional "unauthenticated_user_actor"`

          default: unauthenticated_user_actor

        - `ip_address: string`

        - `user_agent: string`

        - `unauthenticated_email_address: optional string or null`

          format: email

      - `AnthropicActor object`

        - `type: optional "anthropic_actor"`

          default: anthropic_actor

        - `email_address: optional string or null`

          format: email

      - `SystemActor object`

        Automated background processing performed by Anthropic systems, acting
        without a user or customer credential.

        - `type: optional "system_actor"`

          default: system_actor

        - `service: optional string or null`

          Name of the automated process that performed the action, when known.

      - `AgentActor object`

        An agent acting under its own identity rather than a user's.

        - `type: optional "agent_actor"`

          default: agent_actor

        - `agent_id: string`

          The agent's ID, such as "cagt_01HX...".

      - `AdminAPIKeyActor object`

        - `type: optional "admin_api_key_actor"`

          default: admin_api_key_actor

        - `admin_api_key_id: string`

        - `ip_address: string`

        - `user_agent: string`

      - `ServiceAccountActor object`

        - `type: optional "service_account_actor"`

          default: service_account_actor

        - `ip_address: string`

        - `service_account_id: string`

        - `user_agent: string`

      - `ScimDirectorySyncActor object`

        - `type: optional "scim_directory_sync_actor"`

          default: scim_directory_sync_actor

        - `directory_id: string`

        - `workos_event_id: string`

        - `idp_connection_type: optional string or null`

      - `FederatedIdentityActor object`

        A federated external workload authenticated via a verified OIDC token.

        Carries the verified issuer, subject, and audience claims from the
        presented JWT.

        - `type: optional "federated_identity_actor"`

          default: federated_identity_actor

        - `issuer: string`

        - `subject: string`

        - `audience: optional array of string`

        - `ip_address: optional string or null`

        - `user_agent: optional string or null`

      - `FederatedActor object`

        An external identity asserted by a trusted provider — a cloud-provider
        gateway or a customer-registered federation issuer — acting without an
        Anthropic-provisioned account or service account.

        - `type: optional "federated_actor"`

          default: federated_actor

        - `provider: Aws or Azure or Gcp or Oidc`

          - `Aws object`

            Asserting party: the AWS account the organization is bound to.

            - `type: optional "aws"`

              default: aws

            - `account_id: string`

            - `signed_principal: string`

              The AWS-signed ARN of the IAM principal that requested the token.

          - `Azure object`

            Asserting party: the Azure subscription the organization is bound to.

            - `type: optional "azure"`

              default: azure

            - `subscription_id: string`

          - `Gcp object`

            Asserting party: the GCP project the organization is bound to.

            - `type: optional "gcp"`

              default: gcp

            - `project_number: string`

          - `Oidc object`

            Asserting party: a customer-registered OIDC federation issuer.

            - `type: optional "oidc"`

              default: oidc

            - `issuer: optional string or null`

              The federation issuer's URL. Null when the presented credential failed verification.

        - `ip_address: optional string or null`

        - `subject: optional string or null`

          The provider's verified identifier for the caller; its form depends on the provider.

        - `user_agent: optional string or null`

      - `AttestedDeviceActor object`

        An attested mobile device authenticated via Apple App Attest.

        - `type: optional "attested_device_actor"`

          default: attested_device_actor

        - `external_client_id: string`

        - `kid_hash: string`

        - `ip_address: optional string or null`

        - `user_agent: optional string or null`

    - `group_id: string`

      Tagged ID of the updated group

    - `id: optional string`

      Unique identifier for the activity e.g. 'activity_abcd1234'

    - `created_at: optional string`

      When this activity occurred.

      format: date-time

    - `organization_id: optional string or null`

      Organization ID this activity is associated with

    - `organization_uuid: optional string or null`

      Organization UUID where the activity occurred. Null when the activity is not tied to an organization (for example, login and logout events or calls to the Compliance API).

  - `GroupViewed object`

    A group was viewed.

    - `type: optional "group_viewed"`

      default: group_viewed

    - `actor: APIActor or UserActor or UnauthenticatedUserActor or 9 more`

      - `APIActor object`

        - `type: optional "api_actor"`

          default: api_actor

        - `api_key_id: string`

        - `ip_address: string`

        - `user_agent: string`

      - `UserActor object`

        - `type: optional "user_actor"`

          default: user_actor

        - `email_address: string`

          format: email

        - `ip_address: string`

        - `user_agent: string`

        - `user_id: string`

      - `UnauthenticatedUserActor object`

        - `type: optional "unauthenticated_user_actor"`

          default: unauthenticated_user_actor

        - `ip_address: string`

        - `user_agent: string`

        - `unauthenticated_email_address: optional string or null`

          format: email

      - `AnthropicActor object`

        - `type: optional "anthropic_actor"`

          default: anthropic_actor

        - `email_address: optional string or null`

          format: email

      - `SystemActor object`

        Automated background processing performed by Anthropic systems, acting
        without a user or customer credential.

        - `type: optional "system_actor"`

          default: system_actor

        - `service: optional string or null`

          Name of the automated process that performed the action, when known.

      - `AgentActor object`

        An agent acting under its own identity rather than a user's.

        - `type: optional "agent_actor"`

          default: agent_actor

        - `agent_id: string`

          The agent's ID, such as "cagt_01HX...".

      - `AdminAPIKeyActor object`

        - `type: optional "admin_api_key_actor"`

          default: admin_api_key_actor

        - `admin_api_key_id: string`

        - `ip_address: string`

        - `user_agent: string`

      - `ServiceAccountActor object`

        - `type: optional "service_account_actor"`

          default: service_account_actor

        - `ip_address: string`

        - `service_account_id: string`

        - `user_agent: string`

      - `ScimDirectorySyncActor object`

        - `type: optional "scim_directory_sync_actor"`

          default: scim_directory_sync_actor

        - `directory_id: string`

        - `workos_event_id: string`

        - `idp_connection_type: optional string or null`

      - `FederatedIdentityActor object`

        A federated external workload authenticated via a verified OIDC token.

        Carries the verified issuer, subject, and audience claims from the
        presented JWT.

        - `type: optional "federated_identity_actor"`

          default: federated_identity_actor

        - `issuer: string`

        - `subject: string`

        - `audience: optional array of string`

        - `ip_address: optional string or null`

        - `user_agent: optional string or null`

      - `FederatedActor object`

        An external identity asserted by a trusted provider — a cloud-provider
        gateway or a customer-registered federation issuer — acting without an
        Anthropic-provisioned account or service account.

        - `type: optional "federated_actor"`

          default: federated_actor

        - `provider: Aws or Azure or Gcp or Oidc`

          - `Aws object`

            Asserting party: the AWS account the organization is bound to.

            - `type: optional "aws"`

              default: aws

            - `account_id: string`

            - `signed_principal: string`

              The AWS-signed ARN of the IAM principal that requested the token.

          - `Azure object`

            Asserting party: the Azure subscription the organization is bound to.

            - `type: optional "azure"`

              default: azure

            - `subscription_id: string`

          - `Gcp object`

            Asserting party: the GCP project the organization is bound to.

            - `type: optional "gcp"`

              default: gcp

            - `project_number: string`

          - `Oidc object`

            Asserting party: a customer-registered OIDC federation issuer.

            - `type: optional "oidc"`

              default: oidc

            - `issuer: optional string or null`

              The federation issuer's URL. Null when the presented credential failed verification.

        - `ip_address: optional string or null`

        - `subject: optional string or null`

          The provider's verified identifier for the caller; its form depends on the provider.

        - `user_agent: optional string or null`

      - `AttestedDeviceActor object`

        An attested mobile device authenticated via Apple App Attest.

        - `type: optional "attested_device_actor"`

          default: attested_device_actor

        - `external_client_id: string`

        - `kid_hash: string`

        - `ip_address: optional string or null`

        - `user_agent: optional string or null`

    - `group_id: string`

      Tagged ID of the viewed group

    - `id: optional string`

      Unique identifier for the activity e.g. 'activity_abcd1234'

    - `created_at: optional string`

      When this activity occurred.

      format: date-time

    - `organization_id: optional string or null`

      Organization ID this activity is associated with

    - `organization_uuid: optional string or null`

      Organization UUID where the activity occurred. Null when the activity is not tied to an organization (for example, login and logout events or calls to the Compliance API).

  - `GroupVisibilityUpdated object`

    An RBAC group's visibility policy was updated.

    - `type: optional "group_visibility_updated"`

      default: group_visibility_updated

    - `actor: APIActor or UserActor or UnauthenticatedUserActor or 9 more`

      - `APIActor object`

        - `type: optional "api_actor"`

          default: api_actor

        - `api_key_id: string`

        - `ip_address: string`

        - `user_agent: string`

      - `UserActor object`

        - `type: optional "user_actor"`

          default: user_actor

        - `email_address: string`

          format: email

        - `ip_address: string`

        - `user_agent: string`

        - `user_id: string`

      - `UnauthenticatedUserActor object`

        - `type: optional "unauthenticated_user_actor"`

          default: unauthenticated_user_actor

        - `ip_address: string`

        - `user_agent: string`

        - `unauthenticated_email_address: optional string or null`

          format: email

      - `AnthropicActor object`

        - `type: optional "anthropic_actor"`

          default: anthropic_actor

        - `email_address: optional string or null`

          format: email

      - `SystemActor object`

        Automated background processing performed by Anthropic systems, acting
        without a user or customer credential.

        - `type: optional "system_actor"`

          default: system_actor

        - `service: optional string or null`

          Name of the automated process that performed the action, when known.

      - `AgentActor object`

        An agent acting under its own identity rather than a user's.

        - `type: optional "agent_actor"`

          default: agent_actor

        - `agent_id: string`

          The agent's ID, such as "cagt_01HX...".

      - `AdminAPIKeyActor object`

        - `type: optional "admin_api_key_actor"`

          default: admin_api_key_actor

        - `admin_api_key_id: string`

        - `ip_address: string`

        - `user_agent: string`

      - `ServiceAccountActor object`

        - `type: optional "service_account_actor"`

          default: service_account_actor

        - `ip_address: string`

        - `service_account_id: string`

        - `user_agent: string`

      - `ScimDirectorySyncActor object`

        - `type: optional "scim_directory_sync_actor"`

          default: scim_directory_sync_actor

        - `directory_id: string`

        - `workos_event_id: string`

        - `idp_connection_type: optional string or null`

      - `FederatedIdentityActor object`

        A federated external workload authenticated via a verified OIDC token.

        Carries the verified issuer, subject, and audience claims from the
        presented JWT.

        - `type: optional "federated_identity_actor"`

          default: federated_identity_actor

        - `issuer: string`

        - `subject: string`

        - `audience: optional array of string`

        - `ip_address: optional string or null`

        - `user_agent: optional string or null`

      - `FederatedActor object`

        An external identity asserted by a trusted provider — a cloud-provider
        gateway or a customer-registered federation issuer — acting without an
        Anthropic-provisioned account or service account.

        - `type: optional "federated_actor"`

          default: federated_actor

        - `provider: Aws or Azure or Gcp or Oidc`

          - `Aws object`

            Asserting party: the AWS account the organization is bound to.

            - `type: optional "aws"`

              default: aws

            - `account_id: string`

            - `signed_principal: string`

              The AWS-signed ARN of the IAM principal that requested the token.

          - `Azure object`

            Asserting party: the Azure subscription the organization is bound to.

            - `type: optional "azure"`

              default: azure

            - `subscription_id: string`

          - `Gcp object`

            Asserting party: the GCP project the organization is bound to.

            - `type: optional "gcp"`

              default: gcp

            - `project_number: string`

          - `Oidc object`

            Asserting party: a customer-registered OIDC federation issuer.

            - `type: optional "oidc"`

              default: oidc

            - `issuer: optional string or null`

              The federation issuer's URL. Null when the presented credential failed verification.

        - `ip_address: optional string or null`

        - `subject: optional string or null`

          The provider's verified identifier for the caller; its form depends on the provider.

        - `user_agent: optional string or null`

      - `AttestedDeviceActor object`

        An attested mobile device authenticated via Apple App Attest.

        - `type: optional "attested_device_actor"`

          default: attested_device_actor

        - `external_client_id: string`

        - `kid_hash: string`

        - `ip_address: optional string or null`

        - `user_agent: optional string or null`

    - `group_id: string`

      Tagged ID of the group whose visibility policy was updated.

    - `id: optional string`

      Unique identifier for the activity e.g. 'activity_abcd1234'

    - `created_at: optional string`

      When this activity occurred.

      format: date-time

    - `organization_id: optional string or null`

      Organization ID this activity is associated with

    - `organization_uuid: optional string or null`

      Organization UUID where the activity occurred. Null when the activity is not tied to an organization (for example, login and logout events or calls to the Compliance API).

    - `policies: optional array of object`

      The group's visibility policy after this update.

      - `audience: "everyone" or "members" or "none" or "unspecified"`

        The audience granted this visibility facet.

        - `"everyone"`

        - `"members"`

        - `"none"`

        - `"unspecified"`

      - `visibility_type: "discover" or "share_with" or "unspecified" or "view_members"`

        The visibility facet this entry grants.

        - `"discover"`

        - `"share_with"`

        - `"unspecified"`

        - `"view_members"`

    - `previous_policies: optional array of object`

      The group's visibility policy before this update.

      - `audience: "everyone" or "members" or "none" or "unspecified"`

        The audience granted this visibility facet.

        - `"everyone"`

        - `"members"`

        - `"none"`

        - `"unspecified"`

      - `visibility_type: "discover" or "share_with" or "unspecified" or "view_members"`

        The visibility facet this entry grants.

        - `"discover"`

        - `"share_with"`

        - `"unspecified"`

        - `"view_members"`

  - `InferenceHooksCircuitBreakerTripped object`

    The organization's Inference hooks circuit breaker tripped automatically: calls to the organization's Inference hooks endpoint crossed a failure threshold, and inspection was suspended to protect live traffic. While tripped, requests are handled according to the organization's failure handling setting — allowed through uninspected (fail open) or rejected (fail closed) — and no per-request Inference hooks activities are recorded. Inspection turns back on by itself once the organization's Inference hooks endpoint returns a valid allow or deny answer to Anthropic's test request again, at least 3 minutes after the trip. An administrator can also end the tripped state by re-enabling Inference hooks inspection. If an administrator saves the Inference hooks settings after the trip (even without changing anything) or generates a new signing secret, inspection no longer turns back on by itself and stays off until an administrator re-enables it.

    - `type: optional "inference_hooks_circuit_breaker_tripped"`

      default: inference_hooks_circuit_breaker_tripped

    - `actor: APIActor or UserActor or UnauthenticatedUserActor or 9 more`

      - `APIActor object`

        - `type: optional "api_actor"`

          default: api_actor

        - `api_key_id: string`

        - `ip_address: string`

        - `user_agent: string`

      - `UserActor object`

        - `type: optional "user_actor"`

          default: user_actor

        - `email_address: string`

          format: email

        - `ip_address: string`

        - `user_agent: string`

        - `user_id: string`

      - `UnauthenticatedUserActor object`

        - `type: optional "unauthenticated_user_actor"`

          default: unauthenticated_user_actor

        - `ip_address: string`

        - `user_agent: string`

        - `unauthenticated_email_address: optional string or null`

          format: email

      - `AnthropicActor object`

        - `type: optional "anthropic_actor"`

          default: anthropic_actor

        - `email_address: optional string or null`

          format: email

      - `SystemActor object`

        Automated background processing performed by Anthropic systems, acting
        without a user or customer credential.

        - `type: optional "system_actor"`

          default: system_actor

        - `service: optional string or null`

          Name of the automated process that performed the action, when known.

      - `AgentActor object`

        An agent acting under its own identity rather than a user's.

        - `type: optional "agent_actor"`

          default: agent_actor

        - `agent_id: string`

          The agent's ID, such as "cagt_01HX...".

      - `AdminAPIKeyActor object`

        - `type: optional "admin_api_key_actor"`

          default: admin_api_key_actor

        - `admin_api_key_id: string`

        - `ip_address: string`

        - `user_agent: string`

      - `ServiceAccountActor object`

        - `type: optional "service_account_actor"`

          default: service_account_actor

        - `ip_address: string`

        - `service_account_id: string`

        - `user_agent: string`

      - `ScimDirectorySyncActor object`

        - `type: optional "scim_directory_sync_actor"`

          default: scim_directory_sync_actor

        - `directory_id: string`

        - `workos_event_id: string`

        - `idp_connection_type: optional string or null`

      - `FederatedIdentityActor object`

        A federated external workload authenticated via a verified OIDC token.

        Carries the verified issuer, subject, and audience claims from the
        presented JWT.

        - `type: optional "federated_identity_actor"`

          default: federated_identity_actor

        - `issuer: string`

        - `subject: string`

        - `audience: optional array of string`

        - `ip_address: optional string or null`

        - `user_agent: optional string or null`

      - `FederatedActor object`

        An external identity asserted by a trusted provider — a cloud-provider
        gateway or a customer-registered federation issuer — acting without an
        Anthropic-provisioned account or service account.

        - `type: optional "federated_actor"`

          default: federated_actor

        - `provider: Aws or Azure or Gcp or Oidc`

          - `Aws object`

            Asserting party: the AWS account the organization is bound to.

            - `type: optional "aws"`

              default: aws

            - `account_id: string`

            - `signed_principal: string`

              The AWS-signed ARN of the IAM principal that requested the token.

          - `Azure object`

            Asserting party: the Azure subscription the organization is bound to.

            - `type: optional "azure"`

              default: azure

            - `subscription_id: string`

          - `Gcp object`

            Asserting party: the GCP project the organization is bound to.

            - `type: optional "gcp"`

              default: gcp

            - `project_number: string`

          - `Oidc object`

            Asserting party: a customer-registered OIDC federation issuer.

            - `type: optional "oidc"`

              default: oidc

            - `issuer: optional string or null`

              The federation issuer's URL. Null when the presented credential failed verification.

        - `ip_address: optional string or null`

        - `subject: optional string or null`

          The provider's verified identifier for the caller; its form depends on the provider.

        - `user_agent: optional string or null`

      - `AttestedDeviceActor object`

        An attested mobile device authenticated via Apple App Attest.

        - `type: optional "attested_device_actor"`

          default: attested_device_actor

        - `external_client_id: string`

        - `kid_hash: string`

        - `ip_address: optional string or null`

        - `user_agent: optional string or null`

    - `fail_mode: string`

      The failure handling in effect when the breaker tripped: "fail_open" (requests proceed uninspected) or "fail_closed" (requests are rejected).

    - `trigger_reason: string`

      The kind of failure that crossed the threshold. Currently always "webhook_error": repeated failures of calls to the organization's Inference hooks endpoint.

    - `id: optional string`

      Unique identifier for the activity e.g. 'activity_abcd1234'

    - `created_at: optional string`

      When this activity occurred.

      format: date-time

    - `organization_id: optional string or null`

      Organization ID this activity is associated with

    - `organization_uuid: optional string or null`

      Organization UUID where the activity occurred. Null when the activity is not tied to an organization (for example, login and logout events or calls to the Compliance API).

    - `surface: optional string or null`

      The product surface of the request whose failure tripped the breaker, e.g. "claude-ai" or "claude-code".

  - `InferenceHooksRequestDenied object`

    Inference hooks inspection denied a request. The request was blocked.

    - `type: optional "inference_hooks_request_denied"`

      default: inference_hooks_request_denied

    - `actor: APIActor or UserActor or UnauthenticatedUserActor or 9 more`

      - `APIActor object`

        - `type: optional "api_actor"`

          default: api_actor

        - `api_key_id: string`

        - `ip_address: string`

        - `user_agent: string`

      - `UserActor object`

        - `type: optional "user_actor"`

          default: user_actor

        - `email_address: string`

          format: email

        - `ip_address: string`

        - `user_agent: string`

        - `user_id: string`

      - `UnauthenticatedUserActor object`

        - `type: optional "unauthenticated_user_actor"`

          default: unauthenticated_user_actor

        - `ip_address: string`

        - `user_agent: string`

        - `unauthenticated_email_address: optional string or null`

          format: email

      - `AnthropicActor object`

        - `type: optional "anthropic_actor"`

          default: anthropic_actor

        - `email_address: optional string or null`

          format: email

      - `SystemActor object`

        Automated background processing performed by Anthropic systems, acting
        without a user or customer credential.

        - `type: optional "system_actor"`

          default: system_actor

        - `service: optional string or null`

          Name of the automated process that performed the action, when known.

      - `AgentActor object`

        An agent acting under its own identity rather than a user's.

        - `type: optional "agent_actor"`

          default: agent_actor

        - `agent_id: string`

          The agent's ID, such as "cagt_01HX...".

      - `AdminAPIKeyActor object`

        - `type: optional "admin_api_key_actor"`

          default: admin_api_key_actor

        - `admin_api_key_id: string`

        - `ip_address: string`

        - `user_agent: string`

      - `ServiceAccountActor object`

        - `type: optional "service_account_actor"`

          default: service_account_actor

        - `ip_address: string`

        - `service_account_id: string`

        - `user_agent: string`

      - `ScimDirectorySyncActor object`

        - `type: optional "scim_directory_sync_actor"`

          default: scim_directory_sync_actor

        - `directory_id: string`

        - `workos_event_id: string`

        - `idp_connection_type: optional string or null`

      - `FederatedIdentityActor object`

        A federated external workload authenticated via a verified OIDC token.

        Carries the verified issuer, subject, and audience claims from the
        presented JWT.

        - `type: optional "federated_identity_actor"`

          default: federated_identity_actor

        - `issuer: string`

        - `subject: string`

        - `audience: optional array of string`

        - `ip_address: optional string or null`

        - `user_agent: optional string or null`

      - `FederatedActor object`

        An external identity asserted by a trusted provider — a cloud-provider
        gateway or a customer-registered federation issuer — acting without an
        Anthropic-provisioned account or service account.

        - `type: optional "federated_actor"`

          default: federated_actor

        - `provider: Aws or Azure or Gcp or Oidc`

          - `Aws object`

            Asserting party: the AWS account the organization is bound to.

            - `type: optional "aws"`

              default: aws

            - `account_id: string`

            - `signed_principal: string`

              The AWS-signed ARN of the IAM principal that requested the token.

          - `Azure object`

            Asserting party: the Azure subscription the organization is bound to.

            - `type: optional "azure"`

              default: azure

            - `subscription_id: string`

          - `Gcp object`

            Asserting party: the GCP project the organization is bound to.

            - `type: optional "gcp"`

              default: gcp

            - `project_number: string`

          - `Oidc object`

            Asserting party: a customer-registered OIDC federation issuer.

            - `type: optional "oidc"`

              default: oidc

            - `issuer: optional string or null`

              The federation issuer's URL. Null when the presented credential failed verification.

        - `ip_address: optional string or null`

        - `subject: optional string or null`

          The provider's verified identifier for the caller; its form depends on the provider.

        - `user_agent: optional string or null`

      - `AttestedDeviceActor object`

        An attested mobile device authenticated via Apple App Attest.

        - `type: optional "attested_device_actor"`

          default: attested_device_actor

        - `external_client_id: string`

        - `kid_hash: string`

        - `ip_address: optional string or null`

        - `user_agent: optional string or null`

    - `id: optional string`

      Unique identifier for the activity e.g. 'activity_abcd1234'

    - `conversation_id: optional string or null`

      The conversation the denied request belonged to, when available. The identifier format depends on `surface`.

    - `created_at: optional string`

      When this activity occurred.

      format: date-time

    - `event: optional string or null`

      Which hook event the Inference hooks endpoint denied, the same value it received as `type`: "prompt" (the request's prompt, inspected before the model ran), "tool_call" (the tool calls in a model response, inspected before any of them ran) or "file" (an uploaded file, inspected before it was stored). Absent means "prompt".

    - `organization_id: optional string or null`

      Organization ID this activity is associated with

    - `organization_uuid: optional string or null`

      Organization UUID where the activity occurred. Null when the activity is not tied to an organization (for example, login and logout events or calls to the Compliance API).

    - `reference_id: optional string or null`

      The Inference hooks endpoint's own identifier for this scan, when it returned one — lets this denial be matched to the corresponding record in the inspection provider's console.

    - `request_id: optional string or null`

      Anthropic's identifier for the denied request — the same value sent to the Inference hooks endpoint as `request_id`.

    - `surface: optional string or null`

      The product surface the request came from, e.g. "claude-ai" or "claude-code".

  - `InferenceHooksRequestFailedOpen object`

    A request proceeded without Inference hooks inspection because a verdict could not be obtained and the organization's Inference hooks configuration is set to fail open.

    - `type: optional "inference_hooks_request_failed_open"`

      default: inference_hooks_request_failed_open

    - `actor: APIActor or UserActor or UnauthenticatedUserActor or 9 more`

      - `APIActor object`

        - `type: optional "api_actor"`

          default: api_actor

        - `api_key_id: string`

        - `ip_address: string`

        - `user_agent: string`

      - `UserActor object`

        - `type: optional "user_actor"`

          default: user_actor

        - `email_address: string`

          format: email

        - `ip_address: string`

        - `user_agent: string`

        - `user_id: string`

      - `UnauthenticatedUserActor object`

        - `type: optional "unauthenticated_user_actor"`

          default: unauthenticated_user_actor

        - `ip_address: string`

        - `user_agent: string`

        - `unauthenticated_email_address: optional string or null`

          format: email

      - `AnthropicActor object`

        - `type: optional "anthropic_actor"`

          default: anthropic_actor

        - `email_address: optional string or null`

          format: email

      - `SystemActor object`

        Automated background processing performed by Anthropic systems, acting
        without a user or customer credential.

        - `type: optional "system_actor"`

          default: system_actor

        - `service: optional string or null`

          Name of the automated process that performed the action, when known.

      - `AgentActor object`

        An agent acting under its own identity rather than a user's.

        - `type: optional "agent_actor"`

          default: agent_actor

        - `agent_id: string`

          The agent's ID, such as "cagt_01HX...".

      - `AdminAPIKeyActor object`

        - `type: optional "admin_api_key_actor"`

          default: admin_api_key_actor

        - `admin_api_key_id: string`

        - `ip_address: string`

        - `user_agent: string`

      - `ServiceAccountActor object`

        - `type: optional "service_account_actor"`

          default: service_account_actor

        - `ip_address: string`

        - `service_account_id: string`

        - `user_agent: string`

      - `ScimDirectorySyncActor object`

        - `type: optional "scim_directory_sync_actor"`

          default: scim_directory_sync_actor

        - `directory_id: string`

        - `workos_event_id: string`

        - `idp_connection_type: optional string or null`

      - `FederatedIdentityActor object`

        A federated external workload authenticated via a verified OIDC token.

        Carries the verified issuer, subject, and audience claims from the
        presented JWT.

        - `type: optional "federated_identity_actor"`

          default: federated_identity_actor

        - `issuer: string`

        - `subject: string`

        - `audience: optional array of string`

        - `ip_address: optional string or null`

        - `user_agent: optional string or null`

      - `FederatedActor object`

        An external identity asserted by a trusted provider — a cloud-provider
        gateway or a customer-registered federation issuer — acting without an
        Anthropic-provisioned account or service account.

        - `type: optional "federated_actor"`

          default: federated_actor

        - `provider: Aws or Azure or Gcp or Oidc`

          - `Aws object`

            Asserting party: the AWS account the organization is bound to.

            - `type: optional "aws"`

              default: aws

            - `account_id: string`

            - `signed_principal: string`

              The AWS-signed ARN of the IAM principal that requested the token.

          - `Azure object`

            Asserting party: the Azure subscription the organization is bound to.

            - `type: optional "azure"`

              default: azure

            - `subscription_id: string`

          - `Gcp object`

            Asserting party: the GCP project the organization is bound to.

            - `type: optional "gcp"`

              default: gcp

            - `project_number: string`

          - `Oidc object`

            Asserting party: a customer-registered OIDC federation issuer.

            - `type: optional "oidc"`

              default: oidc

            - `issuer: optional string or null`

              The federation issuer's URL. Null when the presented credential failed verification.

        - `ip_address: optional string or null`

        - `subject: optional string or null`

          The provider's verified identifier for the caller; its form depends on the provider.

        - `user_agent: optional string or null`

      - `AttestedDeviceActor object`

        An attested mobile device authenticated via Apple App Attest.

        - `type: optional "attested_device_actor"`

          default: attested_device_actor

        - `external_client_id: string`

        - `kid_hash: string`

        - `ip_address: optional string or null`

        - `user_agent: optional string or null`

    - `reason: "endpoint_error" or "endpoint_timeout" or "internal_error" or "unspecified"`

      Why Inference hooks inspection did not return a verdict.

      - `"endpoint_error"`

      - `"endpoint_timeout"`

      - `"internal_error"`

      - `"unspecified"`

    - `id: optional string`

      Unique identifier for the activity e.g. 'activity_abcd1234'

    - `conversation_id: optional string or null`

      The conversation the request belonged to, when available. The identifier format depends on `surface`.

    - `created_at: optional string`

      When this activity occurred.

      format: date-time

    - `event: optional string or null`

      Set to "file" for an uploaded file that went ahead without a verdict, the value a call to the Inference hooks endpoint carries as `type` for a file. Absent means the request's prompt or its tool calls.

    - `organization_id: optional string or null`

      Organization ID this activity is associated with

    - `organization_uuid: optional string or null`

      Organization UUID where the activity occurred. Null when the activity is not tied to an organization (for example, login and logout events or calls to the Compliance API).

    - `request_id: optional string or null`

      Anthropic's identifier for the request that proceeded uninspected. When a call to the Inference hooks endpoint was made for this request, it carried this value as `request_id`.

    - `surface: optional string or null`

      The product surface the request came from, e.g. "claude-ai" or "claude-code".

  - `IntegrationUserConnected object`

    User connected to an integration.

    - `type: optional "integration_user_connected"`

      default: integration_user_connected

    - `actor: APIActor or UserActor or UnauthenticatedUserActor or 9 more`

      - `APIActor object`

        - `type: optional "api_actor"`

          default: api_actor

        - `api_key_id: string`

        - `ip_address: string`

        - `user_agent: string`

      - `UserActor object`

        - `type: optional "user_actor"`

          default: user_actor

        - `email_address: string`

          format: email

        - `ip_address: string`

        - `user_agent: string`

        - `user_id: string`

      - `UnauthenticatedUserActor object`

        - `type: optional "unauthenticated_user_actor"`

          default: unauthenticated_user_actor

        - `ip_address: string`

        - `user_agent: string`

        - `unauthenticated_email_address: optional string or null`

          format: email

      - `AnthropicActor object`

        - `type: optional "anthropic_actor"`

          default: anthropic_actor

        - `email_address: optional string or null`

          format: email

      - `SystemActor object`

        Automated background processing performed by Anthropic systems, acting
        without a user or customer credential.

        - `type: optional "system_actor"`

          default: system_actor

        - `service: optional string or null`

          Name of the automated process that performed the action, when known.

      - `AgentActor object`

        An agent acting under its own identity rather than a user's.

        - `type: optional "agent_actor"`

          default: agent_actor

        - `agent_id: string`

          The agent's ID, such as "cagt_01HX...".

      - `AdminAPIKeyActor object`

        - `type: optional "admin_api_key_actor"`

          default: admin_api_key_actor

        - `admin_api_key_id: string`

        - `ip_address: string`

        - `user_agent: string`

      - `ServiceAccountActor object`

        - `type: optional "service_account_actor"`

          default: service_account_actor

        - `ip_address: string`

        - `service_account_id: string`

        - `user_agent: string`

      - `ScimDirectorySyncActor object`

        - `type: optional "scim_directory_sync_actor"`

          default: scim_directory_sync_actor

        - `directory_id: string`

        - `workos_event_id: string`

        - `idp_connection_type: optional string or null`

      - `FederatedIdentityActor object`

        A federated external workload authenticated via a verified OIDC token.

        Carries the verified issuer, subject, and audience claims from the
        presented JWT.

        - `type: optional "federated_identity_actor"`

          default: federated_identity_actor

        - `issuer: string`

        - `subject: string`

        - `audience: optional array of string`

        - `ip_address: optional string or null`

        - `user_agent: optional string or null`

      - `FederatedActor object`

        An external identity asserted by a trusted provider — a cloud-provider
        gateway or a customer-registered federation issuer — acting without an
        Anthropic-provisioned account or service account.

        - `type: optional "federated_actor"`

          default: federated_actor

        - `provider: Aws or Azure or Gcp or Oidc`

          - `Aws object`

            Asserting party: the AWS account the organization is bound to.

            - `type: optional "aws"`

              default: aws

            - `account_id: string`

            - `signed_principal: string`

              The AWS-signed ARN of the IAM principal that requested the token.

          - `Azure object`

            Asserting party: the Azure subscription the organization is bound to.

            - `type: optional "azure"`

              default: azure

            - `subscription_id: string`

          - `Gcp object`

            Asserting party: the GCP project the organization is bound to.

            - `type: optional "gcp"`

              default: gcp

            - `project_number: string`

          - `Oidc object`

            Asserting party: a customer-registered OIDC federation issuer.

            - `type: optional "oidc"`

              default: oidc

            - `issuer: optional string or null`

              The federation issuer's URL. Null when the presented credential failed verification.

        - `ip_address: optional string or null`

        - `subject: optional string or null`

          The provider's verified identifier for the caller; its form depends on the provider.

        - `user_agent: optional string or null`

      - `AttestedDeviceActor object`

        An attested mobile device authenticated via Apple App Attest.

        - `type: optional "attested_device_actor"`

          default: attested_device_actor

        - `external_client_id: string`

        - `kid_hash: string`

        - `ip_address: optional string or null`

        - `user_agent: optional string or null`

    - `id: optional string`

      Unique identifier for the activity e.g. 'activity_abcd1234'

    - `created_at: optional string`

      When this activity occurred.

      format: date-time

    - `integration_type: optional string or null`

      The kind of integration the user connected, e.g. "github", "gdrive", "slack", or "mcp" for a remote MCP server.

    - `mcp_server_id: optional string or null`

      ID of the connected remote MCP server, when the integration is a remote MCP server.

    - `mcp_server_name: optional string or null`

      Display name of the connected remote MCP server, when the integration is a remote MCP server.

    - `organization_id: optional string or null`

      Organization ID this activity is associated with

    - `organization_uuid: optional string or null`

      Organization UUID where the activity occurred. Null when the activity is not tied to an organization (for example, login and logout events or calls to the Compliance API).

    - `token_vault_connect_mode: optional string or null`

      How a token vault credential sign-in was completed: "authorization_server" for a sign-in at an administrator-provided authorization server, or "mcp_server" for a sign-in at a tool server the organization has not registered as a connector.

  - `IntegrationUserDisconnected object`

    User disconnected from an integration.

    - `type: optional "integration_user_disconnected"`

      default: integration_user_disconnected

    - `actor: APIActor or UserActor or UnauthenticatedUserActor or 9 more`

      - `APIActor object`

        - `type: optional "api_actor"`

          default: api_actor

        - `api_key_id: string`

        - `ip_address: string`

        - `user_agent: string`

      - `UserActor object`

        - `type: optional "user_actor"`

          default: user_actor

        - `email_address: string`

          format: email

        - `ip_address: string`

        - `user_agent: string`

        - `user_id: string`

      - `UnauthenticatedUserActor object`

        - `type: optional "unauthenticated_user_actor"`

          default: unauthenticated_user_actor

        - `ip_address: string`

        - `user_agent: string`

        - `unauthenticated_email_address: optional string or null`

          format: email

      - `AnthropicActor object`

        - `type: optional "anthropic_actor"`

          default: anthropic_actor

        - `email_address: optional string or null`

          format: email

      - `SystemActor object`

        Automated background processing performed by Anthropic systems, acting
        without a user or customer credential.

        - `type: optional "system_actor"`

          default: system_actor

        - `service: optional string or null`

          Name of the automated process that performed the action, when known.

      - `AgentActor object`

        An agent acting under its own identity rather than a user's.

        - `type: optional "agent_actor"`

          default: agent_actor

        - `agent_id: string`

          The agent's ID, such as "cagt_01HX...".

      - `AdminAPIKeyActor object`

        - `type: optional "admin_api_key_actor"`

          default: admin_api_key_actor

        - `admin_api_key_id: string`

        - `ip_address: string`

        - `user_agent: string`

      - `ServiceAccountActor object`

        - `type: optional "service_account_actor"`

          default: service_account_actor

        - `ip_address: string`

        - `service_account_id: string`

        - `user_agent: string`

      - `ScimDirectorySyncActor object`

        - `type: optional "scim_directory_sync_actor"`

          default: scim_directory_sync_actor

        - `directory_id: string`

        - `workos_event_id: string`

        - `idp_connection_type: optional string or null`

      - `FederatedIdentityActor object`

        A federated external workload authenticated via a verified OIDC token.

        Carries the verified issuer, subject, and audience claims from the
        presented JWT.

        - `type: optional "federated_identity_actor"`

          default: federated_identity_actor

        - `issuer: string`

        - `subject: string`

        - `audience: optional array of string`

        - `ip_address: optional string or null`

        - `user_agent: optional string or null`

      - `FederatedActor object`

        An external identity asserted by a trusted provider — a cloud-provider
        gateway or a customer-registered federation issuer — acting without an
        Anthropic-provisioned account or service account.

        - `type: optional "federated_actor"`

          default: federated_actor

        - `provider: Aws or Azure or Gcp or Oidc`

          - `Aws object`

            Asserting party: the AWS account the organization is bound to.

            - `type: optional "aws"`

              default: aws

            - `account_id: string`

            - `signed_principal: string`

              The AWS-signed ARN of the IAM principal that requested the token.

          - `Azure object`

            Asserting party: the Azure subscription the organization is bound to.

            - `type: optional "azure"`

              default: azure

            - `subscription_id: string`

          - `Gcp object`

            Asserting party: the GCP project the organization is bound to.

            - `type: optional "gcp"`

              default: gcp

            - `project_number: string`

          - `Oidc object`

            Asserting party: a customer-registered OIDC federation issuer.

            - `type: optional "oidc"`

              default: oidc

            - `issuer: optional string or null`

              The federation issuer's URL. Null when the presented credential failed verification.

        - `ip_address: optional string or null`

        - `subject: optional string or null`

          The provider's verified identifier for the caller; its form depends on the provider.

        - `user_agent: optional string or null`

      - `AttestedDeviceActor object`

        An attested mobile device authenticated via Apple App Attest.

        - `type: optional "attested_device_actor"`

          default: attested_device_actor

        - `external_client_id: string`

        - `kid_hash: string`

        - `ip_address: optional string or null`

        - `user_agent: optional string or null`

    - `id: optional string`

      Unique identifier for the activity e.g. 'activity_abcd1234'

    - `created_at: optional string`

      When this activity occurred.

      format: date-time

    - `integration_type: optional string or null`

      The kind of integration the user disconnected, e.g. "github", "gdrive", "slack", or "mcp" for a remote MCP server.

    - `mcp_server_id: optional string or null`

      ID of the disconnected remote MCP server, when the integration is a remote MCP server.

    - `mcp_server_name: optional string or null`

      Display name of the disconnected remote MCP server, when the integration is a remote MCP server.

    - `organization_id: optional string or null`

      Organization ID this activity is associated with

    - `organization_uuid: optional string or null`

      Organization UUID where the activity occurred. Null when the activity is not tied to an organization (for example, login and logout events or calls to the Compliance API).

  - `InvoiceCollectionMethodUpdated object`

    Invoice collection method was changed.

    - `type: optional "invoice_collection_method_updated"`

      default: invoice_collection_method_updated

    - `actor: APIActor or UserActor or UnauthenticatedUserActor or 9 more`

      - `APIActor object`

        - `type: optional "api_actor"`

          default: api_actor

        - `api_key_id: string`

        - `ip_address: string`

        - `user_agent: string`

      - `UserActor object`

        - `type: optional "user_actor"`

          default: user_actor

        - `email_address: string`

          format: email

        - `ip_address: string`

        - `user_agent: string`

        - `user_id: string`

      - `UnauthenticatedUserActor object`

        - `type: optional "unauthenticated_user_actor"`

          default: unauthenticated_user_actor

        - `ip_address: string`

        - `user_agent: string`

        - `unauthenticated_email_address: optional string or null`

          format: email

      - `AnthropicActor object`

        - `type: optional "anthropic_actor"`

          default: anthropic_actor

        - `email_address: optional string or null`

          format: email

      - `SystemActor object`

        Automated background processing performed by Anthropic systems, acting
        without a user or customer credential.

        - `type: optional "system_actor"`

          default: system_actor

        - `service: optional string or null`

          Name of the automated process that performed the action, when known.

      - `AgentActor object`

        An agent acting under its own identity rather than a user's.

        - `type: optional "agent_actor"`

          default: agent_actor

        - `agent_id: string`

          The agent's ID, such as "cagt_01HX...".

      - `AdminAPIKeyActor object`

        - `type: optional "admin_api_key_actor"`

          default: admin_api_key_actor

        - `admin_api_key_id: string`

        - `ip_address: string`

        - `user_agent: string`

      - `ServiceAccountActor object`

        - `type: optional "service_account_actor"`

          default: service_account_actor

        - `ip_address: string`

        - `service_account_id: string`

        - `user_agent: string`

      - `ScimDirectorySyncActor object`

        - `type: optional "scim_directory_sync_actor"`

          default: scim_directory_sync_actor

        - `directory_id: string`

        - `workos_event_id: string`

        - `idp_connection_type: optional string or null`

      - `FederatedIdentityActor object`

        A federated external workload authenticated via a verified OIDC token.

        Carries the verified issuer, subject, and audience claims from the
        presented JWT.

        - `type: optional "federated_identity_actor"`

          default: federated_identity_actor

        - `issuer: string`

        - `subject: string`

        - `audience: optional array of string`

        - `ip_address: optional string or null`

        - `user_agent: optional string or null`

      - `FederatedActor object`

        An external identity asserted by a trusted provider — a cloud-provider
        gateway or a customer-registered federation issuer — acting without an
        Anthropic-provisioned account or service account.

        - `type: optional "federated_actor"`

          default: federated_actor

        - `provider: Aws or Azure or Gcp or Oidc`

          - `Aws object`

            Asserting party: the AWS account the organization is bound to.

            - `type: optional "aws"`

              default: aws

            - `account_id: string`

            - `signed_principal: string`

              The AWS-signed ARN of the IAM principal that requested the token.

          - `Azure object`

            Asserting party: the Azure subscription the organization is bound to.

            - `type: optional "azure"`

              default: azure

            - `subscription_id: string`

          - `Gcp object`

            Asserting party: the GCP project the organization is bound to.

            - `type: optional "gcp"`

              default: gcp

            - `project_number: string`

          - `Oidc object`

            Asserting party: a customer-registered OIDC federation issuer.

            - `type: optional "oidc"`

              default: oidc

            - `issuer: optional string or null`

              The federation issuer's URL. Null when the presented credential failed verification.

        - `ip_address: optional string or null`

        - `subject: optional string or null`

          The provider's verified identifier for the caller; its form depends on the provider.

        - `user_agent: optional string or null`

      - `AttestedDeviceActor object`

        An attested mobile device authenticated via Apple App Attest.

        - `type: optional "attested_device_actor"`

          default: attested_device_actor

        - `external_client_id: string`

        - `kid_hash: string`

        - `ip_address: optional string or null`

        - `user_agent: optional string or null`

    - `id: optional string`

      Unique identifier for the activity e.g. 'activity_abcd1234'

    - `created_at: optional string`

      When this activity occurred.

      format: date-time

    - `new_collection_method: optional string or null`

      New collection method (e.g. charge_automatically, send_invoice).

    - `organization_id: optional string or null`

      Organization ID this activity is associated with

    - `organization_uuid: optional string or null`

      Organization UUID where the activity occurred. Null when the activity is not tied to an organization (for example, login and logout events or calls to the Compliance API).

  - `UserLoggedOut object`

    A user signed out of one or all sessions.

    - `type: optional "user_logged_out"`

      default: user_logged_out

    - `actor: APIActor or UserActor or UnauthenticatedUserActor or 9 more`

      - `APIActor object`

        - `type: optional "api_actor"`

          default: api_actor

        - `api_key_id: string`

        - `ip_address: string`

        - `user_agent: string`

      - `UserActor object`

        - `type: optional "user_actor"`

          default: user_actor

        - `email_address: string`

          format: email

        - `ip_address: string`

        - `user_agent: string`

        - `user_id: string`

      - `UnauthenticatedUserActor object`

        - `type: optional "unauthenticated_user_actor"`

          default: unauthenticated_user_actor

        - `ip_address: string`

        - `user_agent: string`

        - `unauthenticated_email_address: optional string or null`

          format: email

      - `AnthropicActor object`

        - `type: optional "anthropic_actor"`

          default: anthropic_actor

        - `email_address: optional string or null`

          format: email

      - `SystemActor object`

        Automated background processing performed by Anthropic systems, acting
        without a user or customer credential.

        - `type: optional "system_actor"`

          default: system_actor

        - `service: optional string or null`

          Name of the automated process that performed the action, when known.

      - `AgentActor object`

        An agent acting under its own identity rather than a user's.

        - `type: optional "agent_actor"`

          default: agent_actor

        - `agent_id: string`

          The agent's ID, such as "cagt_01HX...".

      - `AdminAPIKeyActor object`

        - `type: optional "admin_api_key_actor"`

          default: admin_api_key_actor

        - `admin_api_key_id: string`

        - `ip_address: string`

        - `user_agent: string`

      - `ServiceAccountActor object`

        - `type: optional "service_account_actor"`

          default: service_account_actor

        - `ip_address: string`

        - `service_account_id: string`

        - `user_agent: string`

      - `ScimDirectorySyncActor object`

        - `type: optional "scim_directory_sync_actor"`

          default: scim_directory_sync_actor

        - `directory_id: string`

        - `workos_event_id: string`

        - `idp_connection_type: optional string or null`

      - `FederatedIdentityActor object`

        A federated external workload authenticated via a verified OIDC token.

        Carries the verified issuer, subject, and audience claims from the
        presented JWT.

        - `type: optional "federated_identity_actor"`

          default: federated_identity_actor

        - `issuer: string`

        - `subject: string`

        - `audience: optional array of string`

        - `ip_address: optional string or null`

        - `user_agent: optional string or null`

      - `FederatedActor object`

        An external identity asserted by a trusted provider — a cloud-provider
        gateway or a customer-registered federation issuer — acting without an
        Anthropic-provisioned account or service account.

        - `type: optional "federated_actor"`

          default: federated_actor

        - `provider: Aws or Azure or Gcp or Oidc`

          - `Aws object`

            Asserting party: the AWS account the organization is bound to.

            - `type: optional "aws"`

              default: aws

            - `account_id: string`

            - `signed_principal: string`

              The AWS-signed ARN of the IAM principal that requested the token.

          - `Azure object`

            Asserting party: the Azure subscription the organization is bound to.

            - `type: optional "azure"`

              default: azure

            - `subscription_id: string`

          - `Gcp object`

            Asserting party: the GCP project the organization is bound to.

            - `type: optional "gcp"`

              default: gcp

            - `project_number: string`

          - `Oidc object`

            Asserting party: a customer-registered OIDC federation issuer.

            - `type: optional "oidc"`

              default: oidc

            - `issuer: optional string or null`

              The federation issuer's URL. Null when the presented credential failed verification.

        - `ip_address: optional string or null`

        - `subject: optional string or null`

          The provider's verified identifier for the caller; its form depends on the provider.

        - `user_agent: optional string or null`

      - `AttestedDeviceActor object`

        An attested mobile device authenticated via Apple App Attest.

        - `type: optional "attested_device_actor"`

          default: attested_device_actor

        - `external_client_id: string`

        - `kid_hash: string`

        - `ip_address: optional string or null`

        - `user_agent: optional string or null`

    - `id: optional string`

      Unique identifier for the activity e.g. 'activity_abcd1234'

    - `created_at: optional string`

      When this activity occurred.

      format: date-time

    - `organization_id: optional string or null`

      Organization ID this activity is associated with

    - `organization_uuid: optional string or null`

      Organization UUID where the activity occurred. Null when the activity is not tied to an organization (for example, login and logout events or calls to the Compliance API).

  - `LtiLaunchInitiated object`

    LTI launch was initiated.

    - `type: optional "lti_launch_initiated"`

      default: lti_launch_initiated

    - `actor: APIActor or UserActor or UnauthenticatedUserActor or 9 more`

      - `APIActor object`

        - `type: optional "api_actor"`

          default: api_actor

        - `api_key_id: string`

        - `ip_address: string`

        - `user_agent: string`

      - `UserActor object`

        - `type: optional "user_actor"`

          default: user_actor

        - `email_address: string`

          format: email

        - `ip_address: string`

        - `user_agent: string`

        - `user_id: string`

      - `UnauthenticatedUserActor object`

        - `type: optional "unauthenticated_user_actor"`

          default: unauthenticated_user_actor

        - `ip_address: string`

        - `user_agent: string`

        - `unauthenticated_email_address: optional string or null`

          format: email

      - `AnthropicActor object`

        - `type: optional "anthropic_actor"`

          default: anthropic_actor

        - `email_address: optional string or null`

          format: email

      - `SystemActor object`

        Automated background processing performed by Anthropic systems, acting
        without a user or customer credential.

        - `type: optional "system_actor"`

          default: system_actor

        - `service: optional string or null`

          Name of the automated process that performed the action, when known.

      - `AgentActor object`

        An agent acting under its own identity rather than a user's.

        - `type: optional "agent_actor"`

          default: agent_actor

        - `agent_id: string`

          The agent's ID, such as "cagt_01HX...".

      - `AdminAPIKeyActor object`

        - `type: optional "admin_api_key_actor"`

          default: admin_api_key_actor

        - `admin_api_key_id: string`

        - `ip_address: string`

        - `user_agent: string`

      - `ServiceAccountActor object`

        - `type: optional "service_account_actor"`

          default: service_account_actor

        - `ip_address: string`

        - `service_account_id: string`

        - `user_agent: string`

      - `ScimDirectorySyncActor object`

        - `type: optional "scim_directory_sync_actor"`

          default: scim_directory_sync_actor

        - `directory_id: string`

        - `workos_event_id: string`

        - `idp_connection_type: optional string or null`

      - `FederatedIdentityActor object`

        A federated external workload authenticated via a verified OIDC token.

        Carries the verified issuer, subject, and audience claims from the
        presented JWT.

        - `type: optional "federated_identity_actor"`

          default: federated_identity_actor

        - `issuer: string`

        - `subject: string`

        - `audience: optional array of string`

        - `ip_address: optional string or null`

        - `user_agent: optional string or null`

      - `FederatedActor object`

        An external identity asserted by a trusted provider — a cloud-provider
        gateway or a customer-registered federation issuer — acting without an
        Anthropic-provisioned account or service account.

        - `type: optional "federated_actor"`

          default: federated_actor

        - `provider: Aws or Azure or Gcp or Oidc`

          - `Aws object`

            Asserting party: the AWS account the organization is bound to.

            - `type: optional "aws"`

              default: aws

            - `account_id: string`

            - `signed_principal: string`

              The AWS-signed ARN of the IAM principal that requested the token.

          - `Azure object`

            Asserting party: the Azure subscription the organization is bound to.

            - `type: optional "azure"`

              default: azure

            - `subscription_id: string`

          - `Gcp object`

            Asserting party: the GCP project the organization is bound to.

            - `type: optional "gcp"`

              default: gcp

            - `project_number: string`

          - `Oidc object`

            Asserting party: a customer-registered OIDC federation issuer.

            - `type: optional "oidc"`

              default: oidc

            - `issuer: optional string or null`

              The federation issuer's URL. Null when the presented credential failed verification.

        - `ip_address: optional string or null`

        - `subject: optional string or null`

          The provider's verified identifier for the caller; its form depends on the provider.

        - `user_agent: optional string or null`

      - `AttestedDeviceActor object`

        An attested mobile device authenticated via Apple App Attest.

        - `type: optional "attested_device_actor"`

          default: attested_device_actor

        - `external_client_id: string`

        - `kid_hash: string`

        - `ip_address: optional string or null`

        - `user_agent: optional string or null`

    - `id: optional string`

      Unique identifier for the activity e.g. 'activity_abcd1234'

    - `created_at: optional string`

      When this activity occurred.

      format: date-time

    - `organization_id: optional string or null`

      Organization ID this activity is associated with

    - `organization_uuid: optional string or null`

      Organization UUID where the activity occurred. Null when the activity is not tied to an organization (for example, login and logout events or calls to the Compliance API).

  - `LtiLaunchSuccess object`

    LTI launch completed successfully.

    - `type: optional "lti_launch_success"`

      default: lti_launch_success

    - `actor: APIActor or UserActor or UnauthenticatedUserActor or 9 more`

      - `APIActor object`

        - `type: optional "api_actor"`

          default: api_actor

        - `api_key_id: string`

        - `ip_address: string`

        - `user_agent: string`

      - `UserActor object`

        - `type: optional "user_actor"`

          default: user_actor

        - `email_address: string`

          format: email

        - `ip_address: string`

        - `user_agent: string`

        - `user_id: string`

      - `UnauthenticatedUserActor object`

        - `type: optional "unauthenticated_user_actor"`

          default: unauthenticated_user_actor

        - `ip_address: string`

        - `user_agent: string`

        - `unauthenticated_email_address: optional string or null`

          format: email

      - `AnthropicActor object`

        - `type: optional "anthropic_actor"`

          default: anthropic_actor

        - `email_address: optional string or null`

          format: email

      - `SystemActor object`

        Automated background processing performed by Anthropic systems, acting
        without a user or customer credential.

        - `type: optional "system_actor"`

          default: system_actor

        - `service: optional string or null`

          Name of the automated process that performed the action, when known.

      - `AgentActor object`

        An agent acting under its own identity rather than a user's.

        - `type: optional "agent_actor"`

          default: agent_actor

        - `agent_id: string`

          The agent's ID, such as "cagt_01HX...".

      - `AdminAPIKeyActor object`

        - `type: optional "admin_api_key_actor"`

          default: admin_api_key_actor

        - `admin_api_key_id: string`

        - `ip_address: string`

        - `user_agent: string`

      - `ServiceAccountActor object`

        - `type: optional "service_account_actor"`

          default: service_account_actor

        - `ip_address: string`

        - `service_account_id: string`

        - `user_agent: string`

      - `ScimDirectorySyncActor object`

        - `type: optional "scim_directory_sync_actor"`

          default: scim_directory_sync_actor

        - `directory_id: string`

        - `workos_event_id: string`

        - `idp_connection_type: optional string or null`

      - `FederatedIdentityActor object`

        A federated external workload authenticated via a verified OIDC token.

        Carries the verified issuer, subject, and audience claims from the
        presented JWT.

        - `type: optional "federated_identity_actor"`

          default: federated_identity_actor

        - `issuer: string`

        - `subject: string`

        - `audience: optional array of string`

        - `ip_address: optional string or null`

        - `user_agent: optional string or null`

      - `FederatedActor object`

        An external identity asserted by a trusted provider — a cloud-provider
        gateway or a customer-registered federation issuer — acting without an
        Anthropic-provisioned account or service account.

        - `type: optional "federated_actor"`

          default: federated_actor

        - `provider: Aws or Azure or Gcp or Oidc`

          - `Aws object`

            Asserting party: the AWS account the organization is bound to.

            - `type: optional "aws"`

              default: aws

            - `account_id: string`

            - `signed_principal: string`

              The AWS-signed ARN of the IAM principal that requested the token.

          - `Azure object`

            Asserting party: the Azure subscription the organization is bound to.

            - `type: optional "azure"`

              default: azure

            - `subscription_id: string`

          - `Gcp object`

            Asserting party: the GCP project the organization is bound to.

            - `type: optional "gcp"`

              default: gcp

            - `project_number: string`

          - `Oidc object`

            Asserting party: a customer-registered OIDC federation issuer.

            - `type: optional "oidc"`

              default: oidc

            - `issuer: optional string or null`

              The federation issuer's URL. Null when the presented credential failed verification.

        - `ip_address: optional string or null`

        - `subject: optional string or null`

          The provider's verified identifier for the caller; its form depends on the provider.

        - `user_agent: optional string or null`

      - `AttestedDeviceActor object`

        An attested mobile device authenticated via Apple App Attest.

        - `type: optional "attested_device_actor"`

          default: attested_device_actor

        - `external_client_id: string`

        - `kid_hash: string`

        - `ip_address: optional string or null`

        - `user_agent: optional string or null`

    - `id: optional string`

      Unique identifier for the activity e.g. 'activity_abcd1234'

    - `created_at: optional string`

      When this activity occurred.

      format: date-time

    - `organization_id: optional string or null`

      Organization ID this activity is associated with

    - `organization_uuid: optional string or null`

      Organization UUID where the activity occurred. Null when the activity is not tied to an organization (for example, login and logout events or calls to the Compliance API).

  - `LtiPlatformCreated object`

    Anthropic staff created an LTI platform integration on behalf of an org.

    - `type: optional "lti_platform_created"`

      default: lti_platform_created

    - `actor: APIActor or UserActor or UnauthenticatedUserActor or 9 more`

      - `APIActor object`

        - `type: optional "api_actor"`

          default: api_actor

        - `api_key_id: string`

        - `ip_address: string`

        - `user_agent: string`

      - `UserActor object`

        - `type: optional "user_actor"`

          default: user_actor

        - `email_address: string`

          format: email

        - `ip_address: string`

        - `user_agent: string`

        - `user_id: string`

      - `UnauthenticatedUserActor object`

        - `type: optional "unauthenticated_user_actor"`

          default: unauthenticated_user_actor

        - `ip_address: string`

        - `user_agent: string`

        - `unauthenticated_email_address: optional string or null`

          format: email

      - `AnthropicActor object`

        - `type: optional "anthropic_actor"`

          default: anthropic_actor

        - `email_address: optional string or null`

          format: email

      - `SystemActor object`

        Automated background processing performed by Anthropic systems, acting
        without a user or customer credential.

        - `type: optional "system_actor"`

          default: system_actor

        - `service: optional string or null`

          Name of the automated process that performed the action, when known.

      - `AgentActor object`

        An agent acting under its own identity rather than a user's.

        - `type: optional "agent_actor"`

          default: agent_actor

        - `agent_id: string`

          The agent's ID, such as "cagt_01HX...".

      - `AdminAPIKeyActor object`

        - `type: optional "admin_api_key_actor"`

          default: admin_api_key_actor

        - `admin_api_key_id: string`

        - `ip_address: string`

        - `user_agent: string`

      - `ServiceAccountActor object`

        - `type: optional "service_account_actor"`

          default: service_account_actor

        - `ip_address: string`

        - `service_account_id: string`

        - `user_agent: string`

      - `ScimDirectorySyncActor object`

        - `type: optional "scim_directory_sync_actor"`

          default: scim_directory_sync_actor

        - `directory_id: string`

        - `workos_event_id: string`

        - `idp_connection_type: optional string or null`

      - `FederatedIdentityActor object`

        A federated external workload authenticated via a verified OIDC token.

        Carries the verified issuer, subject, and audience claims from the
        presented JWT.

        - `type: optional "federated_identity_actor"`

          default: federated_identity_actor

        - `issuer: string`

        - `subject: string`

        - `audience: optional array of string`

        - `ip_address: optional string or null`

        - `user_agent: optional string or null`

      - `FederatedActor object`

        An external identity asserted by a trusted provider — a cloud-provider
        gateway or a customer-registered federation issuer — acting without an
        Anthropic-provisioned account or service account.

        - `type: optional "federated_actor"`

          default: federated_actor

        - `provider: Aws or Azure or Gcp or Oidc`

          - `Aws object`

            Asserting party: the AWS account the organization is bound to.

            - `type: optional "aws"`

              default: aws

            - `account_id: string`

            - `signed_principal: string`

              The AWS-signed ARN of the IAM principal that requested the token.

          - `Azure object`

            Asserting party: the Azure subscription the organization is bound to.

            - `type: optional "azure"`

              default: azure

            - `subscription_id: string`

          - `Gcp object`

            Asserting party: the GCP project the organization is bound to.

            - `type: optional "gcp"`

              default: gcp

            - `project_number: string`

          - `Oidc object`

            Asserting party: a customer-registered OIDC federation issuer.

            - `type: optional "oidc"`

              default: oidc

            - `issuer: optional string or null`

              The federation issuer's URL. Null when the presented credential failed verification.

        - `ip_address: optional string or null`

        - `subject: optional string or null`

          The provider's verified identifier for the caller; its form depends on the provider.

        - `user_agent: optional string or null`

      - `AttestedDeviceActor object`

        An attested mobile device authenticated via Apple App Attest.

        - `type: optional "attested_device_actor"`

          default: attested_device_actor

        - `external_client_id: string`

        - `kid_hash: string`

        - `ip_address: optional string or null`

        - `user_agent: optional string or null`

    - `lti_platform_id: string`

      UUID of the LTI platform

    - `lti_platform_issuer: string`

      Platform issuer URL

    - `id: optional string`

      Unique identifier for the activity e.g. 'activity_abcd1234'

    - `created_at: optional string`

      When this activity occurred.

      format: date-time

    - `organization_id: optional string or null`

      Organization ID this activity is associated with

    - `organization_uuid: optional string or null`

      Organization UUID where the activity occurred. Null when the activity is not tied to an organization (for example, login and logout events or calls to the Compliance API).

  - `LtiPlatformUpdated object`

    Anthropic staff updated an LTI platform integration on behalf of an org.

    - `type: optional "lti_platform_updated"`

      default: lti_platform_updated

    - `actor: APIActor or UserActor or UnauthenticatedUserActor or 9 more`

      - `APIActor object`

        - `type: optional "api_actor"`

          default: api_actor

        - `api_key_id: string`

        - `ip_address: string`

        - `user_agent: string`

      - `UserActor object`

        - `type: optional "user_actor"`

          default: user_actor

        - `email_address: string`

          format: email

        - `ip_address: string`

        - `user_agent: string`

        - `user_id: string`

      - `UnauthenticatedUserActor object`

        - `type: optional "unauthenticated_user_actor"`

          default: unauthenticated_user_actor

        - `ip_address: string`

        - `user_agent: string`

        - `unauthenticated_email_address: optional string or null`

          format: email

      - `AnthropicActor object`

        - `type: optional "anthropic_actor"`

          default: anthropic_actor

        - `email_address: optional string or null`

          format: email

      - `SystemActor object`

        Automated background processing performed by Anthropic systems, acting
        without a user or customer credential.

        - `type: optional "system_actor"`

          default: system_actor

        - `service: optional string or null`

          Name of the automated process that performed the action, when known.

      - `AgentActor object`

        An agent acting under its own identity rather than a user's.

        - `type: optional "agent_actor"`

          default: agent_actor

        - `agent_id: string`

          The agent's ID, such as "cagt_01HX...".

      - `AdminAPIKeyActor object`

        - `type: optional "admin_api_key_actor"`

          default: admin_api_key_actor

        - `admin_api_key_id: string`

        - `ip_address: string`

        - `user_agent: string`

      - `ServiceAccountActor object`

        - `type: optional "service_account_actor"`

          default: service_account_actor

        - `ip_address: string`

        - `service_account_id: string`

        - `user_agent: string`

      - `ScimDirectorySyncActor object`

        - `type: optional "scim_directory_sync_actor"`

          default: scim_directory_sync_actor

        - `directory_id: string`

        - `workos_event_id: string`

        - `idp_connection_type: optional string or null`

      - `FederatedIdentityActor object`

        A federated external workload authenticated via a verified OIDC token.

        Carries the verified issuer, subject, and audience claims from the
        presented JWT.

        - `type: optional "federated_identity_actor"`

          default: federated_identity_actor

        - `issuer: string`

        - `subject: string`

        - `audience: optional array of string`

        - `ip_address: optional string or null`

        - `user_agent: optional string or null`

      - `FederatedActor object`

        An external identity asserted by a trusted provider — a cloud-provider
        gateway or a customer-registered federation issuer — acting without an
        Anthropic-provisioned account or service account.

        - `type: optional "federated_actor"`

          default: federated_actor

        - `provider: Aws or Azure or Gcp or Oidc`

          - `Aws object`

            Asserting party: the AWS account the organization is bound to.

            - `type: optional "aws"`

              default: aws

            - `account_id: string`

            - `signed_principal: string`

              The AWS-signed ARN of the IAM principal that requested the token.

          - `Azure object`

            Asserting party: the Azure subscription the organization is bound to.

            - `type: optional "azure"`

              default: azure

            - `subscription_id: string`

          - `Gcp object`

            Asserting party: the GCP project the organization is bound to.

            - `type: optional "gcp"`

              default: gcp

            - `project_number: string`

          - `Oidc object`

            Asserting party: a customer-registered OIDC federation issuer.

            - `type: optional "oidc"`

              default: oidc

            - `issuer: optional string or null`

              The federation issuer's URL. Null when the presented credential failed verification.

        - `ip_address: optional string or null`

        - `subject: optional string or null`

          The provider's verified identifier for the caller; its form depends on the provider.

        - `user_agent: optional string or null`

      - `AttestedDeviceActor object`

        An attested mobile device authenticated via Apple App Attest.

        - `type: optional "attested_device_actor"`

          default: attested_device_actor

        - `external_client_id: string`

        - `kid_hash: string`

        - `ip_address: optional string or null`

        - `user_agent: optional string or null`

    - `lti_platform_id: string`

      UUID of the LTI platform

    - `id: optional string`

      Unique identifier for the activity e.g. 'activity_abcd1234'

    - `created_at: optional string`

      When this activity occurred.

      format: date-time

    - `lti_platform_issuer: optional string or null`

      Platform issuer URL

    - `organization_id: optional string or null`

      Organization ID this activity is associated with

    - `organization_uuid: optional string or null`

      Organization UUID where the activity occurred. Null when the activity is not tied to an organization (for example, login and logout events or calls to the Compliance API).

  - `MagicLinkLoginFailed object`

    A magic link sign-in attempt failed.

    - `type: optional "magic_link_login_failed"`

      default: magic_link_login_failed

    - `actor: APIActor or UserActor or UnauthenticatedUserActor or 9 more`

      - `APIActor object`

        - `type: optional "api_actor"`

          default: api_actor

        - `api_key_id: string`

        - `ip_address: string`

        - `user_agent: string`

      - `UserActor object`

        - `type: optional "user_actor"`

          default: user_actor

        - `email_address: string`

          format: email

        - `ip_address: string`

        - `user_agent: string`

        - `user_id: string`

      - `UnauthenticatedUserActor object`

        - `type: optional "unauthenticated_user_actor"`

          default: unauthenticated_user_actor

        - `ip_address: string`

        - `user_agent: string`

        - `unauthenticated_email_address: optional string or null`

          format: email

      - `AnthropicActor object`

        - `type: optional "anthropic_actor"`

          default: anthropic_actor

        - `email_address: optional string or null`

          format: email

      - `SystemActor object`

        Automated background processing performed by Anthropic systems, acting
        without a user or customer credential.

        - `type: optional "system_actor"`

          default: system_actor

        - `service: optional string or null`

          Name of the automated process that performed the action, when known.

      - `AgentActor object`

        An agent acting under its own identity rather than a user's.

        - `type: optional "agent_actor"`

          default: agent_actor

        - `agent_id: string`

          The agent's ID, such as "cagt_01HX...".

      - `AdminAPIKeyActor object`

        - `type: optional "admin_api_key_actor"`

          default: admin_api_key_actor

        - `admin_api_key_id: string`

        - `ip_address: string`

        - `user_agent: string`

      - `ServiceAccountActor object`

        - `type: optional "service_account_actor"`

          default: service_account_actor

        - `ip_address: string`

        - `service_account_id: string`

        - `user_agent: string`

      - `ScimDirectorySyncActor object`

        - `type: optional "scim_directory_sync_actor"`

          default: scim_directory_sync_actor

        - `directory_id: string`

        - `workos_event_id: string`

        - `idp_connection_type: optional string or null`

      - `FederatedIdentityActor object`

        A federated external workload authenticated via a verified OIDC token.

        Carries the verified issuer, subject, and audience claims from the
        presented JWT.

        - `type: optional "federated_identity_actor"`

          default: federated_identity_actor

        - `issuer: string`

        - `subject: string`

        - `audience: optional array of string`

        - `ip_address: optional string or null`

        - `user_agent: optional string or null`

      - `FederatedActor object`

        An external identity asserted by a trusted provider — a cloud-provider
        gateway or a customer-registered federation issuer — acting without an
        Anthropic-provisioned account or service account.

        - `type: optional "federated_actor"`

          default: federated_actor

        - `provider: Aws or Azure or Gcp or Oidc`

          - `Aws object`

            Asserting party: the AWS account the organization is bound to.

            - `type: optional "aws"`

              default: aws

            - `account_id: string`

            - `signed_principal: string`

              The AWS-signed ARN of the IAM principal that requested the token.

          - `Azure object`

            Asserting party: the Azure subscription the organization is bound to.

            - `type: optional "azure"`

              default: azure

            - `subscription_id: string`

          - `Gcp object`

            Asserting party: the GCP project the organization is bound to.

            - `type: optional "gcp"`

              default: gcp

            - `project_number: string`

          - `Oidc object`

            Asserting party: a customer-registered OIDC federation issuer.

            - `type: optional "oidc"`

              default: oidc

            - `issuer: optional string or null`

              The federation issuer's URL. Null when the presented credential failed verification.

        - `ip_address: optional string or null`

        - `subject: optional string or null`

          The provider's verified identifier for the caller; its form depends on the provider.

        - `user_agent: optional string or null`

      - `AttestedDeviceActor object`

        An attested mobile device authenticated via Apple App Attest.

        - `type: optional "attested_device_actor"`

          default: attested_device_actor

        - `external_client_id: string`

        - `kid_hash: string`

        - `ip_address: optional string or null`

        - `user_agent: optional string or null`

    - `id: optional string`

      Unique identifier for the activity e.g. 'activity_abcd1234'

    - `created_at: optional string`

      When this activity occurred.

      format: date-time

    - `organization_id: optional string or null`

      Organization ID this activity is associated with

    - `organization_uuid: optional string or null`

      Organization UUID where the activity occurred. Null when the activity is not tied to an organization (for example, login and logout events or calls to the Compliance API).

  - `MagicLinkLoginInitiated object`

    A user requested a magic link sign-in email.

    - `type: optional "magic_link_login_initiated"`

      default: magic_link_login_initiated

    - `actor: APIActor or UserActor or UnauthenticatedUserActor or 9 more`

      - `APIActor object`

        - `type: optional "api_actor"`

          default: api_actor

        - `api_key_id: string`

        - `ip_address: string`

        - `user_agent: string`

      - `UserActor object`

        - `type: optional "user_actor"`

          default: user_actor

        - `email_address: string`

          format: email

        - `ip_address: string`

        - `user_agent: string`

        - `user_id: string`

      - `UnauthenticatedUserActor object`

        - `type: optional "unauthenticated_user_actor"`

          default: unauthenticated_user_actor

        - `ip_address: string`

        - `user_agent: string`

        - `unauthenticated_email_address: optional string or null`

          format: email

      - `AnthropicActor object`

        - `type: optional "anthropic_actor"`

          default: anthropic_actor

        - `email_address: optional string or null`

          format: email

      - `SystemActor object`

        Automated background processing performed by Anthropic systems, acting
        without a user or customer credential.

        - `type: optional "system_actor"`

          default: system_actor

        - `service: optional string or null`

          Name of the automated process that performed the action, when known.

      - `AgentActor object`

        An agent acting under its own identity rather than a user's.

        - `type: optional "agent_actor"`

          default: agent_actor

        - `agent_id: string`

          The agent's ID, such as "cagt_01HX...".

      - `AdminAPIKeyActor object`

        - `type: optional "admin_api_key_actor"`

          default: admin_api_key_actor

        - `admin_api_key_id: string`

        - `ip_address: string`

        - `user_agent: string`

      - `ServiceAccountActor object`

        - `type: optional "service_account_actor"`

          default: service_account_actor

        - `ip_address: string`

        - `service_account_id: string`

        - `user_agent: string`

      - `ScimDirectorySyncActor object`

        - `type: optional "scim_directory_sync_actor"`

          default: scim_directory_sync_actor

        - `directory_id: string`

        - `workos_event_id: string`

        - `idp_connection_type: optional string or null`

      - `FederatedIdentityActor object`

        A federated external workload authenticated via a verified OIDC token.

        Carries the verified issuer, subject, and audience claims from the
        presented JWT.

        - `type: optional "federated_identity_actor"`

          default: federated_identity_actor

        - `issuer: string`

        - `subject: string`

        - `audience: optional array of string`

        - `ip_address: optional string or null`

        - `user_agent: optional string or null`

      - `FederatedActor object`

        An external identity asserted by a trusted provider — a cloud-provider
        gateway or a customer-registered federation issuer — acting without an
        Anthropic-provisioned account or service account.

        - `type: optional "federated_actor"`

          default: federated_actor

        - `provider: Aws or Azure or Gcp or Oidc`

          - `Aws object`

            Asserting party: the AWS account the organization is bound to.

            - `type: optional "aws"`

              default: aws

            - `account_id: string`

            - `signed_principal: string`

              The AWS-signed ARN of the IAM principal that requested the token.

          - `Azure object`

            Asserting party: the Azure subscription the organization is bound to.

            - `type: optional "azure"`

              default: azure

            - `subscription_id: string`

          - `Gcp object`

            Asserting party: the GCP project the organization is bound to.

            - `type: optional "gcp"`

              default: gcp

            - `project_number: string`

          - `Oidc object`

            Asserting party: a customer-registered OIDC federation issuer.

            - `type: optional "oidc"`

              default: oidc

            - `issuer: optional string or null`

              The federation issuer's URL. Null when the presented credential failed verification.

        - `ip_address: optional string or null`

        - `subject: optional string or null`

          The provider's verified identifier for the caller; its form depends on the provider.

        - `user_agent: optional string or null`

      - `AttestedDeviceActor object`

        An attested mobile device authenticated via Apple App Attest.

        - `type: optional "attested_device_actor"`

          default: attested_device_actor

        - `external_client_id: string`

        - `kid_hash: string`

        - `ip_address: optional string or null`

        - `user_agent: optional string or null`

    - `id: optional string`

      Unique identifier for the activity e.g. 'activity_abcd1234'

    - `created_at: optional string`

      When this activity occurred.

      format: date-time

    - `organization_id: optional string or null`

      Organization ID this activity is associated with

    - `organization_uuid: optional string or null`

      Organization UUID where the activity occurred. Null when the activity is not tied to an organization (for example, login and logout events or calls to the Compliance API).

  - `MagicLinkLoginSucceeded object`

    A user successfully signed in with a magic link email.

    - `type: optional "magic_link_login_succeeded"`

      default: magic_link_login_succeeded

    - `actor: APIActor or UserActor or UnauthenticatedUserActor or 9 more`

      - `APIActor object`

        - `type: optional "api_actor"`

          default: api_actor

        - `api_key_id: string`

        - `ip_address: string`

        - `user_agent: string`

      - `UserActor object`

        - `type: optional "user_actor"`

          default: user_actor

        - `email_address: string`

          format: email

        - `ip_address: string`

        - `user_agent: string`

        - `user_id: string`

      - `UnauthenticatedUserActor object`

        - `type: optional "unauthenticated_user_actor"`

          default: unauthenticated_user_actor

        - `ip_address: string`

        - `user_agent: string`

        - `unauthenticated_email_address: optional string or null`

          format: email

      - `AnthropicActor object`

        - `type: optional "anthropic_actor"`

          default: anthropic_actor

        - `email_address: optional string or null`

          format: email

      - `SystemActor object`

        Automated background processing performed by Anthropic systems, acting
        without a user or customer credential.

        - `type: optional "system_actor"`

          default: system_actor

        - `service: optional string or null`

          Name of the automated process that performed the action, when known.

      - `AgentActor object`

        An agent acting under its own identity rather than a user's.

        - `type: optional "agent_actor"`

          default: agent_actor

        - `agent_id: string`

          The agent's ID, such as "cagt_01HX...".

      - `AdminAPIKeyActor object`

        - `type: optional "admin_api_key_actor"`

          default: admin_api_key_actor

        - `admin_api_key_id: string`

        - `ip_address: string`

        - `user_agent: string`

      - `ServiceAccountActor object`

        - `type: optional "service_account_actor"`

          default: service_account_actor

        - `ip_address: string`

        - `service_account_id: string`

        - `user_agent: string`

      - `ScimDirectorySyncActor object`

        - `type: optional "scim_directory_sync_actor"`

          default: scim_directory_sync_actor

        - `directory_id: string`

        - `workos_event_id: string`

        - `idp_connection_type: optional string or null`

      - `FederatedIdentityActor object`

        A federated external workload authenticated via a verified OIDC token.

        Carries the verified issuer, subject, and audience claims from the
        presented JWT.

        - `type: optional "federated_identity_actor"`

          default: federated_identity_actor

        - `issuer: string`

        - `subject: string`

        - `audience: optional array of string`

        - `ip_address: optional string or null`

        - `user_agent: optional string or null`

      - `FederatedActor object`

        An external identity asserted by a trusted provider — a cloud-provider
        gateway or a customer-registered federation issuer — acting without an
        Anthropic-provisioned account or service account.

        - `type: optional "federated_actor"`

          default: federated_actor

        - `provider: Aws or Azure or Gcp or Oidc`

          - `Aws object`

            Asserting party: the AWS account the organization is bound to.

            - `type: optional "aws"`

              default: aws

            - `account_id: string`

            - `signed_principal: string`

              The AWS-signed ARN of the IAM principal that requested the token.

          - `Azure object`

            Asserting party: the Azure subscription the organization is bound to.

            - `type: optional "azure"`

              default: azure

            - `subscription_id: string`

          - `Gcp object`

            Asserting party: the GCP project the organization is bound to.

            - `type: optional "gcp"`

              default: gcp

            - `project_number: string`

          - `Oidc object`

            Asserting party: a customer-registered OIDC federation issuer.

            - `type: optional "oidc"`

              default: oidc

            - `issuer: optional string or null`

              The federation issuer's URL. Null when the presented credential failed verification.

        - `ip_address: optional string or null`

        - `subject: optional string or null`

          The provider's verified identifier for the caller; its form depends on the provider.

        - `user_agent: optional string or null`

      - `AttestedDeviceActor object`

        An attested mobile device authenticated via Apple App Attest.

        - `type: optional "attested_device_actor"`

          default: attested_device_actor

        - `external_client_id: string`

        - `kid_hash: string`

        - `ip_address: optional string or null`

        - `user_agent: optional string or null`

    - `id: optional string`

      Unique identifier for the activity e.g. 'activity_abcd1234'

    - `auth_method: optional "magic_link" or "unspecified" or null`

      The method the user used to authenticate. May be absent on activities recorded before this field was introduced.

      - `"magic_link"`

      - `"unspecified"`

    - `created_at: optional string`

      When this activity occurred.

      format: date-time

    - `mfa_method: optional "not_used" or "unspecified" or null`

      The second authentication factor performed during this login, if any. `null` when the second-factor status is not recorded on this event — for example, when authentication was delegated to an external identity provider and any second factor is not visible to Anthropic, or when this event is one step of a multistep login whose MFA is reported on another activity. May be absent on activities recorded before this field was introduced.

      - `"not_used"`

      - `"unspecified"`

    - `organization_id: optional string or null`

      Organization ID this activity is associated with

    - `organization_uuid: optional string or null`

      Organization UUID where the activity occurred. Null when the activity is not tied to an organization (for example, login and logout events or calls to the Compliance API).

  - `ManagedOrganizationSetupCompleted object`

    Managed (AWS Marketplace) organization setup was completed.

    - `type: optional "managed_organization_setup_completed"`

      default: managed_organization_setup_completed

    - `actor: APIActor or UserActor or UnauthenticatedUserActor or 9 more`

      - `APIActor object`

        - `type: optional "api_actor"`

          default: api_actor

        - `api_key_id: string`

        - `ip_address: string`

        - `user_agent: string`

      - `UserActor object`

        - `type: optional "user_actor"`

          default: user_actor

        - `email_address: string`

          format: email

        - `ip_address: string`

        - `user_agent: string`

        - `user_id: string`

      - `UnauthenticatedUserActor object`

        - `type: optional "unauthenticated_user_actor"`

          default: unauthenticated_user_actor

        - `ip_address: string`

        - `user_agent: string`

        - `unauthenticated_email_address: optional string or null`

          format: email

      - `AnthropicActor object`

        - `type: optional "anthropic_actor"`

          default: anthropic_actor

        - `email_address: optional string or null`

          format: email

      - `SystemActor object`

        Automated background processing performed by Anthropic systems, acting
        without a user or customer credential.

        - `type: optional "system_actor"`

          default: system_actor

        - `service: optional string or null`

          Name of the automated process that performed the action, when known.

      - `AgentActor object`

        An agent acting under its own identity rather than a user's.

        - `type: optional "agent_actor"`

          default: agent_actor

        - `agent_id: string`

          The agent's ID, such as "cagt_01HX...".

      - `AdminAPIKeyActor object`

        - `type: optional "admin_api_key_actor"`

          default: admin_api_key_actor

        - `admin_api_key_id: string`

        - `ip_address: string`

        - `user_agent: string`

      - `ServiceAccountActor object`

        - `type: optional "service_account_actor"`

          default: service_account_actor

        - `ip_address: string`

        - `service_account_id: string`

        - `user_agent: string`

      - `ScimDirectorySyncActor object`

        - `type: optional "scim_directory_sync_actor"`

          default: scim_directory_sync_actor

        - `directory_id: string`

        - `workos_event_id: string`

        - `idp_connection_type: optional string or null`

      - `FederatedIdentityActor object`

        A federated external workload authenticated via a verified OIDC token.

        Carries the verified issuer, subject, and audience claims from the
        presented JWT.

        - `type: optional "federated_identity_actor"`

          default: federated_identity_actor

        - `issuer: string`

        - `subject: string`

        - `audience: optional array of string`

        - `ip_address: optional string or null`

        - `user_agent: optional string or null`

      - `FederatedActor object`

        An external identity asserted by a trusted provider — a cloud-provider
        gateway or a customer-registered federation issuer — acting without an
        Anthropic-provisioned account or service account.

        - `type: optional "federated_actor"`

          default: federated_actor

        - `provider: Aws or Azure or Gcp or Oidc`

          - `Aws object`

            Asserting party: the AWS account the organization is bound to.

            - `type: optional "aws"`

              default: aws

            - `account_id: string`

            - `signed_principal: string`

              The AWS-signed ARN of the IAM principal that requested the token.

          - `Azure object`

            Asserting party: the Azure subscription the organization is bound to.

            - `type: optional "azure"`

              default: azure

            - `subscription_id: string`

          - `Gcp object`

            Asserting party: the GCP project the organization is bound to.

            - `type: optional "gcp"`

              default: gcp

            - `project_number: string`

          - `Oidc object`

            Asserting party: a customer-registered OIDC federation issuer.

            - `type: optional "oidc"`

              default: oidc

            - `issuer: optional string or null`

              The federation issuer's URL. Null when the presented credential failed verification.

        - `ip_address: optional string or null`

        - `subject: optional string or null`

          The provider's verified identifier for the caller; its form depends on the provider.

        - `user_agent: optional string or null`

      - `AttestedDeviceActor object`

        An attested mobile device authenticated via Apple App Attest.

        - `type: optional "attested_device_actor"`

          default: attested_device_actor

        - `external_client_id: string`

        - `kid_hash: string`

        - `ip_address: optional string or null`

        - `user_agent: optional string or null`

    - `id: optional string`

      Unique identifier for the activity e.g. 'activity_abcd1234'

    - `created_at: optional string`

      When this activity occurred.

      format: date-time

    - `organization_id: optional string or null`

      Organization ID this activity is associated with

    - `organization_uuid: optional string or null`

      Organization UUID where the activity occurred. Null when the activity is not tied to an organization (for example, login and logout events or calls to the Compliance API).

  - `MarketplaceCreated object`

    Admin created an organization marketplace.

    - `type: optional "marketplace_created"`

      default: marketplace_created

    - `actor: APIActor or UserActor or UnauthenticatedUserActor or 9 more`

      - `APIActor object`

        - `type: optional "api_actor"`

          default: api_actor

        - `api_key_id: string`

        - `ip_address: string`

        - `user_agent: string`

      - `UserActor object`

        - `type: optional "user_actor"`

          default: user_actor

        - `email_address: string`

          format: email

        - `ip_address: string`

        - `user_agent: string`

        - `user_id: string`

      - `UnauthenticatedUserActor object`

        - `type: optional "unauthenticated_user_actor"`

          default: unauthenticated_user_actor

        - `ip_address: string`

        - `user_agent: string`

        - `unauthenticated_email_address: optional string or null`

          format: email

      - `AnthropicActor object`

        - `type: optional "anthropic_actor"`

          default: anthropic_actor

        - `email_address: optional string or null`

          format: email

      - `SystemActor object`

        Automated background processing performed by Anthropic systems, acting
        without a user or customer credential.

        - `type: optional "system_actor"`

          default: system_actor

        - `service: optional string or null`

          Name of the automated process that performed the action, when known.

      - `AgentActor object`

        An agent acting under its own identity rather than a user's.

        - `type: optional "agent_actor"`

          default: agent_actor

        - `agent_id: string`

          The agent's ID, such as "cagt_01HX...".

      - `AdminAPIKeyActor object`

        - `type: optional "admin_api_key_actor"`

          default: admin_api_key_actor

        - `admin_api_key_id: string`

        - `ip_address: string`

        - `user_agent: string`

      - `ServiceAccountActor object`

        - `type: optional "service_account_actor"`

          default: service_account_actor

        - `ip_address: string`

        - `service_account_id: string`

        - `user_agent: string`

      - `ScimDirectorySyncActor object`

        - `type: optional "scim_directory_sync_actor"`

          default: scim_directory_sync_actor

        - `directory_id: string`

        - `workos_event_id: string`

        - `idp_connection_type: optional string or null`

      - `FederatedIdentityActor object`

        A federated external workload authenticated via a verified OIDC token.

        Carries the verified issuer, subject, and audience claims from the
        presented JWT.

        - `type: optional "federated_identity_actor"`

          default: federated_identity_actor

        - `issuer: string`

        - `subject: string`

        - `audience: optional array of string`

        - `ip_address: optional string or null`

        - `user_agent: optional string or null`

      - `FederatedActor object`

        An external identity asserted by a trusted provider — a cloud-provider
        gateway or a customer-registered federation issuer — acting without an
        Anthropic-provisioned account or service account.

        - `type: optional "federated_actor"`

          default: federated_actor

        - `provider: Aws or Azure or Gcp or Oidc`

          - `Aws object`

            Asserting party: the AWS account the organization is bound to.

            - `type: optional "aws"`

              default: aws

            - `account_id: string`

            - `signed_principal: string`

              The AWS-signed ARN of the IAM principal that requested the token.

          - `Azure object`

            Asserting party: the Azure subscription the organization is bound to.

            - `type: optional "azure"`

              default: azure

            - `subscription_id: string`

          - `Gcp object`

            Asserting party: the GCP project the organization is bound to.

            - `type: optional "gcp"`

              default: gcp

            - `project_number: string`

          - `Oidc object`

            Asserting party: a customer-registered OIDC federation issuer.

            - `type: optional "oidc"`

              default: oidc

            - `issuer: optional string or null`

              The federation issuer's URL. Null when the presented credential failed verification.

        - `ip_address: optional string or null`

        - `subject: optional string or null`

          The provider's verified identifier for the caller; its form depends on the provider.

        - `user_agent: optional string or null`

      - `AttestedDeviceActor object`

        An attested mobile device authenticated via Apple App Attest.

        - `type: optional "attested_device_actor"`

          default: attested_device_actor

        - `external_client_id: string`

        - `kid_hash: string`

        - `ip_address: optional string or null`

        - `user_agent: optional string or null`

    - `marketplace_id: string`

      Tagged ID of the marketplace

    - `id: optional string`

      Unique identifier for the activity e.g. 'activity_abcd1234'

    - `attestations: optional array of object`

      Legal attestations given with this change, such as "safe_for_phi"; empty when the request carried none.

      - `type: string`

        Attestation type, such as "safe_for_phi" (acceptance of the HIPAA notice shown for the change).

      - `content_hash: string`

        Digest of the legal text that was accepted, identifying its version, as the actor's client reported it (not verified against a known document).

    - `created_at: optional string`

      When this activity occurred.

      format: date-time

    - `default_installation_preference: optional string or null`

      Default installation preference the marketplace was created with, applied to its plugins that have no preference of their own (required, auto_install, available or not_available); absent when none was set

    - `organization_id: optional string or null`

      Organization ID this activity is associated with

    - `organization_uuid: optional string or null`

      Organization UUID where the activity occurred. Null when the activity is not tied to an organization (for example, login and logout events or calls to the Compliance API).

  - `MarketplaceDeleted object`

    Admin deleted an organization marketplace.

    - `type: optional "marketplace_deleted"`

      default: marketplace_deleted

    - `actor: APIActor or UserActor or UnauthenticatedUserActor or 9 more`

      - `APIActor object`

        - `type: optional "api_actor"`

          default: api_actor

        - `api_key_id: string`

        - `ip_address: string`

        - `user_agent: string`

      - `UserActor object`

        - `type: optional "user_actor"`

          default: user_actor

        - `email_address: string`

          format: email

        - `ip_address: string`

        - `user_agent: string`

        - `user_id: string`

      - `UnauthenticatedUserActor object`

        - `type: optional "unauthenticated_user_actor"`

          default: unauthenticated_user_actor

        - `ip_address: string`

        - `user_agent: string`

        - `unauthenticated_email_address: optional string or null`

          format: email

      - `AnthropicActor object`

        - `type: optional "anthropic_actor"`

          default: anthropic_actor

        - `email_address: optional string or null`

          format: email

      - `SystemActor object`

        Automated background processing performed by Anthropic systems, acting
        without a user or customer credential.

        - `type: optional "system_actor"`

          default: system_actor

        - `service: optional string or null`

          Name of the automated process that performed the action, when known.

      - `AgentActor object`

        An agent acting under its own identity rather than a user's.

        - `type: optional "agent_actor"`

          default: agent_actor

        - `agent_id: string`

          The agent's ID, such as "cagt_01HX...".

      - `AdminAPIKeyActor object`

        - `type: optional "admin_api_key_actor"`

          default: admin_api_key_actor

        - `admin_api_key_id: string`

        - `ip_address: string`

        - `user_agent: string`

      - `ServiceAccountActor object`

        - `type: optional "service_account_actor"`

          default: service_account_actor

        - `ip_address: string`

        - `service_account_id: string`

        - `user_agent: string`

      - `ScimDirectorySyncActor object`

        - `type: optional "scim_directory_sync_actor"`

          default: scim_directory_sync_actor

        - `directory_id: string`

        - `workos_event_id: string`

        - `idp_connection_type: optional string or null`

      - `FederatedIdentityActor object`

        A federated external workload authenticated via a verified OIDC token.

        Carries the verified issuer, subject, and audience claims from the
        presented JWT.

        - `type: optional "federated_identity_actor"`

          default: federated_identity_actor

        - `issuer: string`

        - `subject: string`

        - `audience: optional array of string`

        - `ip_address: optional string or null`

        - `user_agent: optional string or null`

      - `FederatedActor object`

        An external identity asserted by a trusted provider — a cloud-provider
        gateway or a customer-registered federation issuer — acting without an
        Anthropic-provisioned account or service account.

        - `type: optional "federated_actor"`

          default: federated_actor

        - `provider: Aws or Azure or Gcp or Oidc`

          - `Aws object`

            Asserting party: the AWS account the organization is bound to.

            - `type: optional "aws"`

              default: aws

            - `account_id: string`

            - `signed_principal: string`

              The AWS-signed ARN of the IAM principal that requested the token.

          - `Azure object`

            Asserting party: the Azure subscription the organization is bound to.

            - `type: optional "azure"`

              default: azure

            - `subscription_id: string`

          - `Gcp object`

            Asserting party: the GCP project the organization is bound to.

            - `type: optional "gcp"`

              default: gcp

            - `project_number: string`

          - `Oidc object`

            Asserting party: a customer-registered OIDC federation issuer.

            - `type: optional "oidc"`

              default: oidc

            - `issuer: optional string or null`

              The federation issuer's URL. Null when the presented credential failed verification.

        - `ip_address: optional string or null`

        - `subject: optional string or null`

          The provider's verified identifier for the caller; its form depends on the provider.

        - `user_agent: optional string or null`

      - `AttestedDeviceActor object`

        An attested mobile device authenticated via Apple App Attest.

        - `type: optional "attested_device_actor"`

          default: attested_device_actor

        - `external_client_id: string`

        - `kid_hash: string`

        - `ip_address: optional string or null`

        - `user_agent: optional string or null`

    - `marketplace_id: string`

      Tagged ID of the marketplace

    - `id: optional string`

      Unique identifier for the activity e.g. 'activity_abcd1234'

    - `created_at: optional string`

      When this activity occurred.

      format: date-time

    - `organization_id: optional string or null`

      Organization ID this activity is associated with

    - `organization_uuid: optional string or null`

      Organization UUID where the activity occurred. Null when the activity is not tied to an organization (for example, login and logout events or calls to the Compliance API).

  - `MarketplaceManagerRoleAssigned object`

    Admin allowed an RBAC custom role to manage an organization plugin marketplace.

    - `type: optional "marketplace_manager_role_assigned"`

      default: marketplace_manager_role_assigned

    - `actor: APIActor or UserActor or UnauthenticatedUserActor or 9 more`

      - `APIActor object`

        - `type: optional "api_actor"`

          default: api_actor

        - `api_key_id: string`

        - `ip_address: string`

        - `user_agent: string`

      - `UserActor object`

        - `type: optional "user_actor"`

          default: user_actor

        - `email_address: string`

          format: email

        - `ip_address: string`

        - `user_agent: string`

        - `user_id: string`

      - `UnauthenticatedUserActor object`

        - `type: optional "unauthenticated_user_actor"`

          default: unauthenticated_user_actor

        - `ip_address: string`

        - `user_agent: string`

        - `unauthenticated_email_address: optional string or null`

          format: email

      - `AnthropicActor object`

        - `type: optional "anthropic_actor"`

          default: anthropic_actor

        - `email_address: optional string or null`

          format: email

      - `SystemActor object`

        Automated background processing performed by Anthropic systems, acting
        without a user or customer credential.

        - `type: optional "system_actor"`

          default: system_actor

        - `service: optional string or null`

          Name of the automated process that performed the action, when known.

      - `AgentActor object`

        An agent acting under its own identity rather than a user's.

        - `type: optional "agent_actor"`

          default: agent_actor

        - `agent_id: string`

          The agent's ID, such as "cagt_01HX...".

      - `AdminAPIKeyActor object`

        - `type: optional "admin_api_key_actor"`

          default: admin_api_key_actor

        - `admin_api_key_id: string`

        - `ip_address: string`

        - `user_agent: string`

      - `ServiceAccountActor object`

        - `type: optional "service_account_actor"`

          default: service_account_actor

        - `ip_address: string`

        - `service_account_id: string`

        - `user_agent: string`

      - `ScimDirectorySyncActor object`

        - `type: optional "scim_directory_sync_actor"`

          default: scim_directory_sync_actor

        - `directory_id: string`

        - `workos_event_id: string`

        - `idp_connection_type: optional string or null`

      - `FederatedIdentityActor object`

        A federated external workload authenticated via a verified OIDC token.

        Carries the verified issuer, subject, and audience claims from the
        presented JWT.

        - `type: optional "federated_identity_actor"`

          default: federated_identity_actor

        - `issuer: string`

        - `subject: string`

        - `audience: optional array of string`

        - `ip_address: optional string or null`

        - `user_agent: optional string or null`

      - `FederatedActor object`

        An external identity asserted by a trusted provider — a cloud-provider
        gateway or a customer-registered federation issuer — acting without an
        Anthropic-provisioned account or service account.

        - `type: optional "federated_actor"`

          default: federated_actor

        - `provider: Aws or Azure or Gcp or Oidc`

          - `Aws object`

            Asserting party: the AWS account the organization is bound to.

            - `type: optional "aws"`

              default: aws

            - `account_id: string`

            - `signed_principal: string`

              The AWS-signed ARN of the IAM principal that requested the token.

          - `Azure object`

            Asserting party: the Azure subscription the organization is bound to.

            - `type: optional "azure"`

              default: azure

            - `subscription_id: string`

          - `Gcp object`

            Asserting party: the GCP project the organization is bound to.

            - `type: optional "gcp"`

              default: gcp

            - `project_number: string`

          - `Oidc object`

            Asserting party: a customer-registered OIDC federation issuer.

            - `type: optional "oidc"`

              default: oidc

            - `issuer: optional string or null`

              The federation issuer's URL. Null when the presented credential failed verification.

        - `ip_address: optional string or null`

        - `subject: optional string or null`

          The provider's verified identifier for the caller; its form depends on the provider.

        - `user_agent: optional string or null`

      - `AttestedDeviceActor object`

        An attested mobile device authenticated via Apple App Attest.

        - `type: optional "attested_device_actor"`

          default: attested_device_actor

        - `external_client_id: string`

        - `kid_hash: string`

        - `ip_address: optional string or null`

        - `user_agent: optional string or null`

    - `marketplace_id: string`

      Tagged ID of the marketplace the role may now manage

    - `role_id: string`

      Tagged ID of the role

    - `id: optional string`

      Unique identifier for the activity e.g. 'activity_abcd1234'

    - `created_at: optional string`

      When this activity occurred.

      format: date-time

    - `organization_id: optional string or null`

      Organization ID this activity is associated with

    - `organization_uuid: optional string or null`

      Organization UUID where the activity occurred. Null when the activity is not tied to an organization (for example, login and logout events or calls to the Compliance API).

  - `MarketplaceManagerRoleUnassigned object`

    Admin stopped an RBAC custom role from managing an organization plugin marketplace.

    - `type: optional "marketplace_manager_role_unassigned"`

      default: marketplace_manager_role_unassigned

    - `actor: APIActor or UserActor or UnauthenticatedUserActor or 9 more`

      - `APIActor object`

        - `type: optional "api_actor"`

          default: api_actor

        - `api_key_id: string`

        - `ip_address: string`

        - `user_agent: string`

      - `UserActor object`

        - `type: optional "user_actor"`

          default: user_actor

        - `email_address: string`

          format: email

        - `ip_address: string`

        - `user_agent: string`

        - `user_id: string`

      - `UnauthenticatedUserActor object`

        - `type: optional "unauthenticated_user_actor"`

          default: unauthenticated_user_actor

        - `ip_address: string`

        - `user_agent: string`

        - `unauthenticated_email_address: optional string or null`

          format: email

      - `AnthropicActor object`

        - `type: optional "anthropic_actor"`

          default: anthropic_actor

        - `email_address: optional string or null`

          format: email

      - `SystemActor object`

        Automated background processing performed by Anthropic systems, acting
        without a user or customer credential.

        - `type: optional "system_actor"`

          default: system_actor

        - `service: optional string or null`

          Name of the automated process that performed the action, when known.

      - `AgentActor object`

        An agent acting under its own identity rather than a user's.

        - `type: optional "agent_actor"`

          default: agent_actor

        - `agent_id: string`

          The agent's ID, such as "cagt_01HX...".

      - `AdminAPIKeyActor object`

        - `type: optional "admin_api_key_actor"`

          default: admin_api_key_actor

        - `admin_api_key_id: string`

        - `ip_address: string`

        - `user_agent: string`

      - `ServiceAccountActor object`

        - `type: optional "service_account_actor"`

          default: service_account_actor

        - `ip_address: string`

        - `service_account_id: string`

        - `user_agent: string`

      - `ScimDirectorySyncActor object`

        - `type: optional "scim_directory_sync_actor"`

          default: scim_directory_sync_actor

        - `directory_id: string`

        - `workos_event_id: string`

        - `idp_connection_type: optional string or null`

      - `FederatedIdentityActor object`

        A federated external workload authenticated via a verified OIDC token.

        Carries the verified issuer, subject, and audience claims from the
        presented JWT.

        - `type: optional "federated_identity_actor"`

          default: federated_identity_actor

        - `issuer: string`

        - `subject: string`

        - `audience: optional array of string`

        - `ip_address: optional string or null`

        - `user_agent: optional string or null`

      - `FederatedActor object`

        An external identity asserted by a trusted provider — a cloud-provider
        gateway or a customer-registered federation issuer — acting without an
        Anthropic-provisioned account or service account.

        - `type: optional "federated_actor"`

          default: federated_actor

        - `provider: Aws or Azure or Gcp or Oidc`

          - `Aws object`

            Asserting party: the AWS account the organization is bound to.

            - `type: optional "aws"`

              default: aws

            - `account_id: string`

            - `signed_principal: string`

              The AWS-signed ARN of the IAM principal that requested the token.

          - `Azure object`

            Asserting party: the Azure subscription the organization is bound to.

            - `type: optional "azure"`

              default: azure

            - `subscription_id: string`

          - `Gcp object`

            Asserting party: the GCP project the organization is bound to.

            - `type: optional "gcp"`

              default: gcp

            - `project_number: string`

          - `Oidc object`

            Asserting party: a customer-registered OIDC federation issuer.

            - `type: optional "oidc"`

              default: oidc

            - `issuer: optional string or null`

              The federation issuer's URL. Null when the presented credential failed verification.

        - `ip_address: optional string or null`

        - `subject: optional string or null`

          The provider's verified identifier for the caller; its form depends on the provider.

        - `user_agent: optional string or null`

      - `AttestedDeviceActor object`

        An attested mobile device authenticated via Apple App Attest.

        - `type: optional "attested_device_actor"`

          default: attested_device_actor

        - `external_client_id: string`

        - `kid_hash: string`

        - `ip_address: optional string or null`

        - `user_agent: optional string or null`

    - `marketplace_id: string`

      Tagged ID of the marketplace the role no longer manages

    - `role_id: string`

      Tagged ID of the role

    - `id: optional string`

      Unique identifier for the activity e.g. 'activity_abcd1234'

    - `created_at: optional string`

      When this activity occurred.

      format: date-time

    - `organization_id: optional string or null`

      Organization ID this activity is associated with

    - `organization_uuid: optional string or null`

      Organization UUID where the activity occurred. Null when the activity is not tied to an organization (for example, login and logout events or calls to the Compliance API).

  - `MarketplaceUpdated object`

    Admin updated an organization marketplace.

    - `type: optional "marketplace_updated"`

      default: marketplace_updated

    - `actor: APIActor or UserActor or UnauthenticatedUserActor or 9 more`

      - `APIActor object`

        - `type: optional "api_actor"`

          default: api_actor

        - `api_key_id: string`

        - `ip_address: string`

        - `user_agent: string`

      - `UserActor object`

        - `type: optional "user_actor"`

          default: user_actor

        - `email_address: string`

          format: email

        - `ip_address: string`

        - `user_agent: string`

        - `user_id: string`

      - `UnauthenticatedUserActor object`

        - `type: optional "unauthenticated_user_actor"`

          default: unauthenticated_user_actor

        - `ip_address: string`

        - `user_agent: string`

        - `unauthenticated_email_address: optional string or null`

          format: email

      - `AnthropicActor object`

        - `type: optional "anthropic_actor"`

          default: anthropic_actor

        - `email_address: optional string or null`

          format: email

      - `SystemActor object`

        Automated background processing performed by Anthropic systems, acting
        without a user or customer credential.

        - `type: optional "system_actor"`

          default: system_actor

        - `service: optional string or null`

          Name of the automated process that performed the action, when known.

      - `AgentActor object`

        An agent acting under its own identity rather than a user's.

        - `type: optional "agent_actor"`

          default: agent_actor

        - `agent_id: string`

          The agent's ID, such as "cagt_01HX...".

      - `AdminAPIKeyActor object`

        - `type: optional "admin_api_key_actor"`

          default: admin_api_key_actor

        - `admin_api_key_id: string`

        - `ip_address: string`

        - `user_agent: string`

      - `ServiceAccountActor object`

        - `type: optional "service_account_actor"`

          default: service_account_actor

        - `ip_address: string`

        - `service_account_id: string`

        - `user_agent: string`

      - `ScimDirectorySyncActor object`

        - `type: optional "scim_directory_sync_actor"`

          default: scim_directory_sync_actor

        - `directory_id: string`

        - `workos_event_id: string`

        - `idp_connection_type: optional string or null`

      - `FederatedIdentityActor object`

        A federated external workload authenticated via a verified OIDC token.

        Carries the verified issuer, subject, and audience claims from the
        presented JWT.

        - `type: optional "federated_identity_actor"`

          default: federated_identity_actor

        - `issuer: string`

        - `subject: string`

        - `audience: optional array of string`

        - `ip_address: optional string or null`

        - `user_agent: optional string or null`

      - `FederatedActor object`

        An external identity asserted by a trusted provider — a cloud-provider
        gateway or a customer-registered federation issuer — acting without an
        Anthropic-provisioned account or service account.

        - `type: optional "federated_actor"`

          default: federated_actor

        - `provider: Aws or Azure or Gcp or Oidc`

          - `Aws object`

            Asserting party: the AWS account the organization is bound to.

            - `type: optional "aws"`

              default: aws

            - `account_id: string`

            - `signed_principal: string`

              The AWS-signed ARN of the IAM principal that requested the token.

          - `Azure object`

            Asserting party: the Azure subscription the organization is bound to.

            - `type: optional "azure"`

              default: azure

            - `subscription_id: string`

          - `Gcp object`

            Asserting party: the GCP project the organization is bound to.

            - `type: optional "gcp"`

              default: gcp

            - `project_number: string`

          - `Oidc object`

            Asserting party: a customer-registered OIDC federation issuer.

            - `type: optional "oidc"`

              default: oidc

            - `issuer: optional string or null`

              The federation issuer's URL. Null when the presented credential failed verification.

        - `ip_address: optional string or null`

        - `subject: optional string or null`

          The provider's verified identifier for the caller; its form depends on the provider.

        - `user_agent: optional string or null`

      - `AttestedDeviceActor object`

        An attested mobile device authenticated via Apple App Attest.

        - `type: optional "attested_device_actor"`

          default: attested_device_actor

        - `external_client_id: string`

        - `kid_hash: string`

        - `ip_address: optional string or null`

        - `user_agent: optional string or null`

    - `marketplace_id: string`

      Tagged ID of the marketplace

    - `id: optional string`

      Unique identifier for the activity e.g. 'activity_abcd1234'

    - `attestations: optional array of object`

      Legal attestations given with this change, such as "safe_for_phi"; empty when the request carried none.

      - `type: string`

        Attestation type, such as "safe_for_phi" (acceptance of the HIPAA notice shown for the change).

      - `content_hash: string`

        Digest of the legal text that was accepted, identifying its version, as the actor's client reported it (not verified against a known document).

    - `created_at: optional string`

      When this activity occurred.

      format: date-time

    - `organization_id: optional string or null`

      Organization ID this activity is associated with

    - `organization_uuid: optional string or null`

      Organization UUID where the activity occurred. Null when the activity is not tied to an organization (for example, login and logout events or calls to the Compliance API).

    - `updates: optional array of object`

      The setting changes applied in this update; empty for an update that changed no recorded setting (such as a sync)

      - `type: "default_installation_preference" or "unspecified"`

        The marketplace setting that changed

        - `"default_installation_preference"`

        - `"unspecified"`

      - `current_value: string`

        Setting value immediately after this change; empty when the setting is no longer set

      - `previous_value: string`

        Setting value immediately before this change; empty when the setting was not set

  - `MarketplaceWebhookDeleted object`

    Admin removed the GitHub push webhook for a marketplace.

    - `type: optional "marketplace_webhook_deleted"`

      default: marketplace_webhook_deleted

    - `actor: APIActor or UserActor or UnauthenticatedUserActor or 9 more`

      - `APIActor object`

        - `type: optional "api_actor"`

          default: api_actor

        - `api_key_id: string`

        - `ip_address: string`

        - `user_agent: string`

      - `UserActor object`

        - `type: optional "user_actor"`

          default: user_actor

        - `email_address: string`

          format: email

        - `ip_address: string`

        - `user_agent: string`

        - `user_id: string`

      - `UnauthenticatedUserActor object`

        - `type: optional "unauthenticated_user_actor"`

          default: unauthenticated_user_actor

        - `ip_address: string`

        - `user_agent: string`

        - `unauthenticated_email_address: optional string or null`

          format: email

      - `AnthropicActor object`

        - `type: optional "anthropic_actor"`

          default: anthropic_actor

        - `email_address: optional string or null`

          format: email

      - `SystemActor object`

        Automated background processing performed by Anthropic systems, acting
        without a user or customer credential.

        - `type: optional "system_actor"`

          default: system_actor

        - `service: optional string or null`

          Name of the automated process that performed the action, when known.

      - `AgentActor object`

        An agent acting under its own identity rather than a user's.

        - `type: optional "agent_actor"`

          default: agent_actor

        - `agent_id: string`

          The agent's ID, such as "cagt_01HX...".

      - `AdminAPIKeyActor object`

        - `type: optional "admin_api_key_actor"`

          default: admin_api_key_actor

        - `admin_api_key_id: string`

        - `ip_address: string`

        - `user_agent: string`

      - `ServiceAccountActor object`

        - `type: optional "service_account_actor"`

          default: service_account_actor

        - `ip_address: string`

        - `service_account_id: string`

        - `user_agent: string`

      - `ScimDirectorySyncActor object`

        - `type: optional "scim_directory_sync_actor"`

          default: scim_directory_sync_actor

        - `directory_id: string`

        - `workos_event_id: string`

        - `idp_connection_type: optional string or null`

      - `FederatedIdentityActor object`

        A federated external workload authenticated via a verified OIDC token.

        Carries the verified issuer, subject, and audience claims from the
        presented JWT.

        - `type: optional "federated_identity_actor"`

          default: federated_identity_actor

        - `issuer: string`

        - `subject: string`

        - `audience: optional array of string`

        - `ip_address: optional string or null`

        - `user_agent: optional string or null`

      - `FederatedActor object`

        An external identity asserted by a trusted provider — a cloud-provider
        gateway or a customer-registered federation issuer — acting without an
        Anthropic-provisioned account or service account.

        - `type: optional "federated_actor"`

          default: federated_actor

        - `provider: Aws or Azure or Gcp or Oidc`

          - `Aws object`

            Asserting party: the AWS account the organization is bound to.

            - `type: optional "aws"`

              default: aws

            - `account_id: string`

            - `signed_principal: string`

              The AWS-signed ARN of the IAM principal that requested the token.

          - `Azure object`

            Asserting party: the Azure subscription the organization is bound to.

            - `type: optional "azure"`

              default: azure

            - `subscription_id: string`

          - `Gcp object`

            Asserting party: the GCP project the organization is bound to.

            - `type: optional "gcp"`

              default: gcp

            - `project_number: string`

          - `Oidc object`

            Asserting party: a customer-registered OIDC federation issuer.

            - `type: optional "oidc"`

              default: oidc

            - `issuer: optional string or null`

              The federation issuer's URL. Null when the presented credential failed verification.

        - `ip_address: optional string or null`

        - `subject: optional string or null`

          The provider's verified identifier for the caller; its form depends on the provider.

        - `user_agent: optional string or null`

      - `AttestedDeviceActor object`

        An attested mobile device authenticated via Apple App Attest.

        - `type: optional "attested_device_actor"`

          default: attested_device_actor

        - `external_client_id: string`

        - `kid_hash: string`

        - `ip_address: optional string or null`

        - `user_agent: optional string or null`

    - `marketplace_id: string`

      Tagged ID of the marketplace

    - `id: optional string`

      Unique identifier for the activity e.g. 'activity_abcd1234'

    - `created_at: optional string`

      When this activity occurred.

      format: date-time

    - `organization_id: optional string or null`

      Organization ID this activity is associated with

    - `organization_uuid: optional string or null`

      Organization UUID where the activity occurred. Null when the activity is not tied to an organization (for example, login and logout events or calls to the Compliance API).

  - `MarketplaceWebhookProvisioned object`

    Admin provisioned a GitHub push webhook for a marketplace.

    - `type: optional "marketplace_webhook_provisioned"`

      default: marketplace_webhook_provisioned

    - `actor: APIActor or UserActor or UnauthenticatedUserActor or 9 more`

      - `APIActor object`

        - `type: optional "api_actor"`

          default: api_actor

        - `api_key_id: string`

        - `ip_address: string`

        - `user_agent: string`

      - `UserActor object`

        - `type: optional "user_actor"`

          default: user_actor

        - `email_address: string`

          format: email

        - `ip_address: string`

        - `user_agent: string`

        - `user_id: string`

      - `UnauthenticatedUserActor object`

        - `type: optional "unauthenticated_user_actor"`

          default: unauthenticated_user_actor

        - `ip_address: string`

        - `user_agent: string`

        - `unauthenticated_email_address: optional string or null`

          format: email

      - `AnthropicActor object`

        - `type: optional "anthropic_actor"`

          default: anthropic_actor

        - `email_address: optional string or null`

          format: email

      - `SystemActor object`

        Automated background processing performed by Anthropic systems, acting
        without a user or customer credential.

        - `type: optional "system_actor"`

          default: system_actor

        - `service: optional string or null`

          Name of the automated process that performed the action, when known.

      - `AgentActor object`

        An agent acting under its own identity rather than a user's.

        - `type: optional "agent_actor"`

          default: agent_actor

        - `agent_id: string`

          The agent's ID, such as "cagt_01HX...".

      - `AdminAPIKeyActor object`

        - `type: optional "admin_api_key_actor"`

          default: admin_api_key_actor

        - `admin_api_key_id: string`

        - `ip_address: string`

        - `user_agent: string`

      - `ServiceAccountActor object`

        - `type: optional "service_account_actor"`

          default: service_account_actor

        - `ip_address: string`

        - `service_account_id: string`

        - `user_agent: string`

      - `ScimDirectorySyncActor object`

        - `type: optional "scim_directory_sync_actor"`

          default: scim_directory_sync_actor

        - `directory_id: string`

        - `workos_event_id: string`

        - `idp_connection_type: optional string or null`

      - `FederatedIdentityActor object`

        A federated external workload authenticated via a verified OIDC token.

        Carries the verified issuer, subject, and audience claims from the
        presented JWT.

        - `type: optional "federated_identity_actor"`

          default: federated_identity_actor

        - `issuer: string`

        - `subject: string`

        - `audience: optional array of string`

        - `ip_address: optional string or null`

        - `user_agent: optional string or null`

      - `FederatedActor object`

        An external identity asserted by a trusted provider — a cloud-provider
        gateway or a customer-registered federation issuer — acting without an
        Anthropic-provisioned account or service account.

        - `type: optional "federated_actor"`

          default: federated_actor

        - `provider: Aws or Azure or Gcp or Oidc`

          - `Aws object`

            Asserting party: the AWS account the organization is bound to.

            - `type: optional "aws"`

              default: aws

            - `account_id: string`

            - `signed_principal: string`

              The AWS-signed ARN of the IAM principal that requested the token.

          - `Azure object`

            Asserting party: the Azure subscription the organization is bound to.

            - `type: optional "azure"`

              default: azure

            - `subscription_id: string`

          - `Gcp object`

            Asserting party: the GCP project the organization is bound to.

            - `type: optional "gcp"`

              default: gcp

            - `project_number: string`

          - `Oidc object`

            Asserting party: a customer-registered OIDC federation issuer.

            - `type: optional "oidc"`

              default: oidc

            - `issuer: optional string or null`

              The federation issuer's URL. Null when the presented credential failed verification.

        - `ip_address: optional string or null`

        - `subject: optional string or null`

          The provider's verified identifier for the caller; its form depends on the provider.

        - `user_agent: optional string or null`

      - `AttestedDeviceActor object`

        An attested mobile device authenticated via Apple App Attest.

        - `type: optional "attested_device_actor"`

          default: attested_device_actor

        - `external_client_id: string`

        - `kid_hash: string`

        - `ip_address: optional string or null`

        - `user_agent: optional string or null`

    - `marketplace_id: string`

      Tagged ID of the marketplace

    - `id: optional string`

      Unique identifier for the activity e.g. 'activity_abcd1234'

    - `created_at: optional string`

      When this activity occurred.

      format: date-time

    - `github_webhook_id: optional number or null`

      GitHub-assigned webhook ID returned by the hooks API

    - `organization_id: optional string or null`

      Organization ID this activity is associated with

    - `organization_uuid: optional string or null`

      Organization UUID where the activity occurred. Null when the activity is not tied to an organization (for example, login and logout events or calls to the Compliance API).

  - `McpDirectoryServerCreated object`

    The organization created a draft MCP directory listing.

    - `type: optional "mcp_directory_server_created"`

      default: mcp_directory_server_created

    - `actor: APIActor or UserActor or UnauthenticatedUserActor or 9 more`

      - `APIActor object`

        - `type: optional "api_actor"`

          default: api_actor

        - `api_key_id: string`

        - `ip_address: string`

        - `user_agent: string`

      - `UserActor object`

        - `type: optional "user_actor"`

          default: user_actor

        - `email_address: string`

          format: email

        - `ip_address: string`

        - `user_agent: string`

        - `user_id: string`

      - `UnauthenticatedUserActor object`

        - `type: optional "unauthenticated_user_actor"`

          default: unauthenticated_user_actor

        - `ip_address: string`

        - `user_agent: string`

        - `unauthenticated_email_address: optional string or null`

          format: email

      - `AnthropicActor object`

        - `type: optional "anthropic_actor"`

          default: anthropic_actor

        - `email_address: optional string or null`

          format: email

      - `SystemActor object`

        Automated background processing performed by Anthropic systems, acting
        without a user or customer credential.

        - `type: optional "system_actor"`

          default: system_actor

        - `service: optional string or null`

          Name of the automated process that performed the action, when known.

      - `AgentActor object`

        An agent acting under its own identity rather than a user's.

        - `type: optional "agent_actor"`

          default: agent_actor

        - `agent_id: string`

          The agent's ID, such as "cagt_01HX...".

      - `AdminAPIKeyActor object`

        - `type: optional "admin_api_key_actor"`

          default: admin_api_key_actor

        - `admin_api_key_id: string`

        - `ip_address: string`

        - `user_agent: string`

      - `ServiceAccountActor object`

        - `type: optional "service_account_actor"`

          default: service_account_actor

        - `ip_address: string`

        - `service_account_id: string`

        - `user_agent: string`

      - `ScimDirectorySyncActor object`

        - `type: optional "scim_directory_sync_actor"`

          default: scim_directory_sync_actor

        - `directory_id: string`

        - `workos_event_id: string`

        - `idp_connection_type: optional string or null`

      - `FederatedIdentityActor object`

        A federated external workload authenticated via a verified OIDC token.

        Carries the verified issuer, subject, and audience claims from the
        presented JWT.

        - `type: optional "federated_identity_actor"`

          default: federated_identity_actor

        - `issuer: string`

        - `subject: string`

        - `audience: optional array of string`

        - `ip_address: optional string or null`

        - `user_agent: optional string or null`

      - `FederatedActor object`

        An external identity asserted by a trusted provider — a cloud-provider
        gateway or a customer-registered federation issuer — acting without an
        Anthropic-provisioned account or service account.

        - `type: optional "federated_actor"`

          default: federated_actor

        - `provider: Aws or Azure or Gcp or Oidc`

          - `Aws object`

            Asserting party: the AWS account the organization is bound to.

            - `type: optional "aws"`

              default: aws

            - `account_id: string`

            - `signed_principal: string`

              The AWS-signed ARN of the IAM principal that requested the token.

          - `Azure object`

            Asserting party: the Azure subscription the organization is bound to.

            - `type: optional "azure"`

              default: azure

            - `subscription_id: string`

          - `Gcp object`

            Asserting party: the GCP project the organization is bound to.

            - `type: optional "gcp"`

              default: gcp

            - `project_number: string`

          - `Oidc object`

            Asserting party: a customer-registered OIDC federation issuer.

            - `type: optional "oidc"`

              default: oidc

            - `issuer: optional string or null`

              The federation issuer's URL. Null when the presented credential failed verification.

        - `ip_address: optional string or null`

        - `subject: optional string or null`

          The provider's verified identifier for the caller; its form depends on the provider.

        - `user_agent: optional string or null`

      - `AttestedDeviceActor object`

        An attested mobile device authenticated via Apple App Attest.

        - `type: optional "attested_device_actor"`

          default: attested_device_actor

        - `external_client_id: string`

        - `kid_hash: string`

        - `ip_address: optional string or null`

        - `user_agent: optional string or null`

    - `mcp_directory_server_id: string`

      Tagged ID of the MCP directory listing

    - `id: optional string`

      Unique identifier for the activity e.g. 'activity_abcd1234'

    - `created_at: optional string`

      When this activity occurred.

      format: date-time

    - `organization_id: optional string or null`

      Organization ID this activity is associated with

    - `organization_uuid: optional string or null`

      Organization UUID where the activity occurred. Null when the activity is not tied to an organization (for example, login and logout events or calls to the Compliance API).

  - `McpDirectoryServerDeleted object`

    The organization deleted its MCP directory listing.

    - `type: optional "mcp_directory_server_deleted"`

      default: mcp_directory_server_deleted

    - `actor: APIActor or UserActor or UnauthenticatedUserActor or 9 more`

      - `APIActor object`

        - `type: optional "api_actor"`

          default: api_actor

        - `api_key_id: string`

        - `ip_address: string`

        - `user_agent: string`

      - `UserActor object`

        - `type: optional "user_actor"`

          default: user_actor

        - `email_address: string`

          format: email

        - `ip_address: string`

        - `user_agent: string`

        - `user_id: string`

      - `UnauthenticatedUserActor object`

        - `type: optional "unauthenticated_user_actor"`

          default: unauthenticated_user_actor

        - `ip_address: string`

        - `user_agent: string`

        - `unauthenticated_email_address: optional string or null`

          format: email

      - `AnthropicActor object`

        - `type: optional "anthropic_actor"`

          default: anthropic_actor

        - `email_address: optional string or null`

          format: email

      - `SystemActor object`

        Automated background processing performed by Anthropic systems, acting
        without a user or customer credential.

        - `type: optional "system_actor"`

          default: system_actor

        - `service: optional string or null`

          Name of the automated process that performed the action, when known.

      - `AgentActor object`

        An agent acting under its own identity rather than a user's.

        - `type: optional "agent_actor"`

          default: agent_actor

        - `agent_id: string`

          The agent's ID, such as "cagt_01HX...".

      - `AdminAPIKeyActor object`

        - `type: optional "admin_api_key_actor"`

          default: admin_api_key_actor

        - `admin_api_key_id: string`

        - `ip_address: string`

        - `user_agent: string`

      - `ServiceAccountActor object`

        - `type: optional "service_account_actor"`

          default: service_account_actor

        - `ip_address: string`

        - `service_account_id: string`

        - `user_agent: string`

      - `ScimDirectorySyncActor object`

        - `type: optional "scim_directory_sync_actor"`

          default: scim_directory_sync_actor

        - `directory_id: string`

        - `workos_event_id: string`

        - `idp_connection_type: optional string or null`

      - `FederatedIdentityActor object`

        A federated external workload authenticated via a verified OIDC token.

        Carries the verified issuer, subject, and audience claims from the
        presented JWT.

        - `type: optional "federated_identity_actor"`

          default: federated_identity_actor

        - `issuer: string`

        - `subject: string`

        - `audience: optional array of string`

        - `ip_address: optional string or null`

        - `user_agent: optional string or null`

      - `FederatedActor object`

        An external identity asserted by a trusted provider — a cloud-provider
        gateway or a customer-registered federation issuer — acting without an
        Anthropic-provisioned account or service account.

        - `type: optional "federated_actor"`

          default: federated_actor

        - `provider: Aws or Azure or Gcp or Oidc`

          - `Aws object`

            Asserting party: the AWS account the organization is bound to.

            - `type: optional "aws"`

              default: aws

            - `account_id: string`

            - `signed_principal: string`

              The AWS-signed ARN of the IAM principal that requested the token.

          - `Azure object`

            Asserting party: the Azure subscription the organization is bound to.

            - `type: optional "azure"`

              default: azure

            - `subscription_id: string`

          - `Gcp object`

            Asserting party: the GCP project the organization is bound to.

            - `type: optional "gcp"`

              default: gcp

            - `project_number: string`

          - `Oidc object`

            Asserting party: a customer-registered OIDC federation issuer.

            - `type: optional "oidc"`

              default: oidc

            - `issuer: optional string or null`

              The federation issuer's URL. Null when the presented credential failed verification.

        - `ip_address: optional string or null`

        - `subject: optional string or null`

          The provider's verified identifier for the caller; its form depends on the provider.

        - `user_agent: optional string or null`

      - `AttestedDeviceActor object`

        An attested mobile device authenticated via Apple App Attest.

        - `type: optional "attested_device_actor"`

          default: attested_device_actor

        - `external_client_id: string`

        - `kid_hash: string`

        - `ip_address: optional string or null`

        - `user_agent: optional string or null`

    - `mcp_directory_server_id: string`

      Tagged ID of the MCP directory listing

    - `id: optional string`

      Unique identifier for the activity e.g. 'activity_abcd1234'

    - `created_at: optional string`

      When this activity occurred.

      format: date-time

    - `organization_id: optional string or null`

      Organization ID this activity is associated with

    - `organization_uuid: optional string or null`

      Organization UUID where the activity occurred. Null when the activity is not tied to an organization (for example, login and logout events or calls to the Compliance API).

  - `McpDirectoryServerPublished object`

    The organization published its approved MCP directory listing.

    - `type: optional "mcp_directory_server_published"`

      default: mcp_directory_server_published

    - `actor: APIActor or UserActor or UnauthenticatedUserActor or 9 more`

      - `APIActor object`

        - `type: optional "api_actor"`

          default: api_actor

        - `api_key_id: string`

        - `ip_address: string`

        - `user_agent: string`

      - `UserActor object`

        - `type: optional "user_actor"`

          default: user_actor

        - `email_address: string`

          format: email

        - `ip_address: string`

        - `user_agent: string`

        - `user_id: string`

      - `UnauthenticatedUserActor object`

        - `type: optional "unauthenticated_user_actor"`

          default: unauthenticated_user_actor

        - `ip_address: string`

        - `user_agent: string`

        - `unauthenticated_email_address: optional string or null`

          format: email

      - `AnthropicActor object`

        - `type: optional "anthropic_actor"`

          default: anthropic_actor

        - `email_address: optional string or null`

          format: email

      - `SystemActor object`

        Automated background processing performed by Anthropic systems, acting
        without a user or customer credential.

        - `type: optional "system_actor"`

          default: system_actor

        - `service: optional string or null`

          Name of the automated process that performed the action, when known.

      - `AgentActor object`

        An agent acting under its own identity rather than a user's.

        - `type: optional "agent_actor"`

          default: agent_actor

        - `agent_id: string`

          The agent's ID, such as "cagt_01HX...".

      - `AdminAPIKeyActor object`

        - `type: optional "admin_api_key_actor"`

          default: admin_api_key_actor

        - `admin_api_key_id: string`

        - `ip_address: string`

        - `user_agent: string`

      - `ServiceAccountActor object`

        - `type: optional "service_account_actor"`

          default: service_account_actor

        - `ip_address: string`

        - `service_account_id: string`

        - `user_agent: string`

      - `ScimDirectorySyncActor object`

        - `type: optional "scim_directory_sync_actor"`

          default: scim_directory_sync_actor

        - `directory_id: string`

        - `workos_event_id: string`

        - `idp_connection_type: optional string or null`

      - `FederatedIdentityActor object`

        A federated external workload authenticated via a verified OIDC token.

        Carries the verified issuer, subject, and audience claims from the
        presented JWT.

        - `type: optional "federated_identity_actor"`

          default: federated_identity_actor

        - `issuer: string`

        - `subject: string`

        - `audience: optional array of string`

        - `ip_address: optional string or null`

        - `user_agent: optional string or null`

      - `FederatedActor object`

        An external identity asserted by a trusted provider — a cloud-provider
        gateway or a customer-registered federation issuer — acting without an
        Anthropic-provisioned account or service account.

        - `type: optional "federated_actor"`

          default: federated_actor

        - `provider: Aws or Azure or Gcp or Oidc`

          - `Aws object`

            Asserting party: the AWS account the organization is bound to.

            - `type: optional "aws"`

              default: aws

            - `account_id: string`

            - `signed_principal: string`

              The AWS-signed ARN of the IAM principal that requested the token.

          - `Azure object`

            Asserting party: the Azure subscription the organization is bound to.

            - `type: optional "azure"`

              default: azure

            - `subscription_id: string`

          - `Gcp object`

            Asserting party: the GCP project the organization is bound to.

            - `type: optional "gcp"`

              default: gcp

            - `project_number: string`

          - `Oidc object`

            Asserting party: a customer-registered OIDC federation issuer.

            - `type: optional "oidc"`

              default: oidc

            - `issuer: optional string or null`

              The federation issuer's URL. Null when the presented credential failed verification.

        - `ip_address: optional string or null`

        - `subject: optional string or null`

          The provider's verified identifier for the caller; its form depends on the provider.

        - `user_agent: optional string or null`

      - `AttestedDeviceActor object`

        An attested mobile device authenticated via Apple App Attest.

        - `type: optional "attested_device_actor"`

          default: attested_device_actor

        - `external_client_id: string`

        - `kid_hash: string`

        - `ip_address: optional string or null`

        - `user_agent: optional string or null`

    - `mcp_directory_server_id: string`

      Tagged ID of the MCP directory listing

    - `mcp_directory_server_name: string`

      Display name of the MCP directory listing

    - `id: optional string`

      Unique identifier for the activity e.g. 'activity_abcd1234'

    - `created_at: optional string`

      When this activity occurred.

      format: date-time

    - `organization_id: optional string or null`

      Organization ID this activity is associated with

    - `organization_uuid: optional string or null`

      Organization UUID where the activity occurred. Null when the activity is not tied to an organization (for example, login and logout events or calls to the Compliance API).

  - `McpDirectoryServerUpdated object`

    The organization changed its MCP directory listing.

    - `type: optional "mcp_directory_server_updated"`

      default: mcp_directory_server_updated

    - `action: "credential_cleared" or "credential_rotated" or "credential_set" or 4 more`

      What changed (values may be added over time): `edited` (the listing, or the information kept for its review, was saved; most edits to a published listing then wait for review), `submitted` (a draft listing was sent for review), `pending_edit_discarded` (an edit that was not yet published was discarded), `credential_set` (a sign-in credential was stored for the listing), `credential_rotated` (a stored credential was replaced) or `credential_cleared` (a stored credential was removed). When it isn't known what was stored before, `credential_set` can also mean a client ID that was already there, `credential_rotated` a credential stored for the first time, and `credential_cleared` a removal of something that wasn't there.

      - `"credential_cleared"`

      - `"credential_rotated"`

      - `"credential_set"`

      - `"edited"`

      - `"pending_edit_discarded"`

      - `"submitted"`

      - `"unspecified"`

    - `actor: APIActor or UserActor or UnauthenticatedUserActor or 9 more`

      - `APIActor object`

        - `type: optional "api_actor"`

          default: api_actor

        - `api_key_id: string`

        - `ip_address: string`

        - `user_agent: string`

      - `UserActor object`

        - `type: optional "user_actor"`

          default: user_actor

        - `email_address: string`

          format: email

        - `ip_address: string`

        - `user_agent: string`

        - `user_id: string`

      - `UnauthenticatedUserActor object`

        - `type: optional "unauthenticated_user_actor"`

          default: unauthenticated_user_actor

        - `ip_address: string`

        - `user_agent: string`

        - `unauthenticated_email_address: optional string or null`

          format: email

      - `AnthropicActor object`

        - `type: optional "anthropic_actor"`

          default: anthropic_actor

        - `email_address: optional string or null`

          format: email

      - `SystemActor object`

        Automated background processing performed by Anthropic systems, acting
        without a user or customer credential.

        - `type: optional "system_actor"`

          default: system_actor

        - `service: optional string or null`

          Name of the automated process that performed the action, when known.

      - `AgentActor object`

        An agent acting under its own identity rather than a user's.

        - `type: optional "agent_actor"`

          default: agent_actor

        - `agent_id: string`

          The agent's ID, such as "cagt_01HX...".

      - `AdminAPIKeyActor object`

        - `type: optional "admin_api_key_actor"`

          default: admin_api_key_actor

        - `admin_api_key_id: string`

        - `ip_address: string`

        - `user_agent: string`

      - `ServiceAccountActor object`

        - `type: optional "service_account_actor"`

          default: service_account_actor

        - `ip_address: string`

        - `service_account_id: string`

        - `user_agent: string`

      - `ScimDirectorySyncActor object`

        - `type: optional "scim_directory_sync_actor"`

          default: scim_directory_sync_actor

        - `directory_id: string`

        - `workos_event_id: string`

        - `idp_connection_type: optional string or null`

      - `FederatedIdentityActor object`

        A federated external workload authenticated via a verified OIDC token.

        Carries the verified issuer, subject, and audience claims from the
        presented JWT.

        - `type: optional "federated_identity_actor"`

          default: federated_identity_actor

        - `issuer: string`

        - `subject: string`

        - `audience: optional array of string`

        - `ip_address: optional string or null`

        - `user_agent: optional string or null`

      - `FederatedActor object`

        An external identity asserted by a trusted provider — a cloud-provider
        gateway or a customer-registered federation issuer — acting without an
        Anthropic-provisioned account or service account.

        - `type: optional "federated_actor"`

          default: federated_actor

        - `provider: Aws or Azure or Gcp or Oidc`

          - `Aws object`

            Asserting party: the AWS account the organization is bound to.

            - `type: optional "aws"`

              default: aws

            - `account_id: string`

            - `signed_principal: string`

              The AWS-signed ARN of the IAM principal that requested the token.

          - `Azure object`

            Asserting party: the Azure subscription the organization is bound to.

            - `type: optional "azure"`

              default: azure

            - `subscription_id: string`

          - `Gcp object`

            Asserting party: the GCP project the organization is bound to.

            - `type: optional "gcp"`

              default: gcp

            - `project_number: string`

          - `Oidc object`

            Asserting party: a customer-registered OIDC federation issuer.

            - `type: optional "oidc"`

              default: oidc

            - `issuer: optional string or null`

              The federation issuer's URL. Null when the presented credential failed verification.

        - `ip_address: optional string or null`

        - `subject: optional string or null`

          The provider's verified identifier for the caller; its form depends on the provider.

        - `user_agent: optional string or null`

      - `AttestedDeviceActor object`

        An attested mobile device authenticated via Apple App Attest.

        - `type: optional "attested_device_actor"`

          default: attested_device_actor

        - `external_client_id: string`

        - `kid_hash: string`

        - `ip_address: optional string or null`

        - `user_agent: optional string or null`

    - `mcp_directory_server_id: string`

      Tagged ID of the MCP directory listing

    - `id: optional string`

      Unique identifier for the activity e.g. 'activity_abcd1234'

    - `created_at: optional string`

      When this activity occurred.

      format: date-time

    - `credential_types: optional array of "client_id" or "client_secret" or "header" or "unspecified"`

      For a credential action, the kinds of credential that changed. Values, client IDs and header names aren't recorded.

      - `"client_id"`

      - `"client_secret"`

      - `"header"`

      - `"unspecified"`

    - `organization_id: optional string or null`

      Organization ID this activity is associated with

    - `organization_uuid: optional string or null`

      Organization UUID where the activity occurred. Null when the activity is not tied to an organization (for example, login and logout events or calls to the Compliance API).

  - `McpServerCreated object`

    An MCP server was added to the organization.

    - `type: optional "mcp_server_created"`

      default: mcp_server_created

    - `actor: APIActor or UserActor or UnauthenticatedUserActor or 9 more`

      - `APIActor object`

        - `type: optional "api_actor"`

          default: api_actor

        - `api_key_id: string`

        - `ip_address: string`

        - `user_agent: string`

      - `UserActor object`

        - `type: optional "user_actor"`

          default: user_actor

        - `email_address: string`

          format: email

        - `ip_address: string`

        - `user_agent: string`

        - `user_id: string`

      - `UnauthenticatedUserActor object`

        - `type: optional "unauthenticated_user_actor"`

          default: unauthenticated_user_actor

        - `ip_address: string`

        - `user_agent: string`

        - `unauthenticated_email_address: optional string or null`

          format: email

      - `AnthropicActor object`

        - `type: optional "anthropic_actor"`

          default: anthropic_actor

        - `email_address: optional string or null`

          format: email

      - `SystemActor object`

        Automated background processing performed by Anthropic systems, acting
        without a user or customer credential.

        - `type: optional "system_actor"`

          default: system_actor

        - `service: optional string or null`

          Name of the automated process that performed the action, when known.

      - `AgentActor object`

        An agent acting under its own identity rather than a user's.

        - `type: optional "agent_actor"`

          default: agent_actor

        - `agent_id: string`

          The agent's ID, such as "cagt_01HX...".

      - `AdminAPIKeyActor object`

        - `type: optional "admin_api_key_actor"`

          default: admin_api_key_actor

        - `admin_api_key_id: string`

        - `ip_address: string`

        - `user_agent: string`

      - `ServiceAccountActor object`

        - `type: optional "service_account_actor"`

          default: service_account_actor

        - `ip_address: string`

        - `service_account_id: string`

        - `user_agent: string`

      - `ScimDirectorySyncActor object`

        - `type: optional "scim_directory_sync_actor"`

          default: scim_directory_sync_actor

        - `directory_id: string`

        - `workos_event_id: string`

        - `idp_connection_type: optional string or null`

      - `FederatedIdentityActor object`

        A federated external workload authenticated via a verified OIDC token.

        Carries the verified issuer, subject, and audience claims from the
        presented JWT.

        - `type: optional "federated_identity_actor"`

          default: federated_identity_actor

        - `issuer: string`

        - `subject: string`

        - `audience: optional array of string`

        - `ip_address: optional string or null`

        - `user_agent: optional string or null`

      - `FederatedActor object`

        An external identity asserted by a trusted provider — a cloud-provider
        gateway or a customer-registered federation issuer — acting without an
        Anthropic-provisioned account or service account.

        - `type: optional "federated_actor"`

          default: federated_actor

        - `provider: Aws or Azure or Gcp or Oidc`

          - `Aws object`

            Asserting party: the AWS account the organization is bound to.

            - `type: optional "aws"`

              default: aws

            - `account_id: string`

            - `signed_principal: string`

              The AWS-signed ARN of the IAM principal that requested the token.

          - `Azure object`

            Asserting party: the Azure subscription the organization is bound to.

            - `type: optional "azure"`

              default: azure

            - `subscription_id: string`

          - `Gcp object`

            Asserting party: the GCP project the organization is bound to.

            - `type: optional "gcp"`

              default: gcp

            - `project_number: string`

          - `Oidc object`

            Asserting party: a customer-registered OIDC federation issuer.

            - `type: optional "oidc"`

              default: oidc

            - `issuer: optional string or null`

              The federation issuer's URL. Null when the presented credential failed verification.

        - `ip_address: optional string or null`

        - `subject: optional string or null`

          The provider's verified identifier for the caller; its form depends on the provider.

        - `user_agent: optional string or null`

      - `AttestedDeviceActor object`

        An attested mobile device authenticated via Apple App Attest.

        - `type: optional "attested_device_actor"`

          default: attested_device_actor

        - `external_client_id: string`

        - `kid_hash: string`

        - `ip_address: optional string or null`

        - `user_agent: optional string or null`

    - `mcp_server_id: string`

      Tagged ID of the MCP server

    - `mcp_server_name: string`

      Display name of the MCP server

    - `id: optional string`

      Unique identifier for the activity e.g. 'activity_abcd1234'

    - `attestations: optional array of object`

      Legal attestations given with this change, such as "safe_for_phi"; empty when the request carried none.

      - `type: string`

        Attestation type, such as "safe_for_phi" (acceptance of the HIPAA notice shown for the change).

      - `content_hash: string`

        Digest of the legal text that was accepted, identifying its version, as the actor's client reported it (not verified against a known document).

    - `auth_method_type: optional "no_auth" or "oauth" or "static_headers" or "unspecified" or null`

      How the connector authenticates, when the request declared it. Absent otherwise.

      - `"no_auth"`

      - `"oauth"`

      - `"static_headers"`

      - `"unspecified"`

    - `created_at: optional string`

      When this activity occurred.

      format: date-time

    - `header_count: optional number or null`

      How many request headers the request declared, when it declared an auth method or no auth. Absent otherwise.

    - `organization_id: optional string or null`

      Organization ID this activity is associated with

    - `organization_uuid: optional string or null`

      Organization UUID where the activity occurred. Null when the activity is not tied to an organization (for example, login and logout events or calls to the Compliance API).

  - `McpServerDeleted object`

    An MCP server was removed from the organization.

    - `type: optional "mcp_server_deleted"`

      default: mcp_server_deleted

    - `actor: APIActor or UserActor or UnauthenticatedUserActor or 9 more`

      - `APIActor object`

        - `type: optional "api_actor"`

          default: api_actor

        - `api_key_id: string`

        - `ip_address: string`

        - `user_agent: string`

      - `UserActor object`

        - `type: optional "user_actor"`

          default: user_actor

        - `email_address: string`

          format: email

        - `ip_address: string`

        - `user_agent: string`

        - `user_id: string`

      - `UnauthenticatedUserActor object`

        - `type: optional "unauthenticated_user_actor"`

          default: unauthenticated_user_actor

        - `ip_address: string`

        - `user_agent: string`

        - `unauthenticated_email_address: optional string or null`

          format: email

      - `AnthropicActor object`

        - `type: optional "anthropic_actor"`

          default: anthropic_actor

        - `email_address: optional string or null`

          format: email

      - `SystemActor object`

        Automated background processing performed by Anthropic systems, acting
        without a user or customer credential.

        - `type: optional "system_actor"`

          default: system_actor

        - `service: optional string or null`

          Name of the automated process that performed the action, when known.

      - `AgentActor object`

        An agent acting under its own identity rather than a user's.

        - `type: optional "agent_actor"`

          default: agent_actor

        - `agent_id: string`

          The agent's ID, such as "cagt_01HX...".

      - `AdminAPIKeyActor object`

        - `type: optional "admin_api_key_actor"`

          default: admin_api_key_actor

        - `admin_api_key_id: string`

        - `ip_address: string`

        - `user_agent: string`

      - `ServiceAccountActor object`

        - `type: optional "service_account_actor"`

          default: service_account_actor

        - `ip_address: string`

        - `service_account_id: string`

        - `user_agent: string`

      - `ScimDirectorySyncActor object`

        - `type: optional "scim_directory_sync_actor"`

          default: scim_directory_sync_actor

        - `directory_id: string`

        - `workos_event_id: string`

        - `idp_connection_type: optional string or null`

      - `FederatedIdentityActor object`

        A federated external workload authenticated via a verified OIDC token.

        Carries the verified issuer, subject, and audience claims from the
        presented JWT.

        - `type: optional "federated_identity_actor"`

          default: federated_identity_actor

        - `issuer: string`

        - `subject: string`

        - `audience: optional array of string`

        - `ip_address: optional string or null`

        - `user_agent: optional string or null`

      - `FederatedActor object`

        An external identity asserted by a trusted provider — a cloud-provider
        gateway or a customer-registered federation issuer — acting without an
        Anthropic-provisioned account or service account.

        - `type: optional "federated_actor"`

          default: federated_actor

        - `provider: Aws or Azure or Gcp or Oidc`

          - `Aws object`

            Asserting party: the AWS account the organization is bound to.

            - `type: optional "aws"`

              default: aws

            - `account_id: string`

            - `signed_principal: string`

              The AWS-signed ARN of the IAM principal that requested the token.

          - `Azure object`

            Asserting party: the Azure subscription the organization is bound to.

            - `type: optional "azure"`

              default: azure

            - `subscription_id: string`

          - `Gcp object`

            Asserting party: the GCP project the organization is bound to.

            - `type: optional "gcp"`

              default: gcp

            - `project_number: string`

          - `Oidc object`

            Asserting party: a customer-registered OIDC federation issuer.

            - `type: optional "oidc"`

              default: oidc

            - `issuer: optional string or null`

              The federation issuer's URL. Null when the presented credential failed verification.

        - `ip_address: optional string or null`

        - `subject: optional string or null`

          The provider's verified identifier for the caller; its form depends on the provider.

        - `user_agent: optional string or null`

      - `AttestedDeviceActor object`

        An attested mobile device authenticated via Apple App Attest.

        - `type: optional "attested_device_actor"`

          default: attested_device_actor

        - `external_client_id: string`

        - `kid_hash: string`

        - `ip_address: optional string or null`

        - `user_agent: optional string or null`

    - `mcp_server_id: string`

      Tagged ID of the MCP server

    - `mcp_server_name: string`

      Display name of the MCP server

    - `id: optional string`

      Unique identifier for the activity e.g. 'activity_abcd1234'

    - `created_at: optional string`

      When this activity occurred.

      format: date-time

    - `organization_id: optional string or null`

      Organization ID this activity is associated with

    - `organization_uuid: optional string or null`

      Organization UUID where the activity occurred. Null when the activity is not tied to an organization (for example, login and logout events or calls to the Compliance API).

  - `McpServerManagedAuthIssuerRegistered object`

    An administrator asked an MCP server's authorization server to trust an identity issuer for the organization's enterprise managed authorization (auto-connect); the event is recorded whether the server accepted the request, refused it or gave no clear answer. Most attempts that ended before Claude tried to send the request, for example because the administrator declined at the authorization server's sign-in page, are not recorded, and rarely an attempt that got further may also go unrecorded.

    - `type: optional "mcp_server_managed_auth_issuer_registered"`

      default: mcp_server_managed_auth_issuer_registered

    - `actor: APIActor or UserActor or UnauthenticatedUserActor or 9 more`

      - `APIActor object`

        - `type: optional "api_actor"`

          default: api_actor

        - `api_key_id: string`

        - `ip_address: string`

        - `user_agent: string`

      - `UserActor object`

        - `type: optional "user_actor"`

          default: user_actor

        - `email_address: string`

          format: email

        - `ip_address: string`

        - `user_agent: string`

        - `user_id: string`

      - `UnauthenticatedUserActor object`

        - `type: optional "unauthenticated_user_actor"`

          default: unauthenticated_user_actor

        - `ip_address: string`

        - `user_agent: string`

        - `unauthenticated_email_address: optional string or null`

          format: email

      - `AnthropicActor object`

        - `type: optional "anthropic_actor"`

          default: anthropic_actor

        - `email_address: optional string or null`

          format: email

      - `SystemActor object`

        Automated background processing performed by Anthropic systems, acting
        without a user or customer credential.

        - `type: optional "system_actor"`

          default: system_actor

        - `service: optional string or null`

          Name of the automated process that performed the action, when known.

      - `AgentActor object`

        An agent acting under its own identity rather than a user's.

        - `type: optional "agent_actor"`

          default: agent_actor

        - `agent_id: string`

          The agent's ID, such as "cagt_01HX...".

      - `AdminAPIKeyActor object`

        - `type: optional "admin_api_key_actor"`

          default: admin_api_key_actor

        - `admin_api_key_id: string`

        - `ip_address: string`

        - `user_agent: string`

      - `ServiceAccountActor object`

        - `type: optional "service_account_actor"`

          default: service_account_actor

        - `ip_address: string`

        - `service_account_id: string`

        - `user_agent: string`

      - `ScimDirectorySyncActor object`

        - `type: optional "scim_directory_sync_actor"`

          default: scim_directory_sync_actor

        - `directory_id: string`

        - `workos_event_id: string`

        - `idp_connection_type: optional string or null`

      - `FederatedIdentityActor object`

        A federated external workload authenticated via a verified OIDC token.

        Carries the verified issuer, subject, and audience claims from the
        presented JWT.

        - `type: optional "federated_identity_actor"`

          default: federated_identity_actor

        - `issuer: string`

        - `subject: string`

        - `audience: optional array of string`

        - `ip_address: optional string or null`

        - `user_agent: optional string or null`

      - `FederatedActor object`

        An external identity asserted by a trusted provider — a cloud-provider
        gateway or a customer-registered federation issuer — acting without an
        Anthropic-provisioned account or service account.

        - `type: optional "federated_actor"`

          default: federated_actor

        - `provider: Aws or Azure or Gcp or Oidc`

          - `Aws object`

            Asserting party: the AWS account the organization is bound to.

            - `type: optional "aws"`

              default: aws

            - `account_id: string`

            - `signed_principal: string`

              The AWS-signed ARN of the IAM principal that requested the token.

          - `Azure object`

            Asserting party: the Azure subscription the organization is bound to.

            - `type: optional "azure"`

              default: azure

            - `subscription_id: string`

          - `Gcp object`

            Asserting party: the GCP project the organization is bound to.

            - `type: optional "gcp"`

              default: gcp

            - `project_number: string`

          - `Oidc object`

            Asserting party: a customer-registered OIDC federation issuer.

            - `type: optional "oidc"`

              default: oidc

            - `issuer: optional string or null`

              The federation issuer's URL. Null when the presented credential failed verification.

        - `ip_address: optional string or null`

        - `subject: optional string or null`

          The provider's verified identifier for the caller; its form depends on the provider.

        - `user_agent: optional string or null`

      - `AttestedDeviceActor object`

        An attested mobile device authenticated via Apple App Attest.

        - `type: optional "attested_device_actor"`

          default: attested_device_actor

        - `external_client_id: string`

        - `kid_hash: string`

        - `ip_address: optional string or null`

        - `user_agent: optional string or null`

    - `managed_auth_mode: string`

      The managed-authorization mode of the request: "claude" (Claude-issued auth, where Claude issues the identity assertions) or "sso" (IdP-managed auth, where the organization's identity provider issues them).

    - `mcp_server_id: string`

      Tagged ID of the MCP server, for example "mcpsrv_01Ab...".

    - `outcome: "refused" or "success" or "unconfirmed" or "unspecified"`

      How the request ended. "success": the authorization server accepted the issuer. "refused": it answered with a refusal. "unconfirmed": no clear answer came back, so the issuer may or may not be trusted; to find out, ask the connected service behind the MCP server. "unspecified" is never emitted.

      - `"refused"`

      - `"success"`

      - `"unconfirmed"`

      - `"unspecified"`

    - `result_code: string`

      A more specific code for how the request ended. With outcome "success": "success". With "refused": "access_denied" or "issuer_in_use" (error codes the authorization server returned: it refused the request as not permitted, or reported that the issuer is already registered) or "authorization_server_rejected" (any other refusal). With "unconfirmed": "authorization_server_unavailable" (it could not be reached, did not answer in time, answered with a server error, or sent an answer too long to read), "authorization_server_redirected" (it answered with a redirect, which is not followed), "authorization_server_invalid_response" (its answer could not be understood) or "internal_error" (an error at Anthropic, so it is not known whether the request was sent). Values may be added over time; treat an unrecognized value according to outcome.

    - `id: optional string`

      Unique identifier for the activity e.g. 'activity_abcd1234'

    - `correlation_id: optional string or null`

      An opaque identifier customers can quote when contacting Anthropic support about this request.

    - `created_at: optional string`

      When this activity occurred.

      format: date-time

    - `identity_assertion_issuer: optional string or null`

      The issuer the authorization server was asked to trust: Claude's issuer for the organization in "claude" mode, or the issuer of the organization's identity provider in "sso" mode. Always present when outcome is "success"; otherwise only when the request may have reached the authorization server.

    - `mcp_server_name: optional string or null`

      The MCP server's display name at the time of the request, when available.

    - `organization_id: optional string or null`

      Organization ID this activity is associated with

    - `organization_uuid: optional string or null`

      Organization UUID where the activity occurred. Null when the activity is not tied to an organization (for example, login and logout events or calls to the Compliance API).

  - `McpServerManagedAuthTokenExchanged object`

    A user attempted to obtain an access token for an MCP server via enterprise managed authorization (auto-connect). This event reports the outcomes of attempted token exchanges. Repeated failures with the same cause may be reported once until the cause changes, and requests refused before a token exchange is attempted are not reported, except the "connector_scope_not_granted" and "identity_assertion_refused" failures described under error_type.

    - `type: optional "mcp_server_managed_auth_token_exchanged"`

      default: mcp_server_managed_auth_token_exchanged

    - `actor: APIActor or UserActor or UnauthenticatedUserActor or 9 more`

      - `APIActor object`

        - `type: optional "api_actor"`

          default: api_actor

        - `api_key_id: string`

        - `ip_address: string`

        - `user_agent: string`

      - `UserActor object`

        - `type: optional "user_actor"`

          default: user_actor

        - `email_address: string`

          format: email

        - `ip_address: string`

        - `user_agent: string`

        - `user_id: string`

      - `UnauthenticatedUserActor object`

        - `type: optional "unauthenticated_user_actor"`

          default: unauthenticated_user_actor

        - `ip_address: string`

        - `user_agent: string`

        - `unauthenticated_email_address: optional string or null`

          format: email

      - `AnthropicActor object`

        - `type: optional "anthropic_actor"`

          default: anthropic_actor

        - `email_address: optional string or null`

          format: email

      - `SystemActor object`

        Automated background processing performed by Anthropic systems, acting
        without a user or customer credential.

        - `type: optional "system_actor"`

          default: system_actor

        - `service: optional string or null`

          Name of the automated process that performed the action, when known.

      - `AgentActor object`

        An agent acting under its own identity rather than a user's.

        - `type: optional "agent_actor"`

          default: agent_actor

        - `agent_id: string`

          The agent's ID, such as "cagt_01HX...".

      - `AdminAPIKeyActor object`

        - `type: optional "admin_api_key_actor"`

          default: admin_api_key_actor

        - `admin_api_key_id: string`

        - `ip_address: string`

        - `user_agent: string`

      - `ServiceAccountActor object`

        - `type: optional "service_account_actor"`

          default: service_account_actor

        - `ip_address: string`

        - `service_account_id: string`

        - `user_agent: string`

      - `ScimDirectorySyncActor object`

        - `type: optional "scim_directory_sync_actor"`

          default: scim_directory_sync_actor

        - `directory_id: string`

        - `workos_event_id: string`

        - `idp_connection_type: optional string or null`

      - `FederatedIdentityActor object`

        A federated external workload authenticated via a verified OIDC token.

        Carries the verified issuer, subject, and audience claims from the
        presented JWT.

        - `type: optional "federated_identity_actor"`

          default: federated_identity_actor

        - `issuer: string`

        - `subject: string`

        - `audience: optional array of string`

        - `ip_address: optional string or null`

        - `user_agent: optional string or null`

      - `FederatedActor object`

        An external identity asserted by a trusted provider — a cloud-provider
        gateway or a customer-registered federation issuer — acting without an
        Anthropic-provisioned account or service account.

        - `type: optional "federated_actor"`

          default: federated_actor

        - `provider: Aws or Azure or Gcp or Oidc`

          - `Aws object`

            Asserting party: the AWS account the organization is bound to.

            - `type: optional "aws"`

              default: aws

            - `account_id: string`

            - `signed_principal: string`

              The AWS-signed ARN of the IAM principal that requested the token.

          - `Azure object`

            Asserting party: the Azure subscription the organization is bound to.

            - `type: optional "azure"`

              default: azure

            - `subscription_id: string`

          - `Gcp object`

            Asserting party: the GCP project the organization is bound to.

            - `type: optional "gcp"`

              default: gcp

            - `project_number: string`

          - `Oidc object`

            Asserting party: a customer-registered OIDC federation issuer.

            - `type: optional "oidc"`

              default: oidc

            - `issuer: optional string or null`

              The federation issuer's URL. Null when the presented credential failed verification.

        - `ip_address: optional string or null`

        - `subject: optional string or null`

          The provider's verified identifier for the caller; its form depends on the provider.

        - `user_agent: optional string or null`

      - `AttestedDeviceActor object`

        An attested mobile device authenticated via Apple App Attest.

        - `type: optional "attested_device_actor"`

          default: attested_device_actor

        - `external_client_id: string`

        - `kid_hash: string`

        - `ip_address: optional string or null`

        - `user_agent: optional string or null`

    - `managed_auth_mode: string`

      The managed-authorization mode used for the exchange: "claude" (Claude-issued auth, where Claude issues the identity assertion) or "sso" (IdP-managed auth, where the organization's identity provider issues it).

    - `mcp_server_id: string`

      The MCP server the exchange was attempted for, e.g. "mcpsrv_01Ab...".

    - `id: optional string`

      Unique identifier for the activity e.g. 'activity_abcd1234'

    - `assertion_jti: optional string or null`

      The JWT ID of the identity assertion presented to the authorization server, when one was issued, for cross-reference with the logs of the identity provider or the authorization server.

    - `authorization_server_issuer: optional string or null`

      The issuer identifier of the authorization server the exchange was attempted against.

    - `correlation_id: optional string or null`

      An opaque identifier customers can quote when contacting Anthropic support about this exchange.

    - `created_at: optional string`

      When this activity occurred.

      format: date-time

    - `error_subtype: optional string or null`

      A more specific classification of the failure, when available. For authorization-server rejections this is the OAuth error code the server returned (for example "invalid_grant"); for identity-provider rejections this is the error code the identity provider returned; for refused identity assertions, which occur with Claude-issued auth unless noted, this is a reason code: "not_org_member" (the user's membership in the organization could not be confirmed), "email_missing" (the user's account has no email address), "email_unsupported" (the user's email address has a non-ASCII character), "audience_not_pinned" (no authorization server is confirmed for the MCP server, for example because its URL was changed; see authorization_server_issuer on mcp_server_managed_auth_updated), "audience_changed" (the authorization server's issuer identifier is no longer the confirmed one), "audience_invalid" (Claude does not issue assertions for that issuer identifier, for example because it is not a plain https URL on a public host name), "audience_anthropic_host" (that issuer identifier is on a host that Anthropic controls) or "connector_on_tunnel" (managed authorization is not available at the MCP server's URL, for example because the server is reached through an MCP tunnel; this can also occur with IdP-managed auth). Values may be added over time; treat an unrecognized value as a generic failure.

    - `error_type: optional string or null`

      A short classification of why the exchange failed, when outcome is "failure". Values include "authorization_server_rejected", "authorization_server_unavailable", "identity_provider_rejected", "sso_session_invalid", "sso_connection_unsupported", "connector_scope_not_granted" and "identity_assertion_refused". The last two are refusals made before a token exchange was attempted: "connector_scope_not_granted" means the organization's role configuration grants no scopes on this connector; "identity_assertion_refused" means no identity assertion could be issued for this user and server (for example, the user's membership in the organization could not be confirmed, or the MCP server's authorization server is not the one an administrator confirmed), and is reported when access the user already had could not be renewed and, depending on the reason, when first connecting; error_subtype names the reason. Values may be added over time; treat an unrecognized value as a generic failure.

    - `mcp_server_name: optional string or null`

      The MCP server's display name at the time of the exchange, when available.

    - `organization_id: optional string or null`

      Organization ID this activity is associated with

    - `organization_uuid: optional string or null`

      Organization UUID where the activity occurred. Null when the activity is not tied to an organization (for example, login and logout events or calls to the Compliance API).

    - `outcome: optional string or null`

      Whether the token exchange succeeded ("success") or was rejected ("failure").

  - `McpServerManagedAuthUpdated object`

    An MCP server's enterprise managed authorization (auto-connect) settings were set, changed, or cleared, including when they were supplied while the server was being added or edited. Fields without a "previous_" prefix describe the settings after the change and are null when the server has no managed authorization settings afterwards; "previous_" fields describe the settings before the change and are null when the server had none before (always the case for a newly added server).

    - `type: optional "mcp_server_managed_auth_updated"`

      default: mcp_server_managed_auth_updated

    - `actor: APIActor or UserActor or UnauthenticatedUserActor or 9 more`

      - `APIActor object`

        - `type: optional "api_actor"`

          default: api_actor

        - `api_key_id: string`

        - `ip_address: string`

        - `user_agent: string`

      - `UserActor object`

        - `type: optional "user_actor"`

          default: user_actor

        - `email_address: string`

          format: email

        - `ip_address: string`

        - `user_agent: string`

        - `user_id: string`

      - `UnauthenticatedUserActor object`

        - `type: optional "unauthenticated_user_actor"`

          default: unauthenticated_user_actor

        - `ip_address: string`

        - `user_agent: string`

        - `unauthenticated_email_address: optional string or null`

          format: email

      - `AnthropicActor object`

        - `type: optional "anthropic_actor"`

          default: anthropic_actor

        - `email_address: optional string or null`

          format: email

      - `SystemActor object`

        Automated background processing performed by Anthropic systems, acting
        without a user or customer credential.

        - `type: optional "system_actor"`

          default: system_actor

        - `service: optional string or null`

          Name of the automated process that performed the action, when known.

      - `AgentActor object`

        An agent acting under its own identity rather than a user's.

        - `type: optional "agent_actor"`

          default: agent_actor

        - `agent_id: string`

          The agent's ID, such as "cagt_01HX...".

      - `AdminAPIKeyActor object`

        - `type: optional "admin_api_key_actor"`

          default: admin_api_key_actor

        - `admin_api_key_id: string`

        - `ip_address: string`

        - `user_agent: string`

      - `ServiceAccountActor object`

        - `type: optional "service_account_actor"`

          default: service_account_actor

        - `ip_address: string`

        - `service_account_id: string`

        - `user_agent: string`

      - `ScimDirectorySyncActor object`

        - `type: optional "scim_directory_sync_actor"`

          default: scim_directory_sync_actor

        - `directory_id: string`

        - `workos_event_id: string`

        - `idp_connection_type: optional string or null`

      - `FederatedIdentityActor object`

        A federated external workload authenticated via a verified OIDC token.

        Carries the verified issuer, subject, and audience claims from the
        presented JWT.

        - `type: optional "federated_identity_actor"`

          default: federated_identity_actor

        - `issuer: string`

        - `subject: string`

        - `audience: optional array of string`

        - `ip_address: optional string or null`

        - `user_agent: optional string or null`

      - `FederatedActor object`

        An external identity asserted by a trusted provider — a cloud-provider
        gateway or a customer-registered federation issuer — acting without an
        Anthropic-provisioned account or service account.

        - `type: optional "federated_actor"`

          default: federated_actor

        - `provider: Aws or Azure or Gcp or Oidc`

          - `Aws object`

            Asserting party: the AWS account the organization is bound to.

            - `type: optional "aws"`

              default: aws

            - `account_id: string`

            - `signed_principal: string`

              The AWS-signed ARN of the IAM principal that requested the token.

          - `Azure object`

            Asserting party: the Azure subscription the organization is bound to.

            - `type: optional "azure"`

              default: azure

            - `subscription_id: string`

          - `Gcp object`

            Asserting party: the GCP project the organization is bound to.

            - `type: optional "gcp"`

              default: gcp

            - `project_number: string`

          - `Oidc object`

            Asserting party: a customer-registered OIDC federation issuer.

            - `type: optional "oidc"`

              default: oidc

            - `issuer: optional string or null`

              The federation issuer's URL. Null when the presented credential failed verification.

        - `ip_address: optional string or null`

        - `subject: optional string or null`

          The provider's verified identifier for the caller; its form depends on the provider.

        - `user_agent: optional string or null`

      - `AttestedDeviceActor object`

        An attested mobile device authenticated via Apple App Attest.

        - `type: optional "attested_device_actor"`

          default: attested_device_actor

        - `external_client_id: string`

        - `kid_hash: string`

        - `ip_address: optional string or null`

        - `user_agent: optional string or null`

    - `mcp_server_id: string`

      Tagged ID of the MCP server

    - `mcp_server_name: string`

      Display name of the MCP server

    - `id: optional string`

      Unique identifier for the activity e.g. 'activity_abcd1234'

    - `allowed_scopes: optional string or null`

      The OAuth scopes managed authorization may request for the server after the change, as a space-delimited list. Null when no scope restriction is configured (or the server has no managed authorization settings); an empty string when the restriction permits no scopes.

    - `authorization_server_issuer: optional string or null`

      The issuer identifier of the authorization server an administrator has confirmed for the server's managed authorization, after the change. Used with Claude-issued auth (managed_auth_mode "claude"), where identity assertions for the server are issued only to this authorization server. Null when none is confirmed: always in other modes, and with Claude-issued auth, for example, after the server's URL changes, until an administrator confirms one again.

    - `built_in_roles_included: optional boolean or null`

      Whether, after the change, managed authorization extends to members who hold one of the organization's built-in roles (such as User, Admin, or Owner) rather than a custom role, in addition to members whose custom role grants it. This describes whom managed authorization reaches and is reported on every change, independent of how built-in role access is configured.

    - `created_at: optional string`

      When this activity occurred.

      format: date-time

    - `individual_auth_enabled: optional boolean or null`

      Whether members may authorize the server individually, through their own sign-in and consent, after the change.

    - `managed_auth_enabled: optional boolean or null`

      Whether managed authorization is enabled for the server after the change, so that members whose role permits it are authorized with an identity assertion issued on their behalf; managed_auth_mode says who issues it.

    - `managed_auth_mode: optional string or null`

      The managed-authorization mode after the change: who issues the identity assertion presented on members' behalf. "claude" (Claude-issued auth) means Claude; "sso" (IdP-managed auth) means the organization's identity provider. Recorded whenever managed authorization settings exist, whether or not managed authorization is enabled; null when the server has no managed authorization settings after the change.

    - `mcp_server_url: optional string or null`

      Origin (scheme, host and port, the default port omitted) of the MCP server at the time of the change; the path is never included. Null when not available, and on activities recorded before this field was limited to the origin.

    - `organization_id: optional string or null`

      Organization ID this activity is associated with

    - `organization_uuid: optional string or null`

      Organization UUID where the activity occurred. Null when the activity is not tied to an organization (for example, login and logout events or calls to the Compliance API).

    - `partner_tenant_id: optional string or null`

      The organization's tenant ID at the connected service behind the MCP server, as set by an administrator in the Tenant ID field of the server's managed authorization setup, after the change. Used with Claude-issued auth (managed_auth_mode "claude"), where it is included in identity assertions so the connected service can route them to the organization's tenant. Null when none is set, which is always the case in other modes.

    - `previous_allowed_scopes: optional string or null`

      The OAuth scope restriction before the change, as a space-delimited list; null when no scope restriction was configured.

    - `previous_authorization_server_issuer: optional string or null`

      The confirmed authorization server issuer before the change; null when none was confirmed.

    - `previous_built_in_roles_included: optional boolean or null`

      Whether managed authorization extended to members holding one of the organization's built-in roles before the change.

    - `previous_individual_auth_enabled: optional boolean or null`

      Whether members could authorize the server individually before the change.

    - `previous_managed_auth_enabled: optional boolean or null`

      Whether managed authorization was enabled for the server before the change.

    - `previous_partner_tenant_id: optional string or null`

      The tenant ID at the connected service before the change; null when none was set.

  - `McpServerUpdated object`

    An MCP server's configuration was updated.

    - `type: optional "mcp_server_updated"`

      default: mcp_server_updated

    - `actor: APIActor or UserActor or UnauthenticatedUserActor or 9 more`

      - `APIActor object`

        - `type: optional "api_actor"`

          default: api_actor

        - `api_key_id: string`

        - `ip_address: string`

        - `user_agent: string`

      - `UserActor object`

        - `type: optional "user_actor"`

          default: user_actor

        - `email_address: string`

          format: email

        - `ip_address: string`

        - `user_agent: string`

        - `user_id: string`

      - `UnauthenticatedUserActor object`

        - `type: optional "unauthenticated_user_actor"`

          default: unauthenticated_user_actor

        - `ip_address: string`

        - `user_agent: string`

        - `unauthenticated_email_address: optional string or null`

          format: email

      - `AnthropicActor object`

        - `type: optional "anthropic_actor"`

          default: anthropic_actor

        - `email_address: optional string or null`

          format: email

      - `SystemActor object`

        Automated background processing performed by Anthropic systems, acting
        without a user or customer credential.

        - `type: optional "system_actor"`

          default: system_actor

        - `service: optional string or null`

          Name of the automated process that performed the action, when known.

      - `AgentActor object`

        An agent acting under its own identity rather than a user's.

        - `type: optional "agent_actor"`

          default: agent_actor

        - `agent_id: string`

          The agent's ID, such as "cagt_01HX...".

      - `AdminAPIKeyActor object`

        - `type: optional "admin_api_key_actor"`

          default: admin_api_key_actor

        - `admin_api_key_id: string`

        - `ip_address: string`

        - `user_agent: string`

      - `ServiceAccountActor object`

        - `type: optional "service_account_actor"`

          default: service_account_actor

        - `ip_address: string`

        - `service_account_id: string`

        - `user_agent: string`

      - `ScimDirectorySyncActor object`

        - `type: optional "scim_directory_sync_actor"`

          default: scim_directory_sync_actor

        - `directory_id: string`

        - `workos_event_id: string`

        - `idp_connection_type: optional string or null`

      - `FederatedIdentityActor object`

        A federated external workload authenticated via a verified OIDC token.

        Carries the verified issuer, subject, and audience claims from the
        presented JWT.

        - `type: optional "federated_identity_actor"`

          default: federated_identity_actor

        - `issuer: string`

        - `subject: string`

        - `audience: optional array of string`

        - `ip_address: optional string or null`

        - `user_agent: optional string or null`

      - `FederatedActor object`

        An external identity asserted by a trusted provider — a cloud-provider
        gateway or a customer-registered federation issuer — acting without an
        Anthropic-provisioned account or service account.

        - `type: optional "federated_actor"`

          default: federated_actor

        - `provider: Aws or Azure or Gcp or Oidc`

          - `Aws object`

            Asserting party: the AWS account the organization is bound to.

            - `type: optional "aws"`

              default: aws

            - `account_id: string`

            - `signed_principal: string`

              The AWS-signed ARN of the IAM principal that requested the token.

          - `Azure object`

            Asserting party: the Azure subscription the organization is bound to.

            - `type: optional "azure"`

              default: azure

            - `subscription_id: string`

          - `Gcp object`

            Asserting party: the GCP project the organization is bound to.

            - `type: optional "gcp"`

              default: gcp

            - `project_number: string`

          - `Oidc object`

            Asserting party: a customer-registered OIDC federation issuer.

            - `type: optional "oidc"`

              default: oidc

            - `issuer: optional string or null`

              The federation issuer's URL. Null when the presented credential failed verification.

        - `ip_address: optional string or null`

        - `subject: optional string or null`

          The provider's verified identifier for the caller; its form depends on the provider.

        - `user_agent: optional string or null`

      - `AttestedDeviceActor object`

        An attested mobile device authenticated via Apple App Attest.

        - `type: optional "attested_device_actor"`

          default: attested_device_actor

        - `external_client_id: string`

        - `kid_hash: string`

        - `ip_address: optional string or null`

        - `user_agent: optional string or null`

    - `mcp_server_id: string`

      Tagged ID of the MCP server

    - `mcp_server_name: string`

      Display name of the MCP server

    - `id: optional string`

      Unique identifier for the activity e.g. 'activity_abcd1234'

    - `attestations: optional array of object`

      Legal attestations given with this change, such as "safe_for_phi"; empty when the request carried none.

      - `type: string`

        Attestation type, such as "safe_for_phi" (acceptance of the HIPAA notice shown for the change).

      - `content_hash: string`

        Digest of the legal text that was accepted, identifying its version, as the actor's client reported it (not verified against a known document).

    - `created_at: optional string`

      When this activity occurred.

      format: date-time

    - `organization_id: optional string or null`

      Organization ID this activity is associated with

    - `organization_uuid: optional string or null`

      Organization UUID where the activity occurred. Null when the activity is not tied to an organization (for example, login and logout events or calls to the Compliance API).

  - `McpToolPolicyUpdated object`

    The permission restriction for an MCP tool was set or cleared.

    - `type: optional "mcp_tool_policy_updated"`

      default: mcp_tool_policy_updated

    - `actor: APIActor or UserActor or UnauthenticatedUserActor or 9 more`

      - `APIActor object`

        - `type: optional "api_actor"`

          default: api_actor

        - `api_key_id: string`

        - `ip_address: string`

        - `user_agent: string`

      - `UserActor object`

        - `type: optional "user_actor"`

          default: user_actor

        - `email_address: string`

          format: email

        - `ip_address: string`

        - `user_agent: string`

        - `user_id: string`

      - `UnauthenticatedUserActor object`

        - `type: optional "unauthenticated_user_actor"`

          default: unauthenticated_user_actor

        - `ip_address: string`

        - `user_agent: string`

        - `unauthenticated_email_address: optional string or null`

          format: email

      - `AnthropicActor object`

        - `type: optional "anthropic_actor"`

          default: anthropic_actor

        - `email_address: optional string or null`

          format: email

      - `SystemActor object`

        Automated background processing performed by Anthropic systems, acting
        without a user or customer credential.

        - `type: optional "system_actor"`

          default: system_actor

        - `service: optional string or null`

          Name of the automated process that performed the action, when known.

      - `AgentActor object`

        An agent acting under its own identity rather than a user's.

        - `type: optional "agent_actor"`

          default: agent_actor

        - `agent_id: string`

          The agent's ID, such as "cagt_01HX...".

      - `AdminAPIKeyActor object`

        - `type: optional "admin_api_key_actor"`

          default: admin_api_key_actor

        - `admin_api_key_id: string`

        - `ip_address: string`

        - `user_agent: string`

      - `ServiceAccountActor object`

        - `type: optional "service_account_actor"`

          default: service_account_actor

        - `ip_address: string`

        - `service_account_id: string`

        - `user_agent: string`

      - `ScimDirectorySyncActor object`

        - `type: optional "scim_directory_sync_actor"`

          default: scim_directory_sync_actor

        - `directory_id: string`

        - `workos_event_id: string`

        - `idp_connection_type: optional string or null`

      - `FederatedIdentityActor object`

        A federated external workload authenticated via a verified OIDC token.

        Carries the verified issuer, subject, and audience claims from the
        presented JWT.

        - `type: optional "federated_identity_actor"`

          default: federated_identity_actor

        - `issuer: string`

        - `subject: string`

        - `audience: optional array of string`

        - `ip_address: optional string or null`

        - `user_agent: optional string or null`

      - `FederatedActor object`

        An external identity asserted by a trusted provider — a cloud-provider
        gateway or a customer-registered federation issuer — acting without an
        Anthropic-provisioned account or service account.

        - `type: optional "federated_actor"`

          default: federated_actor

        - `provider: Aws or Azure or Gcp or Oidc`

          - `Aws object`

            Asserting party: the AWS account the organization is bound to.

            - `type: optional "aws"`

              default: aws

            - `account_id: string`

            - `signed_principal: string`

              The AWS-signed ARN of the IAM principal that requested the token.

          - `Azure object`

            Asserting party: the Azure subscription the organization is bound to.

            - `type: optional "azure"`

              default: azure

            - `subscription_id: string`

          - `Gcp object`

            Asserting party: the GCP project the organization is bound to.

            - `type: optional "gcp"`

              default: gcp

            - `project_number: string`

          - `Oidc object`

            Asserting party: a customer-registered OIDC federation issuer.

            - `type: optional "oidc"`

              default: oidc

            - `issuer: optional string or null`

              The federation issuer's URL. Null when the presented credential failed verification.

        - `ip_address: optional string or null`

        - `subject: optional string or null`

          The provider's verified identifier for the caller; its form depends on the provider.

        - `user_agent: optional string or null`

      - `AttestedDeviceActor object`

        An attested mobile device authenticated via Apple App Attest.

        - `type: optional "attested_device_actor"`

          default: attested_device_actor

        - `external_client_id: string`

        - `kid_hash: string`

        - `ip_address: optional string or null`

        - `user_agent: optional string or null`

    - `mcp_server_id: string`

      Tagged ID of the MCP server

    - `mcp_server_name: string`

      Display name of the MCP server

    - `tool_name: string`

      Tool name (or '*' for the MCP-server-wide default)

    - `id: optional string`

      Unique identifier for the activity e.g. 'activity_abcd1234'

    - `action: optional "reenabled" or "unspecified" or null`

      "reenabled" when the change lifted the organization-wide block on the server (the block a HIPAA configuration places); unset for any other restriction change.

      - `"reenabled"`

      - `"unspecified"`

    - `attestations: optional array of object`

      Legal attestations given with this change, such as "safe_for_phi"; empty when the request carried none (a server that already carries one is not asked again).

      - `type: string`

        Attestation type, such as "safe_for_phi" (acceptance of the HIPAA notice shown for the change).

      - `content_hash: string`

        Digest of the legal text that was accepted, identifying its version, as the actor's client reported it (not verified against a known document).

    - `created_at: optional string`

      When this activity occurred.

      format: date-time

    - `max_permission: optional string or null`

      New max_permission value ('allow' | 'ask' | 'blocked'), or null when cleared

    - `organization_id: optional string or null`

      Organization ID this activity is associated with

    - `organization_uuid: optional string or null`

      Organization UUID where the activity occurred. Null when the activity is not tied to an organization (for example, login and logout events or calls to the Compliance API).

  - `MeetingAssistantAccessFailed object`

    A request to start or stop the Claude Meetings assistant was refused.

    - `type: optional "meeting_assistant_access_failed"`

      default: meeting_assistant_access_failed

    - `actor: APIActor or UserActor or UnauthenticatedUserActor or 9 more`

      - `APIActor object`

        - `type: optional "api_actor"`

          default: api_actor

        - `api_key_id: string`

        - `ip_address: string`

        - `user_agent: string`

      - `UserActor object`

        - `type: optional "user_actor"`

          default: user_actor

        - `email_address: string`

          format: email

        - `ip_address: string`

        - `user_agent: string`

        - `user_id: string`

      - `UnauthenticatedUserActor object`

        - `type: optional "unauthenticated_user_actor"`

          default: unauthenticated_user_actor

        - `ip_address: string`

        - `user_agent: string`

        - `unauthenticated_email_address: optional string or null`

          format: email

      - `AnthropicActor object`

        - `type: optional "anthropic_actor"`

          default: anthropic_actor

        - `email_address: optional string or null`

          format: email

      - `SystemActor object`

        Automated background processing performed by Anthropic systems, acting
        without a user or customer credential.

        - `type: optional "system_actor"`

          default: system_actor

        - `service: optional string or null`

          Name of the automated process that performed the action, when known.

      - `AgentActor object`

        An agent acting under its own identity rather than a user's.

        - `type: optional "agent_actor"`

          default: agent_actor

        - `agent_id: string`

          The agent's ID, such as "cagt_01HX...".

      - `AdminAPIKeyActor object`

        - `type: optional "admin_api_key_actor"`

          default: admin_api_key_actor

        - `admin_api_key_id: string`

        - `ip_address: string`

        - `user_agent: string`

      - `ServiceAccountActor object`

        - `type: optional "service_account_actor"`

          default: service_account_actor

        - `ip_address: string`

        - `service_account_id: string`

        - `user_agent: string`

      - `ScimDirectorySyncActor object`

        - `type: optional "scim_directory_sync_actor"`

          default: scim_directory_sync_actor

        - `directory_id: string`

        - `workos_event_id: string`

        - `idp_connection_type: optional string or null`

      - `FederatedIdentityActor object`

        A federated external workload authenticated via a verified OIDC token.

        Carries the verified issuer, subject, and audience claims from the
        presented JWT.

        - `type: optional "federated_identity_actor"`

          default: federated_identity_actor

        - `issuer: string`

        - `subject: string`

        - `audience: optional array of string`

        - `ip_address: optional string or null`

        - `user_agent: optional string or null`

      - `FederatedActor object`

        An external identity asserted by a trusted provider — a cloud-provider
        gateway or a customer-registered federation issuer — acting without an
        Anthropic-provisioned account or service account.

        - `type: optional "federated_actor"`

          default: federated_actor

        - `provider: Aws or Azure or Gcp or Oidc`

          - `Aws object`

            Asserting party: the AWS account the organization is bound to.

            - `type: optional "aws"`

              default: aws

            - `account_id: string`

            - `signed_principal: string`

              The AWS-signed ARN of the IAM principal that requested the token.

          - `Azure object`

            Asserting party: the Azure subscription the organization is bound to.

            - `type: optional "azure"`

              default: azure

            - `subscription_id: string`

          - `Gcp object`

            Asserting party: the GCP project the organization is bound to.

            - `type: optional "gcp"`

              default: gcp

            - `project_number: string`

          - `Oidc object`

            Asserting party: a customer-registered OIDC federation issuer.

            - `type: optional "oidc"`

              default: oidc

            - `issuer: optional string or null`

              The federation issuer's URL. Null when the presented credential failed verification.

        - `ip_address: optional string or null`

        - `subject: optional string or null`

          The provider's verified identifier for the caller; its form depends on the provider.

        - `user_agent: optional string or null`

      - `AttestedDeviceActor object`

        An attested mobile device authenticated via Apple App Attest.

        - `type: optional "attested_device_actor"`

          default: attested_device_actor

        - `external_client_id: string`

        - `kid_hash: string`

        - `ip_address: optional string or null`

        - `user_agent: optional string or null`

    - `reason: "external_attendees" or "feature_disabled" or "not_authorized" or 3 more`

      Why the request was refused.

      - `"external_attendees"`

      - `"feature_disabled"`

      - `"not_authorized"`

      - `"restricted_org"`

      - `"unspecified"`

      - `"unverifiable"`

    - `id: optional string`

      Unique identifier for the activity e.g. 'activity_abcd1234'

    - `created_at: optional string`

      When this activity occurred.

      format: date-time

    - `organization_id: optional string or null`

      Organization ID this activity is associated with

    - `organization_uuid: optional string or null`

      Organization UUID where the activity occurred. Null when the activity is not tied to an organization (for example, login and logout events or calls to the Compliance API).

  - `MeetingAssistantStarted object`

    The Claude Meetings assistant was started for a meeting on a member's behalf, to join as a separate participant and write its notes to a Claude project.

    - `type: optional "meeting_assistant_started"`

      default: meeting_assistant_started

    - `actor: APIActor or UserActor or UnauthenticatedUserActor or 9 more`

      - `APIActor object`

        - `type: optional "api_actor"`

          default: api_actor

        - `api_key_id: string`

        - `ip_address: string`

        - `user_agent: string`

      - `UserActor object`

        - `type: optional "user_actor"`

          default: user_actor

        - `email_address: string`

          format: email

        - `ip_address: string`

        - `user_agent: string`

        - `user_id: string`

      - `UnauthenticatedUserActor object`

        - `type: optional "unauthenticated_user_actor"`

          default: unauthenticated_user_actor

        - `ip_address: string`

        - `user_agent: string`

        - `unauthenticated_email_address: optional string or null`

          format: email

      - `AnthropicActor object`

        - `type: optional "anthropic_actor"`

          default: anthropic_actor

        - `email_address: optional string or null`

          format: email

      - `SystemActor object`

        Automated background processing performed by Anthropic systems, acting
        without a user or customer credential.

        - `type: optional "system_actor"`

          default: system_actor

        - `service: optional string or null`

          Name of the automated process that performed the action, when known.

      - `AgentActor object`

        An agent acting under its own identity rather than a user's.

        - `type: optional "agent_actor"`

          default: agent_actor

        - `agent_id: string`

          The agent's ID, such as "cagt_01HX...".

      - `AdminAPIKeyActor object`

        - `type: optional "admin_api_key_actor"`

          default: admin_api_key_actor

        - `admin_api_key_id: string`

        - `ip_address: string`

        - `user_agent: string`

      - `ServiceAccountActor object`

        - `type: optional "service_account_actor"`

          default: service_account_actor

        - `ip_address: string`

        - `service_account_id: string`

        - `user_agent: string`

      - `ScimDirectorySyncActor object`

        - `type: optional "scim_directory_sync_actor"`

          default: scim_directory_sync_actor

        - `directory_id: string`

        - `workos_event_id: string`

        - `idp_connection_type: optional string or null`

      - `FederatedIdentityActor object`

        A federated external workload authenticated via a verified OIDC token.

        Carries the verified issuer, subject, and audience claims from the
        presented JWT.

        - `type: optional "federated_identity_actor"`

          default: federated_identity_actor

        - `issuer: string`

        - `subject: string`

        - `audience: optional array of string`

        - `ip_address: optional string or null`

        - `user_agent: optional string or null`

      - `FederatedActor object`

        An external identity asserted by a trusted provider — a cloud-provider
        gateway or a customer-registered federation issuer — acting without an
        Anthropic-provisioned account or service account.

        - `type: optional "federated_actor"`

          default: federated_actor

        - `provider: Aws or Azure or Gcp or Oidc`

          - `Aws object`

            Asserting party: the AWS account the organization is bound to.

            - `type: optional "aws"`

              default: aws

            - `account_id: string`

            - `signed_principal: string`

              The AWS-signed ARN of the IAM principal that requested the token.

          - `Azure object`

            Asserting party: the Azure subscription the organization is bound to.

            - `type: optional "azure"`

              default: azure

            - `subscription_id: string`

          - `Gcp object`

            Asserting party: the GCP project the organization is bound to.

            - `type: optional "gcp"`

              default: gcp

            - `project_number: string`

          - `Oidc object`

            Asserting party: a customer-registered OIDC federation issuer.

            - `type: optional "oidc"`

              default: oidc

            - `issuer: optional string or null`

              The federation issuer's URL. Null when the presented credential failed verification.

        - `ip_address: optional string or null`

        - `subject: optional string or null`

          The provider's verified identifier for the caller; its form depends on the provider.

        - `user_agent: optional string or null`

      - `AttestedDeviceActor object`

        An attested mobile device authenticated via Apple App Attest.

        - `type: optional "attested_device_actor"`

          default: attested_device_actor

        - `external_client_id: string`

        - `kid_hash: string`

        - `ip_address: optional string or null`

        - `user_agent: optional string or null`

    - `attested_internal: boolean`

      Whether the member's app stated that everyone in the meeting belongs to the organization: the member confirmed it, or the app checked the invitation. Always false for `scheduled` starts and for starts the app sent by itself.

    - `invite_audience: "has_external" or "not_checked" or "unknown" or 2 more`

      What the calendar invitation said about who was invited: `verified_internal`, `has_external`, `unknown` or `not_checked`.

      - `"has_external"`

      - `"not_checked"`

      - `"unknown"`

      - `"unspecified"`

      - `"verified_internal"`

    - `meeting_assistant_id: string`

      Tagged ID of this run of the meeting assistant, e.g. "mtas_01HX...".

    - `start_path: "scheduled" or "session" or "unspecified"`

      How the assistant was asked to join: `session` (sent from the member's own app) or `scheduled` (joined from the member's calendar).

      - `"scheduled"`

      - `"session"`

      - `"unspecified"`

    - `id: optional string`

      Unique identifier for the activity e.g. 'activity_abcd1234'

    - `claude_project_id: optional string or null`

      Tagged ID of the Claude project the meeting's notes are written to, e.g. "claude_proj_01HX..."; absent when the start failed before the assistant was tied to a project.

    - `created_at: optional string`

      When this activity occurred.

      format: date-time

    - `meeting_digest: optional string or null`

      Keyed hash of the meeting's code or ID: the same on every record of this organization that carries it, for that code or ID. This record does not carry the meeting link.

    - `organization_id: optional string or null`

      Organization ID this activity is associated with

    - `organization_uuid: optional string or null`

      Organization UUID where the activity occurred. Null when the activity is not tied to an organization (for example, login and logout events or calls to the Compliance API).

  - `MeetingAssistantStopped object`

    The Claude Meetings assistant was stopped by a member or by the service.

    - `type: optional "meeting_assistant_stopped"`

      default: meeting_assistant_stopped

    - `actor: APIActor or UserActor or UnauthenticatedUserActor or 9 more`

      - `APIActor object`

        - `type: optional "api_actor"`

          default: api_actor

        - `api_key_id: string`

        - `ip_address: string`

        - `user_agent: string`

      - `UserActor object`

        - `type: optional "user_actor"`

          default: user_actor

        - `email_address: string`

          format: email

        - `ip_address: string`

        - `user_agent: string`

        - `user_id: string`

      - `UnauthenticatedUserActor object`

        - `type: optional "unauthenticated_user_actor"`

          default: unauthenticated_user_actor

        - `ip_address: string`

        - `user_agent: string`

        - `unauthenticated_email_address: optional string or null`

          format: email

      - `AnthropicActor object`

        - `type: optional "anthropic_actor"`

          default: anthropic_actor

        - `email_address: optional string or null`

          format: email

      - `SystemActor object`

        Automated background processing performed by Anthropic systems, acting
        without a user or customer credential.

        - `type: optional "system_actor"`

          default: system_actor

        - `service: optional string or null`

          Name of the automated process that performed the action, when known.

      - `AgentActor object`

        An agent acting under its own identity rather than a user's.

        - `type: optional "agent_actor"`

          default: agent_actor

        - `agent_id: string`

          The agent's ID, such as "cagt_01HX...".

      - `AdminAPIKeyActor object`

        - `type: optional "admin_api_key_actor"`

          default: admin_api_key_actor

        - `admin_api_key_id: string`

        - `ip_address: string`

        - `user_agent: string`

      - `ServiceAccountActor object`

        - `type: optional "service_account_actor"`

          default: service_account_actor

        - `ip_address: string`

        - `service_account_id: string`

        - `user_agent: string`

      - `ScimDirectorySyncActor object`

        - `type: optional "scim_directory_sync_actor"`

          default: scim_directory_sync_actor

        - `directory_id: string`

        - `workos_event_id: string`

        - `idp_connection_type: optional string or null`

      - `FederatedIdentityActor object`

        A federated external workload authenticated via a verified OIDC token.

        Carries the verified issuer, subject, and audience claims from the
        presented JWT.

        - `type: optional "federated_identity_actor"`

          default: federated_identity_actor

        - `issuer: string`

        - `subject: string`

        - `audience: optional array of string`

        - `ip_address: optional string or null`

        - `user_agent: optional string or null`

      - `FederatedActor object`

        An external identity asserted by a trusted provider — a cloud-provider
        gateway or a customer-registered federation issuer — acting without an
        Anthropic-provisioned account or service account.

        - `type: optional "federated_actor"`

          default: federated_actor

        - `provider: Aws or Azure or Gcp or Oidc`

          - `Aws object`

            Asserting party: the AWS account the organization is bound to.

            - `type: optional "aws"`

              default: aws

            - `account_id: string`

            - `signed_principal: string`

              The AWS-signed ARN of the IAM principal that requested the token.

          - `Azure object`

            Asserting party: the Azure subscription the organization is bound to.

            - `type: optional "azure"`

              default: azure

            - `subscription_id: string`

          - `Gcp object`

            Asserting party: the GCP project the organization is bound to.

            - `type: optional "gcp"`

              default: gcp

            - `project_number: string`

          - `Oidc object`

            Asserting party: a customer-registered OIDC federation issuer.

            - `type: optional "oidc"`

              default: oidc

            - `issuer: optional string or null`

              The federation issuer's URL. Null when the presented credential failed verification.

        - `ip_address: optional string or null`

        - `subject: optional string or null`

          The provider's verified identifier for the caller; its form depends on the provider.

        - `user_agent: optional string or null`

      - `AttestedDeviceActor object`

        An attested mobile device authenticated via Apple App Attest.

        - `type: optional "attested_device_actor"`

          default: attested_device_actor

        - `external_client_id: string`

        - `kid_hash: string`

        - `ip_address: optional string or null`

        - `user_agent: optional string or null`

    - `meeting_assistant_id: string`

      Tagged ID of the run of the meeting assistant that was stopped, e.g. "mtas_01HX...".

    - `id: optional string`

      Unique identifier for the activity e.g. 'activity_abcd1234'

    - `cause: optional "asked_to_leave" or "participants_not_verified" or "service_ended" or "unspecified" or null`

      Why the service stopped the assistant: `asked_to_leave` when someone in the call asked it to leave, `participants_not_verified` when it found someone outside the organization or could not read the participant list, `service_ended` for its other reasons, or `unspecified` for a reason that has no published value yet; absent when a member stopped it from the app.

      - `"asked_to_leave"`

      - `"participants_not_verified"`

      - `"service_ended"`

      - `"unspecified"`

    - `claude_project_id: optional string or null`

      Tagged ID of the Claude project the meeting's notes are written to, e.g. "claude_proj_01HX..."; absent when the assistant had not yet been tied to a project.

    - `created_at: optional string`

      When this activity occurred.

      format: date-time

    - `meeting_digest: optional string or null`

      Keyed hash of the meeting's code or ID, as on meeting_assistant_started.

    - `organization_id: optional string or null`

      Organization ID this activity is associated with

    - `organization_uuid: optional string or null`

      Organization UUID where the activity occurred. Null when the activity is not tied to an organization (for example, login and logout events or calls to the Compliance API).

  - `MeetingAssistantUpdated object`

    The Claude Meetings assistant joined a meeting, did not join it or left it, was asked to pause or resume, or was told whether to treat an external guest as a colleague in the meeting.

    - `type: optional "meeting_assistant_updated"`

      default: meeting_assistant_updated

    - `action: "ended" or "guest_trust_removed" or "guest_trusted" or 5 more`

      What changed: `joined`, `join_failed`, `ended`, `paused`, `resumed`, `guest_trusted` or `guest_trust_removed`. `paused` and `resumed` record the request, which may not take effect; the actor of `paused` is the system when someone in the meeting asked the assistant itself to pause.

      - `"ended"`

      - `"guest_trust_removed"`

      - `"guest_trusted"`

      - `"join_failed"`

      - `"joined"`

      - `"paused"`

      - `"resumed"`

      - `"unspecified"`

    - `actor: APIActor or UserActor or UnauthenticatedUserActor or 9 more`

      - `APIActor object`

        - `type: optional "api_actor"`

          default: api_actor

        - `api_key_id: string`

        - `ip_address: string`

        - `user_agent: string`

      - `UserActor object`

        - `type: optional "user_actor"`

          default: user_actor

        - `email_address: string`

          format: email

        - `ip_address: string`

        - `user_agent: string`

        - `user_id: string`

      - `UnauthenticatedUserActor object`

        - `type: optional "unauthenticated_user_actor"`

          default: unauthenticated_user_actor

        - `ip_address: string`

        - `user_agent: string`

        - `unauthenticated_email_address: optional string or null`

          format: email

      - `AnthropicActor object`

        - `type: optional "anthropic_actor"`

          default: anthropic_actor

        - `email_address: optional string or null`

          format: email

      - `SystemActor object`

        Automated background processing performed by Anthropic systems, acting
        without a user or customer credential.

        - `type: optional "system_actor"`

          default: system_actor

        - `service: optional string or null`

          Name of the automated process that performed the action, when known.

      - `AgentActor object`

        An agent acting under its own identity rather than a user's.

        - `type: optional "agent_actor"`

          default: agent_actor

        - `agent_id: string`

          The agent's ID, such as "cagt_01HX...".

      - `AdminAPIKeyActor object`

        - `type: optional "admin_api_key_actor"`

          default: admin_api_key_actor

        - `admin_api_key_id: string`

        - `ip_address: string`

        - `user_agent: string`

      - `ServiceAccountActor object`

        - `type: optional "service_account_actor"`

          default: service_account_actor

        - `ip_address: string`

        - `service_account_id: string`

        - `user_agent: string`

      - `ScimDirectorySyncActor object`

        - `type: optional "scim_directory_sync_actor"`

          default: scim_directory_sync_actor

        - `directory_id: string`

        - `workos_event_id: string`

        - `idp_connection_type: optional string or null`

      - `FederatedIdentityActor object`

        A federated external workload authenticated via a verified OIDC token.

        Carries the verified issuer, subject, and audience claims from the
        presented JWT.

        - `type: optional "federated_identity_actor"`

          default: federated_identity_actor

        - `issuer: string`

        - `subject: string`

        - `audience: optional array of string`

        - `ip_address: optional string or null`

        - `user_agent: optional string or null`

      - `FederatedActor object`

        An external identity asserted by a trusted provider — a cloud-provider
        gateway or a customer-registered federation issuer — acting without an
        Anthropic-provisioned account or service account.

        - `type: optional "federated_actor"`

          default: federated_actor

        - `provider: Aws or Azure or Gcp or Oidc`

          - `Aws object`

            Asserting party: the AWS account the organization is bound to.

            - `type: optional "aws"`

              default: aws

            - `account_id: string`

            - `signed_principal: string`

              The AWS-signed ARN of the IAM principal that requested the token.

          - `Azure object`

            Asserting party: the Azure subscription the organization is bound to.

            - `type: optional "azure"`

              default: azure

            - `subscription_id: string`

          - `Gcp object`

            Asserting party: the GCP project the organization is bound to.

            - `type: optional "gcp"`

              default: gcp

            - `project_number: string`

          - `Oidc object`

            Asserting party: a customer-registered OIDC federation issuer.

            - `type: optional "oidc"`

              default: oidc

            - `issuer: optional string or null`

              The federation issuer's URL. Null when the presented credential failed verification.

        - `ip_address: optional string or null`

        - `subject: optional string or null`

          The provider's verified identifier for the caller; its form depends on the provider.

        - `user_agent: optional string or null`

      - `AttestedDeviceActor object`

        An attested mobile device authenticated via Apple App Attest.

        - `type: optional "attested_device_actor"`

          default: attested_device_actor

        - `external_client_id: string`

        - `kid_hash: string`

        - `ip_address: optional string or null`

        - `user_agent: optional string or null`

    - `meeting_assistant_id: string`

      Tagged ID of this run of the meeting assistant, e.g. "mtas_01HX...".

    - `id: optional string`

      Unique identifier for the activity e.g. 'activity_abcd1234'

    - `claude_project_id: optional string or null`

      Tagged ID of the Claude project the meeting's notes are written to, e.g. "claude_proj_01HX..."; absent when the assistant was not tied to a project.

    - `created_at: optional string`

      When this activity occurred.

      format: date-time

    - `join_failure_reason: optional "assistant_error" or "audio_check_failed" or "not_admitted" or 4 more or null`

      Why the assistant did not join; set only when `action` is `join_failed`.

      - `"assistant_error"`

      - `"audio_check_failed"`

      - `"not_admitted"`

      - `"stopped_before_join"`

      - `"unspecified"`

      - `"verification_challenge"`

      - `"wrong_account"`

    - `leave_cause: optional "asked_to_leave" or "meeting_ended" or "meeting_idle" or 6 more or null`

      Why the assistant left; set only when `action` is `ended`.

      - `"asked_to_leave"`

      - `"meeting_ended"`

      - `"meeting_idle"`

      - `"notice_not_posted"`

      - `"participants_not_verified"`

      - `"removed_by_host"`

      - `"service_ended"`

      - `"stop_requested"`

      - `"unspecified"`

    - `meeting_digest: optional string or null`

      Keyed hash of the meeting's code or ID, as on meeting_assistant_started.

    - `organization_id: optional string or null`

      Organization ID this activity is associated with

    - `organization_uuid: optional string or null`

      Organization UUID where the activity occurred. Null when the activity is not tied to an organization (for example, login and logout events or calls to the Compliance API).

    - `trusted_guest_id: optional string or null`

      Tagged ID of the guest, as on meeting_trusted_guest_added; set only when `action` is `guest_trusted` or `guest_trust_removed`, and absent for a guest who has no lasting ID, such as someone who joined by phone.

  - `MeetingNotesDistributed object`

    The Claude Meetings assistant's notes of a meeting were distributed after the meeting, or could not be.

    - `type: optional "meeting_notes_distributed"`

      default: meeting_notes_distributed

    - `actor: APIActor or UserActor or UnauthenticatedUserActor or 9 more`

      - `APIActor object`

        - `type: optional "api_actor"`

          default: api_actor

        - `api_key_id: string`

        - `ip_address: string`

        - `user_agent: string`

      - `UserActor object`

        - `type: optional "user_actor"`

          default: user_actor

        - `email_address: string`

          format: email

        - `ip_address: string`

        - `user_agent: string`

        - `user_id: string`

      - `UnauthenticatedUserActor object`

        - `type: optional "unauthenticated_user_actor"`

          default: unauthenticated_user_actor

        - `ip_address: string`

        - `user_agent: string`

        - `unauthenticated_email_address: optional string or null`

          format: email

      - `AnthropicActor object`

        - `type: optional "anthropic_actor"`

          default: anthropic_actor

        - `email_address: optional string or null`

          format: email

      - `SystemActor object`

        Automated background processing performed by Anthropic systems, acting
        without a user or customer credential.

        - `type: optional "system_actor"`

          default: system_actor

        - `service: optional string or null`

          Name of the automated process that performed the action, when known.

      - `AgentActor object`

        An agent acting under its own identity rather than a user's.

        - `type: optional "agent_actor"`

          default: agent_actor

        - `agent_id: string`

          The agent's ID, such as "cagt_01HX...".

      - `AdminAPIKeyActor object`

        - `type: optional "admin_api_key_actor"`

          default: admin_api_key_actor

        - `admin_api_key_id: string`

        - `ip_address: string`

        - `user_agent: string`

      - `ServiceAccountActor object`

        - `type: optional "service_account_actor"`

          default: service_account_actor

        - `ip_address: string`

        - `service_account_id: string`

        - `user_agent: string`

      - `ScimDirectorySyncActor object`

        - `type: optional "scim_directory_sync_actor"`

          default: scim_directory_sync_actor

        - `directory_id: string`

        - `workos_event_id: string`

        - `idp_connection_type: optional string or null`

      - `FederatedIdentityActor object`

        A federated external workload authenticated via a verified OIDC token.

        Carries the verified issuer, subject, and audience claims from the
        presented JWT.

        - `type: optional "federated_identity_actor"`

          default: federated_identity_actor

        - `issuer: string`

        - `subject: string`

        - `audience: optional array of string`

        - `ip_address: optional string or null`

        - `user_agent: optional string or null`

      - `FederatedActor object`

        An external identity asserted by a trusted provider — a cloud-provider
        gateway or a customer-registered federation issuer — acting without an
        Anthropic-provisioned account or service account.

        - `type: optional "federated_actor"`

          default: federated_actor

        - `provider: Aws or Azure or Gcp or Oidc`

          - `Aws object`

            Asserting party: the AWS account the organization is bound to.

            - `type: optional "aws"`

              default: aws

            - `account_id: string`

            - `signed_principal: string`

              The AWS-signed ARN of the IAM principal that requested the token.

          - `Azure object`

            Asserting party: the Azure subscription the organization is bound to.

            - `type: optional "azure"`

              default: azure

            - `subscription_id: string`

          - `Gcp object`

            Asserting party: the GCP project the organization is bound to.

            - `type: optional "gcp"`

              default: gcp

            - `project_number: string`

          - `Oidc object`

            Asserting party: a customer-registered OIDC federation issuer.

            - `type: optional "oidc"`

              default: oidc

            - `issuer: optional string or null`

              The federation issuer's URL. Null when the presented credential failed verification.

        - `ip_address: optional string or null`

        - `subject: optional string or null`

          The provider's verified identifier for the caller; its form depends on the provider.

        - `user_agent: optional string or null`

      - `AttestedDeviceActor object`

        An attested mobile device authenticated via Apple App Attest.

        - `type: optional "attested_device_actor"`

          default: attested_device_actor

        - `external_client_id: string`

        - `kid_hash: string`

        - `ip_address: optional string or null`

        - `user_agent: optional string or null`

    - `claude_project_id: string`

      Tagged ID of the Claude project the meeting's notes are written to, e.g. "claude_proj_01HX..."; the same project the meeting's other records name.

    - `destination: "email" or "unspecified"`

      Where the notes were sent.

      - `"email"`

      - `"unspecified"`

    - `meeting_assistant_id: string`

      Tagged ID of the run of the meeting assistant whose notes these are, e.g. "mtas_01HX...".

    - `outcome: "failed" or "not_sent" or "sent" or "unspecified"`

      Whether they were sent.

      - `"failed"`

      - `"not_sent"`

      - `"sent"`

      - `"unspecified"`

    - `visibility: "owner_only" or "recipients" or "unspecified"`

      Who the notes were addressed to.

      - `"owner_only"`

      - `"recipients"`

      - `"unspecified"`

    - `id: optional string`

      Unique identifier for the activity e.g. 'activity_abcd1234'

    - `created_at: optional string`

      When this activity occurred.

      format: date-time

    - `organization_id: optional string or null`

      Organization ID this activity is associated with

    - `organization_uuid: optional string or null`

      Organization UUID where the activity occurred. Null when the activity is not tied to an organization (for example, login and logout events or calls to the Compliance API).

    - `recipient_count: optional number or null`

      How many people the notes were sent to.

  - `MeetingTrustedGuestAdded object`

    A member added an external guest to their list of trusted guests for meetings.

    - `type: optional "meeting_trusted_guest_added"`

      default: meeting_trusted_guest_added

    - `actor: APIActor or UserActor or UnauthenticatedUserActor or 9 more`

      - `APIActor object`

        - `type: optional "api_actor"`

          default: api_actor

        - `api_key_id: string`

        - `ip_address: string`

        - `user_agent: string`

      - `UserActor object`

        - `type: optional "user_actor"`

          default: user_actor

        - `email_address: string`

          format: email

        - `ip_address: string`

        - `user_agent: string`

        - `user_id: string`

      - `UnauthenticatedUserActor object`

        - `type: optional "unauthenticated_user_actor"`

          default: unauthenticated_user_actor

        - `ip_address: string`

        - `user_agent: string`

        - `unauthenticated_email_address: optional string or null`

          format: email

      - `AnthropicActor object`

        - `type: optional "anthropic_actor"`

          default: anthropic_actor

        - `email_address: optional string or null`

          format: email

      - `SystemActor object`

        Automated background processing performed by Anthropic systems, acting
        without a user or customer credential.

        - `type: optional "system_actor"`

          default: system_actor

        - `service: optional string or null`

          Name of the automated process that performed the action, when known.

      - `AgentActor object`

        An agent acting under its own identity rather than a user's.

        - `type: optional "agent_actor"`

          default: agent_actor

        - `agent_id: string`

          The agent's ID, such as "cagt_01HX...".

      - `AdminAPIKeyActor object`

        - `type: optional "admin_api_key_actor"`

          default: admin_api_key_actor

        - `admin_api_key_id: string`

        - `ip_address: string`

        - `user_agent: string`

      - `ServiceAccountActor object`

        - `type: optional "service_account_actor"`

          default: service_account_actor

        - `ip_address: string`

        - `service_account_id: string`

        - `user_agent: string`

      - `ScimDirectorySyncActor object`

        - `type: optional "scim_directory_sync_actor"`

          default: scim_directory_sync_actor

        - `directory_id: string`

        - `workos_event_id: string`

        - `idp_connection_type: optional string or null`

      - `FederatedIdentityActor object`

        A federated external workload authenticated via a verified OIDC token.

        Carries the verified issuer, subject, and audience claims from the
        presented JWT.

        - `type: optional "federated_identity_actor"`

          default: federated_identity_actor

        - `issuer: string`

        - `subject: string`

        - `audience: optional array of string`

        - `ip_address: optional string or null`

        - `user_agent: optional string or null`

      - `FederatedActor object`

        An external identity asserted by a trusted provider — a cloud-provider
        gateway or a customer-registered federation issuer — acting without an
        Anthropic-provisioned account or service account.

        - `type: optional "federated_actor"`

          default: federated_actor

        - `provider: Aws or Azure or Gcp or Oidc`

          - `Aws object`

            Asserting party: the AWS account the organization is bound to.

            - `type: optional "aws"`

              default: aws

            - `account_id: string`

            - `signed_principal: string`

              The AWS-signed ARN of the IAM principal that requested the token.

          - `Azure object`

            Asserting party: the Azure subscription the organization is bound to.

            - `type: optional "azure"`

              default: azure

            - `subscription_id: string`

          - `Gcp object`

            Asserting party: the GCP project the organization is bound to.

            - `type: optional "gcp"`

              default: gcp

            - `project_number: string`

          - `Oidc object`

            Asserting party: a customer-registered OIDC federation issuer.

            - `type: optional "oidc"`

              default: oidc

            - `issuer: optional string or null`

              The federation issuer's URL. Null when the presented credential failed verification.

        - `ip_address: optional string or null`

        - `subject: optional string or null`

          The provider's verified identifier for the caller; its form depends on the provider.

        - `user_agent: optional string or null`

      - `AttestedDeviceActor object`

        An attested mobile device authenticated via Apple App Attest.

        - `type: optional "attested_device_actor"`

          default: attested_device_actor

        - `external_client_id: string`

        - `kid_hash: string`

        - `ip_address: optional string or null`

        - `user_agent: optional string or null`

    - `trusted_guest_id: string`

      Tagged ID of the guest, e.g. "mttg_01HX...": the same for every record of the same guest in this organization.

    - `id: optional string`

      Unique identifier for the activity e.g. 'activity_abcd1234'

    - `created_at: optional string`

      When this activity occurred.

      format: date-time

    - `organization_id: optional string or null`

      Organization ID this activity is associated with

    - `organization_uuid: optional string or null`

      Organization UUID where the activity occurred. Null when the activity is not tied to an organization (for example, login and logout events or calls to the Compliance API).

  - `MeetingTrustedGuestRemoved object`

    A member removed an external guest from their list of trusted guests for meetings.

    - `type: optional "meeting_trusted_guest_removed"`

      default: meeting_trusted_guest_removed

    - `actor: APIActor or UserActor or UnauthenticatedUserActor or 9 more`

      - `APIActor object`

        - `type: optional "api_actor"`

          default: api_actor

        - `api_key_id: string`

        - `ip_address: string`

        - `user_agent: string`

      - `UserActor object`

        - `type: optional "user_actor"`

          default: user_actor

        - `email_address: string`

          format: email

        - `ip_address: string`

        - `user_agent: string`

        - `user_id: string`

      - `UnauthenticatedUserActor object`

        - `type: optional "unauthenticated_user_actor"`

          default: unauthenticated_user_actor

        - `ip_address: string`

        - `user_agent: string`

        - `unauthenticated_email_address: optional string or null`

          format: email

      - `AnthropicActor object`

        - `type: optional "anthropic_actor"`

          default: anthropic_actor

        - `email_address: optional string or null`

          format: email

      - `SystemActor object`

        Automated background processing performed by Anthropic systems, acting
        without a user or customer credential.

        - `type: optional "system_actor"`

          default: system_actor

        - `service: optional string or null`

          Name of the automated process that performed the action, when known.

      - `AgentActor object`

        An agent acting under its own identity rather than a user's.

        - `type: optional "agent_actor"`

          default: agent_actor

        - `agent_id: string`

          The agent's ID, such as "cagt_01HX...".

      - `AdminAPIKeyActor object`

        - `type: optional "admin_api_key_actor"`

          default: admin_api_key_actor

        - `admin_api_key_id: string`

        - `ip_address: string`

        - `user_agent: string`

      - `ServiceAccountActor object`

        - `type: optional "service_account_actor"`

          default: service_account_actor

        - `ip_address: string`

        - `service_account_id: string`

        - `user_agent: string`

      - `ScimDirectorySyncActor object`

        - `type: optional "scim_directory_sync_actor"`

          default: scim_directory_sync_actor

        - `directory_id: string`

        - `workos_event_id: string`

        - `idp_connection_type: optional string or null`

      - `FederatedIdentityActor object`

        A federated external workload authenticated via a verified OIDC token.

        Carries the verified issuer, subject, and audience claims from the
        presented JWT.

        - `type: optional "federated_identity_actor"`

          default: federated_identity_actor

        - `issuer: string`

        - `subject: string`

        - `audience: optional array of string`

        - `ip_address: optional string or null`

        - `user_agent: optional string or null`

      - `FederatedActor object`

        An external identity asserted by a trusted provider — a cloud-provider
        gateway or a customer-registered federation issuer — acting without an
        Anthropic-provisioned account or service account.

        - `type: optional "federated_actor"`

          default: federated_actor

        - `provider: Aws or Azure or Gcp or Oidc`

          - `Aws object`

            Asserting party: the AWS account the organization is bound to.

            - `type: optional "aws"`

              default: aws

            - `account_id: string`

            - `signed_principal: string`

              The AWS-signed ARN of the IAM principal that requested the token.

          - `Azure object`

            Asserting party: the Azure subscription the organization is bound to.

            - `type: optional "azure"`

              default: azure

            - `subscription_id: string`

          - `Gcp object`

            Asserting party: the GCP project the organization is bound to.

            - `type: optional "gcp"`

              default: gcp

            - `project_number: string`

          - `Oidc object`

            Asserting party: a customer-registered OIDC federation issuer.

            - `type: optional "oidc"`

              default: oidc

            - `issuer: optional string or null`

              The federation issuer's URL. Null when the presented credential failed verification.

        - `ip_address: optional string or null`

        - `subject: optional string or null`

          The provider's verified identifier for the caller; its form depends on the provider.

        - `user_agent: optional string or null`

      - `AttestedDeviceActor object`

        An attested mobile device authenticated via Apple App Attest.

        - `type: optional "attested_device_actor"`

          default: attested_device_actor

        - `external_client_id: string`

        - `kid_hash: string`

        - `ip_address: optional string or null`

        - `user_agent: optional string or null`

    - `trusted_guest_id: string`

      Tagged ID of the guest, as on meeting_trusted_guest_added.

    - `id: optional string`

      Unique identifier for the activity e.g. 'activity_abcd1234'

    - `created_at: optional string`

      When this activity occurred.

      format: date-time

    - `organization_id: optional string or null`

      Organization ID this activity is associated with

    - `organization_uuid: optional string or null`

      Organization UUID where the activity occurred. Null when the activity is not tied to an organization (for example, login and logout events or calls to the Compliance API).

  - `OrgAnalyticsAPICapabilityUpdated object`

    Organization analytics_api capability was enabled or disabled.

    - `type: optional "org_analytics_api_capability_updated"`

      default: org_analytics_api_capability_updated

    - `actor: APIActor or UserActor or UnauthenticatedUserActor or 9 more`

      - `APIActor object`

        - `type: optional "api_actor"`

          default: api_actor

        - `api_key_id: string`

        - `ip_address: string`

        - `user_agent: string`

      - `UserActor object`

        - `type: optional "user_actor"`

          default: user_actor

        - `email_address: string`

          format: email

        - `ip_address: string`

        - `user_agent: string`

        - `user_id: string`

      - `UnauthenticatedUserActor object`

        - `type: optional "unauthenticated_user_actor"`

          default: unauthenticated_user_actor

        - `ip_address: string`

        - `user_agent: string`

        - `unauthenticated_email_address: optional string or null`

          format: email

      - `AnthropicActor object`

        - `type: optional "anthropic_actor"`

          default: anthropic_actor

        - `email_address: optional string or null`

          format: email

      - `SystemActor object`

        Automated background processing performed by Anthropic systems, acting
        without a user or customer credential.

        - `type: optional "system_actor"`

          default: system_actor

        - `service: optional string or null`

          Name of the automated process that performed the action, when known.

      - `AgentActor object`

        An agent acting under its own identity rather than a user's.

        - `type: optional "agent_actor"`

          default: agent_actor

        - `agent_id: string`

          The agent's ID, such as "cagt_01HX...".

      - `AdminAPIKeyActor object`

        - `type: optional "admin_api_key_actor"`

          default: admin_api_key_actor

        - `admin_api_key_id: string`

        - `ip_address: string`

        - `user_agent: string`

      - `ServiceAccountActor object`

        - `type: optional "service_account_actor"`

          default: service_account_actor

        - `ip_address: string`

        - `service_account_id: string`

        - `user_agent: string`

      - `ScimDirectorySyncActor object`

        - `type: optional "scim_directory_sync_actor"`

          default: scim_directory_sync_actor

        - `directory_id: string`

        - `workos_event_id: string`

        - `idp_connection_type: optional string or null`

      - `FederatedIdentityActor object`

        A federated external workload authenticated via a verified OIDC token.

        Carries the verified issuer, subject, and audience claims from the
        presented JWT.

        - `type: optional "federated_identity_actor"`

          default: federated_identity_actor

        - `issuer: string`

        - `subject: string`

        - `audience: optional array of string`

        - `ip_address: optional string or null`

        - `user_agent: optional string or null`

      - `FederatedActor object`

        An external identity asserted by a trusted provider — a cloud-provider
        gateway or a customer-registered federation issuer — acting without an
        Anthropic-provisioned account or service account.

        - `type: optional "federated_actor"`

          default: federated_actor

        - `provider: Aws or Azure or Gcp or Oidc`

          - `Aws object`

            Asserting party: the AWS account the organization is bound to.

            - `type: optional "aws"`

              default: aws

            - `account_id: string`

            - `signed_principal: string`

              The AWS-signed ARN of the IAM principal that requested the token.

          - `Azure object`

            Asserting party: the Azure subscription the organization is bound to.

            - `type: optional "azure"`

              default: azure

            - `subscription_id: string`

          - `Gcp object`

            Asserting party: the GCP project the organization is bound to.

            - `type: optional "gcp"`

              default: gcp

            - `project_number: string`

          - `Oidc object`

            Asserting party: a customer-registered OIDC federation issuer.

            - `type: optional "oidc"`

              default: oidc

            - `issuer: optional string or null`

              The federation issuer's URL. Null when the presented credential failed verification.

        - `ip_address: optional string or null`

        - `subject: optional string or null`

          The provider's verified identifier for the caller; its form depends on the provider.

        - `user_agent: optional string or null`

      - `AttestedDeviceActor object`

        An attested mobile device authenticated via Apple App Attest.

        - `type: optional "attested_device_actor"`

          default: attested_device_actor

        - `external_client_id: string`

        - `kid_hash: string`

        - `ip_address: optional string or null`

        - `user_agent: optional string or null`

    - `id: optional string`

      Unique identifier for the activity e.g. 'activity_abcd1234'

    - `created_at: optional string`

      When this activity occurred.

      format: date-time

    - `current_value: optional boolean or null`

      Whether the analytics API capability is enabled immediately after this change

    - `organization_id: optional string or null`

      Organization ID this activity is associated with

    - `organization_uuid: optional string or null`

      Organization UUID where the activity occurred. Null when the activity is not tied to an organization (for example, login and logout events or calls to the Compliance API).

    - `previous_value: optional boolean or null`

      Whether the analytics API capability was enabled immediately before this change

  - `OrgBanAppealSubmitted object`

    A member asked Anthropic to review a ban on the organization.

    - `type: optional "org_ban_appeal_submitted"`

      default: org_ban_appeal_submitted

    - `actor: APIActor or UserActor or UnauthenticatedUserActor or 9 more`

      - `APIActor object`

        - `type: optional "api_actor"`

          default: api_actor

        - `api_key_id: string`

        - `ip_address: string`

        - `user_agent: string`

      - `UserActor object`

        - `type: optional "user_actor"`

          default: user_actor

        - `email_address: string`

          format: email

        - `ip_address: string`

        - `user_agent: string`

        - `user_id: string`

      - `UnauthenticatedUserActor object`

        - `type: optional "unauthenticated_user_actor"`

          default: unauthenticated_user_actor

        - `ip_address: string`

        - `user_agent: string`

        - `unauthenticated_email_address: optional string or null`

          format: email

      - `AnthropicActor object`

        - `type: optional "anthropic_actor"`

          default: anthropic_actor

        - `email_address: optional string or null`

          format: email

      - `SystemActor object`

        Automated background processing performed by Anthropic systems, acting
        without a user or customer credential.

        - `type: optional "system_actor"`

          default: system_actor

        - `service: optional string or null`

          Name of the automated process that performed the action, when known.

      - `AgentActor object`

        An agent acting under its own identity rather than a user's.

        - `type: optional "agent_actor"`

          default: agent_actor

        - `agent_id: string`

          The agent's ID, such as "cagt_01HX...".

      - `AdminAPIKeyActor object`

        - `type: optional "admin_api_key_actor"`

          default: admin_api_key_actor

        - `admin_api_key_id: string`

        - `ip_address: string`

        - `user_agent: string`

      - `ServiceAccountActor object`

        - `type: optional "service_account_actor"`

          default: service_account_actor

        - `ip_address: string`

        - `service_account_id: string`

        - `user_agent: string`

      - `ScimDirectorySyncActor object`

        - `type: optional "scim_directory_sync_actor"`

          default: scim_directory_sync_actor

        - `directory_id: string`

        - `workos_event_id: string`

        - `idp_connection_type: optional string or null`

      - `FederatedIdentityActor object`

        A federated external workload authenticated via a verified OIDC token.

        Carries the verified issuer, subject, and audience claims from the
        presented JWT.

        - `type: optional "federated_identity_actor"`

          default: federated_identity_actor

        - `issuer: string`

        - `subject: string`

        - `audience: optional array of string`

        - `ip_address: optional string or null`

        - `user_agent: optional string or null`

      - `FederatedActor object`

        An external identity asserted by a trusted provider — a cloud-provider
        gateway or a customer-registered federation issuer — acting without an
        Anthropic-provisioned account or service account.

        - `type: optional "federated_actor"`

          default: federated_actor

        - `provider: Aws or Azure or Gcp or Oidc`

          - `Aws object`

            Asserting party: the AWS account the organization is bound to.

            - `type: optional "aws"`

              default: aws

            - `account_id: string`

            - `signed_principal: string`

              The AWS-signed ARN of the IAM principal that requested the token.

          - `Azure object`

            Asserting party: the Azure subscription the organization is bound to.

            - `type: optional "azure"`

              default: azure

            - `subscription_id: string`

          - `Gcp object`

            Asserting party: the GCP project the organization is bound to.

            - `type: optional "gcp"`

              default: gcp

            - `project_number: string`

          - `Oidc object`

            Asserting party: a customer-registered OIDC federation issuer.

            - `type: optional "oidc"`

              default: oidc

            - `issuer: optional string or null`

              The federation issuer's URL. Null when the presented credential failed verification.

        - `ip_address: optional string or null`

        - `subject: optional string or null`

          The provider's verified identifier for the caller; its form depends on the provider.

        - `user_agent: optional string or null`

      - `AttestedDeviceActor object`

        An attested mobile device authenticated via Apple App Attest.

        - `type: optional "attested_device_actor"`

          default: attested_device_actor

        - `external_client_id: string`

        - `kid_hash: string`

        - `ip_address: optional string or null`

        - `user_agent: optional string or null`

    - `id: optional string`

      Unique identifier for the activity e.g. 'activity_abcd1234'

    - `created_at: optional string`

      When this activity occurred.

      format: date-time

    - `organization_id: optional string or null`

      Organization ID this activity is associated with

    - `organization_uuid: optional string or null`

      Organization UUID where the activity occurred. Null when the activity is not tied to an organization (for example, login and logout events or calls to the Compliance API).

  - `OrgBulkDeleteInitiated object`

    Organization bulk deletion was initiated.

    - `type: optional "org_bulk_delete_initiated"`

      default: org_bulk_delete_initiated

    - `actor: APIActor or UserActor or UnauthenticatedUserActor or 9 more`

      - `APIActor object`

        - `type: optional "api_actor"`

          default: api_actor

        - `api_key_id: string`

        - `ip_address: string`

        - `user_agent: string`

      - `UserActor object`

        - `type: optional "user_actor"`

          default: user_actor

        - `email_address: string`

          format: email

        - `ip_address: string`

        - `user_agent: string`

        - `user_id: string`

      - `UnauthenticatedUserActor object`

        - `type: optional "unauthenticated_user_actor"`

          default: unauthenticated_user_actor

        - `ip_address: string`

        - `user_agent: string`

        - `unauthenticated_email_address: optional string or null`

          format: email

      - `AnthropicActor object`

        - `type: optional "anthropic_actor"`

          default: anthropic_actor

        - `email_address: optional string or null`

          format: email

      - `SystemActor object`

        Automated background processing performed by Anthropic systems, acting
        without a user or customer credential.

        - `type: optional "system_actor"`

          default: system_actor

        - `service: optional string or null`

          Name of the automated process that performed the action, when known.

      - `AgentActor object`

        An agent acting under its own identity rather than a user's.

        - `type: optional "agent_actor"`

          default: agent_actor

        - `agent_id: string`

          The agent's ID, such as "cagt_01HX...".

      - `AdminAPIKeyActor object`

        - `type: optional "admin_api_key_actor"`

          default: admin_api_key_actor

        - `admin_api_key_id: string`

        - `ip_address: string`

        - `user_agent: string`

      - `ServiceAccountActor object`

        - `type: optional "service_account_actor"`

          default: service_account_actor

        - `ip_address: string`

        - `service_account_id: string`

        - `user_agent: string`

      - `ScimDirectorySyncActor object`

        - `type: optional "scim_directory_sync_actor"`

          default: scim_directory_sync_actor

        - `directory_id: string`

        - `workos_event_id: string`

        - `idp_connection_type: optional string or null`

      - `FederatedIdentityActor object`

        A federated external workload authenticated via a verified OIDC token.

        Carries the verified issuer, subject, and audience claims from the
        presented JWT.

        - `type: optional "federated_identity_actor"`

          default: federated_identity_actor

        - `issuer: string`

        - `subject: string`

        - `audience: optional array of string`

        - `ip_address: optional string or null`

        - `user_agent: optional string or null`

      - `FederatedActor object`

        An external identity asserted by a trusted provider — a cloud-provider
        gateway or a customer-registered federation issuer — acting without an
        Anthropic-provisioned account or service account.

        - `type: optional "federated_actor"`

          default: federated_actor

        - `provider: Aws or Azure or Gcp or Oidc`

          - `Aws object`

            Asserting party: the AWS account the organization is bound to.

            - `type: optional "aws"`

              default: aws

            - `account_id: string`

            - `signed_principal: string`

              The AWS-signed ARN of the IAM principal that requested the token.

          - `Azure object`

            Asserting party: the Azure subscription the organization is bound to.

            - `type: optional "azure"`

              default: azure

            - `subscription_id: string`

          - `Gcp object`

            Asserting party: the GCP project the organization is bound to.

            - `type: optional "gcp"`

              default: gcp

            - `project_number: string`

          - `Oidc object`

            Asserting party: a customer-registered OIDC federation issuer.

            - `type: optional "oidc"`

              default: oidc

            - `issuer: optional string or null`

              The federation issuer's URL. Null when the presented credential failed verification.

        - `ip_address: optional string or null`

        - `subject: optional string or null`

          The provider's verified identifier for the caller; its form depends on the provider.

        - `user_agent: optional string or null`

      - `AttestedDeviceActor object`

        An attested mobile device authenticated via Apple App Attest.

        - `type: optional "attested_device_actor"`

          default: attested_device_actor

        - `external_client_id: string`

        - `kid_hash: string`

        - `ip_address: optional string or null`

        - `user_agent: optional string or null`

    - `id: optional string`

      Unique identifier for the activity e.g. 'activity_abcd1234'

    - `created_at: optional string`

      When this activity occurred.

      format: date-time

    - `organization_id: optional string or null`

      Organization ID this activity is associated with

    - `organization_uuid: optional string or null`

      Organization UUID where the activity occurred. Null when the activity is not tied to an organization (for example, login and logout events or calls to the Compliance API).

  - `OrgCapabilityGrantAdded object`

    A capability grant was added to a workspace, a role, or a cloud account linked in the Verification Portal.

    - `type: optional "org_capability_grant_added"`

      default: org_capability_grant_added

    - `actor: APIActor or UserActor or UnauthenticatedUserActor or 9 more`

      - `APIActor object`

        - `type: optional "api_actor"`

          default: api_actor

        - `api_key_id: string`

        - `ip_address: string`

        - `user_agent: string`

      - `UserActor object`

        - `type: optional "user_actor"`

          default: user_actor

        - `email_address: string`

          format: email

        - `ip_address: string`

        - `user_agent: string`

        - `user_id: string`

      - `UnauthenticatedUserActor object`

        - `type: optional "unauthenticated_user_actor"`

          default: unauthenticated_user_actor

        - `ip_address: string`

        - `user_agent: string`

        - `unauthenticated_email_address: optional string or null`

          format: email

      - `AnthropicActor object`

        - `type: optional "anthropic_actor"`

          default: anthropic_actor

        - `email_address: optional string or null`

          format: email

      - `SystemActor object`

        Automated background processing performed by Anthropic systems, acting
        without a user or customer credential.

        - `type: optional "system_actor"`

          default: system_actor

        - `service: optional string or null`

          Name of the automated process that performed the action, when known.

      - `AgentActor object`

        An agent acting under its own identity rather than a user's.

        - `type: optional "agent_actor"`

          default: agent_actor

        - `agent_id: string`

          The agent's ID, such as "cagt_01HX...".

      - `AdminAPIKeyActor object`

        - `type: optional "admin_api_key_actor"`

          default: admin_api_key_actor

        - `admin_api_key_id: string`

        - `ip_address: string`

        - `user_agent: string`

      - `ServiceAccountActor object`

        - `type: optional "service_account_actor"`

          default: service_account_actor

        - `ip_address: string`

        - `service_account_id: string`

        - `user_agent: string`

      - `ScimDirectorySyncActor object`

        - `type: optional "scim_directory_sync_actor"`

          default: scim_directory_sync_actor

        - `directory_id: string`

        - `workos_event_id: string`

        - `idp_connection_type: optional string or null`

      - `FederatedIdentityActor object`

        A federated external workload authenticated via a verified OIDC token.

        Carries the verified issuer, subject, and audience claims from the
        presented JWT.

        - `type: optional "federated_identity_actor"`

          default: federated_identity_actor

        - `issuer: string`

        - `subject: string`

        - `audience: optional array of string`

        - `ip_address: optional string or null`

        - `user_agent: optional string or null`

      - `FederatedActor object`

        An external identity asserted by a trusted provider — a cloud-provider
        gateway or a customer-registered federation issuer — acting without an
        Anthropic-provisioned account or service account.

        - `type: optional "federated_actor"`

          default: federated_actor

        - `provider: Aws or Azure or Gcp or Oidc`

          - `Aws object`

            Asserting party: the AWS account the organization is bound to.

            - `type: optional "aws"`

              default: aws

            - `account_id: string`

            - `signed_principal: string`

              The AWS-signed ARN of the IAM principal that requested the token.

          - `Azure object`

            Asserting party: the Azure subscription the organization is bound to.

            - `type: optional "azure"`

              default: azure

            - `subscription_id: string`

          - `Gcp object`

            Asserting party: the GCP project the organization is bound to.

            - `type: optional "gcp"`

              default: gcp

            - `project_number: string`

          - `Oidc object`

            Asserting party: a customer-registered OIDC federation issuer.

            - `type: optional "oidc"`

              default: oidc

            - `issuer: optional string or null`

              The federation issuer's URL. Null when the presented credential failed verification.

        - `ip_address: optional string or null`

        - `subject: optional string or null`

          The provider's verified identifier for the caller; its form depends on the provider.

        - `user_agent: optional string or null`

      - `AttestedDeviceActor object`

        An attested mobile device authenticated via Apple App Attest.

        - `type: optional "attested_device_actor"`

          default: attested_device_actor

        - `external_client_id: string`

        - `kid_hash: string`

        - `ip_address: optional string or null`

        - `user_agent: optional string or null`

    - `grant_type: string`

      The type of capability grant that was added.

    - `principal_id: string`

      The principal the grant was added to: the tagged ID of a workspace or role, an AWS account ID, or a Google Cloud project number.

    - `principal_type: "aws_account" or "google_cloud_project" or "rbac_role" or 2 more`

      The kind of principal the grant was added to (values may be added over time).

      - `"aws_account"`

      - `"google_cloud_project"`

      - `"rbac_role"`

      - `"unspecified"`

      - `"workspace"`

    - `id: optional string`

      Unique identifier for the activity e.g. 'activity_abcd1234'

    - `created_at: optional string`

      When this activity occurred.

      format: date-time

    - `organization_id: optional string or null`

      Organization ID this activity is associated with

    - `organization_uuid: optional string or null`

      Organization UUID where the activity occurred. Null when the activity is not tied to an organization (for example, login and logout events or calls to the Compliance API).

  - `OrgCapabilityGrantRemoved object`

    A capability grant was removed from a workspace, a role, or a cloud account linked in the Verification Portal.

    - `type: optional "org_capability_grant_removed"`

      default: org_capability_grant_removed

    - `actor: APIActor or UserActor or UnauthenticatedUserActor or 9 more`

      - `APIActor object`

        - `type: optional "api_actor"`

          default: api_actor

        - `api_key_id: string`

        - `ip_address: string`

        - `user_agent: string`

      - `UserActor object`

        - `type: optional "user_actor"`

          default: user_actor

        - `email_address: string`

          format: email

        - `ip_address: string`

        - `user_agent: string`

        - `user_id: string`

      - `UnauthenticatedUserActor object`

        - `type: optional "unauthenticated_user_actor"`

          default: unauthenticated_user_actor

        - `ip_address: string`

        - `user_agent: string`

        - `unauthenticated_email_address: optional string or null`

          format: email

      - `AnthropicActor object`

        - `type: optional "anthropic_actor"`

          default: anthropic_actor

        - `email_address: optional string or null`

          format: email

      - `SystemActor object`

        Automated background processing performed by Anthropic systems, acting
        without a user or customer credential.

        - `type: optional "system_actor"`

          default: system_actor

        - `service: optional string or null`

          Name of the automated process that performed the action, when known.

      - `AgentActor object`

        An agent acting under its own identity rather than a user's.

        - `type: optional "agent_actor"`

          default: agent_actor

        - `agent_id: string`

          The agent's ID, such as "cagt_01HX...".

      - `AdminAPIKeyActor object`

        - `type: optional "admin_api_key_actor"`

          default: admin_api_key_actor

        - `admin_api_key_id: string`

        - `ip_address: string`

        - `user_agent: string`

      - `ServiceAccountActor object`

        - `type: optional "service_account_actor"`

          default: service_account_actor

        - `ip_address: string`

        - `service_account_id: string`

        - `user_agent: string`

      - `ScimDirectorySyncActor object`

        - `type: optional "scim_directory_sync_actor"`

          default: scim_directory_sync_actor

        - `directory_id: string`

        - `workos_event_id: string`

        - `idp_connection_type: optional string or null`

      - `FederatedIdentityActor object`

        A federated external workload authenticated via a verified OIDC token.

        Carries the verified issuer, subject, and audience claims from the
        presented JWT.

        - `type: optional "federated_identity_actor"`

          default: federated_identity_actor

        - `issuer: string`

        - `subject: string`

        - `audience: optional array of string`

        - `ip_address: optional string or null`

        - `user_agent: optional string or null`

      - `FederatedActor object`

        An external identity asserted by a trusted provider — a cloud-provider
        gateway or a customer-registered federation issuer — acting without an
        Anthropic-provisioned account or service account.

        - `type: optional "federated_actor"`

          default: federated_actor

        - `provider: Aws or Azure or Gcp or Oidc`

          - `Aws object`

            Asserting party: the AWS account the organization is bound to.

            - `type: optional "aws"`

              default: aws

            - `account_id: string`

            - `signed_principal: string`

              The AWS-signed ARN of the IAM principal that requested the token.

          - `Azure object`

            Asserting party: the Azure subscription the organization is bound to.

            - `type: optional "azure"`

              default: azure

            - `subscription_id: string`

          - `Gcp object`

            Asserting party: the GCP project the organization is bound to.

            - `type: optional "gcp"`

              default: gcp

            - `project_number: string`

          - `Oidc object`

            Asserting party: a customer-registered OIDC federation issuer.

            - `type: optional "oidc"`

              default: oidc

            - `issuer: optional string or null`

              The federation issuer's URL. Null when the presented credential failed verification.

        - `ip_address: optional string or null`

        - `subject: optional string or null`

          The provider's verified identifier for the caller; its form depends on the provider.

        - `user_agent: optional string or null`

      - `AttestedDeviceActor object`

        An attested mobile device authenticated via Apple App Attest.

        - `type: optional "attested_device_actor"`

          default: attested_device_actor

        - `external_client_id: string`

        - `kid_hash: string`

        - `ip_address: optional string or null`

        - `user_agent: optional string or null`

    - `grant_type: string`

      The type of capability grant that was removed.

    - `principal_id: string`

      The principal the grant was removed from: the tagged ID of a workspace or role, an AWS account ID, or a Google Cloud project number.

    - `principal_type: "aws_account" or "google_cloud_project" or "rbac_role" or 2 more`

      The kind of principal the grant was removed from (values may be added over time).

      - `"aws_account"`

      - `"google_cloud_project"`

      - `"rbac_role"`

      - `"unspecified"`

      - `"workspace"`

    - `id: optional string`

      Unique identifier for the activity e.g. 'activity_abcd1234'

    - `created_at: optional string`

      When this activity occurred.

      format: date-time

    - `organization_id: optional string or null`

      Organization ID this activity is associated with

    - `organization_uuid: optional string or null`

      Organization UUID where the activity occurred. Null when the activity is not tied to an organization (for example, login and logout events or calls to the Compliance API).

  - `OrgChatCoworkUnifiedDisabled object`

    The organization's setting for the unified Chat and Cowork experience was turned off.

    - `type: optional "org_chat_cowork_unified_disabled"`

      default: org_chat_cowork_unified_disabled

    - `actor: APIActor or UserActor or UnauthenticatedUserActor or 9 more`

      - `APIActor object`

        - `type: optional "api_actor"`

          default: api_actor

        - `api_key_id: string`

        - `ip_address: string`

        - `user_agent: string`

      - `UserActor object`

        - `type: optional "user_actor"`

          default: user_actor

        - `email_address: string`

          format: email

        - `ip_address: string`

        - `user_agent: string`

        - `user_id: string`

      - `UnauthenticatedUserActor object`

        - `type: optional "unauthenticated_user_actor"`

          default: unauthenticated_user_actor

        - `ip_address: string`

        - `user_agent: string`

        - `unauthenticated_email_address: optional string or null`

          format: email

      - `AnthropicActor object`

        - `type: optional "anthropic_actor"`

          default: anthropic_actor

        - `email_address: optional string or null`

          format: email

      - `SystemActor object`

        Automated background processing performed by Anthropic systems, acting
        without a user or customer credential.

        - `type: optional "system_actor"`

          default: system_actor

        - `service: optional string or null`

          Name of the automated process that performed the action, when known.

      - `AgentActor object`

        An agent acting under its own identity rather than a user's.

        - `type: optional "agent_actor"`

          default: agent_actor

        - `agent_id: string`

          The agent's ID, such as "cagt_01HX...".

      - `AdminAPIKeyActor object`

        - `type: optional "admin_api_key_actor"`

          default: admin_api_key_actor

        - `admin_api_key_id: string`

        - `ip_address: string`

        - `user_agent: string`

      - `ServiceAccountActor object`

        - `type: optional "service_account_actor"`

          default: service_account_actor

        - `ip_address: string`

        - `service_account_id: string`

        - `user_agent: string`

      - `ScimDirectorySyncActor object`

        - `type: optional "scim_directory_sync_actor"`

          default: scim_directory_sync_actor

        - `directory_id: string`

        - `workos_event_id: string`

        - `idp_connection_type: optional string or null`

      - `FederatedIdentityActor object`

        A federated external workload authenticated via a verified OIDC token.

        Carries the verified issuer, subject, and audience claims from the
        presented JWT.

        - `type: optional "federated_identity_actor"`

          default: federated_identity_actor

        - `issuer: string`

        - `subject: string`

        - `audience: optional array of string`

        - `ip_address: optional string or null`

        - `user_agent: optional string or null`

      - `FederatedActor object`

        An external identity asserted by a trusted provider — a cloud-provider
        gateway or a customer-registered federation issuer — acting without an
        Anthropic-provisioned account or service account.

        - `type: optional "federated_actor"`

          default: federated_actor

        - `provider: Aws or Azure or Gcp or Oidc`

          - `Aws object`

            Asserting party: the AWS account the organization is bound to.

            - `type: optional "aws"`

              default: aws

            - `account_id: string`

            - `signed_principal: string`

              The AWS-signed ARN of the IAM principal that requested the token.

          - `Azure object`

            Asserting party: the Azure subscription the organization is bound to.

            - `type: optional "azure"`

              default: azure

            - `subscription_id: string`

          - `Gcp object`

            Asserting party: the GCP project the organization is bound to.

            - `type: optional "gcp"`

              default: gcp

            - `project_number: string`

          - `Oidc object`

            Asserting party: a customer-registered OIDC federation issuer.

            - `type: optional "oidc"`

              default: oidc

            - `issuer: optional string or null`

              The federation issuer's URL. Null when the presented credential failed verification.

        - `ip_address: optional string or null`

        - `subject: optional string or null`

          The provider's verified identifier for the caller; its form depends on the provider.

        - `user_agent: optional string or null`

      - `AttestedDeviceActor object`

        An attested mobile device authenticated via Apple App Attest.

        - `type: optional "attested_device_actor"`

          default: attested_device_actor

        - `external_client_id: string`

        - `kid_hash: string`

        - `ip_address: optional string or null`

        - `user_agent: optional string or null`

    - `id: optional string`

      Unique identifier for the activity e.g. 'activity_abcd1234'

    - `created_at: optional string`

      When this activity occurred.

      format: date-time

    - `current_value: optional boolean or null`

      Setting value immediately after this change

    - `organization_id: optional string or null`

      Organization ID this activity is associated with

    - `organization_uuid: optional string or null`

      Organization UUID where the activity occurred. Null when the activity is not tied to an organization (for example, login and logout events or calls to the Compliance API).

    - `previous_value: optional boolean or null`

      Setting value immediately before this change

  - `OrgChatCoworkUnifiedEnabled object`

    The organization's setting for the unified Chat and Cowork experience was turned on.

    - `type: optional "org_chat_cowork_unified_enabled"`

      default: org_chat_cowork_unified_enabled

    - `actor: APIActor or UserActor or UnauthenticatedUserActor or 9 more`

      - `APIActor object`

        - `type: optional "api_actor"`

          default: api_actor

        - `api_key_id: string`

        - `ip_address: string`

        - `user_agent: string`

      - `UserActor object`

        - `type: optional "user_actor"`

          default: user_actor

        - `email_address: string`

          format: email

        - `ip_address: string`

        - `user_agent: string`

        - `user_id: string`

      - `UnauthenticatedUserActor object`

        - `type: optional "unauthenticated_user_actor"`

          default: unauthenticated_user_actor

        - `ip_address: string`

        - `user_agent: string`

        - `unauthenticated_email_address: optional string or null`

          format: email

      - `AnthropicActor object`

        - `type: optional "anthropic_actor"`

          default: anthropic_actor

        - `email_address: optional string or null`

          format: email

      - `SystemActor object`

        Automated background processing performed by Anthropic systems, acting
        without a user or customer credential.

        - `type: optional "system_actor"`

          default: system_actor

        - `service: optional string or null`

          Name of the automated process that performed the action, when known.

      - `AgentActor object`

        An agent acting under its own identity rather than a user's.

        - `type: optional "agent_actor"`

          default: agent_actor

        - `agent_id: string`

          The agent's ID, such as "cagt_01HX...".

      - `AdminAPIKeyActor object`

        - `type: optional "admin_api_key_actor"`

          default: admin_api_key_actor

        - `admin_api_key_id: string`

        - `ip_address: string`

        - `user_agent: string`

      - `ServiceAccountActor object`

        - `type: optional "service_account_actor"`

          default: service_account_actor

        - `ip_address: string`

        - `service_account_id: string`

        - `user_agent: string`

      - `ScimDirectorySyncActor object`

        - `type: optional "scim_directory_sync_actor"`

          default: scim_directory_sync_actor

        - `directory_id: string`

        - `workos_event_id: string`

        - `idp_connection_type: optional string or null`

      - `FederatedIdentityActor object`

        A federated external workload authenticated via a verified OIDC token.

        Carries the verified issuer, subject, and audience claims from the
        presented JWT.

        - `type: optional "federated_identity_actor"`

          default: federated_identity_actor

        - `issuer: string`

        - `subject: string`

        - `audience: optional array of string`

        - `ip_address: optional string or null`

        - `user_agent: optional string or null`

      - `FederatedActor object`

        An external identity asserted by a trusted provider — a cloud-provider
        gateway or a customer-registered federation issuer — acting without an
        Anthropic-provisioned account or service account.

        - `type: optional "federated_actor"`

          default: federated_actor

        - `provider: Aws or Azure or Gcp or Oidc`

          - `Aws object`

            Asserting party: the AWS account the organization is bound to.

            - `type: optional "aws"`

              default: aws

            - `account_id: string`

            - `signed_principal: string`

              The AWS-signed ARN of the IAM principal that requested the token.

          - `Azure object`

            Asserting party: the Azure subscription the organization is bound to.

            - `type: optional "azure"`

              default: azure

            - `subscription_id: string`

          - `Gcp object`

            Asserting party: the GCP project the organization is bound to.

            - `type: optional "gcp"`

              default: gcp

            - `project_number: string`

          - `Oidc object`

            Asserting party: a customer-registered OIDC federation issuer.

            - `type: optional "oidc"`

              default: oidc

            - `issuer: optional string or null`

              The federation issuer's URL. Null when the presented credential failed verification.

        - `ip_address: optional string or null`

        - `subject: optional string or null`

          The provider's verified identifier for the caller; its form depends on the provider.

        - `user_agent: optional string or null`

      - `AttestedDeviceActor object`

        An attested mobile device authenticated via Apple App Attest.

        - `type: optional "attested_device_actor"`

          default: attested_device_actor

        - `external_client_id: string`

        - `kid_hash: string`

        - `ip_address: optional string or null`

        - `user_agent: optional string or null`

    - `id: optional string`

      Unique identifier for the activity e.g. 'activity_abcd1234'

    - `created_at: optional string`

      When this activity occurred.

      format: date-time

    - `current_value: optional boolean or null`

      Setting value immediately after this change

    - `organization_id: optional string or null`

      Organization ID this activity is associated with

    - `organization_uuid: optional string or null`

      Organization UUID where the activity occurred. Null when the activity is not tied to an organization (for example, login and logout events or calls to the Compliance API).

    - `previous_value: optional boolean or null`

      Setting value immediately before this change

  - `OrgClaudeCodeDataSharingDisabled object`

    Organization Claude Code data sharing was disabled.

    - `type: optional "org_claude_code_data_sharing_disabled"`

      default: org_claude_code_data_sharing_disabled

    - `actor: APIActor or UserActor or UnauthenticatedUserActor or 9 more`

      - `APIActor object`

        - `type: optional "api_actor"`

          default: api_actor

        - `api_key_id: string`

        - `ip_address: string`

        - `user_agent: string`

      - `UserActor object`

        - `type: optional "user_actor"`

          default: user_actor

        - `email_address: string`

          format: email

        - `ip_address: string`

        - `user_agent: string`

        - `user_id: string`

      - `UnauthenticatedUserActor object`

        - `type: optional "unauthenticated_user_actor"`

          default: unauthenticated_user_actor

        - `ip_address: string`

        - `user_agent: string`

        - `unauthenticated_email_address: optional string or null`

          format: email

      - `AnthropicActor object`

        - `type: optional "anthropic_actor"`

          default: anthropic_actor

        - `email_address: optional string or null`

          format: email

      - `SystemActor object`

        Automated background processing performed by Anthropic systems, acting
        without a user or customer credential.

        - `type: optional "system_actor"`

          default: system_actor

        - `service: optional string or null`

          Name of the automated process that performed the action, when known.

      - `AgentActor object`

        An agent acting under its own identity rather than a user's.

        - `type: optional "agent_actor"`

          default: agent_actor

        - `agent_id: string`

          The agent's ID, such as "cagt_01HX...".

      - `AdminAPIKeyActor object`

        - `type: optional "admin_api_key_actor"`

          default: admin_api_key_actor

        - `admin_api_key_id: string`

        - `ip_address: string`

        - `user_agent: string`

      - `ServiceAccountActor object`

        - `type: optional "service_account_actor"`

          default: service_account_actor

        - `ip_address: string`

        - `service_account_id: string`

        - `user_agent: string`

      - `ScimDirectorySyncActor object`

        - `type: optional "scim_directory_sync_actor"`

          default: scim_directory_sync_actor

        - `directory_id: string`

        - `workos_event_id: string`

        - `idp_connection_type: optional string or null`

      - `FederatedIdentityActor object`

        A federated external workload authenticated via a verified OIDC token.

        Carries the verified issuer, subject, and audience claims from the
        presented JWT.

        - `type: optional "federated_identity_actor"`

          default: federated_identity_actor

        - `issuer: string`

        - `subject: string`

        - `audience: optional array of string`

        - `ip_address: optional string or null`

        - `user_agent: optional string or null`

      - `FederatedActor object`

        An external identity asserted by a trusted provider — a cloud-provider
        gateway or a customer-registered federation issuer — acting without an
        Anthropic-provisioned account or service account.

        - `type: optional "federated_actor"`

          default: federated_actor

        - `provider: Aws or Azure or Gcp or Oidc`

          - `Aws object`

            Asserting party: the AWS account the organization is bound to.

            - `type: optional "aws"`

              default: aws

            - `account_id: string`

            - `signed_principal: string`

              The AWS-signed ARN of the IAM principal that requested the token.

          - `Azure object`

            Asserting party: the Azure subscription the organization is bound to.

            - `type: optional "azure"`

              default: azure

            - `subscription_id: string`

          - `Gcp object`

            Asserting party: the GCP project the organization is bound to.

            - `type: optional "gcp"`

              default: gcp

            - `project_number: string`

          - `Oidc object`

            Asserting party: a customer-registered OIDC federation issuer.

            - `type: optional "oidc"`

              default: oidc

            - `issuer: optional string or null`

              The federation issuer's URL. Null when the presented credential failed verification.

        - `ip_address: optional string or null`

        - `subject: optional string or null`

          The provider's verified identifier for the caller; its form depends on the provider.

        - `user_agent: optional string or null`

      - `AttestedDeviceActor object`

        An attested mobile device authenticated via Apple App Attest.

        - `type: optional "attested_device_actor"`

          default: attested_device_actor

        - `external_client_id: string`

        - `kid_hash: string`

        - `ip_address: optional string or null`

        - `user_agent: optional string or null`

    - `id: optional string`

      Unique identifier for the activity e.g. 'activity_abcd1234'

    - `created_at: optional string`

      When this activity occurred.

      format: date-time

    - `current_value: optional boolean or null`

      Setting value immediately after this change

    - `organization_id: optional string or null`

      Organization ID this activity is associated with

    - `organization_uuid: optional string or null`

      Organization UUID where the activity occurred. Null when the activity is not tied to an organization (for example, login and logout events or calls to the Compliance API).

    - `previous_value: optional boolean or null`

      Setting value immediately before this change

  - `OrgClaudeCodeDataSharingEnabled object`

    Organization Claude Code data sharing was enabled.

    - `type: optional "org_claude_code_data_sharing_enabled"`

      default: org_claude_code_data_sharing_enabled

    - `actor: APIActor or UserActor or UnauthenticatedUserActor or 9 more`

      - `APIActor object`

        - `type: optional "api_actor"`

          default: api_actor

        - `api_key_id: string`

        - `ip_address: string`

        - `user_agent: string`

      - `UserActor object`

        - `type: optional "user_actor"`

          default: user_actor

        - `email_address: string`

          format: email

        - `ip_address: string`

        - `user_agent: string`

        - `user_id: string`

      - `UnauthenticatedUserActor object`

        - `type: optional "unauthenticated_user_actor"`

          default: unauthenticated_user_actor

        - `ip_address: string`

        - `user_agent: string`

        - `unauthenticated_email_address: optional string or null`

          format: email

      - `AnthropicActor object`

        - `type: optional "anthropic_actor"`

          default: anthropic_actor

        - `email_address: optional string or null`

          format: email

      - `SystemActor object`

        Automated background processing performed by Anthropic systems, acting
        without a user or customer credential.

        - `type: optional "system_actor"`

          default: system_actor

        - `service: optional string or null`

          Name of the automated process that performed the action, when known.

      - `AgentActor object`

        An agent acting under its own identity rather than a user's.

        - `type: optional "agent_actor"`

          default: agent_actor

        - `agent_id: string`

          The agent's ID, such as "cagt_01HX...".

      - `AdminAPIKeyActor object`

        - `type: optional "admin_api_key_actor"`

          default: admin_api_key_actor

        - `admin_api_key_id: string`

        - `ip_address: string`

        - `user_agent: string`

      - `ServiceAccountActor object`

        - `type: optional "service_account_actor"`

          default: service_account_actor

        - `ip_address: string`

        - `service_account_id: string`

        - `user_agent: string`

      - `ScimDirectorySyncActor object`

        - `type: optional "scim_directory_sync_actor"`

          default: scim_directory_sync_actor

        - `directory_id: string`

        - `workos_event_id: string`

        - `idp_connection_type: optional string or null`

      - `FederatedIdentityActor object`

        A federated external workload authenticated via a verified OIDC token.

        Carries the verified issuer, subject, and audience claims from the
        presented JWT.

        - `type: optional "federated_identity_actor"`

          default: federated_identity_actor

        - `issuer: string`

        - `subject: string`

        - `audience: optional array of string`

        - `ip_address: optional string or null`

        - `user_agent: optional string or null`

      - `FederatedActor object`

        An external identity asserted by a trusted provider — a cloud-provider
        gateway or a customer-registered federation issuer — acting without an
        Anthropic-provisioned account or service account.

        - `type: optional "federated_actor"`

          default: federated_actor

        - `provider: Aws or Azure or Gcp or Oidc`

          - `Aws object`

            Asserting party: the AWS account the organization is bound to.

            - `type: optional "aws"`

              default: aws

            - `account_id: string`

            - `signed_principal: string`

              The AWS-signed ARN of the IAM principal that requested the token.

          - `Azure object`

            Asserting party: the Azure subscription the organization is bound to.

            - `type: optional "azure"`

              default: azure

            - `subscription_id: string`

          - `Gcp object`

            Asserting party: the GCP project the organization is bound to.

            - `type: optional "gcp"`

              default: gcp

            - `project_number: string`

          - `Oidc object`

            Asserting party: a customer-registered OIDC federation issuer.

            - `type: optional "oidc"`

              default: oidc

            - `issuer: optional string or null`

              The federation issuer's URL. Null when the presented credential failed verification.

        - `ip_address: optional string or null`

        - `subject: optional string or null`

          The provider's verified identifier for the caller; its form depends on the provider.

        - `user_agent: optional string or null`

      - `AttestedDeviceActor object`

        An attested mobile device authenticated via Apple App Attest.

        - `type: optional "attested_device_actor"`

          default: attested_device_actor

        - `external_client_id: string`

        - `kid_hash: string`

        - `ip_address: optional string or null`

        - `user_agent: optional string or null`

    - `id: optional string`

      Unique identifier for the activity e.g. 'activity_abcd1234'

    - `created_at: optional string`

      When this activity occurred.

      format: date-time

    - `current_value: optional boolean or null`

      Setting value immediately after this change

    - `organization_id: optional string or null`

      Organization ID this activity is associated with

    - `organization_uuid: optional string or null`

      Organization UUID where the activity occurred. Null when the activity is not tied to an organization (for example, login and logout events or calls to the Compliance API).

    - `previous_value: optional boolean or null`

      Setting value immediately before this change

  - `OrgClaudeCodeDesktopDisabled object`

    Organization Claude Code Desktop was disabled.

    - `type: optional "org_claude_code_desktop_disabled"`

      default: org_claude_code_desktop_disabled

    - `actor: APIActor or UserActor or UnauthenticatedUserActor or 9 more`

      - `APIActor object`

        - `type: optional "api_actor"`

          default: api_actor

        - `api_key_id: string`

        - `ip_address: string`

        - `user_agent: string`

      - `UserActor object`

        - `type: optional "user_actor"`

          default: user_actor

        - `email_address: string`

          format: email

        - `ip_address: string`

        - `user_agent: string`

        - `user_id: string`

      - `UnauthenticatedUserActor object`

        - `type: optional "unauthenticated_user_actor"`

          default: unauthenticated_user_actor

        - `ip_address: string`

        - `user_agent: string`

        - `unauthenticated_email_address: optional string or null`

          format: email

      - `AnthropicActor object`

        - `type: optional "anthropic_actor"`

          default: anthropic_actor

        - `email_address: optional string or null`

          format: email

      - `SystemActor object`

        Automated background processing performed by Anthropic systems, acting
        without a user or customer credential.

        - `type: optional "system_actor"`

          default: system_actor

        - `service: optional string or null`

          Name of the automated process that performed the action, when known.

      - `AgentActor object`

        An agent acting under its own identity rather than a user's.

        - `type: optional "agent_actor"`

          default: agent_actor

        - `agent_id: string`

          The agent's ID, such as "cagt_01HX...".

      - `AdminAPIKeyActor object`

        - `type: optional "admin_api_key_actor"`

          default: admin_api_key_actor

        - `admin_api_key_id: string`

        - `ip_address: string`

        - `user_agent: string`

      - `ServiceAccountActor object`

        - `type: optional "service_account_actor"`

          default: service_account_actor

        - `ip_address: string`

        - `service_account_id: string`

        - `user_agent: string`

      - `ScimDirectorySyncActor object`

        - `type: optional "scim_directory_sync_actor"`

          default: scim_directory_sync_actor

        - `directory_id: string`

        - `workos_event_id: string`

        - `idp_connection_type: optional string or null`

      - `FederatedIdentityActor object`

        A federated external workload authenticated via a verified OIDC token.

        Carries the verified issuer, subject, and audience claims from the
        presented JWT.

        - `type: optional "federated_identity_actor"`

          default: federated_identity_actor

        - `issuer: string`

        - `subject: string`

        - `audience: optional array of string`

        - `ip_address: optional string or null`

        - `user_agent: optional string or null`

      - `FederatedActor object`

        An external identity asserted by a trusted provider — a cloud-provider
        gateway or a customer-registered federation issuer — acting without an
        Anthropic-provisioned account or service account.

        - `type: optional "federated_actor"`

          default: federated_actor

        - `provider: Aws or Azure or Gcp or Oidc`

          - `Aws object`

            Asserting party: the AWS account the organization is bound to.

            - `type: optional "aws"`

              default: aws

            - `account_id: string`

            - `signed_principal: string`

              The AWS-signed ARN of the IAM principal that requested the token.

          - `Azure object`

            Asserting party: the Azure subscription the organization is bound to.

            - `type: optional "azure"`

              default: azure

            - `subscription_id: string`

          - `Gcp object`

            Asserting party: the GCP project the organization is bound to.

            - `type: optional "gcp"`

              default: gcp

            - `project_number: string`

          - `Oidc object`

            Asserting party: a customer-registered OIDC federation issuer.

            - `type: optional "oidc"`

              default: oidc

            - `issuer: optional string or null`

              The federation issuer's URL. Null when the presented credential failed verification.

        - `ip_address: optional string or null`

        - `subject: optional string or null`

          The provider's verified identifier for the caller; its form depends on the provider.

        - `user_agent: optional string or null`

      - `AttestedDeviceActor object`

        An attested mobile device authenticated via Apple App Attest.

        - `type: optional "attested_device_actor"`

          default: attested_device_actor

        - `external_client_id: string`

        - `kid_hash: string`

        - `ip_address: optional string or null`

        - `user_agent: optional string or null`

    - `id: optional string`

      Unique identifier for the activity e.g. 'activity_abcd1234'

    - `created_at: optional string`

      When this activity occurred.

      format: date-time

    - `current_value: optional boolean or null`

      Setting value immediately after this change

    - `organization_id: optional string or null`

      Organization ID this activity is associated with

    - `organization_uuid: optional string or null`

      Organization UUID where the activity occurred. Null when the activity is not tied to an organization (for example, login and logout events or calls to the Compliance API).

    - `previous_value: optional boolean or null`

      Setting value immediately before this change

  - `OrgClaudeCodeDesktopEnabled object`

    Organization Claude Code Desktop was enabled.

    - `type: optional "org_claude_code_desktop_enabled"`

      default: org_claude_code_desktop_enabled

    - `actor: APIActor or UserActor or UnauthenticatedUserActor or 9 more`

      - `APIActor object`

        - `type: optional "api_actor"`

          default: api_actor

        - `api_key_id: string`

        - `ip_address: string`

        - `user_agent: string`

      - `UserActor object`

        - `type: optional "user_actor"`

          default: user_actor

        - `email_address: string`

          format: email

        - `ip_address: string`

        - `user_agent: string`

        - `user_id: string`

      - `UnauthenticatedUserActor object`

        - `type: optional "unauthenticated_user_actor"`

          default: unauthenticated_user_actor

        - `ip_address: string`

        - `user_agent: string`

        - `unauthenticated_email_address: optional string or null`

          format: email

      - `AnthropicActor object`

        - `type: optional "anthropic_actor"`

          default: anthropic_actor

        - `email_address: optional string or null`

          format: email

      - `SystemActor object`

        Automated background processing performed by Anthropic systems, acting
        without a user or customer credential.

        - `type: optional "system_actor"`

          default: system_actor

        - `service: optional string or null`

          Name of the automated process that performed the action, when known.

      - `AgentActor object`

        An agent acting under its own identity rather than a user's.

        - `type: optional "agent_actor"`

          default: agent_actor

        - `agent_id: string`

          The agent's ID, such as "cagt_01HX...".

      - `AdminAPIKeyActor object`

        - `type: optional "admin_api_key_actor"`

          default: admin_api_key_actor

        - `admin_api_key_id: string`

        - `ip_address: string`

        - `user_agent: string`

      - `ServiceAccountActor object`

        - `type: optional "service_account_actor"`

          default: service_account_actor

        - `ip_address: string`

        - `service_account_id: string`

        - `user_agent: string`

      - `ScimDirectorySyncActor object`

        - `type: optional "scim_directory_sync_actor"`

          default: scim_directory_sync_actor

        - `directory_id: string`

        - `workos_event_id: string`

        - `idp_connection_type: optional string or null`

      - `FederatedIdentityActor object`

        A federated external workload authenticated via a verified OIDC token.

        Carries the verified issuer, subject, and audience claims from the
        presented JWT.

        - `type: optional "federated_identity_actor"`

          default: federated_identity_actor

        - `issuer: string`

        - `subject: string`

        - `audience: optional array of string`

        - `ip_address: optional string or null`

        - `user_agent: optional string or null`

      - `FederatedActor object`

        An external identity asserted by a trusted provider — a cloud-provider
        gateway or a customer-registered federation issuer — acting without an
        Anthropic-provisioned account or service account.

        - `type: optional "federated_actor"`

          default: federated_actor

        - `provider: Aws or Azure or Gcp or Oidc`

          - `Aws object`

            Asserting party: the AWS account the organization is bound to.

            - `type: optional "aws"`

              default: aws

            - `account_id: string`

            - `signed_principal: string`

              The AWS-signed ARN of the IAM principal that requested the token.

          - `Azure object`

            Asserting party: the Azure subscription the organization is bound to.

            - `type: optional "azure"`

              default: azure

            - `subscription_id: string`

          - `Gcp object`

            Asserting party: the GCP project the organization is bound to.

            - `type: optional "gcp"`

              default: gcp

            - `project_number: string`

          - `Oidc object`

            Asserting party: a customer-registered OIDC federation issuer.

            - `type: optional "oidc"`

              default: oidc

            - `issuer: optional string or null`

              The federation issuer's URL. Null when the presented credential failed verification.

        - `ip_address: optional string or null`

        - `subject: optional string or null`

          The provider's verified identifier for the caller; its form depends on the provider.

        - `user_agent: optional string or null`

      - `AttestedDeviceActor object`

        An attested mobile device authenticated via Apple App Attest.

        - `type: optional "attested_device_actor"`

          default: attested_device_actor

        - `external_client_id: string`

        - `kid_hash: string`

        - `ip_address: optional string or null`

        - `user_agent: optional string or null`

    - `id: optional string`

      Unique identifier for the activity e.g. 'activity_abcd1234'

    - `created_at: optional string`

      When this activity occurred.

      format: date-time

    - `current_value: optional boolean or null`

      Setting value immediately after this change

    - `organization_id: optional string or null`

      Organization ID this activity is associated with

    - `organization_uuid: optional string or null`

      Organization UUID where the activity occurred. Null when the activity is not tied to an organization (for example, login and logout events or calls to the Compliance API).

    - `previous_value: optional boolean or null`

      Setting value immediately before this change

  - `OrgClaudeCodeManagedSettingsAssignmentDeactivated object`

    A group with an assigned Claude Code managed-settings profile was deleted, so the profile no longer applies through that group.

    - `type: optional "org_claude_code_managed_settings_assignment_deactivated"`

      default: org_claude_code_managed_settings_assignment_deactivated

    - `actor: APIActor or UserActor or UnauthenticatedUserActor or 9 more`

      - `APIActor object`

        - `type: optional "api_actor"`

          default: api_actor

        - `api_key_id: string`

        - `ip_address: string`

        - `user_agent: string`

      - `UserActor object`

        - `type: optional "user_actor"`

          default: user_actor

        - `email_address: string`

          format: email

        - `ip_address: string`

        - `user_agent: string`

        - `user_id: string`

      - `UnauthenticatedUserActor object`

        - `type: optional "unauthenticated_user_actor"`

          default: unauthenticated_user_actor

        - `ip_address: string`

        - `user_agent: string`

        - `unauthenticated_email_address: optional string or null`

          format: email

      - `AnthropicActor object`

        - `type: optional "anthropic_actor"`

          default: anthropic_actor

        - `email_address: optional string or null`

          format: email

      - `SystemActor object`

        Automated background processing performed by Anthropic systems, acting
        without a user or customer credential.

        - `type: optional "system_actor"`

          default: system_actor

        - `service: optional string or null`

          Name of the automated process that performed the action, when known.

      - `AgentActor object`

        An agent acting under its own identity rather than a user's.

        - `type: optional "agent_actor"`

          default: agent_actor

        - `agent_id: string`

          The agent's ID, such as "cagt_01HX...".

      - `AdminAPIKeyActor object`

        - `type: optional "admin_api_key_actor"`

          default: admin_api_key_actor

        - `admin_api_key_id: string`

        - `ip_address: string`

        - `user_agent: string`

      - `ServiceAccountActor object`

        - `type: optional "service_account_actor"`

          default: service_account_actor

        - `ip_address: string`

        - `service_account_id: string`

        - `user_agent: string`

      - `ScimDirectorySyncActor object`

        - `type: optional "scim_directory_sync_actor"`

          default: scim_directory_sync_actor

        - `directory_id: string`

        - `workos_event_id: string`

        - `idp_connection_type: optional string or null`

      - `FederatedIdentityActor object`

        A federated external workload authenticated via a verified OIDC token.

        Carries the verified issuer, subject, and audience claims from the
        presented JWT.

        - `type: optional "federated_identity_actor"`

          default: federated_identity_actor

        - `issuer: string`

        - `subject: string`

        - `audience: optional array of string`

        - `ip_address: optional string or null`

        - `user_agent: optional string or null`

      - `FederatedActor object`

        An external identity asserted by a trusted provider — a cloud-provider
        gateway or a customer-registered federation issuer — acting without an
        Anthropic-provisioned account or service account.

        - `type: optional "federated_actor"`

          default: federated_actor

        - `provider: Aws or Azure or Gcp or Oidc`

          - `Aws object`

            Asserting party: the AWS account the organization is bound to.

            - `type: optional "aws"`

              default: aws

            - `account_id: string`

            - `signed_principal: string`

              The AWS-signed ARN of the IAM principal that requested the token.

          - `Azure object`

            Asserting party: the Azure subscription the organization is bound to.

            - `type: optional "azure"`

              default: azure

            - `subscription_id: string`

          - `Gcp object`

            Asserting party: the GCP project the organization is bound to.

            - `type: optional "gcp"`

              default: gcp

            - `project_number: string`

          - `Oidc object`

            Asserting party: a customer-registered OIDC federation issuer.

            - `type: optional "oidc"`

              default: oidc

            - `issuer: optional string or null`

              The federation issuer's URL. Null when the presented credential failed verification.

        - `ip_address: optional string or null`

        - `subject: optional string or null`

          The provider's verified identifier for the caller; its form depends on the provider.

        - `user_agent: optional string or null`

      - `AttestedDeviceActor object`

        An attested mobile device authenticated via Apple App Attest.

        - `type: optional "attested_device_actor"`

          default: attested_device_actor

        - `external_client_id: string`

        - `kid_hash: string`

        - `ip_address: optional string or null`

        - `user_agent: optional string or null`

    - `group_id: string`

      Tagged ID (rbac_group_...) of the deleted group.

    - `profile_id: string`

      Tagged ID (cmsp_...) of the profile that was assigned to the group.

    - `id: optional string`

      Unique identifier for the activity e.g. 'activity_abcd1234'

    - `created_at: optional string`

      When this activity occurred.

      format: date-time

    - `organization_id: optional string or null`

      Organization ID this activity is associated with

    - `organization_uuid: optional string or null`

      Organization UUID where the activity occurred. Null when the activity is not tied to an organization (for example, login and logout events or calls to the Compliance API).

    - `rank: optional number or null`

      The group's place in the ranked list of assignments, where 0 is first.

  - `OrgClaudeCodeManagedSettingsAssignmentsUpdated object`

    The organization's Claude Code group-based managed-settings assignment list was replaced: the ranked mapping of user groups to settings profiles, and the optional catch-all profile for users in no listed group.

    - `type: optional "org_claude_code_managed_settings_assignments_updated"`

      default: org_claude_code_managed_settings_assignments_updated

    - `actor: APIActor or UserActor or UnauthenticatedUserActor or 9 more`

      - `APIActor object`

        - `type: optional "api_actor"`

          default: api_actor

        - `api_key_id: string`

        - `ip_address: string`

        - `user_agent: string`

      - `UserActor object`

        - `type: optional "user_actor"`

          default: user_actor

        - `email_address: string`

          format: email

        - `ip_address: string`

        - `user_agent: string`

        - `user_id: string`

      - `UnauthenticatedUserActor object`

        - `type: optional "unauthenticated_user_actor"`

          default: unauthenticated_user_actor

        - `ip_address: string`

        - `user_agent: string`

        - `unauthenticated_email_address: optional string or null`

          format: email

      - `AnthropicActor object`

        - `type: optional "anthropic_actor"`

          default: anthropic_actor

        - `email_address: optional string or null`

          format: email

      - `SystemActor object`

        Automated background processing performed by Anthropic systems, acting
        without a user or customer credential.

        - `type: optional "system_actor"`

          default: system_actor

        - `service: optional string or null`

          Name of the automated process that performed the action, when known.

      - `AgentActor object`

        An agent acting under its own identity rather than a user's.

        - `type: optional "agent_actor"`

          default: agent_actor

        - `agent_id: string`

          The agent's ID, such as "cagt_01HX...".

      - `AdminAPIKeyActor object`

        - `type: optional "admin_api_key_actor"`

          default: admin_api_key_actor

        - `admin_api_key_id: string`

        - `ip_address: string`

        - `user_agent: string`

      - `ServiceAccountActor object`

        - `type: optional "service_account_actor"`

          default: service_account_actor

        - `ip_address: string`

        - `service_account_id: string`

        - `user_agent: string`

      - `ScimDirectorySyncActor object`

        - `type: optional "scim_directory_sync_actor"`

          default: scim_directory_sync_actor

        - `directory_id: string`

        - `workos_event_id: string`

        - `idp_connection_type: optional string or null`

      - `FederatedIdentityActor object`

        A federated external workload authenticated via a verified OIDC token.

        Carries the verified issuer, subject, and audience claims from the
        presented JWT.

        - `type: optional "federated_identity_actor"`

          default: federated_identity_actor

        - `issuer: string`

        - `subject: string`

        - `audience: optional array of string`

        - `ip_address: optional string or null`

        - `user_agent: optional string or null`

      - `FederatedActor object`

        An external identity asserted by a trusted provider — a cloud-provider
        gateway or a customer-registered federation issuer — acting without an
        Anthropic-provisioned account or service account.

        - `type: optional "federated_actor"`

          default: federated_actor

        - `provider: Aws or Azure or Gcp or Oidc`

          - `Aws object`

            Asserting party: the AWS account the organization is bound to.

            - `type: optional "aws"`

              default: aws

            - `account_id: string`

            - `signed_principal: string`

              The AWS-signed ARN of the IAM principal that requested the token.

          - `Azure object`

            Asserting party: the Azure subscription the organization is bound to.

            - `type: optional "azure"`

              default: azure

            - `subscription_id: string`

          - `Gcp object`

            Asserting party: the GCP project the organization is bound to.

            - `type: optional "gcp"`

              default: gcp

            - `project_number: string`

          - `Oidc object`

            Asserting party: a customer-registered OIDC federation issuer.

            - `type: optional "oidc"`

              default: oidc

            - `issuer: optional string or null`

              The federation issuer's URL. Null when the presented credential failed verification.

        - `ip_address: optional string or null`

        - `subject: optional string or null`

          The provider's verified identifier for the caller; its form depends on the provider.

        - `user_agent: optional string or null`

      - `AttestedDeviceActor object`

        An attested mobile device authenticated via Apple App Attest.

        - `type: optional "attested_device_actor"`

          default: attested_device_actor

        - `external_client_id: string`

        - `kid_hash: string`

        - `ip_address: optional string or null`

        - `user_agent: optional string or null`

    - `id: optional string`

      Unique identifier for the activity e.g. 'activity_abcd1234'

    - `catch_all_profile_id: optional string or null`

      Tagged ID (cmsp_...) of the profile applied to users in no listed group; unset when the list has no catch-all.

    - `created_at: optional string`

      When this activity occurred.

      format: date-time

    - `current_list_etag: optional string or null`

      The assignment list's version tag immediately after this change.

    - `organization_id: optional string or null`

      Organization ID this activity is associated with

    - `organization_uuid: optional string or null`

      Organization UUID where the activity occurred. Null when the activity is not tied to an organization (for example, login and logout events or calls to the Compliance API).

    - `previous_list_etag: optional string or null`

      The assignment list's version tag immediately before this change.

    - `ranked: optional array of object`

      The new ranked list, in rank order.

      - `group_id: string`

        Tagged ID (rbac_group_...) of the user group.

      - `profile_id: string`

        Tagged ID (cmsp_...) of the settings profile.

  - `OrgClaudeCodeManagedSettingsModeUpdated object`

    The organization's Claude Code managed-settings serving mode was switched between the single organization-wide settings document and group-based profiles.

    - `type: optional "org_claude_code_managed_settings_mode_updated"`

      default: org_claude_code_managed_settings_mode_updated

    - `actor: APIActor or UserActor or UnauthenticatedUserActor or 9 more`

      - `APIActor object`

        - `type: optional "api_actor"`

          default: api_actor

        - `api_key_id: string`

        - `ip_address: string`

        - `user_agent: string`

      - `UserActor object`

        - `type: optional "user_actor"`

          default: user_actor

        - `email_address: string`

          format: email

        - `ip_address: string`

        - `user_agent: string`

        - `user_id: string`

      - `UnauthenticatedUserActor object`

        - `type: optional "unauthenticated_user_actor"`

          default: unauthenticated_user_actor

        - `ip_address: string`

        - `user_agent: string`

        - `unauthenticated_email_address: optional string or null`

          format: email

      - `AnthropicActor object`

        - `type: optional "anthropic_actor"`

          default: anthropic_actor

        - `email_address: optional string or null`

          format: email

      - `SystemActor object`

        Automated background processing performed by Anthropic systems, acting
        without a user or customer credential.

        - `type: optional "system_actor"`

          default: system_actor

        - `service: optional string or null`

          Name of the automated process that performed the action, when known.

      - `AgentActor object`

        An agent acting under its own identity rather than a user's.

        - `type: optional "agent_actor"`

          default: agent_actor

        - `agent_id: string`

          The agent's ID, such as "cagt_01HX...".

      - `AdminAPIKeyActor object`

        - `type: optional "admin_api_key_actor"`

          default: admin_api_key_actor

        - `admin_api_key_id: string`

        - `ip_address: string`

        - `user_agent: string`

      - `ServiceAccountActor object`

        - `type: optional "service_account_actor"`

          default: service_account_actor

        - `ip_address: string`

        - `service_account_id: string`

        - `user_agent: string`

      - `ScimDirectorySyncActor object`

        - `type: optional "scim_directory_sync_actor"`

          default: scim_directory_sync_actor

        - `directory_id: string`

        - `workos_event_id: string`

        - `idp_connection_type: optional string or null`

      - `FederatedIdentityActor object`

        A federated external workload authenticated via a verified OIDC token.

        Carries the verified issuer, subject, and audience claims from the
        presented JWT.

        - `type: optional "federated_identity_actor"`

          default: federated_identity_actor

        - `issuer: string`

        - `subject: string`

        - `audience: optional array of string`

        - `ip_address: optional string or null`

        - `user_agent: optional string or null`

      - `FederatedActor object`

        An external identity asserted by a trusted provider — a cloud-provider
        gateway or a customer-registered federation issuer — acting without an
        Anthropic-provisioned account or service account.

        - `type: optional "federated_actor"`

          default: federated_actor

        - `provider: Aws or Azure or Gcp or Oidc`

          - `Aws object`

            Asserting party: the AWS account the organization is bound to.

            - `type: optional "aws"`

              default: aws

            - `account_id: string`

            - `signed_principal: string`

              The AWS-signed ARN of the IAM principal that requested the token.

          - `Azure object`

            Asserting party: the Azure subscription the organization is bound to.

            - `type: optional "azure"`

              default: azure

            - `subscription_id: string`

          - `Gcp object`

            Asserting party: the GCP project the organization is bound to.

            - `type: optional "gcp"`

              default: gcp

            - `project_number: string`

          - `Oidc object`

            Asserting party: a customer-registered OIDC federation issuer.

            - `type: optional "oidc"`

              default: oidc

            - `issuer: optional string or null`

              The federation issuer's URL. Null when the presented credential failed verification.

        - `ip_address: optional string or null`

        - `subject: optional string or null`

          The provider's verified identifier for the caller; its form depends on the provider.

        - `user_agent: optional string or null`

      - `AttestedDeviceActor object`

        An attested mobile device authenticated via Apple App Attest.

        - `type: optional "attested_device_actor"`

          default: attested_device_actor

        - `external_client_id: string`

        - `kid_hash: string`

        - `ip_address: optional string or null`

        - `user_agent: optional string or null`

    - `current_mode: "group_based" or "org_level" or "unspecified"`

      The serving mode immediately after this change.

      - `"group_based"`

      - `"org_level"`

      - `"unspecified"`

    - `previous_mode: "group_based" or "org_level" or "unspecified"`

      The serving mode immediately before this change.

      - `"group_based"`

      - `"org_level"`

      - `"unspecified"`

    - `id: optional string`

      Unique identifier for the activity e.g. 'activity_abcd1234'

    - `created_at: optional string`

      When this activity occurred.

      format: date-time

    - `organization_id: optional string or null`

      Organization ID this activity is associated with

    - `organization_uuid: optional string or null`

      Organization UUID where the activity occurred. Null when the activity is not tied to an organization (for example, login and logout events or calls to the Compliance API).

  - `OrgClaudeCodeManagedSettingsProfileCreated object`

    A Claude Code managed-settings profile was created for the organization. Profile contents are referenced by identifier and version; the settings document itself is not part of the activity record.

    - `type: optional "org_claude_code_managed_settings_profile_created"`

      default: org_claude_code_managed_settings_profile_created

    - `actor: APIActor or UserActor or UnauthenticatedUserActor or 9 more`

      - `APIActor object`

        - `type: optional "api_actor"`

          default: api_actor

        - `api_key_id: string`

        - `ip_address: string`

        - `user_agent: string`

      - `UserActor object`

        - `type: optional "user_actor"`

          default: user_actor

        - `email_address: string`

          format: email

        - `ip_address: string`

        - `user_agent: string`

        - `user_id: string`

      - `UnauthenticatedUserActor object`

        - `type: optional "unauthenticated_user_actor"`

          default: unauthenticated_user_actor

        - `ip_address: string`

        - `user_agent: string`

        - `unauthenticated_email_address: optional string or null`

          format: email

      - `AnthropicActor object`

        - `type: optional "anthropic_actor"`

          default: anthropic_actor

        - `email_address: optional string or null`

          format: email

      - `SystemActor object`

        Automated background processing performed by Anthropic systems, acting
        without a user or customer credential.

        - `type: optional "system_actor"`

          default: system_actor

        - `service: optional string or null`

          Name of the automated process that performed the action, when known.

      - `AgentActor object`

        An agent acting under its own identity rather than a user's.

        - `type: optional "agent_actor"`

          default: agent_actor

        - `agent_id: string`

          The agent's ID, such as "cagt_01HX...".

      - `AdminAPIKeyActor object`

        - `type: optional "admin_api_key_actor"`

          default: admin_api_key_actor

        - `admin_api_key_id: string`

        - `ip_address: string`

        - `user_agent: string`

      - `ServiceAccountActor object`

        - `type: optional "service_account_actor"`

          default: service_account_actor

        - `ip_address: string`

        - `service_account_id: string`

        - `user_agent: string`

      - `ScimDirectorySyncActor object`

        - `type: optional "scim_directory_sync_actor"`

          default: scim_directory_sync_actor

        - `directory_id: string`

        - `workos_event_id: string`

        - `idp_connection_type: optional string or null`

      - `FederatedIdentityActor object`

        A federated external workload authenticated via a verified OIDC token.

        Carries the verified issuer, subject, and audience claims from the
        presented JWT.

        - `type: optional "federated_identity_actor"`

          default: federated_identity_actor

        - `issuer: string`

        - `subject: string`

        - `audience: optional array of string`

        - `ip_address: optional string or null`

        - `user_agent: optional string or null`

      - `FederatedActor object`

        An external identity asserted by a trusted provider — a cloud-provider
        gateway or a customer-registered federation issuer — acting without an
        Anthropic-provisioned account or service account.

        - `type: optional "federated_actor"`

          default: federated_actor

        - `provider: Aws or Azure or Gcp or Oidc`

          - `Aws object`

            Asserting party: the AWS account the organization is bound to.

            - `type: optional "aws"`

              default: aws

            - `account_id: string`

            - `signed_principal: string`

              The AWS-signed ARN of the IAM principal that requested the token.

          - `Azure object`

            Asserting party: the Azure subscription the organization is bound to.

            - `type: optional "azure"`

              default: azure

            - `subscription_id: string`

          - `Gcp object`

            Asserting party: the GCP project the organization is bound to.

            - `type: optional "gcp"`

              default: gcp

            - `project_number: string`

          - `Oidc object`

            Asserting party: a customer-registered OIDC federation issuer.

            - `type: optional "oidc"`

              default: oidc

            - `issuer: optional string or null`

              The federation issuer's URL. Null when the presented credential failed verification.

        - `ip_address: optional string or null`

        - `subject: optional string or null`

          The provider's verified identifier for the caller; its form depends on the provider.

        - `user_agent: optional string or null`

      - `AttestedDeviceActor object`

        An attested mobile device authenticated via Apple App Attest.

        - `type: optional "attested_device_actor"`

          default: attested_device_actor

        - `external_client_id: string`

        - `kid_hash: string`

        - `ip_address: optional string or null`

        - `user_agent: optional string or null`

    - `current_version: number`

      The profile's initial version number.

    - `profile_id: string`

      Tagged ID (cmsp_...) of the created profile.

    - `id: optional string`

      Unique identifier for the activity e.g. 'activity_abcd1234'

    - `attestations: optional array of object`

      Legal attestations given with this change, such as "safe_for_phi"; empty when the request carried none.

      - `type: string`

        Attestation type, such as "safe_for_phi" (acceptance of the HIPAA notice shown for the change).

      - `content_hash: string`

        Digest of the legal text that was accepted, identifying its version, as the actor's client reported it (not verified against a known document).

    - `created_at: optional string`

      When this activity occurred.

      format: date-time

    - `organization_id: optional string or null`

      Organization ID this activity is associated with

    - `organization_uuid: optional string or null`

      Organization UUID where the activity occurred. Null when the activity is not tied to an organization (for example, login and logout events or calls to the Compliance API).

  - `OrgClaudeCodeManagedSettingsProfileDeleted object`

    A Claude Code managed-settings profile was deleted.

    - `type: optional "org_claude_code_managed_settings_profile_deleted"`

      default: org_claude_code_managed_settings_profile_deleted

    - `actor: APIActor or UserActor or UnauthenticatedUserActor or 9 more`

      - `APIActor object`

        - `type: optional "api_actor"`

          default: api_actor

        - `api_key_id: string`

        - `ip_address: string`

        - `user_agent: string`

      - `UserActor object`

        - `type: optional "user_actor"`

          default: user_actor

        - `email_address: string`

          format: email

        - `ip_address: string`

        - `user_agent: string`

        - `user_id: string`

      - `UnauthenticatedUserActor object`

        - `type: optional "unauthenticated_user_actor"`

          default: unauthenticated_user_actor

        - `ip_address: string`

        - `user_agent: string`

        - `unauthenticated_email_address: optional string or null`

          format: email

      - `AnthropicActor object`

        - `type: optional "anthropic_actor"`

          default: anthropic_actor

        - `email_address: optional string or null`

          format: email

      - `SystemActor object`

        Automated background processing performed by Anthropic systems, acting
        without a user or customer credential.

        - `type: optional "system_actor"`

          default: system_actor

        - `service: optional string or null`

          Name of the automated process that performed the action, when known.

      - `AgentActor object`

        An agent acting under its own identity rather than a user's.

        - `type: optional "agent_actor"`

          default: agent_actor

        - `agent_id: string`

          The agent's ID, such as "cagt_01HX...".

      - `AdminAPIKeyActor object`

        - `type: optional "admin_api_key_actor"`

          default: admin_api_key_actor

        - `admin_api_key_id: string`

        - `ip_address: string`

        - `user_agent: string`

      - `ServiceAccountActor object`

        - `type: optional "service_account_actor"`

          default: service_account_actor

        - `ip_address: string`

        - `service_account_id: string`

        - `user_agent: string`

      - `ScimDirectorySyncActor object`

        - `type: optional "scim_directory_sync_actor"`

          default: scim_directory_sync_actor

        - `directory_id: string`

        - `workos_event_id: string`

        - `idp_connection_type: optional string or null`

      - `FederatedIdentityActor object`

        A federated external workload authenticated via a verified OIDC token.

        Carries the verified issuer, subject, and audience claims from the
        presented JWT.

        - `type: optional "federated_identity_actor"`

          default: federated_identity_actor

        - `issuer: string`

        - `subject: string`

        - `audience: optional array of string`

        - `ip_address: optional string or null`

        - `user_agent: optional string or null`

      - `FederatedActor object`

        An external identity asserted by a trusted provider — a cloud-provider
        gateway or a customer-registered federation issuer — acting without an
        Anthropic-provisioned account or service account.

        - `type: optional "federated_actor"`

          default: federated_actor

        - `provider: Aws or Azure or Gcp or Oidc`

          - `Aws object`

            Asserting party: the AWS account the organization is bound to.

            - `type: optional "aws"`

              default: aws

            - `account_id: string`

            - `signed_principal: string`

              The AWS-signed ARN of the IAM principal that requested the token.

          - `Azure object`

            Asserting party: the Azure subscription the organization is bound to.

            - `type: optional "azure"`

              default: azure

            - `subscription_id: string`

          - `Gcp object`

            Asserting party: the GCP project the organization is bound to.

            - `type: optional "gcp"`

              default: gcp

            - `project_number: string`

          - `Oidc object`

            Asserting party: a customer-registered OIDC federation issuer.

            - `type: optional "oidc"`

              default: oidc

            - `issuer: optional string or null`

              The federation issuer's URL. Null when the presented credential failed verification.

        - `ip_address: optional string or null`

        - `subject: optional string or null`

          The provider's verified identifier for the caller; its form depends on the provider.

        - `user_agent: optional string or null`

      - `AttestedDeviceActor object`

        An attested mobile device authenticated via Apple App Attest.

        - `type: optional "attested_device_actor"`

          default: attested_device_actor

        - `external_client_id: string`

        - `kid_hash: string`

        - `ip_address: optional string or null`

        - `user_agent: optional string or null`

    - `current_version: number`

      The version number the deletion recorded.

    - `previous_version: number`

      The profile's last live version number before the deletion.

    - `profile_id: string`

      Tagged ID (cmsp_...) of the deleted profile.

    - `id: optional string`

      Unique identifier for the activity e.g. 'activity_abcd1234'

    - `created_at: optional string`

      When this activity occurred.

      format: date-time

    - `organization_id: optional string or null`

      Organization ID this activity is associated with

    - `organization_uuid: optional string or null`

      Organization UUID where the activity occurred. Null when the activity is not tied to an organization (for example, login and logout events or calls to the Compliance API).

  - `OrgClaudeCodeManagedSettingsProfileUpdated object`

    A Claude Code managed-settings profile was updated (renamed, or its settings document replaced). Profile contents are referenced by identifier and version; the settings document itself is not part of the activity record.

    - `type: optional "org_claude_code_managed_settings_profile_updated"`

      default: org_claude_code_managed_settings_profile_updated

    - `actor: APIActor or UserActor or UnauthenticatedUserActor or 9 more`

      - `APIActor object`

        - `type: optional "api_actor"`

          default: api_actor

        - `api_key_id: string`

        - `ip_address: string`

        - `user_agent: string`

      - `UserActor object`

        - `type: optional "user_actor"`

          default: user_actor

        - `email_address: string`

          format: email

        - `ip_address: string`

        - `user_agent: string`

        - `user_id: string`

      - `UnauthenticatedUserActor object`

        - `type: optional "unauthenticated_user_actor"`

          default: unauthenticated_user_actor

        - `ip_address: string`

        - `user_agent: string`

        - `unauthenticated_email_address: optional string or null`

          format: email

      - `AnthropicActor object`

        - `type: optional "anthropic_actor"`

          default: anthropic_actor

        - `email_address: optional string or null`

          format: email

      - `SystemActor object`

        Automated background processing performed by Anthropic systems, acting
        without a user or customer credential.

        - `type: optional "system_actor"`

          default: system_actor

        - `service: optional string or null`

          Name of the automated process that performed the action, when known.

      - `AgentActor object`

        An agent acting under its own identity rather than a user's.

        - `type: optional "agent_actor"`

          default: agent_actor

        - `agent_id: string`

          The agent's ID, such as "cagt_01HX...".

      - `AdminAPIKeyActor object`

        - `type: optional "admin_api_key_actor"`

          default: admin_api_key_actor

        - `admin_api_key_id: string`

        - `ip_address: string`

        - `user_agent: string`

      - `ServiceAccountActor object`

        - `type: optional "service_account_actor"`

          default: service_account_actor

        - `ip_address: string`

        - `service_account_id: string`

        - `user_agent: string`

      - `ScimDirectorySyncActor object`

        - `type: optional "scim_directory_sync_actor"`

          default: scim_directory_sync_actor

        - `directory_id: string`

        - `workos_event_id: string`

        - `idp_connection_type: optional string or null`

      - `FederatedIdentityActor object`

        A federated external workload authenticated via a verified OIDC token.

        Carries the verified issuer, subject, and audience claims from the
        presented JWT.

        - `type: optional "federated_identity_actor"`

          default: federated_identity_actor

        - `issuer: string`

        - `subject: string`

        - `audience: optional array of string`

        - `ip_address: optional string or null`

        - `user_agent: optional string or null`

      - `FederatedActor object`

        An external identity asserted by a trusted provider — a cloud-provider
        gateway or a customer-registered federation issuer — acting without an
        Anthropic-provisioned account or service account.

        - `type: optional "federated_actor"`

          default: federated_actor

        - `provider: Aws or Azure or Gcp or Oidc`

          - `Aws object`

            Asserting party: the AWS account the organization is bound to.

            - `type: optional "aws"`

              default: aws

            - `account_id: string`

            - `signed_principal: string`

              The AWS-signed ARN of the IAM principal that requested the token.

          - `Azure object`

            Asserting party: the Azure subscription the organization is bound to.

            - `type: optional "azure"`

              default: azure

            - `subscription_id: string`

          - `Gcp object`

            Asserting party: the GCP project the organization is bound to.

            - `type: optional "gcp"`

              default: gcp

            - `project_number: string`

          - `Oidc object`

            Asserting party: a customer-registered OIDC federation issuer.

            - `type: optional "oidc"`

              default: oidc

            - `issuer: optional string or null`

              The federation issuer's URL. Null when the presented credential failed verification.

        - `ip_address: optional string or null`

        - `subject: optional string or null`

          The provider's verified identifier for the caller; its form depends on the provider.

        - `user_agent: optional string or null`

      - `AttestedDeviceActor object`

        An attested mobile device authenticated via Apple App Attest.

        - `type: optional "attested_device_actor"`

          default: attested_device_actor

        - `external_client_id: string`

        - `kid_hash: string`

        - `ip_address: optional string or null`

        - `user_agent: optional string or null`

    - `current_version: number`

      The profile's version number immediately after this change.

    - `previous_version: number`

      The profile's version number immediately before this change.

    - `profile_id: string`

      Tagged ID (cmsp_...) of the updated profile.

    - `id: optional string`

      Unique identifier for the activity e.g. 'activity_abcd1234'

    - `attestations: optional array of object`

      Legal attestations given with this change, such as "safe_for_phi"; empty when the request carried none.

      - `type: string`

        Attestation type, such as "safe_for_phi" (acceptance of the HIPAA notice shown for the change).

      - `content_hash: string`

        Digest of the legal text that was accepted, identifying its version, as the actor's client reported it (not verified against a known document).

    - `created_at: optional string`

      When this activity occurred.

      format: date-time

    - `organization_id: optional string or null`

      Organization ID this activity is associated with

    - `organization_uuid: optional string or null`

      Organization UUID where the activity occurred. Null when the activity is not tied to an organization (for example, login and logout events or calls to the Compliance API).

    - `updated_fields: optional array of string`

      Which fields the update carried: "name", "settings", or both. A field written with its existing value is still listed; this records what the request wrote, not a value diff.

  - `OrgClaudeCodeZeroDataRetentionDisabled object`

    A primary owner disabled zero data retention for Claude Code, so Claude Code content is retained according to the organization's data retention settings.

    - `type: optional "org_claude_code_zero_data_retention_disabled"`

      default: org_claude_code_zero_data_retention_disabled

    - `actor: APIActor or UserActor or UnauthenticatedUserActor or 9 more`

      - `APIActor object`

        - `type: optional "api_actor"`

          default: api_actor

        - `api_key_id: string`

        - `ip_address: string`

        - `user_agent: string`

      - `UserActor object`

        - `type: optional "user_actor"`

          default: user_actor

        - `email_address: string`

          format: email

        - `ip_address: string`

        - `user_agent: string`

        - `user_id: string`

      - `UnauthenticatedUserActor object`

        - `type: optional "unauthenticated_user_actor"`

          default: unauthenticated_user_actor

        - `ip_address: string`

        - `user_agent: string`

        - `unauthenticated_email_address: optional string or null`

          format: email

      - `AnthropicActor object`

        - `type: optional "anthropic_actor"`

          default: anthropic_actor

        - `email_address: optional string or null`

          format: email

      - `SystemActor object`

        Automated background processing performed by Anthropic systems, acting
        without a user or customer credential.

        - `type: optional "system_actor"`

          default: system_actor

        - `service: optional string or null`

          Name of the automated process that performed the action, when known.

      - `AgentActor object`

        An agent acting under its own identity rather than a user's.

        - `type: optional "agent_actor"`

          default: agent_actor

        - `agent_id: string`

          The agent's ID, such as "cagt_01HX...".

      - `AdminAPIKeyActor object`

        - `type: optional "admin_api_key_actor"`

          default: admin_api_key_actor

        - `admin_api_key_id: string`

        - `ip_address: string`

        - `user_agent: string`

      - `ServiceAccountActor object`

        - `type: optional "service_account_actor"`

          default: service_account_actor

        - `ip_address: string`

        - `service_account_id: string`

        - `user_agent: string`

      - `ScimDirectorySyncActor object`

        - `type: optional "scim_directory_sync_actor"`

          default: scim_directory_sync_actor

        - `directory_id: string`

        - `workos_event_id: string`

        - `idp_connection_type: optional string or null`

      - `FederatedIdentityActor object`

        A federated external workload authenticated via a verified OIDC token.

        Carries the verified issuer, subject, and audience claims from the
        presented JWT.

        - `type: optional "federated_identity_actor"`

          default: federated_identity_actor

        - `issuer: string`

        - `subject: string`

        - `audience: optional array of string`

        - `ip_address: optional string or null`

        - `user_agent: optional string or null`

      - `FederatedActor object`

        An external identity asserted by a trusted provider — a cloud-provider
        gateway or a customer-registered federation issuer — acting without an
        Anthropic-provisioned account or service account.

        - `type: optional "federated_actor"`

          default: federated_actor

        - `provider: Aws or Azure or Gcp or Oidc`

          - `Aws object`

            Asserting party: the AWS account the organization is bound to.

            - `type: optional "aws"`

              default: aws

            - `account_id: string`

            - `signed_principal: string`

              The AWS-signed ARN of the IAM principal that requested the token.

          - `Azure object`

            Asserting party: the Azure subscription the organization is bound to.

            - `type: optional "azure"`

              default: azure

            - `subscription_id: string`

          - `Gcp object`

            Asserting party: the GCP project the organization is bound to.

            - `type: optional "gcp"`

              default: gcp

            - `project_number: string`

          - `Oidc object`

            Asserting party: a customer-registered OIDC federation issuer.

            - `type: optional "oidc"`

              default: oidc

            - `issuer: optional string or null`

              The federation issuer's URL. Null when the presented credential failed verification.

        - `ip_address: optional string or null`

        - `subject: optional string or null`

          The provider's verified identifier for the caller; its form depends on the provider.

        - `user_agent: optional string or null`

      - `AttestedDeviceActor object`

        An attested mobile device authenticated via Apple App Attest.

        - `type: optional "attested_device_actor"`

          default: attested_device_actor

        - `external_client_id: string`

        - `kid_hash: string`

        - `ip_address: optional string or null`

        - `user_agent: optional string or null`

    - `id: optional string`

      Unique identifier for the activity e.g. 'activity_abcd1234'

    - `created_at: optional string`

      When this activity occurred.

      format: date-time

    - `organization_id: optional string or null`

      Organization ID this activity is associated with

    - `organization_uuid: optional string or null`

      Organization UUID where the activity occurred. Null when the activity is not tied to an organization (for example, login and logout events or calls to the Compliance API).

  - `OrgComplianceAPISettingsUpdated object`

    Organization compliance API settings were updated.

    - `type: optional "org_compliance_api_settings_updated"`

      default: org_compliance_api_settings_updated

    - `actor: APIActor or UserActor or UnauthenticatedUserActor or 9 more`

      - `APIActor object`

        - `type: optional "api_actor"`

          default: api_actor

        - `api_key_id: string`

        - `ip_address: string`

        - `user_agent: string`

      - `UserActor object`

        - `type: optional "user_actor"`

          default: user_actor

        - `email_address: string`

          format: email

        - `ip_address: string`

        - `user_agent: string`

        - `user_id: string`

      - `UnauthenticatedUserActor object`

        - `type: optional "unauthenticated_user_actor"`

          default: unauthenticated_user_actor

        - `ip_address: string`

        - `user_agent: string`

        - `unauthenticated_email_address: optional string or null`

          format: email

      - `AnthropicActor object`

        - `type: optional "anthropic_actor"`

          default: anthropic_actor

        - `email_address: optional string or null`

          format: email

      - `SystemActor object`

        Automated background processing performed by Anthropic systems, acting
        without a user or customer credential.

        - `type: optional "system_actor"`

          default: system_actor

        - `service: optional string or null`

          Name of the automated process that performed the action, when known.

      - `AgentActor object`

        An agent acting under its own identity rather than a user's.

        - `type: optional "agent_actor"`

          default: agent_actor

        - `agent_id: string`

          The agent's ID, such as "cagt_01HX...".

      - `AdminAPIKeyActor object`

        - `type: optional "admin_api_key_actor"`

          default: admin_api_key_actor

        - `admin_api_key_id: string`

        - `ip_address: string`

        - `user_agent: string`

      - `ServiceAccountActor object`

        - `type: optional "service_account_actor"`

          default: service_account_actor

        - `ip_address: string`

        - `service_account_id: string`

        - `user_agent: string`

      - `ScimDirectorySyncActor object`

        - `type: optional "scim_directory_sync_actor"`

          default: scim_directory_sync_actor

        - `directory_id: string`

        - `workos_event_id: string`

        - `idp_connection_type: optional string or null`

      - `FederatedIdentityActor object`

        A federated external workload authenticated via a verified OIDC token.

        Carries the verified issuer, subject, and audience claims from the
        presented JWT.

        - `type: optional "federated_identity_actor"`

          default: federated_identity_actor

        - `issuer: string`

        - `subject: string`

        - `audience: optional array of string`

        - `ip_address: optional string or null`

        - `user_agent: optional string or null`

      - `FederatedActor object`

        An external identity asserted by a trusted provider — a cloud-provider
        gateway or a customer-registered federation issuer — acting without an
        Anthropic-provisioned account or service account.

        - `type: optional "federated_actor"`

          default: federated_actor

        - `provider: Aws or Azure or Gcp or Oidc`

          - `Aws object`

            Asserting party: the AWS account the organization is bound to.

            - `type: optional "aws"`

              default: aws

            - `account_id: string`

            - `signed_principal: string`

              The AWS-signed ARN of the IAM principal that requested the token.

          - `Azure object`

            Asserting party: the Azure subscription the organization is bound to.

            - `type: optional "azure"`

              default: azure

            - `subscription_id: string`

          - `Gcp object`

            Asserting party: the GCP project the organization is bound to.

            - `type: optional "gcp"`

              default: gcp

            - `project_number: string`

          - `Oidc object`

            Asserting party: a customer-registered OIDC federation issuer.

            - `type: optional "oidc"`

              default: oidc

            - `issuer: optional string or null`

              The federation issuer's URL. Null when the presented credential failed verification.

        - `ip_address: optional string or null`

        - `subject: optional string or null`

          The provider's verified identifier for the caller; its form depends on the provider.

        - `user_agent: optional string or null`

      - `AttestedDeviceActor object`

        An attested mobile device authenticated via Apple App Attest.

        - `type: optional "attested_device_actor"`

          default: attested_device_actor

        - `external_client_id: string`

        - `kid_hash: string`

        - `ip_address: optional string or null`

        - `user_agent: optional string or null`

    - `id: optional string`

      Unique identifier for the activity e.g. 'activity_abcd1234'

    - `compliance_api_enabled: optional boolean or null`

      Whether the compliance API is enabled for the organization after this change.

    - `compliance_api_logging_enabled: optional boolean or null`

      Whether compliance activity logging is enabled for the organization after this change.

    - `created_at: optional string`

      When this activity occurred.

      format: date-time

    - `organization_id: optional string or null`

      Organization ID this activity is associated with

    - `organization_uuid: optional string or null`

      Organization UUID where the activity occurred. Null when the activity is not tied to an organization (for example, login and logout events or calls to the Compliance API).

  - `OrgConnectorDomainGuardUpdated object`

    Enterprise admin changed whether connectors are restricted to verified domains.

    - `type: optional "org_connector_domain_guard_updated"`

      default: org_connector_domain_guard_updated

    - `actor: APIActor or UserActor or UnauthenticatedUserActor or 9 more`

      - `APIActor object`

        - `type: optional "api_actor"`

          default: api_actor

        - `api_key_id: string`

        - `ip_address: string`

        - `user_agent: string`

      - `UserActor object`

        - `type: optional "user_actor"`

          default: user_actor

        - `email_address: string`

          format: email

        - `ip_address: string`

        - `user_agent: string`

        - `user_id: string`

      - `UnauthenticatedUserActor object`

        - `type: optional "unauthenticated_user_actor"`

          default: unauthenticated_user_actor

        - `ip_address: string`

        - `user_agent: string`

        - `unauthenticated_email_address: optional string or null`

          format: email

      - `AnthropicActor object`

        - `type: optional "anthropic_actor"`

          default: anthropic_actor

        - `email_address: optional string or null`

          format: email

      - `SystemActor object`

        Automated background processing performed by Anthropic systems, acting
        without a user or customer credential.

        - `type: optional "system_actor"`

          default: system_actor

        - `service: optional string or null`

          Name of the automated process that performed the action, when known.

      - `AgentActor object`

        An agent acting under its own identity rather than a user's.

        - `type: optional "agent_actor"`

          default: agent_actor

        - `agent_id: string`

          The agent's ID, such as "cagt_01HX...".

      - `AdminAPIKeyActor object`

        - `type: optional "admin_api_key_actor"`

          default: admin_api_key_actor

        - `admin_api_key_id: string`

        - `ip_address: string`

        - `user_agent: string`

      - `ServiceAccountActor object`

        - `type: optional "service_account_actor"`

          default: service_account_actor

        - `ip_address: string`

        - `service_account_id: string`

        - `user_agent: string`

      - `ScimDirectorySyncActor object`

        - `type: optional "scim_directory_sync_actor"`

          default: scim_directory_sync_actor

        - `directory_id: string`

        - `workos_event_id: string`

        - `idp_connection_type: optional string or null`

      - `FederatedIdentityActor object`

        A federated external workload authenticated via a verified OIDC token.

        Carries the verified issuer, subject, and audience claims from the
        presented JWT.

        - `type: optional "federated_identity_actor"`

          default: federated_identity_actor

        - `issuer: string`

        - `subject: string`

        - `audience: optional array of string`

        - `ip_address: optional string or null`

        - `user_agent: optional string or null`

      - `FederatedActor object`

        An external identity asserted by a trusted provider — a cloud-provider
        gateway or a customer-registered federation issuer — acting without an
        Anthropic-provisioned account or service account.

        - `type: optional "federated_actor"`

          default: federated_actor

        - `provider: Aws or Azure or Gcp or Oidc`

          - `Aws object`

            Asserting party: the AWS account the organization is bound to.

            - `type: optional "aws"`

              default: aws

            - `account_id: string`

            - `signed_principal: string`

              The AWS-signed ARN of the IAM principal that requested the token.

          - `Azure object`

            Asserting party: the Azure subscription the organization is bound to.

            - `type: optional "azure"`

              default: azure

            - `subscription_id: string`

          - `Gcp object`

            Asserting party: the GCP project the organization is bound to.

            - `type: optional "gcp"`

              default: gcp

            - `project_number: string`

          - `Oidc object`

            Asserting party: a customer-registered OIDC federation issuer.

            - `type: optional "oidc"`

              default: oidc

            - `issuer: optional string or null`

              The federation issuer's URL. Null when the presented credential failed verification.

        - `ip_address: optional string or null`

        - `subject: optional string or null`

          The provider's verified identifier for the caller; its form depends on the provider.

        - `user_agent: optional string or null`

      - `AttestedDeviceActor object`

        An attested mobile device authenticated via Apple App Attest.

        - `type: optional "attested_device_actor"`

          default: attested_device_actor

        - `external_client_id: string`

        - `kid_hash: string`

        - `ip_address: optional string or null`

        - `user_agent: optional string or null`

    - `enforced: boolean`

    - `id: optional string`

      Unique identifier for the activity e.g. 'activity_abcd1234'

    - `created_at: optional string`

      When this activity occurred.

      format: date-time

    - `organization_id: optional string or null`

      Organization ID this activity is associated with

    - `organization_uuid: optional string or null`

      Organization UUID where the activity occurred. Null when the activity is not tied to an organization (for example, login and logout events or calls to the Compliance API).

  - `OrgCoworkActWithoutAskingModeDisabled object`

    The "Act without asking" mode in Cowork was disabled for the organization, so members can no longer let Claude act without asking for approval.

    - `type: optional "org_cowork_act_without_asking_mode_disabled"`

      default: org_cowork_act_without_asking_mode_disabled

    - `actor: APIActor or UserActor or UnauthenticatedUserActor or 9 more`

      - `APIActor object`

        - `type: optional "api_actor"`

          default: api_actor

        - `api_key_id: string`

        - `ip_address: string`

        - `user_agent: string`

      - `UserActor object`

        - `type: optional "user_actor"`

          default: user_actor

        - `email_address: string`

          format: email

        - `ip_address: string`

        - `user_agent: string`

        - `user_id: string`

      - `UnauthenticatedUserActor object`

        - `type: optional "unauthenticated_user_actor"`

          default: unauthenticated_user_actor

        - `ip_address: string`

        - `user_agent: string`

        - `unauthenticated_email_address: optional string or null`

          format: email

      - `AnthropicActor object`

        - `type: optional "anthropic_actor"`

          default: anthropic_actor

        - `email_address: optional string or null`

          format: email

      - `SystemActor object`

        Automated background processing performed by Anthropic systems, acting
        without a user or customer credential.

        - `type: optional "system_actor"`

          default: system_actor

        - `service: optional string or null`

          Name of the automated process that performed the action, when known.

      - `AgentActor object`

        An agent acting under its own identity rather than a user's.

        - `type: optional "agent_actor"`

          default: agent_actor

        - `agent_id: string`

          The agent's ID, such as "cagt_01HX...".

      - `AdminAPIKeyActor object`

        - `type: optional "admin_api_key_actor"`

          default: admin_api_key_actor

        - `admin_api_key_id: string`

        - `ip_address: string`

        - `user_agent: string`

      - `ServiceAccountActor object`

        - `type: optional "service_account_actor"`

          default: service_account_actor

        - `ip_address: string`

        - `service_account_id: string`

        - `user_agent: string`

      - `ScimDirectorySyncActor object`

        - `type: optional "scim_directory_sync_actor"`

          default: scim_directory_sync_actor

        - `directory_id: string`

        - `workos_event_id: string`

        - `idp_connection_type: optional string or null`

      - `FederatedIdentityActor object`

        A federated external workload authenticated via a verified OIDC token.

        Carries the verified issuer, subject, and audience claims from the
        presented JWT.

        - `type: optional "federated_identity_actor"`

          default: federated_identity_actor

        - `issuer: string`

        - `subject: string`

        - `audience: optional array of string`

        - `ip_address: optional string or null`

        - `user_agent: optional string or null`

      - `FederatedActor object`

        An external identity asserted by a trusted provider — a cloud-provider
        gateway or a customer-registered federation issuer — acting without an
        Anthropic-provisioned account or service account.

        - `type: optional "federated_actor"`

          default: federated_actor

        - `provider: Aws or Azure or Gcp or Oidc`

          - `Aws object`

            Asserting party: the AWS account the organization is bound to.

            - `type: optional "aws"`

              default: aws

            - `account_id: string`

            - `signed_principal: string`

              The AWS-signed ARN of the IAM principal that requested the token.

          - `Azure object`

            Asserting party: the Azure subscription the organization is bound to.

            - `type: optional "azure"`

              default: azure

            - `subscription_id: string`

          - `Gcp object`

            Asserting party: the GCP project the organization is bound to.

            - `type: optional "gcp"`

              default: gcp

            - `project_number: string`

          - `Oidc object`

            Asserting party: a customer-registered OIDC federation issuer.

            - `type: optional "oidc"`

              default: oidc

            - `issuer: optional string or null`

              The federation issuer's URL. Null when the presented credential failed verification.

        - `ip_address: optional string or null`

        - `subject: optional string or null`

          The provider's verified identifier for the caller; its form depends on the provider.

        - `user_agent: optional string or null`

      - `AttestedDeviceActor object`

        An attested mobile device authenticated via Apple App Attest.

        - `type: optional "attested_device_actor"`

          default: attested_device_actor

        - `external_client_id: string`

        - `kid_hash: string`

        - `ip_address: optional string or null`

        - `user_agent: optional string or null`

    - `id: optional string`

      Unique identifier for the activity e.g. 'activity_abcd1234'

    - `created_at: optional string`

      When this activity occurred.

      format: date-time

    - `organization_id: optional string or null`

      Organization ID this activity is associated with

    - `organization_uuid: optional string or null`

      Organization UUID where the activity occurred. Null when the activity is not tied to an organization (for example, login and logout events or calls to the Compliance API).

  - `OrgCoworkActWithoutAskingModeEnabled object`

    The "Act without asking" mode in Cowork was enabled for the organization, allowing members to let Claude act without asking for approval.

    - `type: optional "org_cowork_act_without_asking_mode_enabled"`

      default: org_cowork_act_without_asking_mode_enabled

    - `actor: APIActor or UserActor or UnauthenticatedUserActor or 9 more`

      - `APIActor object`

        - `type: optional "api_actor"`

          default: api_actor

        - `api_key_id: string`

        - `ip_address: string`

        - `user_agent: string`

      - `UserActor object`

        - `type: optional "user_actor"`

          default: user_actor

        - `email_address: string`

          format: email

        - `ip_address: string`

        - `user_agent: string`

        - `user_id: string`

      - `UnauthenticatedUserActor object`

        - `type: optional "unauthenticated_user_actor"`

          default: unauthenticated_user_actor

        - `ip_address: string`

        - `user_agent: string`

        - `unauthenticated_email_address: optional string or null`

          format: email

      - `AnthropicActor object`

        - `type: optional "anthropic_actor"`

          default: anthropic_actor

        - `email_address: optional string or null`

          format: email

      - `SystemActor object`

        Automated background processing performed by Anthropic systems, acting
        without a user or customer credential.

        - `type: optional "system_actor"`

          default: system_actor

        - `service: optional string or null`

          Name of the automated process that performed the action, when known.

      - `AgentActor object`

        An agent acting under its own identity rather than a user's.

        - `type: optional "agent_actor"`

          default: agent_actor

        - `agent_id: string`

          The agent's ID, such as "cagt_01HX...".

      - `AdminAPIKeyActor object`

        - `type: optional "admin_api_key_actor"`

          default: admin_api_key_actor

        - `admin_api_key_id: string`

        - `ip_address: string`

        - `user_agent: string`

      - `ServiceAccountActor object`

        - `type: optional "service_account_actor"`

          default: service_account_actor

        - `ip_address: string`

        - `service_account_id: string`

        - `user_agent: string`

      - `ScimDirectorySyncActor object`

        - `type: optional "scim_directory_sync_actor"`

          default: scim_directory_sync_actor

        - `directory_id: string`

        - `workos_event_id: string`

        - `idp_connection_type: optional string or null`

      - `FederatedIdentityActor object`

        A federated external workload authenticated via a verified OIDC token.

        Carries the verified issuer, subject, and audience claims from the
        presented JWT.

        - `type: optional "federated_identity_actor"`

          default: federated_identity_actor

        - `issuer: string`

        - `subject: string`

        - `audience: optional array of string`

        - `ip_address: optional string or null`

        - `user_agent: optional string or null`

      - `FederatedActor object`

        An external identity asserted by a trusted provider — a cloud-provider
        gateway or a customer-registered federation issuer — acting without an
        Anthropic-provisioned account or service account.

        - `type: optional "federated_actor"`

          default: federated_actor

        - `provider: Aws or Azure or Gcp or Oidc`

          - `Aws object`

            Asserting party: the AWS account the organization is bound to.

            - `type: optional "aws"`

              default: aws

            - `account_id: string`

            - `signed_principal: string`

              The AWS-signed ARN of the IAM principal that requested the token.

          - `Azure object`

            Asserting party: the Azure subscription the organization is bound to.

            - `type: optional "azure"`

              default: azure

            - `subscription_id: string`

          - `Gcp object`

            Asserting party: the GCP project the organization is bound to.

            - `type: optional "gcp"`

              default: gcp

            - `project_number: string`

          - `Oidc object`

            Asserting party: a customer-registered OIDC federation issuer.

            - `type: optional "oidc"`

              default: oidc

            - `issuer: optional string or null`

              The federation issuer's URL. Null when the presented credential failed verification.

        - `ip_address: optional string or null`

        - `subject: optional string or null`

          The provider's verified identifier for the caller; its form depends on the provider.

        - `user_agent: optional string or null`

      - `AttestedDeviceActor object`

        An attested mobile device authenticated via Apple App Attest.

        - `type: optional "attested_device_actor"`

          default: attested_device_actor

        - `external_client_id: string`

        - `kid_hash: string`

        - `ip_address: optional string or null`

        - `user_agent: optional string or null`

    - `id: optional string`

      Unique identifier for the activity e.g. 'activity_abcd1234'

    - `created_at: optional string`

      When this activity occurred.

      format: date-time

    - `organization_id: optional string or null`

      Organization ID this activity is associated with

    - `organization_uuid: optional string or null`

      Organization UUID where the activity occurred. Null when the activity is not tied to an organization (for example, login and logout events or calls to the Compliance API).

  - `OrgCoworkAgentDisabled object`

    Organization Cowork Agent was disabled.

    - `type: optional "org_cowork_agent_disabled"`

      default: org_cowork_agent_disabled

    - `actor: APIActor or UserActor or UnauthenticatedUserActor or 9 more`

      - `APIActor object`

        - `type: optional "api_actor"`

          default: api_actor

        - `api_key_id: string`

        - `ip_address: string`

        - `user_agent: string`

      - `UserActor object`

        - `type: optional "user_actor"`

          default: user_actor

        - `email_address: string`

          format: email

        - `ip_address: string`

        - `user_agent: string`

        - `user_id: string`

      - `UnauthenticatedUserActor object`

        - `type: optional "unauthenticated_user_actor"`

          default: unauthenticated_user_actor

        - `ip_address: string`

        - `user_agent: string`

        - `unauthenticated_email_address: optional string or null`

          format: email

      - `AnthropicActor object`

        - `type: optional "anthropic_actor"`

          default: anthropic_actor

        - `email_address: optional string or null`

          format: email

      - `SystemActor object`

        Automated background processing performed by Anthropic systems, acting
        without a user or customer credential.

        - `type: optional "system_actor"`

          default: system_actor

        - `service: optional string or null`

          Name of the automated process that performed the action, when known.

      - `AgentActor object`

        An agent acting under its own identity rather than a user's.

        - `type: optional "agent_actor"`

          default: agent_actor

        - `agent_id: string`

          The agent's ID, such as "cagt_01HX...".

      - `AdminAPIKeyActor object`

        - `type: optional "admin_api_key_actor"`

          default: admin_api_key_actor

        - `admin_api_key_id: string`

        - `ip_address: string`

        - `user_agent: string`

      - `ServiceAccountActor object`

        - `type: optional "service_account_actor"`

          default: service_account_actor

        - `ip_address: string`

        - `service_account_id: string`

        - `user_agent: string`

      - `ScimDirectorySyncActor object`

        - `type: optional "scim_directory_sync_actor"`

          default: scim_directory_sync_actor

        - `directory_id: string`

        - `workos_event_id: string`

        - `idp_connection_type: optional string or null`

      - `FederatedIdentityActor object`

        A federated external workload authenticated via a verified OIDC token.

        Carries the verified issuer, subject, and audience claims from the
        presented JWT.

        - `type: optional "federated_identity_actor"`

          default: federated_identity_actor

        - `issuer: string`

        - `subject: string`

        - `audience: optional array of string`

        - `ip_address: optional string or null`

        - `user_agent: optional string or null`

      - `FederatedActor object`

        An external identity asserted by a trusted provider — a cloud-provider
        gateway or a customer-registered federation issuer — acting without an
        Anthropic-provisioned account or service account.

        - `type: optional "federated_actor"`

          default: federated_actor

        - `provider: Aws or Azure or Gcp or Oidc`

          - `Aws object`

            Asserting party: the AWS account the organization is bound to.

            - `type: optional "aws"`

              default: aws

            - `account_id: string`

            - `signed_principal: string`

              The AWS-signed ARN of the IAM principal that requested the token.

          - `Azure object`

            Asserting party: the Azure subscription the organization is bound to.

            - `type: optional "azure"`

              default: azure

            - `subscription_id: string`

          - `Gcp object`

            Asserting party: the GCP project the organization is bound to.

            - `type: optional "gcp"`

              default: gcp

            - `project_number: string`

          - `Oidc object`

            Asserting party: a customer-registered OIDC federation issuer.

            - `type: optional "oidc"`

              default: oidc

            - `issuer: optional string or null`

              The federation issuer's URL. Null when the presented credential failed verification.

        - `ip_address: optional string or null`

        - `subject: optional string or null`

          The provider's verified identifier for the caller; its form depends on the provider.

        - `user_agent: optional string or null`

      - `AttestedDeviceActor object`

        An attested mobile device authenticated via Apple App Attest.

        - `type: optional "attested_device_actor"`

          default: attested_device_actor

        - `external_client_id: string`

        - `kid_hash: string`

        - `ip_address: optional string or null`

        - `user_agent: optional string or null`

    - `id: optional string`

      Unique identifier for the activity e.g. 'activity_abcd1234'

    - `created_at: optional string`

      When this activity occurred.

      format: date-time

    - `current_value: optional boolean or null`

      Setting value immediately after this change

    - `organization_id: optional string or null`

      Organization ID this activity is associated with

    - `organization_uuid: optional string or null`

      Organization UUID where the activity occurred. Null when the activity is not tied to an organization (for example, login and logout events or calls to the Compliance API).

    - `previous_value: optional boolean or null`

      Setting value immediately before this change

  - `OrgCoworkAgentEnabled object`

    Organization Cowork Agent was enabled.

    - `type: optional "org_cowork_agent_enabled"`

      default: org_cowork_agent_enabled

    - `actor: APIActor or UserActor or UnauthenticatedUserActor or 9 more`

      - `APIActor object`

        - `type: optional "api_actor"`

          default: api_actor

        - `api_key_id: string`

        - `ip_address: string`

        - `user_agent: string`

      - `UserActor object`

        - `type: optional "user_actor"`

          default: user_actor

        - `email_address: string`

          format: email

        - `ip_address: string`

        - `user_agent: string`

        - `user_id: string`

      - `UnauthenticatedUserActor object`

        - `type: optional "unauthenticated_user_actor"`

          default: unauthenticated_user_actor

        - `ip_address: string`

        - `user_agent: string`

        - `unauthenticated_email_address: optional string or null`

          format: email

      - `AnthropicActor object`

        - `type: optional "anthropic_actor"`

          default: anthropic_actor

        - `email_address: optional string or null`

          format: email

      - `SystemActor object`

        Automated background processing performed by Anthropic systems, acting
        without a user or customer credential.

        - `type: optional "system_actor"`

          default: system_actor

        - `service: optional string or null`

          Name of the automated process that performed the action, when known.

      - `AgentActor object`

        An agent acting under its own identity rather than a user's.

        - `type: optional "agent_actor"`

          default: agent_actor

        - `agent_id: string`

          The agent's ID, such as "cagt_01HX...".

      - `AdminAPIKeyActor object`

        - `type: optional "admin_api_key_actor"`

          default: admin_api_key_actor

        - `admin_api_key_id: string`

        - `ip_address: string`

        - `user_agent: string`

      - `ServiceAccountActor object`

        - `type: optional "service_account_actor"`

          default: service_account_actor

        - `ip_address: string`

        - `service_account_id: string`

        - `user_agent: string`

      - `ScimDirectorySyncActor object`

        - `type: optional "scim_directory_sync_actor"`

          default: scim_directory_sync_actor

        - `directory_id: string`

        - `workos_event_id: string`

        - `idp_connection_type: optional string or null`

      - `FederatedIdentityActor object`

        A federated external workload authenticated via a verified OIDC token.

        Carries the verified issuer, subject, and audience claims from the
        presented JWT.

        - `type: optional "federated_identity_actor"`

          default: federated_identity_actor

        - `issuer: string`

        - `subject: string`

        - `audience: optional array of string`

        - `ip_address: optional string or null`

        - `user_agent: optional string or null`

      - `FederatedActor object`

        An external identity asserted by a trusted provider — a cloud-provider
        gateway or a customer-registered federation issuer — acting without an
        Anthropic-provisioned account or service account.

        - `type: optional "federated_actor"`

          default: federated_actor

        - `provider: Aws or Azure or Gcp or Oidc`

          - `Aws object`

            Asserting party: the AWS account the organization is bound to.

            - `type: optional "aws"`

              default: aws

            - `account_id: string`

            - `signed_principal: string`

              The AWS-signed ARN of the IAM principal that requested the token.

          - `Azure object`

            Asserting party: the Azure subscription the organization is bound to.

            - `type: optional "azure"`

              default: azure

            - `subscription_id: string`

          - `Gcp object`

            Asserting party: the GCP project the organization is bound to.

            - `type: optional "gcp"`

              default: gcp

            - `project_number: string`

          - `Oidc object`

            Asserting party: a customer-registered OIDC federation issuer.

            - `type: optional "oidc"`

              default: oidc

            - `issuer: optional string or null`

              The federation issuer's URL. Null when the presented credential failed verification.

        - `ip_address: optional string or null`

        - `subject: optional string or null`

          The provider's verified identifier for the caller; its form depends on the provider.

        - `user_agent: optional string or null`

      - `AttestedDeviceActor object`

        An attested mobile device authenticated via Apple App Attest.

        - `type: optional "attested_device_actor"`

          default: attested_device_actor

        - `external_client_id: string`

        - `kid_hash: string`

        - `ip_address: optional string or null`

        - `user_agent: optional string or null`

    - `id: optional string`

      Unique identifier for the activity e.g. 'activity_abcd1234'

    - `created_at: optional string`

      When this activity occurred.

      format: date-time

    - `current_value: optional boolean or null`

      Setting value immediately after this change

    - `organization_id: optional string or null`

      Organization ID this activity is associated with

    - `organization_uuid: optional string or null`

      Organization UUID where the activity occurred. Null when the activity is not tied to an organization (for example, login and logout events or calls to the Compliance API).

    - `previous_value: optional boolean or null`

      Setting value immediately before this change

  - `OrgCoworkAutoModeDisabled object`

    The "Auto" permission mode in Cowork was disabled for the organization, so members can no longer let Claude approve its own actions after a safety check.

    - `type: optional "org_cowork_auto_mode_disabled"`

      default: org_cowork_auto_mode_disabled

    - `actor: APIActor or UserActor or UnauthenticatedUserActor or 9 more`

      - `APIActor object`

        - `type: optional "api_actor"`

          default: api_actor

        - `api_key_id: string`

        - `ip_address: string`

        - `user_agent: string`

      - `UserActor object`

        - `type: optional "user_actor"`

          default: user_actor

        - `email_address: string`

          format: email

        - `ip_address: string`

        - `user_agent: string`

        - `user_id: string`

      - `UnauthenticatedUserActor object`

        - `type: optional "unauthenticated_user_actor"`

          default: unauthenticated_user_actor

        - `ip_address: string`

        - `user_agent: string`

        - `unauthenticated_email_address: optional string or null`

          format: email

      - `AnthropicActor object`

        - `type: optional "anthropic_actor"`

          default: anthropic_actor

        - `email_address: optional string or null`

          format: email

      - `SystemActor object`

        Automated background processing performed by Anthropic systems, acting
        without a user or customer credential.

        - `type: optional "system_actor"`

          default: system_actor

        - `service: optional string or null`

          Name of the automated process that performed the action, when known.

      - `AgentActor object`

        An agent acting under its own identity rather than a user's.

        - `type: optional "agent_actor"`

          default: agent_actor

        - `agent_id: string`

          The agent's ID, such as "cagt_01HX...".

      - `AdminAPIKeyActor object`

        - `type: optional "admin_api_key_actor"`

          default: admin_api_key_actor

        - `admin_api_key_id: string`

        - `ip_address: string`

        - `user_agent: string`

      - `ServiceAccountActor object`

        - `type: optional "service_account_actor"`

          default: service_account_actor

        - `ip_address: string`

        - `service_account_id: string`

        - `user_agent: string`

      - `ScimDirectorySyncActor object`

        - `type: optional "scim_directory_sync_actor"`

          default: scim_directory_sync_actor

        - `directory_id: string`

        - `workos_event_id: string`

        - `idp_connection_type: optional string or null`

      - `FederatedIdentityActor object`

        A federated external workload authenticated via a verified OIDC token.

        Carries the verified issuer, subject, and audience claims from the
        presented JWT.

        - `type: optional "federated_identity_actor"`

          default: federated_identity_actor

        - `issuer: string`

        - `subject: string`

        - `audience: optional array of string`

        - `ip_address: optional string or null`

        - `user_agent: optional string or null`

      - `FederatedActor object`

        An external identity asserted by a trusted provider — a cloud-provider
        gateway or a customer-registered federation issuer — acting without an
        Anthropic-provisioned account or service account.

        - `type: optional "federated_actor"`

          default: federated_actor

        - `provider: Aws or Azure or Gcp or Oidc`

          - `Aws object`

            Asserting party: the AWS account the organization is bound to.

            - `type: optional "aws"`

              default: aws

            - `account_id: string`

            - `signed_principal: string`

              The AWS-signed ARN of the IAM principal that requested the token.

          - `Azure object`

            Asserting party: the Azure subscription the organization is bound to.

            - `type: optional "azure"`

              default: azure

            - `subscription_id: string`

          - `Gcp object`

            Asserting party: the GCP project the organization is bound to.

            - `type: optional "gcp"`

              default: gcp

            - `project_number: string`

          - `Oidc object`

            Asserting party: a customer-registered OIDC federation issuer.

            - `type: optional "oidc"`

              default: oidc

            - `issuer: optional string or null`

              The federation issuer's URL. Null when the presented credential failed verification.

        - `ip_address: optional string or null`

        - `subject: optional string or null`

          The provider's verified identifier for the caller; its form depends on the provider.

        - `user_agent: optional string or null`

      - `AttestedDeviceActor object`

        An attested mobile device authenticated via Apple App Attest.

        - `type: optional "attested_device_actor"`

          default: attested_device_actor

        - `external_client_id: string`

        - `kid_hash: string`

        - `ip_address: optional string or null`

        - `user_agent: optional string or null`

    - `id: optional string`

      Unique identifier for the activity e.g. 'activity_abcd1234'

    - `created_at: optional string`

      When this activity occurred.

      format: date-time

    - `organization_id: optional string or null`

      Organization ID this activity is associated with

    - `organization_uuid: optional string or null`

      Organization UUID where the activity occurred. Null when the activity is not tied to an organization (for example, login and logout events or calls to the Compliance API).

  - `OrgCoworkAutoModeEnabled object`

    The "Auto" permission mode in Cowork was enabled for the organization, allowing members to let Claude approve its own actions after a safety check.

    - `type: optional "org_cowork_auto_mode_enabled"`

      default: org_cowork_auto_mode_enabled

    - `actor: APIActor or UserActor or UnauthenticatedUserActor or 9 more`

      - `APIActor object`

        - `type: optional "api_actor"`

          default: api_actor

        - `api_key_id: string`

        - `ip_address: string`

        - `user_agent: string`

      - `UserActor object`

        - `type: optional "user_actor"`

          default: user_actor

        - `email_address: string`

          format: email

        - `ip_address: string`

        - `user_agent: string`

        - `user_id: string`

      - `UnauthenticatedUserActor object`

        - `type: optional "unauthenticated_user_actor"`

          default: unauthenticated_user_actor

        - `ip_address: string`

        - `user_agent: string`

        - `unauthenticated_email_address: optional string or null`

          format: email

      - `AnthropicActor object`

        - `type: optional "anthropic_actor"`

          default: anthropic_actor

        - `email_address: optional string or null`

          format: email

      - `SystemActor object`

        Automated background processing performed by Anthropic systems, acting
        without a user or customer credential.

        - `type: optional "system_actor"`

          default: system_actor

        - `service: optional string or null`

          Name of the automated process that performed the action, when known.

      - `AgentActor object`

        An agent acting under its own identity rather than a user's.

        - `type: optional "agent_actor"`

          default: agent_actor

        - `agent_id: string`

          The agent's ID, such as "cagt_01HX...".

      - `AdminAPIKeyActor object`

        - `type: optional "admin_api_key_actor"`

          default: admin_api_key_actor

        - `admin_api_key_id: string`

        - `ip_address: string`

        - `user_agent: string`

      - `ServiceAccountActor object`

        - `type: optional "service_account_actor"`

          default: service_account_actor

        - `ip_address: string`

        - `service_account_id: string`

        - `user_agent: string`

      - `ScimDirectorySyncActor object`

        - `type: optional "scim_directory_sync_actor"`

          default: scim_directory_sync_actor

        - `directory_id: string`

        - `workos_event_id: string`

        - `idp_connection_type: optional string or null`

      - `FederatedIdentityActor object`

        A federated external workload authenticated via a verified OIDC token.

        Carries the verified issuer, subject, and audience claims from the
        presented JWT.

        - `type: optional "federated_identity_actor"`

          default: federated_identity_actor

        - `issuer: string`

        - `subject: string`

        - `audience: optional array of string`

        - `ip_address: optional string or null`

        - `user_agent: optional string or null`

      - `FederatedActor object`

        An external identity asserted by a trusted provider — a cloud-provider
        gateway or a customer-registered federation issuer — acting without an
        Anthropic-provisioned account or service account.

        - `type: optional "federated_actor"`

          default: federated_actor

        - `provider: Aws or Azure or Gcp or Oidc`

          - `Aws object`

            Asserting party: the AWS account the organization is bound to.

            - `type: optional "aws"`

              default: aws

            - `account_id: string`

            - `signed_principal: string`

              The AWS-signed ARN of the IAM principal that requested the token.

          - `Azure object`

            Asserting party: the Azure subscription the organization is bound to.

            - `type: optional "azure"`

              default: azure

            - `subscription_id: string`

          - `Gcp object`

            Asserting party: the GCP project the organization is bound to.

            - `type: optional "gcp"`

              default: gcp

            - `project_number: string`

          - `Oidc object`

            Asserting party: a customer-registered OIDC federation issuer.

            - `type: optional "oidc"`

              default: oidc

            - `issuer: optional string or null`

              The federation issuer's URL. Null when the presented credential failed verification.

        - `ip_address: optional string or null`

        - `subject: optional string or null`

          The provider's verified identifier for the caller; its form depends on the provider.

        - `user_agent: optional string or null`

      - `AttestedDeviceActor object`

        An attested mobile device authenticated via Apple App Attest.

        - `type: optional "attested_device_actor"`

          default: attested_device_actor

        - `external_client_id: string`

        - `kid_hash: string`

        - `ip_address: optional string or null`

        - `user_agent: optional string or null`

    - `id: optional string`

      Unique identifier for the activity e.g. 'activity_abcd1234'

    - `created_at: optional string`

      When this activity occurred.

      format: date-time

    - `organization_id: optional string or null`

      Organization ID this activity is associated with

    - `organization_uuid: optional string or null`

      Organization UUID where the activity occurred. Null when the activity is not tied to an organization (for example, login and logout events or calls to the Compliance API).

  - `OrgCoworkBrowserPaneDisabled object`

    The in-app browser in Cowork was disabled for the organization, so Claude can no longer open or use websites in a browser pane during members' Cowork sessions.

    - `type: optional "org_cowork_browser_pane_disabled"`

      default: org_cowork_browser_pane_disabled

    - `actor: APIActor or UserActor or UnauthenticatedUserActor or 9 more`

      - `APIActor object`

        - `type: optional "api_actor"`

          default: api_actor

        - `api_key_id: string`

        - `ip_address: string`

        - `user_agent: string`

      - `UserActor object`

        - `type: optional "user_actor"`

          default: user_actor

        - `email_address: string`

          format: email

        - `ip_address: string`

        - `user_agent: string`

        - `user_id: string`

      - `UnauthenticatedUserActor object`

        - `type: optional "unauthenticated_user_actor"`

          default: unauthenticated_user_actor

        - `ip_address: string`

        - `user_agent: string`

        - `unauthenticated_email_address: optional string or null`

          format: email

      - `AnthropicActor object`

        - `type: optional "anthropic_actor"`

          default: anthropic_actor

        - `email_address: optional string or null`

          format: email

      - `SystemActor object`

        Automated background processing performed by Anthropic systems, acting
        without a user or customer credential.

        - `type: optional "system_actor"`

          default: system_actor

        - `service: optional string or null`

          Name of the automated process that performed the action, when known.

      - `AgentActor object`

        An agent acting under its own identity rather than a user's.

        - `type: optional "agent_actor"`

          default: agent_actor

        - `agent_id: string`

          The agent's ID, such as "cagt_01HX...".

      - `AdminAPIKeyActor object`

        - `type: optional "admin_api_key_actor"`

          default: admin_api_key_actor

        - `admin_api_key_id: string`

        - `ip_address: string`

        - `user_agent: string`

      - `ServiceAccountActor object`

        - `type: optional "service_account_actor"`

          default: service_account_actor

        - `ip_address: string`

        - `service_account_id: string`

        - `user_agent: string`

      - `ScimDirectorySyncActor object`

        - `type: optional "scim_directory_sync_actor"`

          default: scim_directory_sync_actor

        - `directory_id: string`

        - `workos_event_id: string`

        - `idp_connection_type: optional string or null`

      - `FederatedIdentityActor object`

        A federated external workload authenticated via a verified OIDC token.

        Carries the verified issuer, subject, and audience claims from the
        presented JWT.

        - `type: optional "federated_identity_actor"`

          default: federated_identity_actor

        - `issuer: string`

        - `subject: string`

        - `audience: optional array of string`

        - `ip_address: optional string or null`

        - `user_agent: optional string or null`

      - `FederatedActor object`

        An external identity asserted by a trusted provider — a cloud-provider
        gateway or a customer-registered federation issuer — acting without an
        Anthropic-provisioned account or service account.

        - `type: optional "federated_actor"`

          default: federated_actor

        - `provider: Aws or Azure or Gcp or Oidc`

          - `Aws object`

            Asserting party: the AWS account the organization is bound to.

            - `type: optional "aws"`

              default: aws

            - `account_id: string`

            - `signed_principal: string`

              The AWS-signed ARN of the IAM principal that requested the token.

          - `Azure object`

            Asserting party: the Azure subscription the organization is bound to.

            - `type: optional "azure"`

              default: azure

            - `subscription_id: string`

          - `Gcp object`

            Asserting party: the GCP project the organization is bound to.

            - `type: optional "gcp"`

              default: gcp

            - `project_number: string`

          - `Oidc object`

            Asserting party: a customer-registered OIDC federation issuer.

            - `type: optional "oidc"`

              default: oidc

            - `issuer: optional string or null`

              The federation issuer's URL. Null when the presented credential failed verification.

        - `ip_address: optional string or null`

        - `subject: optional string or null`

          The provider's verified identifier for the caller; its form depends on the provider.

        - `user_agent: optional string or null`

      - `AttestedDeviceActor object`

        An attested mobile device authenticated via Apple App Attest.

        - `type: optional "attested_device_actor"`

          default: attested_device_actor

        - `external_client_id: string`

        - `kid_hash: string`

        - `ip_address: optional string or null`

        - `user_agent: optional string or null`

    - `id: optional string`

      Unique identifier for the activity e.g. 'activity_abcd1234'

    - `created_at: optional string`

      When this activity occurred.

      format: date-time

    - `organization_id: optional string or null`

      Organization ID this activity is associated with

    - `organization_uuid: optional string or null`

      Organization UUID where the activity occurred. Null when the activity is not tied to an organization (for example, login and logout events or calls to the Compliance API).

  - `OrgCoworkBrowserPaneEnabled object`

    The in-app browser in Cowork was enabled for the organization, letting Claude open and use websites in a browser pane during members' Cowork sessions.

    - `type: optional "org_cowork_browser_pane_enabled"`

      default: org_cowork_browser_pane_enabled

    - `actor: APIActor or UserActor or UnauthenticatedUserActor or 9 more`

      - `APIActor object`

        - `type: optional "api_actor"`

          default: api_actor

        - `api_key_id: string`

        - `ip_address: string`

        - `user_agent: string`

      - `UserActor object`

        - `type: optional "user_actor"`

          default: user_actor

        - `email_address: string`

          format: email

        - `ip_address: string`

        - `user_agent: string`

        - `user_id: string`

      - `UnauthenticatedUserActor object`

        - `type: optional "unauthenticated_user_actor"`

          default: unauthenticated_user_actor

        - `ip_address: string`

        - `user_agent: string`

        - `unauthenticated_email_address: optional string or null`

          format: email

      - `AnthropicActor object`

        - `type: optional "anthropic_actor"`

          default: anthropic_actor

        - `email_address: optional string or null`

          format: email

      - `SystemActor object`

        Automated background processing performed by Anthropic systems, acting
        without a user or customer credential.

        - `type: optional "system_actor"`

          default: system_actor

        - `service: optional string or null`

          Name of the automated process that performed the action, when known.

      - `AgentActor object`

        An agent acting under its own identity rather than a user's.

        - `type: optional "agent_actor"`

          default: agent_actor

        - `agent_id: string`

          The agent's ID, such as "cagt_01HX...".

      - `AdminAPIKeyActor object`

        - `type: optional "admin_api_key_actor"`

          default: admin_api_key_actor

        - `admin_api_key_id: string`

        - `ip_address: string`

        - `user_agent: string`

      - `ServiceAccountActor object`

        - `type: optional "service_account_actor"`

          default: service_account_actor

        - `ip_address: string`

        - `service_account_id: string`

        - `user_agent: string`

      - `ScimDirectorySyncActor object`

        - `type: optional "scim_directory_sync_actor"`

          default: scim_directory_sync_actor

        - `directory_id: string`

        - `workos_event_id: string`

        - `idp_connection_type: optional string or null`

      - `FederatedIdentityActor object`

        A federated external workload authenticated via a verified OIDC token.

        Carries the verified issuer, subject, and audience claims from the
        presented JWT.

        - `type: optional "federated_identity_actor"`

          default: federated_identity_actor

        - `issuer: string`

        - `subject: string`

        - `audience: optional array of string`

        - `ip_address: optional string or null`

        - `user_agent: optional string or null`

      - `FederatedActor object`

        An external identity asserted by a trusted provider — a cloud-provider
        gateway or a customer-registered federation issuer — acting without an
        Anthropic-provisioned account or service account.

        - `type: optional "federated_actor"`

          default: federated_actor

        - `provider: Aws or Azure or Gcp or Oidc`

          - `Aws object`

            Asserting party: the AWS account the organization is bound to.

            - `type: optional "aws"`

              default: aws

            - `account_id: string`

            - `signed_principal: string`

              The AWS-signed ARN of the IAM principal that requested the token.

          - `Azure object`

            Asserting party: the Azure subscription the organization is bound to.

            - `type: optional "azure"`

              default: azure

            - `subscription_id: string`

          - `Gcp object`

            Asserting party: the GCP project the organization is bound to.

            - `type: optional "gcp"`

              default: gcp

            - `project_number: string`

          - `Oidc object`

            Asserting party: a customer-registered OIDC federation issuer.

            - `type: optional "oidc"`

              default: oidc

            - `issuer: optional string or null`

              The federation issuer's URL. Null when the presented credential failed verification.

        - `ip_address: optional string or null`

        - `subject: optional string or null`

          The provider's verified identifier for the caller; its form depends on the provider.

        - `user_agent: optional string or null`

      - `AttestedDeviceActor object`

        An attested mobile device authenticated via Apple App Attest.

        - `type: optional "attested_device_actor"`

          default: attested_device_actor

        - `external_client_id: string`

        - `kid_hash: string`

        - `ip_address: optional string or null`

        - `user_agent: optional string or null`

    - `id: optional string`

      Unique identifier for the activity e.g. 'activity_abcd1234'

    - `created_at: optional string`

      When this activity occurred.

      format: date-time

    - `organization_id: optional string or null`

      Organization ID this activity is associated with

    - `organization_uuid: optional string or null`

      Organization UUID where the activity occurred. Null when the activity is not tied to an organization (for example, login and logout events or calls to the Compliance API).

  - `OrgCoworkDisabled object`

    Organization cowork was disabled.

    - `type: optional "org_cowork_disabled"`

      default: org_cowork_disabled

    - `actor: APIActor or UserActor or UnauthenticatedUserActor or 9 more`

      - `APIActor object`

        - `type: optional "api_actor"`

          default: api_actor

        - `api_key_id: string`

        - `ip_address: string`

        - `user_agent: string`

      - `UserActor object`

        - `type: optional "user_actor"`

          default: user_actor

        - `email_address: string`

          format: email

        - `ip_address: string`

        - `user_agent: string`

        - `user_id: string`

      - `UnauthenticatedUserActor object`

        - `type: optional "unauthenticated_user_actor"`

          default: unauthenticated_user_actor

        - `ip_address: string`

        - `user_agent: string`

        - `unauthenticated_email_address: optional string or null`

          format: email

      - `AnthropicActor object`

        - `type: optional "anthropic_actor"`

          default: anthropic_actor

        - `email_address: optional string or null`

          format: email

      - `SystemActor object`

        Automated background processing performed by Anthropic systems, acting
        without a user or customer credential.

        - `type: optional "system_actor"`

          default: system_actor

        - `service: optional string or null`

          Name of the automated process that performed the action, when known.

      - `AgentActor object`

        An agent acting under its own identity rather than a user's.

        - `type: optional "agent_actor"`

          default: agent_actor

        - `agent_id: string`

          The agent's ID, such as "cagt_01HX...".

      - `AdminAPIKeyActor object`

        - `type: optional "admin_api_key_actor"`

          default: admin_api_key_actor

        - `admin_api_key_id: string`

        - `ip_address: string`

        - `user_agent: string`

      - `ServiceAccountActor object`

        - `type: optional "service_account_actor"`

          default: service_account_actor

        - `ip_address: string`

        - `service_account_id: string`

        - `user_agent: string`

      - `ScimDirectorySyncActor object`

        - `type: optional "scim_directory_sync_actor"`

          default: scim_directory_sync_actor

        - `directory_id: string`

        - `workos_event_id: string`

        - `idp_connection_type: optional string or null`

      - `FederatedIdentityActor object`

        A federated external workload authenticated via a verified OIDC token.

        Carries the verified issuer, subject, and audience claims from the
        presented JWT.

        - `type: optional "federated_identity_actor"`

          default: federated_identity_actor

        - `issuer: string`

        - `subject: string`

        - `audience: optional array of string`

        - `ip_address: optional string or null`

        - `user_agent: optional string or null`

      - `FederatedActor object`

        An external identity asserted by a trusted provider — a cloud-provider
        gateway or a customer-registered federation issuer — acting without an
        Anthropic-provisioned account or service account.

        - `type: optional "federated_actor"`

          default: federated_actor

        - `provider: Aws or Azure or Gcp or Oidc`

          - `Aws object`

            Asserting party: the AWS account the organization is bound to.

            - `type: optional "aws"`

              default: aws

            - `account_id: string`

            - `signed_principal: string`

              The AWS-signed ARN of the IAM principal that requested the token.

          - `Azure object`

            Asserting party: the Azure subscription the organization is bound to.

            - `type: optional "azure"`

              default: azure

            - `subscription_id: string`

          - `Gcp object`

            Asserting party: the GCP project the organization is bound to.

            - `type: optional "gcp"`

              default: gcp

            - `project_number: string`

          - `Oidc object`

            Asserting party: a customer-registered OIDC federation issuer.

            - `type: optional "oidc"`

              default: oidc

            - `issuer: optional string or null`

              The federation issuer's URL. Null when the presented credential failed verification.

        - `ip_address: optional string or null`

        - `subject: optional string or null`

          The provider's verified identifier for the caller; its form depends on the provider.

        - `user_agent: optional string or null`

      - `AttestedDeviceActor object`

        An attested mobile device authenticated via Apple App Attest.

        - `type: optional "attested_device_actor"`

          default: attested_device_actor

        - `external_client_id: string`

        - `kid_hash: string`

        - `ip_address: optional string or null`

        - `user_agent: optional string or null`

    - `id: optional string`

      Unique identifier for the activity e.g. 'activity_abcd1234'

    - `created_at: optional string`

      When this activity occurred.

      format: date-time

    - `current_value: optional boolean or null`

      Setting value immediately after this change

    - `organization_id: optional string or null`

      Organization ID this activity is associated with

    - `organization_uuid: optional string or null`

      Organization UUID where the activity occurred. Null when the activity is not tied to an organization (for example, login and logout events or calls to the Compliance API).

    - `previous_value: optional boolean or null`

      Setting value immediately before this change

  - `OrgCoworkEnabled object`

    Organization cowork was enabled.

    - `type: optional "org_cowork_enabled"`

      default: org_cowork_enabled

    - `actor: APIActor or UserActor or UnauthenticatedUserActor or 9 more`

      - `APIActor object`

        - `type: optional "api_actor"`

          default: api_actor

        - `api_key_id: string`

        - `ip_address: string`

        - `user_agent: string`

      - `UserActor object`

        - `type: optional "user_actor"`

          default: user_actor

        - `email_address: string`

          format: email

        - `ip_address: string`

        - `user_agent: string`

        - `user_id: string`

      - `UnauthenticatedUserActor object`

        - `type: optional "unauthenticated_user_actor"`

          default: unauthenticated_user_actor

        - `ip_address: string`

        - `user_agent: string`

        - `unauthenticated_email_address: optional string or null`

          format: email

      - `AnthropicActor object`

        - `type: optional "anthropic_actor"`

          default: anthropic_actor

        - `email_address: optional string or null`

          format: email

      - `SystemActor object`

        Automated background processing performed by Anthropic systems, acting
        without a user or customer credential.

        - `type: optional "system_actor"`

          default: system_actor

        - `service: optional string or null`

          Name of the automated process that performed the action, when known.

      - `AgentActor object`

        An agent acting under its own identity rather than a user's.

        - `type: optional "agent_actor"`

          default: agent_actor

        - `agent_id: string`

          The agent's ID, such as "cagt_01HX...".

      - `AdminAPIKeyActor object`

        - `type: optional "admin_api_key_actor"`

          default: admin_api_key_actor

        - `admin_api_key_id: string`

        - `ip_address: string`

        - `user_agent: string`

      - `ServiceAccountActor object`

        - `type: optional "service_account_actor"`

          default: service_account_actor

        - `ip_address: string`

        - `service_account_id: string`

        - `user_agent: string`

      - `ScimDirectorySyncActor object`

        - `type: optional "scim_directory_sync_actor"`

          default: scim_directory_sync_actor

        - `directory_id: string`

        - `workos_event_id: string`

        - `idp_connection_type: optional string or null`

      - `FederatedIdentityActor object`

        A federated external workload authenticated via a verified OIDC token.

        Carries the verified issuer, subject, and audience claims from the
        presented JWT.

        - `type: optional "federated_identity_actor"`

          default: federated_identity_actor

        - `issuer: string`

        - `subject: string`

        - `audience: optional array of string`

        - `ip_address: optional string or null`

        - `user_agent: optional string or null`

      - `FederatedActor object`

        An external identity asserted by a trusted provider — a cloud-provider
        gateway or a customer-registered federation issuer — acting without an
        Anthropic-provisioned account or service account.

        - `type: optional "federated_actor"`

          default: federated_actor

        - `provider: Aws or Azure or Gcp or Oidc`

          - `Aws object`

            Asserting party: the AWS account the organization is bound to.

            - `type: optional "aws"`

              default: aws

            - `account_id: string`

            - `signed_principal: string`

              The AWS-signed ARN of the IAM principal that requested the token.

          - `Azure object`

            Asserting party: the Azure subscription the organization is bound to.

            - `type: optional "azure"`

              default: azure

            - `subscription_id: string`

          - `Gcp object`

            Asserting party: the GCP project the organization is bound to.

            - `type: optional "gcp"`

              default: gcp

            - `project_number: string`

          - `Oidc object`

            Asserting party: a customer-registered OIDC federation issuer.

            - `type: optional "oidc"`

              default: oidc

            - `issuer: optional string or null`

              The federation issuer's URL. Null when the presented credential failed verification.

        - `ip_address: optional string or null`

        - `subject: optional string or null`

          The provider's verified identifier for the caller; its form depends on the provider.

        - `user_agent: optional string or null`

      - `AttestedDeviceActor object`

        An attested mobile device authenticated via Apple App Attest.

        - `type: optional "attested_device_actor"`

          default: attested_device_actor

        - `external_client_id: string`

        - `kid_hash: string`

        - `ip_address: optional string or null`

        - `user_agent: optional string or null`

    - `id: optional string`

      Unique identifier for the activity e.g. 'activity_abcd1234'

    - `created_at: optional string`

      When this activity occurred.

      format: date-time

    - `current_value: optional boolean or null`

      Setting value immediately after this change

    - `organization_id: optional string or null`

      Organization ID this activity is associated with

    - `organization_uuid: optional string or null`

      Organization UUID where the activity occurred. Null when the activity is not tied to an organization (for example, login and logout events or calls to the Compliance API).

    - `previous_value: optional boolean or null`

      Setting value immediately before this change

  - `OrgCoworkMcpAlwaysAllowDisabled object`

    The "Always allow" option for connector tools in Cowork was disabled for the organization, so each use of a connector tool that can make changes requires approval. Read-only connector tools are not affected by this setting.

    - `type: optional "org_cowork_mcp_always_allow_disabled"`

      default: org_cowork_mcp_always_allow_disabled

    - `actor: APIActor or UserActor or UnauthenticatedUserActor or 9 more`

      - `APIActor object`

        - `type: optional "api_actor"`

          default: api_actor

        - `api_key_id: string`

        - `ip_address: string`

        - `user_agent: string`

      - `UserActor object`

        - `type: optional "user_actor"`

          default: user_actor

        - `email_address: string`

          format: email

        - `ip_address: string`

        - `user_agent: string`

        - `user_id: string`

      - `UnauthenticatedUserActor object`

        - `type: optional "unauthenticated_user_actor"`

          default: unauthenticated_user_actor

        - `ip_address: string`

        - `user_agent: string`

        - `unauthenticated_email_address: optional string or null`

          format: email

      - `AnthropicActor object`

        - `type: optional "anthropic_actor"`

          default: anthropic_actor

        - `email_address: optional string or null`

          format: email

      - `SystemActor object`

        Automated background processing performed by Anthropic systems, acting
        without a user or customer credential.

        - `type: optional "system_actor"`

          default: system_actor

        - `service: optional string or null`

          Name of the automated process that performed the action, when known.

      - `AgentActor object`

        An agent acting under its own identity rather than a user's.

        - `type: optional "agent_actor"`

          default: agent_actor

        - `agent_id: string`

          The agent's ID, such as "cagt_01HX...".

      - `AdminAPIKeyActor object`

        - `type: optional "admin_api_key_actor"`

          default: admin_api_key_actor

        - `admin_api_key_id: string`

        - `ip_address: string`

        - `user_agent: string`

      - `ServiceAccountActor object`

        - `type: optional "service_account_actor"`

          default: service_account_actor

        - `ip_address: string`

        - `service_account_id: string`

        - `user_agent: string`

      - `ScimDirectorySyncActor object`

        - `type: optional "scim_directory_sync_actor"`

          default: scim_directory_sync_actor

        - `directory_id: string`

        - `workos_event_id: string`

        - `idp_connection_type: optional string or null`

      - `FederatedIdentityActor object`

        A federated external workload authenticated via a verified OIDC token.

        Carries the verified issuer, subject, and audience claims from the
        presented JWT.

        - `type: optional "federated_identity_actor"`

          default: federated_identity_actor

        - `issuer: string`

        - `subject: string`

        - `audience: optional array of string`

        - `ip_address: optional string or null`

        - `user_agent: optional string or null`

      - `FederatedActor object`

        An external identity asserted by a trusted provider — a cloud-provider
        gateway or a customer-registered federation issuer — acting without an
        Anthropic-provisioned account or service account.

        - `type: optional "federated_actor"`

          default: federated_actor

        - `provider: Aws or Azure or Gcp or Oidc`

          - `Aws object`

            Asserting party: the AWS account the organization is bound to.

            - `type: optional "aws"`

              default: aws

            - `account_id: string`

            - `signed_principal: string`

              The AWS-signed ARN of the IAM principal that requested the token.

          - `Azure object`

            Asserting party: the Azure subscription the organization is bound to.

            - `type: optional "azure"`

              default: azure

            - `subscription_id: string`

          - `Gcp object`

            Asserting party: the GCP project the organization is bound to.

            - `type: optional "gcp"`

              default: gcp

            - `project_number: string`

          - `Oidc object`

            Asserting party: a customer-registered OIDC federation issuer.

            - `type: optional "oidc"`

              default: oidc

            - `issuer: optional string or null`

              The federation issuer's URL. Null when the presented credential failed verification.

        - `ip_address: optional string or null`

        - `subject: optional string or null`

          The provider's verified identifier for the caller; its form depends on the provider.

        - `user_agent: optional string or null`

      - `AttestedDeviceActor object`

        An attested mobile device authenticated via Apple App Attest.

        - `type: optional "attested_device_actor"`

          default: attested_device_actor

        - `external_client_id: string`

        - `kid_hash: string`

        - `ip_address: optional string or null`

        - `user_agent: optional string or null`

    - `id: optional string`

      Unique identifier for the activity e.g. 'activity_abcd1234'

    - `created_at: optional string`

      When this activity occurred.

      format: date-time

    - `organization_id: optional string or null`

      Organization ID this activity is associated with

    - `organization_uuid: optional string or null`

      Organization UUID where the activity occurred. Null when the activity is not tied to an organization (for example, login and logout events or calls to the Compliance API).

  - `OrgCoworkMcpAlwaysAllowEnabled object`

    The "Always allow" option for connector tools in Cowork was enabled for the organization, letting members approve a connector tool that can make changes once and allow its later uses automatically. Read-only connector tools are not affected by this setting.

    - `type: optional "org_cowork_mcp_always_allow_enabled"`

      default: org_cowork_mcp_always_allow_enabled

    - `actor: APIActor or UserActor or UnauthenticatedUserActor or 9 more`

      - `APIActor object`

        - `type: optional "api_actor"`

          default: api_actor

        - `api_key_id: string`

        - `ip_address: string`

        - `user_agent: string`

      - `UserActor object`

        - `type: optional "user_actor"`

          default: user_actor

        - `email_address: string`

          format: email

        - `ip_address: string`

        - `user_agent: string`

        - `user_id: string`

      - `UnauthenticatedUserActor object`

        - `type: optional "unauthenticated_user_actor"`

          default: unauthenticated_user_actor

        - `ip_address: string`

        - `user_agent: string`

        - `unauthenticated_email_address: optional string or null`

          format: email

      - `AnthropicActor object`

        - `type: optional "anthropic_actor"`

          default: anthropic_actor

        - `email_address: optional string or null`

          format: email

      - `SystemActor object`

        Automated background processing performed by Anthropic systems, acting
        without a user or customer credential.

        - `type: optional "system_actor"`

          default: system_actor

        - `service: optional string or null`

          Name of the automated process that performed the action, when known.

      - `AgentActor object`

        An agent acting under its own identity rather than a user's.

        - `type: optional "agent_actor"`

          default: agent_actor

        - `agent_id: string`

          The agent's ID, such as "cagt_01HX...".

      - `AdminAPIKeyActor object`

        - `type: optional "admin_api_key_actor"`

          default: admin_api_key_actor

        - `admin_api_key_id: string`

        - `ip_address: string`

        - `user_agent: string`

      - `ServiceAccountActor object`

        - `type: optional "service_account_actor"`

          default: service_account_actor

        - `ip_address: string`

        - `service_account_id: string`

        - `user_agent: string`

      - `ScimDirectorySyncActor object`

        - `type: optional "scim_directory_sync_actor"`

          default: scim_directory_sync_actor

        - `directory_id: string`

        - `workos_event_id: string`

        - `idp_connection_type: optional string or null`

      - `FederatedIdentityActor object`

        A federated external workload authenticated via a verified OIDC token.

        Carries the verified issuer, subject, and audience claims from the
        presented JWT.

        - `type: optional "federated_identity_actor"`

          default: federated_identity_actor

        - `issuer: string`

        - `subject: string`

        - `audience: optional array of string`

        - `ip_address: optional string or null`

        - `user_agent: optional string or null`

      - `FederatedActor object`

        An external identity asserted by a trusted provider — a cloud-provider
        gateway or a customer-registered federation issuer — acting without an
        Anthropic-provisioned account or service account.

        - `type: optional "federated_actor"`

          default: federated_actor

        - `provider: Aws or Azure or Gcp or Oidc`

          - `Aws object`

            Asserting party: the AWS account the organization is bound to.

            - `type: optional "aws"`

              default: aws

            - `account_id: string`

            - `signed_principal: string`

              The AWS-signed ARN of the IAM principal that requested the token.

          - `Azure object`

            Asserting party: the Azure subscription the organization is bound to.

            - `type: optional "azure"`

              default: azure

            - `subscription_id: string`

          - `Gcp object`

            Asserting party: the GCP project the organization is bound to.

            - `type: optional "gcp"`

              default: gcp

            - `project_number: string`

          - `Oidc object`

            Asserting party: a customer-registered OIDC federation issuer.

            - `type: optional "oidc"`

              default: oidc

            - `issuer: optional string or null`

              The federation issuer's URL. Null when the presented credential failed verification.

        - `ip_address: optional string or null`

        - `subject: optional string or null`

          The provider's verified identifier for the caller; its form depends on the provider.

        - `user_agent: optional string or null`

      - `AttestedDeviceActor object`

        An attested mobile device authenticated via Apple App Attest.

        - `type: optional "attested_device_actor"`

          default: attested_device_actor

        - `external_client_id: string`

        - `kid_hash: string`

        - `ip_address: optional string or null`

        - `user_agent: optional string or null`

    - `id: optional string`

      Unique identifier for the activity e.g. 'activity_abcd1234'

    - `created_at: optional string`

      When this activity occurred.

      format: date-time

    - `organization_id: optional string or null`

      Organization ID this activity is associated with

    - `organization_uuid: optional string or null`

      Organization UUID where the activity occurred. Null when the activity is not tied to an organization (for example, login and logout events or calls to the Compliance API).

  - `OrgCoworkOtlpSettingsUpdated object`

    The organization's Cowork OpenTelemetry monitoring export settings were updated.

    - `type: optional "org_cowork_otlp_settings_updated"`

      default: org_cowork_otlp_settings_updated

    - `actor: APIActor or UserActor or UnauthenticatedUserActor or 9 more`

      - `APIActor object`

        - `type: optional "api_actor"`

          default: api_actor

        - `api_key_id: string`

        - `ip_address: string`

        - `user_agent: string`

      - `UserActor object`

        - `type: optional "user_actor"`

          default: user_actor

        - `email_address: string`

          format: email

        - `ip_address: string`

        - `user_agent: string`

        - `user_id: string`

      - `UnauthenticatedUserActor object`

        - `type: optional "unauthenticated_user_actor"`

          default: unauthenticated_user_actor

        - `ip_address: string`

        - `user_agent: string`

        - `unauthenticated_email_address: optional string or null`

          format: email

      - `AnthropicActor object`

        - `type: optional "anthropic_actor"`

          default: anthropic_actor

        - `email_address: optional string or null`

          format: email

      - `SystemActor object`

        Automated background processing performed by Anthropic systems, acting
        without a user or customer credential.

        - `type: optional "system_actor"`

          default: system_actor

        - `service: optional string or null`

          Name of the automated process that performed the action, when known.

      - `AgentActor object`

        An agent acting under its own identity rather than a user's.

        - `type: optional "agent_actor"`

          default: agent_actor

        - `agent_id: string`

          The agent's ID, such as "cagt_01HX...".

      - `AdminAPIKeyActor object`

        - `type: optional "admin_api_key_actor"`

          default: admin_api_key_actor

        - `admin_api_key_id: string`

        - `ip_address: string`

        - `user_agent: string`

      - `ServiceAccountActor object`

        - `type: optional "service_account_actor"`

          default: service_account_actor

        - `ip_address: string`

        - `service_account_id: string`

        - `user_agent: string`

      - `ScimDirectorySyncActor object`

        - `type: optional "scim_directory_sync_actor"`

          default: scim_directory_sync_actor

        - `directory_id: string`

        - `workos_event_id: string`

        - `idp_connection_type: optional string or null`

      - `FederatedIdentityActor object`

        A federated external workload authenticated via a verified OIDC token.

        Carries the verified issuer, subject, and audience claims from the
        presented JWT.

        - `type: optional "federated_identity_actor"`

          default: federated_identity_actor

        - `issuer: string`

        - `subject: string`

        - `audience: optional array of string`

        - `ip_address: optional string or null`

        - `user_agent: optional string or null`

      - `FederatedActor object`

        An external identity asserted by a trusted provider — a cloud-provider
        gateway or a customer-registered federation issuer — acting without an
        Anthropic-provisioned account or service account.

        - `type: optional "federated_actor"`

          default: federated_actor

        - `provider: Aws or Azure or Gcp or Oidc`

          - `Aws object`

            Asserting party: the AWS account the organization is bound to.

            - `type: optional "aws"`

              default: aws

            - `account_id: string`

            - `signed_principal: string`

              The AWS-signed ARN of the IAM principal that requested the token.

          - `Azure object`

            Asserting party: the Azure subscription the organization is bound to.

            - `type: optional "azure"`

              default: azure

            - `subscription_id: string`

          - `Gcp object`

            Asserting party: the GCP project the organization is bound to.

            - `type: optional "gcp"`

              default: gcp

            - `project_number: string`

          - `Oidc object`

            Asserting party: a customer-registered OIDC federation issuer.

            - `type: optional "oidc"`

              default: oidc

            - `issuer: optional string or null`

              The federation issuer's URL. Null when the presented credential failed verification.

        - `ip_address: optional string or null`

        - `subject: optional string or null`

          The provider's verified identifier for the caller; its form depends on the provider.

        - `user_agent: optional string or null`

      - `AttestedDeviceActor object`

        An attested mobile device authenticated via Apple App Attest.

        - `type: optional "attested_device_actor"`

          default: attested_device_actor

        - `external_client_id: string`

        - `kid_hash: string`

        - `ip_address: optional string or null`

        - `user_agent: optional string or null`

    - `id: optional string`

      Unique identifier for the activity e.g. 'activity_abcd1234'

    - `created_at: optional string`

      When this activity occurred.

      format: date-time

    - `new_otlp_content_capture: optional array of string or null`

      The organization's content-capture settings after the change, as a sorted list of category names. An empty list means content capture is explicitly turned off. Null if the settings are not set or were not modified by this update.

    - `new_otlp_endpoint: optional string or null`

      The OpenTelemetry export endpoint after the change, recorded as its scheme, host and port only (for example, `https://collector.example.com:4318`); the path, query string, user name and password are not recorded. An endpoint entered as only a host and port, without a scheme, is recorded as entered. An empty string means the endpoint was cleared. `<unparseable-url>` means the endpoint was entered in some other form, such as text that is not a URL or a URL whose port is not a number. The previous and new values can be the same even though the endpoint changed, for example when only its path changed. Null if the endpoint is unset or was not itself modified by this update.

    - `new_otlp_protocol: optional string or null`

      The OpenTelemetry export protocol after the change. Null if the protocol is unset or was not itself modified by this update.

    - `new_otlp_resource_attributes: optional string or null`

      The OpenTelemetry resource attributes after the change. `<redacted>` means the attributes were set and their value is not recorded. An empty string means the attributes were cleared. The previous and new values can both be `<redacted>` even though the attributes changed. Null if the attributes are unset or were not themselves modified by this update.

    - `organization_id: optional string or null`

      Organization ID this activity is associated with

    - `organization_uuid: optional string or null`

      Organization UUID where the activity occurred. Null when the activity is not tied to an organization (for example, login and logout events or calls to the Compliance API).

    - `otlp_headers_change: optional "cleared" or "set" or "unspecified" or null`

      Whether the OpenTelemetry export headers were set or cleared. 'set' is recorded for any non-empty submission, including resubmission of an unchanged value. Header values are never included.

      - `"cleared"`

      - `"set"`

      - `"unspecified"`

    - `previous_otlp_content_capture: optional array of string or null`

      The organization's content-capture settings before the change, as a sorted list of category names. An empty list means content capture is explicitly turned off. Null if the settings were not previously set or were not modified by this update.

    - `previous_otlp_endpoint: optional string or null`

      The OpenTelemetry export endpoint before the change, recorded as its scheme, host and port only (for example, `https://collector.example.com:4318`); the path, query string, user name and password are not recorded. An endpoint entered as only a host and port, without a scheme, is recorded as entered. An empty string means the endpoint had been cleared. `<unparseable-url>` means the endpoint was entered in some other form, such as text that is not a URL or a URL whose port is not a number. `<redacted>` means the endpoint was set and its value is not recorded. `<unavailable>` means that whether the endpoint was set is not recorded. The previous and new values can be the same even though the endpoint changed, for example when only its path changed. Null if the endpoint was previously unset or was not itself modified by this update.

    - `previous_otlp_protocol: optional string or null`

      The OpenTelemetry export protocol before the change. Null if the protocol was previously unset or was not itself modified by this update.

    - `previous_otlp_resource_attributes: optional string or null`

      The OpenTelemetry resource attributes before the change. `<redacted>` means the attributes were set and their value is not recorded. An empty string means the attributes had been cleared. `<unavailable>` means that whether the attributes were set is not recorded. The previous and new values can both be `<redacted>` even though the attributes changed. Null if the attributes were previously unset or were not themselves modified by this update.

  - `OrgCoworkRemoteDisabled object`

    Running Cowork in the cloud was disabled for the organization, so members can no longer run Cowork sessions in Anthropic-hosted remote environments.

    - `type: optional "org_cowork_remote_disabled"`

      default: org_cowork_remote_disabled

    - `actor: APIActor or UserActor or UnauthenticatedUserActor or 9 more`

      - `APIActor object`

        - `type: optional "api_actor"`

          default: api_actor

        - `api_key_id: string`

        - `ip_address: string`

        - `user_agent: string`

      - `UserActor object`

        - `type: optional "user_actor"`

          default: user_actor

        - `email_address: string`

          format: email

        - `ip_address: string`

        - `user_agent: string`

        - `user_id: string`

      - `UnauthenticatedUserActor object`

        - `type: optional "unauthenticated_user_actor"`

          default: unauthenticated_user_actor

        - `ip_address: string`

        - `user_agent: string`

        - `unauthenticated_email_address: optional string or null`

          format: email

      - `AnthropicActor object`

        - `type: optional "anthropic_actor"`

          default: anthropic_actor

        - `email_address: optional string or null`

          format: email

      - `SystemActor object`

        Automated background processing performed by Anthropic systems, acting
        without a user or customer credential.

        - `type: optional "system_actor"`

          default: system_actor

        - `service: optional string or null`

          Name of the automated process that performed the action, when known.

      - `AgentActor object`

        An agent acting under its own identity rather than a user's.

        - `type: optional "agent_actor"`

          default: agent_actor

        - `agent_id: string`

          The agent's ID, such as "cagt_01HX...".

      - `AdminAPIKeyActor object`

        - `type: optional "admin_api_key_actor"`

          default: admin_api_key_actor

        - `admin_api_key_id: string`

        - `ip_address: string`

        - `user_agent: string`

      - `ServiceAccountActor object`

        - `type: optional "service_account_actor"`

          default: service_account_actor

        - `ip_address: string`

        - `service_account_id: string`

        - `user_agent: string`

      - `ScimDirectorySyncActor object`

        - `type: optional "scim_directory_sync_actor"`

          default: scim_directory_sync_actor

        - `directory_id: string`

        - `workos_event_id: string`

        - `idp_connection_type: optional string or null`

      - `FederatedIdentityActor object`

        A federated external workload authenticated via a verified OIDC token.

        Carries the verified issuer, subject, and audience claims from the
        presented JWT.

        - `type: optional "federated_identity_actor"`

          default: federated_identity_actor

        - `issuer: string`

        - `subject: string`

        - `audience: optional array of string`

        - `ip_address: optional string or null`

        - `user_agent: optional string or null`

      - `FederatedActor object`

        An external identity asserted by a trusted provider — a cloud-provider
        gateway or a customer-registered federation issuer — acting without an
        Anthropic-provisioned account or service account.

        - `type: optional "federated_actor"`

          default: federated_actor

        - `provider: Aws or Azure or Gcp or Oidc`

          - `Aws object`

            Asserting party: the AWS account the organization is bound to.

            - `type: optional "aws"`

              default: aws

            - `account_id: string`

            - `signed_principal: string`

              The AWS-signed ARN of the IAM principal that requested the token.

          - `Azure object`

            Asserting party: the Azure subscription the organization is bound to.

            - `type: optional "azure"`

              default: azure

            - `subscription_id: string`

          - `Gcp object`

            Asserting party: the GCP project the organization is bound to.

            - `type: optional "gcp"`

              default: gcp

            - `project_number: string`

          - `Oidc object`

            Asserting party: a customer-registered OIDC federation issuer.

            - `type: optional "oidc"`

              default: oidc

            - `issuer: optional string or null`

              The federation issuer's URL. Null when the presented credential failed verification.

        - `ip_address: optional string or null`

        - `subject: optional string or null`

          The provider's verified identifier for the caller; its form depends on the provider.

        - `user_agent: optional string or null`

      - `AttestedDeviceActor object`

        An attested mobile device authenticated via Apple App Attest.

        - `type: optional "attested_device_actor"`

          default: attested_device_actor

        - `external_client_id: string`

        - `kid_hash: string`

        - `ip_address: optional string or null`

        - `user_agent: optional string or null`

    - `id: optional string`

      Unique identifier for the activity e.g. 'activity_abcd1234'

    - `created_at: optional string`

      When this activity occurred.

      format: date-time

    - `organization_id: optional string or null`

      Organization ID this activity is associated with

    - `organization_uuid: optional string or null`

      Organization UUID where the activity occurred. Null when the activity is not tied to an organization (for example, login and logout events or calls to the Compliance API).

  - `OrgCoworkRemoteEnabled object`

    Running Cowork in the cloud was enabled for the organization, allowing members to run Cowork sessions in Anthropic-hosted remote environments.

    - `type: optional "org_cowork_remote_enabled"`

      default: org_cowork_remote_enabled

    - `actor: APIActor or UserActor or UnauthenticatedUserActor or 9 more`

      - `APIActor object`

        - `type: optional "api_actor"`

          default: api_actor

        - `api_key_id: string`

        - `ip_address: string`

        - `user_agent: string`

      - `UserActor object`

        - `type: optional "user_actor"`

          default: user_actor

        - `email_address: string`

          format: email

        - `ip_address: string`

        - `user_agent: string`

        - `user_id: string`

      - `UnauthenticatedUserActor object`

        - `type: optional "unauthenticated_user_actor"`

          default: unauthenticated_user_actor

        - `ip_address: string`

        - `user_agent: string`

        - `unauthenticated_email_address: optional string or null`

          format: email

      - `AnthropicActor object`

        - `type: optional "anthropic_actor"`

          default: anthropic_actor

        - `email_address: optional string or null`

          format: email

      - `SystemActor object`

        Automated background processing performed by Anthropic systems, acting
        without a user or customer credential.

        - `type: optional "system_actor"`

          default: system_actor

        - `service: optional string or null`

          Name of the automated process that performed the action, when known.

      - `AgentActor object`

        An agent acting under its own identity rather than a user's.

        - `type: optional "agent_actor"`

          default: agent_actor

        - `agent_id: string`

          The agent's ID, such as "cagt_01HX...".

      - `AdminAPIKeyActor object`

        - `type: optional "admin_api_key_actor"`

          default: admin_api_key_actor

        - `admin_api_key_id: string`

        - `ip_address: string`

        - `user_agent: string`

      - `ServiceAccountActor object`

        - `type: optional "service_account_actor"`

          default: service_account_actor

        - `ip_address: string`

        - `service_account_id: string`

        - `user_agent: string`

      - `ScimDirectorySyncActor object`

        - `type: optional "scim_directory_sync_actor"`

          default: scim_directory_sync_actor

        - `directory_id: string`

        - `workos_event_id: string`

        - `idp_connection_type: optional string or null`

      - `FederatedIdentityActor object`

        A federated external workload authenticated via a verified OIDC token.

        Carries the verified issuer, subject, and audience claims from the
        presented JWT.

        - `type: optional "federated_identity_actor"`

          default: federated_identity_actor

        - `issuer: string`

        - `subject: string`

        - `audience: optional array of string`

        - `ip_address: optional string or null`

        - `user_agent: optional string or null`

      - `FederatedActor object`

        An external identity asserted by a trusted provider — a cloud-provider
        gateway or a customer-registered federation issuer — acting without an
        Anthropic-provisioned account or service account.

        - `type: optional "federated_actor"`

          default: federated_actor

        - `provider: Aws or Azure or Gcp or Oidc`

          - `Aws object`

            Asserting party: the AWS account the organization is bound to.

            - `type: optional "aws"`

              default: aws

            - `account_id: string`

            - `signed_principal: string`

              The AWS-signed ARN of the IAM principal that requested the token.

          - `Azure object`

            Asserting party: the Azure subscription the organization is bound to.

            - `type: optional "azure"`

              default: azure

            - `subscription_id: string`

          - `Gcp object`

            Asserting party: the GCP project the organization is bound to.

            - `type: optional "gcp"`

              default: gcp

            - `project_number: string`

          - `Oidc object`

            Asserting party: a customer-registered OIDC federation issuer.

            - `type: optional "oidc"`

              default: oidc

            - `issuer: optional string or null`

              The federation issuer's URL. Null when the presented credential failed verification.

        - `ip_address: optional string or null`

        - `subject: optional string or null`

          The provider's verified identifier for the caller; its form depends on the provider.

        - `user_agent: optional string or null`

      - `AttestedDeviceActor object`

        An attested mobile device authenticated via Apple App Attest.

        - `type: optional "attested_device_actor"`

          default: attested_device_actor

        - `external_client_id: string`

        - `kid_hash: string`

        - `ip_address: optional string or null`

        - `user_agent: optional string or null`

    - `id: optional string`

      Unique identifier for the activity e.g. 'activity_abcd1234'

    - `created_at: optional string`

      When this activity occurred.

      format: date-time

    - `organization_id: optional string or null`

      Organization ID this activity is associated with

    - `organization_uuid: optional string or null`

      Organization UUID where the activity occurred. Null when the activity is not tied to an organization (for example, login and logout events or calls to the Compliance API).

  - `OrgCreationBlocked object`

    Organization creation was blocked.

    - `type: optional "org_creation_blocked"`

      default: org_creation_blocked

    - `actor: APIActor or UserActor or UnauthenticatedUserActor or 9 more`

      - `APIActor object`

        - `type: optional "api_actor"`

          default: api_actor

        - `api_key_id: string`

        - `ip_address: string`

        - `user_agent: string`

      - `UserActor object`

        - `type: optional "user_actor"`

          default: user_actor

        - `email_address: string`

          format: email

        - `ip_address: string`

        - `user_agent: string`

        - `user_id: string`

      - `UnauthenticatedUserActor object`

        - `type: optional "unauthenticated_user_actor"`

          default: unauthenticated_user_actor

        - `ip_address: string`

        - `user_agent: string`

        - `unauthenticated_email_address: optional string or null`

          format: email

      - `AnthropicActor object`

        - `type: optional "anthropic_actor"`

          default: anthropic_actor

        - `email_address: optional string or null`

          format: email

      - `SystemActor object`

        Automated background processing performed by Anthropic systems, acting
        without a user or customer credential.

        - `type: optional "system_actor"`

          default: system_actor

        - `service: optional string or null`

          Name of the automated process that performed the action, when known.

      - `AgentActor object`

        An agent acting under its own identity rather than a user's.

        - `type: optional "agent_actor"`

          default: agent_actor

        - `agent_id: string`

          The agent's ID, such as "cagt_01HX...".

      - `AdminAPIKeyActor object`

        - `type: optional "admin_api_key_actor"`

          default: admin_api_key_actor

        - `admin_api_key_id: string`

        - `ip_address: string`

        - `user_agent: string`

      - `ServiceAccountActor object`

        - `type: optional "service_account_actor"`

          default: service_account_actor

        - `ip_address: string`

        - `service_account_id: string`

        - `user_agent: string`

      - `ScimDirectorySyncActor object`

        - `type: optional "scim_directory_sync_actor"`

          default: scim_directory_sync_actor

        - `directory_id: string`

        - `workos_event_id: string`

        - `idp_connection_type: optional string or null`

      - `FederatedIdentityActor object`

        A federated external workload authenticated via a verified OIDC token.

        Carries the verified issuer, subject, and audience claims from the
        presented JWT.

        - `type: optional "federated_identity_actor"`

          default: federated_identity_actor

        - `issuer: string`

        - `subject: string`

        - `audience: optional array of string`

        - `ip_address: optional string or null`

        - `user_agent: optional string or null`

      - `FederatedActor object`

        An external identity asserted by a trusted provider — a cloud-provider
        gateway or a customer-registered federation issuer — acting without an
        Anthropic-provisioned account or service account.

        - `type: optional "federated_actor"`

          default: federated_actor

        - `provider: Aws or Azure or Gcp or Oidc`

          - `Aws object`

            Asserting party: the AWS account the organization is bound to.

            - `type: optional "aws"`

              default: aws

            - `account_id: string`

            - `signed_principal: string`

              The AWS-signed ARN of the IAM principal that requested the token.

          - `Azure object`

            Asserting party: the Azure subscription the organization is bound to.

            - `type: optional "azure"`

              default: azure

            - `subscription_id: string`

          - `Gcp object`

            Asserting party: the GCP project the organization is bound to.

            - `type: optional "gcp"`

              default: gcp

            - `project_number: string`

          - `Oidc object`

            Asserting party: a customer-registered OIDC federation issuer.

            - `type: optional "oidc"`

              default: oidc

            - `issuer: optional string or null`

              The federation issuer's URL. Null when the presented credential failed verification.

        - `ip_address: optional string or null`

        - `subject: optional string or null`

          The provider's verified identifier for the caller; its form depends on the provider.

        - `user_agent: optional string or null`

      - `AttestedDeviceActor object`

        An attested mobile device authenticated via Apple App Attest.

        - `type: optional "attested_device_actor"`

          default: attested_device_actor

        - `external_client_id: string`

        - `kid_hash: string`

        - `ip_address: optional string or null`

        - `user_agent: optional string or null`

    - `id: optional string`

      Unique identifier for the activity e.g. 'activity_abcd1234'

    - `created_at: optional string`

      When this activity occurred.

      format: date-time

    - `organization_id: optional string or null`

      Organization ID this activity is associated with

    - `organization_uuid: optional string or null`

      Organization UUID where the activity occurred. Null when the activity is not tied to an organization (for example, login and logout events or calls to the Compliance API).

    - `reason: optional string or null`

      "blocked" when the organization started preventing users with an email address at one of its verified domains from creating new organizations, "unblocked" when it stopped.

  - `OrgDataExportAccessed object`

    Organization data export file was accessed/downloaded via signed URL.

    - `type: optional "org_data_export_accessed"`

      default: org_data_export_accessed

    - `actor: APIActor or UserActor or UnauthenticatedUserActor or 9 more`

      - `APIActor object`

        - `type: optional "api_actor"`

          default: api_actor

        - `api_key_id: string`

        - `ip_address: string`

        - `user_agent: string`

      - `UserActor object`

        - `type: optional "user_actor"`

          default: user_actor

        - `email_address: string`

          format: email

        - `ip_address: string`

        - `user_agent: string`

        - `user_id: string`

      - `UnauthenticatedUserActor object`

        - `type: optional "unauthenticated_user_actor"`

          default: unauthenticated_user_actor

        - `ip_address: string`

        - `user_agent: string`

        - `unauthenticated_email_address: optional string or null`

          format: email

      - `AnthropicActor object`

        - `type: optional "anthropic_actor"`

          default: anthropic_actor

        - `email_address: optional string or null`

          format: email

      - `SystemActor object`

        Automated background processing performed by Anthropic systems, acting
        without a user or customer credential.

        - `type: optional "system_actor"`

          default: system_actor

        - `service: optional string or null`

          Name of the automated process that performed the action, when known.

      - `AgentActor object`

        An agent acting under its own identity rather than a user's.

        - `type: optional "agent_actor"`

          default: agent_actor

        - `agent_id: string`

          The agent's ID, such as "cagt_01HX...".

      - `AdminAPIKeyActor object`

        - `type: optional "admin_api_key_actor"`

          default: admin_api_key_actor

        - `admin_api_key_id: string`

        - `ip_address: string`

        - `user_agent: string`

      - `ServiceAccountActor object`

        - `type: optional "service_account_actor"`

          default: service_account_actor

        - `ip_address: string`

        - `service_account_id: string`

        - `user_agent: string`

      - `ScimDirectorySyncActor object`

        - `type: optional "scim_directory_sync_actor"`

          default: scim_directory_sync_actor

        - `directory_id: string`

        - `workos_event_id: string`

        - `idp_connection_type: optional string or null`

      - `FederatedIdentityActor object`

        A federated external workload authenticated via a verified OIDC token.

        Carries the verified issuer, subject, and audience claims from the
        presented JWT.

        - `type: optional "federated_identity_actor"`

          default: federated_identity_actor

        - `issuer: string`

        - `subject: string`

        - `audience: optional array of string`

        - `ip_address: optional string or null`

        - `user_agent: optional string or null`

      - `FederatedActor object`

        An external identity asserted by a trusted provider — a cloud-provider
        gateway or a customer-registered federation issuer — acting without an
        Anthropic-provisioned account or service account.

        - `type: optional "federated_actor"`

          default: federated_actor

        - `provider: Aws or Azure or Gcp or Oidc`

          - `Aws object`

            Asserting party: the AWS account the organization is bound to.

            - `type: optional "aws"`

              default: aws

            - `account_id: string`

            - `signed_principal: string`

              The AWS-signed ARN of the IAM principal that requested the token.

          - `Azure object`

            Asserting party: the Azure subscription the organization is bound to.

            - `type: optional "azure"`

              default: azure

            - `subscription_id: string`

          - `Gcp object`

            Asserting party: the GCP project the organization is bound to.

            - `type: optional "gcp"`

              default: gcp

            - `project_number: string`

          - `Oidc object`

            Asserting party: a customer-registered OIDC federation issuer.

            - `type: optional "oidc"`

              default: oidc

            - `issuer: optional string or null`

              The federation issuer's URL. Null when the presented credential failed verification.

        - `ip_address: optional string or null`

        - `subject: optional string or null`

          The provider's verified identifier for the caller; its form depends on the provider.

        - `user_agent: optional string or null`

      - `AttestedDeviceActor object`

        An attested mobile device authenticated via Apple App Attest.

        - `type: optional "attested_device_actor"`

          default: attested_device_actor

        - `external_client_id: string`

        - `kid_hash: string`

        - `ip_address: optional string or null`

        - `user_agent: optional string or null`

    - `id: optional string`

      Unique identifier for the activity e.g. 'activity_abcd1234'

    - `created_at: optional string`

      When this activity occurred.

      format: date-time

    - `export_type: optional "conversations" or "unspecified" or "workbench" or null`

      Which data set was downloaded. Absent on records written before this field was introduced.

      - `"conversations"`

      - `"unspecified"`

      - `"workbench"`

    - `organization_id: optional string or null`

      Organization ID this activity is associated with

    - `organization_uuid: optional string or null`

      Organization UUID where the activity occurred. Null when the activity is not tied to an organization (for example, login and logout events or calls to the Compliance API).

    - `scope: optional "member_own_data" or "unspecified" or null`

      Breadth of the export: 'member_own_data' when it holds only the requesting member's own data. Absent on every other export, and on records written before this field was introduced.

      - `"member_own_data"`

      - `"unspecified"`

  - `OrgDataExportCompleted object`

    Organization data export was completed.

    - `type: optional "org_data_export_completed"`

      default: org_data_export_completed

    - `actor: APIActor or UserActor or UnauthenticatedUserActor or 9 more`

      - `APIActor object`

        - `type: optional "api_actor"`

          default: api_actor

        - `api_key_id: string`

        - `ip_address: string`

        - `user_agent: string`

      - `UserActor object`

        - `type: optional "user_actor"`

          default: user_actor

        - `email_address: string`

          format: email

        - `ip_address: string`

        - `user_agent: string`

        - `user_id: string`

      - `UnauthenticatedUserActor object`

        - `type: optional "unauthenticated_user_actor"`

          default: unauthenticated_user_actor

        - `ip_address: string`

        - `user_agent: string`

        - `unauthenticated_email_address: optional string or null`

          format: email

      - `AnthropicActor object`

        - `type: optional "anthropic_actor"`

          default: anthropic_actor

        - `email_address: optional string or null`

          format: email

      - `SystemActor object`

        Automated background processing performed by Anthropic systems, acting
        without a user or customer credential.

        - `type: optional "system_actor"`

          default: system_actor

        - `service: optional string or null`

          Name of the automated process that performed the action, when known.

      - `AgentActor object`

        An agent acting under its own identity rather than a user's.

        - `type: optional "agent_actor"`

          default: agent_actor

        - `agent_id: string`

          The agent's ID, such as "cagt_01HX...".

      - `AdminAPIKeyActor object`

        - `type: optional "admin_api_key_actor"`

          default: admin_api_key_actor

        - `admin_api_key_id: string`

        - `ip_address: string`

        - `user_agent: string`

      - `ServiceAccountActor object`

        - `type: optional "service_account_actor"`

          default: service_account_actor

        - `ip_address: string`

        - `service_account_id: string`

        - `user_agent: string`

      - `ScimDirectorySyncActor object`

        - `type: optional "scim_directory_sync_actor"`

          default: scim_directory_sync_actor

        - `directory_id: string`

        - `workos_event_id: string`

        - `idp_connection_type: optional string or null`

      - `FederatedIdentityActor object`

        A federated external workload authenticated via a verified OIDC token.

        Carries the verified issuer, subject, and audience claims from the
        presented JWT.

        - `type: optional "federated_identity_actor"`

          default: federated_identity_actor

        - `issuer: string`

        - `subject: string`

        - `audience: optional array of string`

        - `ip_address: optional string or null`

        - `user_agent: optional string or null`

      - `FederatedActor object`

        An external identity asserted by a trusted provider — a cloud-provider
        gateway or a customer-registered federation issuer — acting without an
        Anthropic-provisioned account or service account.

        - `type: optional "federated_actor"`

          default: federated_actor

        - `provider: Aws or Azure or Gcp or Oidc`

          - `Aws object`

            Asserting party: the AWS account the organization is bound to.

            - `type: optional "aws"`

              default: aws

            - `account_id: string`

            - `signed_principal: string`

              The AWS-signed ARN of the IAM principal that requested the token.

          - `Azure object`

            Asserting party: the Azure subscription the organization is bound to.

            - `type: optional "azure"`

              default: azure

            - `subscription_id: string`

          - `Gcp object`

            Asserting party: the GCP project the organization is bound to.

            - `type: optional "gcp"`

              default: gcp

            - `project_number: string`

          - `Oidc object`

            Asserting party: a customer-registered OIDC federation issuer.

            - `type: optional "oidc"`

              default: oidc

            - `issuer: optional string or null`

              The federation issuer's URL. Null when the presented credential failed verification.

        - `ip_address: optional string or null`

        - `subject: optional string or null`

          The provider's verified identifier for the caller; its form depends on the provider.

        - `user_agent: optional string or null`

      - `AttestedDeviceActor object`

        An attested mobile device authenticated via Apple App Attest.

        - `type: optional "attested_device_actor"`

          default: attested_device_actor

        - `external_client_id: string`

        - `kid_hash: string`

        - `ip_address: optional string or null`

        - `user_agent: optional string or null`

    - `id: optional string`

      Unique identifier for the activity e.g. 'activity_abcd1234'

    - `created_at: optional string`

      When this activity occurred.

      format: date-time

    - `export_type: optional "conversations" or "unspecified" or "workbench" or null`

      Which data set was exported. Absent on records written before this field was introduced.

      - `"conversations"`

      - `"unspecified"`

      - `"workbench"`

    - `organization_id: optional string or null`

      Organization ID this activity is associated with

    - `organization_uuid: optional string or null`

      Organization UUID where the activity occurred. Null when the activity is not tied to an organization (for example, login and logout events or calls to the Compliance API).

    - `scope: optional "member_own_data" or "unspecified" or null`

      Breadth of the export: 'member_own_data' when it holds only the requesting member's own data. Absent on every other export, and on records written before this field was introduced.

      - `"member_own_data"`

      - `"unspecified"`

  - `OrgDataExportStarted object`

    Organization data export was started.

    - `type: optional "org_data_export_started"`

      default: org_data_export_started

    - `actor: APIActor or UserActor or UnauthenticatedUserActor or 9 more`

      - `APIActor object`

        - `type: optional "api_actor"`

          default: api_actor

        - `api_key_id: string`

        - `ip_address: string`

        - `user_agent: string`

      - `UserActor object`

        - `type: optional "user_actor"`

          default: user_actor

        - `email_address: string`

          format: email

        - `ip_address: string`

        - `user_agent: string`

        - `user_id: string`

      - `UnauthenticatedUserActor object`

        - `type: optional "unauthenticated_user_actor"`

          default: unauthenticated_user_actor

        - `ip_address: string`

        - `user_agent: string`

        - `unauthenticated_email_address: optional string or null`

          format: email

      - `AnthropicActor object`

        - `type: optional "anthropic_actor"`

          default: anthropic_actor

        - `email_address: optional string or null`

          format: email

      - `SystemActor object`

        Automated background processing performed by Anthropic systems, acting
        without a user or customer credential.

        - `type: optional "system_actor"`

          default: system_actor

        - `service: optional string or null`

          Name of the automated process that performed the action, when known.

      - `AgentActor object`

        An agent acting under its own identity rather than a user's.

        - `type: optional "agent_actor"`

          default: agent_actor

        - `agent_id: string`

          The agent's ID, such as "cagt_01HX...".

      - `AdminAPIKeyActor object`

        - `type: optional "admin_api_key_actor"`

          default: admin_api_key_actor

        - `admin_api_key_id: string`

        - `ip_address: string`

        - `user_agent: string`

      - `ServiceAccountActor object`

        - `type: optional "service_account_actor"`

          default: service_account_actor

        - `ip_address: string`

        - `service_account_id: string`

        - `user_agent: string`

      - `ScimDirectorySyncActor object`

        - `type: optional "scim_directory_sync_actor"`

          default: scim_directory_sync_actor

        - `directory_id: string`

        - `workos_event_id: string`

        - `idp_connection_type: optional string or null`

      - `FederatedIdentityActor object`

        A federated external workload authenticated via a verified OIDC token.

        Carries the verified issuer, subject, and audience claims from the
        presented JWT.

        - `type: optional "federated_identity_actor"`

          default: federated_identity_actor

        - `issuer: string`

        - `subject: string`

        - `audience: optional array of string`

        - `ip_address: optional string or null`

        - `user_agent: optional string or null`

      - `FederatedActor object`

        An external identity asserted by a trusted provider — a cloud-provider
        gateway or a customer-registered federation issuer — acting without an
        Anthropic-provisioned account or service account.

        - `type: optional "federated_actor"`

          default: federated_actor

        - `provider: Aws or Azure or Gcp or Oidc`

          - `Aws object`

            Asserting party: the AWS account the organization is bound to.

            - `type: optional "aws"`

              default: aws

            - `account_id: string`

            - `signed_principal: string`

              The AWS-signed ARN of the IAM principal that requested the token.

          - `Azure object`

            Asserting party: the Azure subscription the organization is bound to.

            - `type: optional "azure"`

              default: azure

            - `subscription_id: string`

          - `Gcp object`

            Asserting party: the GCP project the organization is bound to.

            - `type: optional "gcp"`

              default: gcp

            - `project_number: string`

          - `Oidc object`

            Asserting party: a customer-registered OIDC federation issuer.

            - `type: optional "oidc"`

              default: oidc

            - `issuer: optional string or null`

              The federation issuer's URL. Null when the presented credential failed verification.

        - `ip_address: optional string or null`

        - `subject: optional string or null`

          The provider's verified identifier for the caller; its form depends on the provider.

        - `user_agent: optional string or null`

      - `AttestedDeviceActor object`

        An attested mobile device authenticated via Apple App Attest.

        - `type: optional "attested_device_actor"`

          default: attested_device_actor

        - `external_client_id: string`

        - `kid_hash: string`

        - `ip_address: optional string or null`

        - `user_agent: optional string or null`

    - `id: optional string`

      Unique identifier for the activity e.g. 'activity_abcd1234'

    - `created_at: optional string`

      When this activity occurred.

      format: date-time

    - `export_type: optional "conversations" or "unspecified" or "workbench" or null`

      Which data set was exported. Absent on records written before this field was introduced.

      - `"conversations"`

      - `"unspecified"`

      - `"workbench"`

    - `organization_id: optional string or null`

      Organization ID this activity is associated with

    - `organization_uuid: optional string or null`

      Organization UUID where the activity occurred. Null when the activity is not tied to an organization (for example, login and logout events or calls to the Compliance API).

    - `scope: optional "member_own_data" or "organization" or "unspecified" or null`

      Breadth of the export: 'member_own_data' when it holds only the requesting member's own data. Absent on every other export, and on records written before this field was introduced.

      - `"member_own_data"`

      - `"organization"`

      - `"unspecified"`

  - `OrgDataResidencyUpdated object`

    The organization's inference data residency settings were updated.

    - `type: optional "org_data_residency_updated"`

      default: org_data_residency_updated

    - `actor: APIActor or UserActor or UnauthenticatedUserActor or 9 more`

      - `APIActor object`

        - `type: optional "api_actor"`

          default: api_actor

        - `api_key_id: string`

        - `ip_address: string`

        - `user_agent: string`

      - `UserActor object`

        - `type: optional "user_actor"`

          default: user_actor

        - `email_address: string`

          format: email

        - `ip_address: string`

        - `user_agent: string`

        - `user_id: string`

      - `UnauthenticatedUserActor object`

        - `type: optional "unauthenticated_user_actor"`

          default: unauthenticated_user_actor

        - `ip_address: string`

        - `user_agent: string`

        - `unauthenticated_email_address: optional string or null`

          format: email

      - `AnthropicActor object`

        - `type: optional "anthropic_actor"`

          default: anthropic_actor

        - `email_address: optional string or null`

          format: email

      - `SystemActor object`

        Automated background processing performed by Anthropic systems, acting
        without a user or customer credential.

        - `type: optional "system_actor"`

          default: system_actor

        - `service: optional string or null`

          Name of the automated process that performed the action, when known.

      - `AgentActor object`

        An agent acting under its own identity rather than a user's.

        - `type: optional "agent_actor"`

          default: agent_actor

        - `agent_id: string`

          The agent's ID, such as "cagt_01HX...".

      - `AdminAPIKeyActor object`

        - `type: optional "admin_api_key_actor"`

          default: admin_api_key_actor

        - `admin_api_key_id: string`

        - `ip_address: string`

        - `user_agent: string`

      - `ServiceAccountActor object`

        - `type: optional "service_account_actor"`

          default: service_account_actor

        - `ip_address: string`

        - `service_account_id: string`

        - `user_agent: string`

      - `ScimDirectorySyncActor object`

        - `type: optional "scim_directory_sync_actor"`

          default: scim_directory_sync_actor

        - `directory_id: string`

        - `workos_event_id: string`

        - `idp_connection_type: optional string or null`

      - `FederatedIdentityActor object`

        A federated external workload authenticated via a verified OIDC token.

        Carries the verified issuer, subject, and audience claims from the
        presented JWT.

        - `type: optional "federated_identity_actor"`

          default: federated_identity_actor

        - `issuer: string`

        - `subject: string`

        - `audience: optional array of string`

        - `ip_address: optional string or null`

        - `user_agent: optional string or null`

      - `FederatedActor object`

        An external identity asserted by a trusted provider — a cloud-provider
        gateway or a customer-registered federation issuer — acting without an
        Anthropic-provisioned account or service account.

        - `type: optional "federated_actor"`

          default: federated_actor

        - `provider: Aws or Azure or Gcp or Oidc`

          - `Aws object`

            Asserting party: the AWS account the organization is bound to.

            - `type: optional "aws"`

              default: aws

            - `account_id: string`

            - `signed_principal: string`

              The AWS-signed ARN of the IAM principal that requested the token.

          - `Azure object`

            Asserting party: the Azure subscription the organization is bound to.

            - `type: optional "azure"`

              default: azure

            - `subscription_id: string`

          - `Gcp object`

            Asserting party: the GCP project the organization is bound to.

            - `type: optional "gcp"`

              default: gcp

            - `project_number: string`

          - `Oidc object`

            Asserting party: a customer-registered OIDC federation issuer.

            - `type: optional "oidc"`

              default: oidc

            - `issuer: optional string or null`

              The federation issuer's URL. Null when the presented credential failed verification.

        - `ip_address: optional string or null`

        - `subject: optional string or null`

          The provider's verified identifier for the caller; its form depends on the provider.

        - `user_agent: optional string or null`

      - `AttestedDeviceActor object`

        An attested mobile device authenticated via Apple App Attest.

        - `type: optional "attested_device_actor"`

          default: attested_device_actor

        - `external_client_id: string`

        - `kid_hash: string`

        - `ip_address: optional string or null`

        - `user_agent: optional string or null`

    - `id: optional string`

      Unique identifier for the activity e.g. 'activity_abcd1234'

    - `created_at: optional string`

      When this activity occurred.

      format: date-time

    - `organization_id: optional string or null`

      Organization ID this activity is associated with

    - `organization_uuid: optional string or null`

      Organization UUID where the activity occurred. Null when the activity is not tied to an organization (for example, login and logout events or calls to the Compliance API).

    - `updates: optional array of object`

      The field-level changes applied in this update

      - `type: "allowed_inference_geos" or "default_inference_geo" or "unspecified"`

        The data residency setting that changed

        - `"allowed_inference_geos"`

        - `"default_inference_geo"`

        - `"unspecified"`

      - `current_value: optional string or null`

        Setting value immediately after this change. For allowed_inference_geos: a comma-separated list of geo codes (e.g. 'global,us'), or the literal 'unrestricted'. For default_inference_geo: a single geo code.

      - `previous_value: optional string or null`

        Setting value immediately before this change. For allowed_inference_geos: a comma-separated list of geo codes (e.g. 'global,us'), or the literal 'unrestricted'. For default_inference_geo: a single geo code.

  - `OrgDeletedViaBulk object`

    Organization was deleted via bulk operation.

    - `type: optional "org_deleted_via_bulk"`

      default: org_deleted_via_bulk

    - `actor: APIActor or UserActor or UnauthenticatedUserActor or 9 more`

      - `APIActor object`

        - `type: optional "api_actor"`

          default: api_actor

        - `api_key_id: string`

        - `ip_address: string`

        - `user_agent: string`

      - `UserActor object`

        - `type: optional "user_actor"`

          default: user_actor

        - `email_address: string`

          format: email

        - `ip_address: string`

        - `user_agent: string`

        - `user_id: string`

      - `UnauthenticatedUserActor object`

        - `type: optional "unauthenticated_user_actor"`

          default: unauthenticated_user_actor

        - `ip_address: string`

        - `user_agent: string`

        - `unauthenticated_email_address: optional string or null`

          format: email

      - `AnthropicActor object`

        - `type: optional "anthropic_actor"`

          default: anthropic_actor

        - `email_address: optional string or null`

          format: email

      - `SystemActor object`

        Automated background processing performed by Anthropic systems, acting
        without a user or customer credential.

        - `type: optional "system_actor"`

          default: system_actor

        - `service: optional string or null`

          Name of the automated process that performed the action, when known.

      - `AgentActor object`

        An agent acting under its own identity rather than a user's.

        - `type: optional "agent_actor"`

          default: agent_actor

        - `agent_id: string`

          The agent's ID, such as "cagt_01HX...".

      - `AdminAPIKeyActor object`

        - `type: optional "admin_api_key_actor"`

          default: admin_api_key_actor

        - `admin_api_key_id: string`

        - `ip_address: string`

        - `user_agent: string`

      - `ServiceAccountActor object`

        - `type: optional "service_account_actor"`

          default: service_account_actor

        - `ip_address: string`

        - `service_account_id: string`

        - `user_agent: string`

      - `ScimDirectorySyncActor object`

        - `type: optional "scim_directory_sync_actor"`

          default: scim_directory_sync_actor

        - `directory_id: string`

        - `workos_event_id: string`

        - `idp_connection_type: optional string or null`

      - `FederatedIdentityActor object`

        A federated external workload authenticated via a verified OIDC token.

        Carries the verified issuer, subject, and audience claims from the
        presented JWT.

        - `type: optional "federated_identity_actor"`

          default: federated_identity_actor

        - `issuer: string`

        - `subject: string`

        - `audience: optional array of string`

        - `ip_address: optional string or null`

        - `user_agent: optional string or null`

      - `FederatedActor object`

        An external identity asserted by a trusted provider — a cloud-provider
        gateway or a customer-registered federation issuer — acting without an
        Anthropic-provisioned account or service account.

        - `type: optional "federated_actor"`

          default: federated_actor

        - `provider: Aws or Azure or Gcp or Oidc`

          - `Aws object`

            Asserting party: the AWS account the organization is bound to.

            - `type: optional "aws"`

              default: aws

            - `account_id: string`

            - `signed_principal: string`

              The AWS-signed ARN of the IAM principal that requested the token.

          - `Azure object`

            Asserting party: the Azure subscription the organization is bound to.

            - `type: optional "azure"`

              default: azure

            - `subscription_id: string`

          - `Gcp object`

            Asserting party: the GCP project the organization is bound to.

            - `type: optional "gcp"`

              default: gcp

            - `project_number: string`

          - `Oidc object`

            Asserting party: a customer-registered OIDC federation issuer.

            - `type: optional "oidc"`

              default: oidc

            - `issuer: optional string or null`

              The federation issuer's URL. Null when the presented credential failed verification.

        - `ip_address: optional string or null`

        - `subject: optional string or null`

          The provider's verified identifier for the caller; its form depends on the provider.

        - `user_agent: optional string or null`

      - `AttestedDeviceActor object`

        An attested mobile device authenticated via Apple App Attest.

        - `type: optional "attested_device_actor"`

          default: attested_device_actor

        - `external_client_id: string`

        - `kid_hash: string`

        - `ip_address: optional string or null`

        - `user_agent: optional string or null`

    - `id: optional string`

      Unique identifier for the activity e.g. 'activity_abcd1234'

    - `created_at: optional string`

      When this activity occurred.

      format: date-time

    - `organization_id: optional string or null`

      Organization ID this activity is associated with

    - `organization_uuid: optional string or null`

      Organization UUID where the activity occurred. Null when the activity is not tied to an organization (for example, login and logout events or calls to the Compliance API).

  - `OrgDeletionRequested object`

    Organization deletion was requested.

    - `type: optional "org_deletion_requested"`

      default: org_deletion_requested

    - `actor: APIActor or UserActor or UnauthenticatedUserActor or 9 more`

      - `APIActor object`

        - `type: optional "api_actor"`

          default: api_actor

        - `api_key_id: string`

        - `ip_address: string`

        - `user_agent: string`

      - `UserActor object`

        - `type: optional "user_actor"`

          default: user_actor

        - `email_address: string`

          format: email

        - `ip_address: string`

        - `user_agent: string`

        - `user_id: string`

      - `UnauthenticatedUserActor object`

        - `type: optional "unauthenticated_user_actor"`

          default: unauthenticated_user_actor

        - `ip_address: string`

        - `user_agent: string`

        - `unauthenticated_email_address: optional string or null`

          format: email

      - `AnthropicActor object`

        - `type: optional "anthropic_actor"`

          default: anthropic_actor

        - `email_address: optional string or null`

          format: email

      - `SystemActor object`

        Automated background processing performed by Anthropic systems, acting
        without a user or customer credential.

        - `type: optional "system_actor"`

          default: system_actor

        - `service: optional string or null`

          Name of the automated process that performed the action, when known.

      - `AgentActor object`

        An agent acting under its own identity rather than a user's.

        - `type: optional "agent_actor"`

          default: agent_actor

        - `agent_id: string`

          The agent's ID, such as "cagt_01HX...".

      - `AdminAPIKeyActor object`

        - `type: optional "admin_api_key_actor"`

          default: admin_api_key_actor

        - `admin_api_key_id: string`

        - `ip_address: string`

        - `user_agent: string`

      - `ServiceAccountActor object`

        - `type: optional "service_account_actor"`

          default: service_account_actor

        - `ip_address: string`

        - `service_account_id: string`

        - `user_agent: string`

      - `ScimDirectorySyncActor object`

        - `type: optional "scim_directory_sync_actor"`

          default: scim_directory_sync_actor

        - `directory_id: string`

        - `workos_event_id: string`

        - `idp_connection_type: optional string or null`

      - `FederatedIdentityActor object`

        A federated external workload authenticated via a verified OIDC token.

        Carries the verified issuer, subject, and audience claims from the
        presented JWT.

        - `type: optional "federated_identity_actor"`

          default: federated_identity_actor

        - `issuer: string`

        - `subject: string`

        - `audience: optional array of string`

        - `ip_address: optional string or null`

        - `user_agent: optional string or null`

      - `FederatedActor object`

        An external identity asserted by a trusted provider — a cloud-provider
        gateway or a customer-registered federation issuer — acting without an
        Anthropic-provisioned account or service account.

        - `type: optional "federated_actor"`

          default: federated_actor

        - `provider: Aws or Azure or Gcp or Oidc`

          - `Aws object`

            Asserting party: the AWS account the organization is bound to.

            - `type: optional "aws"`

              default: aws

            - `account_id: string`

            - `signed_principal: string`

              The AWS-signed ARN of the IAM principal that requested the token.

          - `Azure object`

            Asserting party: the Azure subscription the organization is bound to.

            - `type: optional "azure"`

              default: azure

            - `subscription_id: string`

          - `Gcp object`

            Asserting party: the GCP project the organization is bound to.

            - `type: optional "gcp"`

              default: gcp

            - `project_number: string`

          - `Oidc object`

            Asserting party: a customer-registered OIDC federation issuer.

            - `type: optional "oidc"`

              default: oidc

            - `issuer: optional string or null`

              The federation issuer's URL. Null when the presented credential failed verification.

        - `ip_address: optional string or null`

        - `subject: optional string or null`

          The provider's verified identifier for the caller; its form depends on the provider.

        - `user_agent: optional string or null`

      - `AttestedDeviceActor object`

        An attested mobile device authenticated via Apple App Attest.

        - `type: optional "attested_device_actor"`

          default: attested_device_actor

        - `external_client_id: string`

        - `kid_hash: string`

        - `ip_address: optional string or null`

        - `user_agent: optional string or null`

    - `id: optional string`

      Unique identifier for the activity e.g. 'activity_abcd1234'

    - `created_at: optional string`

      When this activity occurred.

      format: date-time

    - `organization_id: optional string or null`

      Organization ID this activity is associated with

    - `organization_uuid: optional string or null`

      Organization UUID where the activity occurred. Null when the activity is not tied to an organization (for example, login and logout events or calls to the Compliance API).

  - `OrgDirectoryResyncCompleted object`

    Organization directory resync completed successfully.

    - `type: optional "org_directory_resync_completed"`

      default: org_directory_resync_completed

    - `actor: APIActor or UserActor or UnauthenticatedUserActor or 9 more`

      - `APIActor object`

        - `type: optional "api_actor"`

          default: api_actor

        - `api_key_id: string`

        - `ip_address: string`

        - `user_agent: string`

      - `UserActor object`

        - `type: optional "user_actor"`

          default: user_actor

        - `email_address: string`

          format: email

        - `ip_address: string`

        - `user_agent: string`

        - `user_id: string`

      - `UnauthenticatedUserActor object`

        - `type: optional "unauthenticated_user_actor"`

          default: unauthenticated_user_actor

        - `ip_address: string`

        - `user_agent: string`

        - `unauthenticated_email_address: optional string or null`

          format: email

      - `AnthropicActor object`

        - `type: optional "anthropic_actor"`

          default: anthropic_actor

        - `email_address: optional string or null`

          format: email

      - `SystemActor object`

        Automated background processing performed by Anthropic systems, acting
        without a user or customer credential.

        - `type: optional "system_actor"`

          default: system_actor

        - `service: optional string or null`

          Name of the automated process that performed the action, when known.

      - `AgentActor object`

        An agent acting under its own identity rather than a user's.

        - `type: optional "agent_actor"`

          default: agent_actor

        - `agent_id: string`

          The agent's ID, such as "cagt_01HX...".

      - `AdminAPIKeyActor object`

        - `type: optional "admin_api_key_actor"`

          default: admin_api_key_actor

        - `admin_api_key_id: string`

        - `ip_address: string`

        - `user_agent: string`

      - `ServiceAccountActor object`

        - `type: optional "service_account_actor"`

          default: service_account_actor

        - `ip_address: string`

        - `service_account_id: string`

        - `user_agent: string`

      - `ScimDirectorySyncActor object`

        - `type: optional "scim_directory_sync_actor"`

          default: scim_directory_sync_actor

        - `directory_id: string`

        - `workos_event_id: string`

        - `idp_connection_type: optional string or null`

      - `FederatedIdentityActor object`

        A federated external workload authenticated via a verified OIDC token.

        Carries the verified issuer, subject, and audience claims from the
        presented JWT.

        - `type: optional "federated_identity_actor"`

          default: federated_identity_actor

        - `issuer: string`

        - `subject: string`

        - `audience: optional array of string`

        - `ip_address: optional string or null`

        - `user_agent: optional string or null`

      - `FederatedActor object`

        An external identity asserted by a trusted provider — a cloud-provider
        gateway or a customer-registered federation issuer — acting without an
        Anthropic-provisioned account or service account.

        - `type: optional "federated_actor"`

          default: federated_actor

        - `provider: Aws or Azure or Gcp or Oidc`

          - `Aws object`

            Asserting party: the AWS account the organization is bound to.

            - `type: optional "aws"`

              default: aws

            - `account_id: string`

            - `signed_principal: string`

              The AWS-signed ARN of the IAM principal that requested the token.

          - `Azure object`

            Asserting party: the Azure subscription the organization is bound to.

            - `type: optional "azure"`

              default: azure

            - `subscription_id: string`

          - `Gcp object`

            Asserting party: the GCP project the organization is bound to.

            - `type: optional "gcp"`

              default: gcp

            - `project_number: string`

          - `Oidc object`

            Asserting party: a customer-registered OIDC federation issuer.

            - `type: optional "oidc"`

              default: oidc

            - `issuer: optional string or null`

              The federation issuer's URL. Null when the presented credential failed verification.

        - `ip_address: optional string or null`

        - `subject: optional string or null`

          The provider's verified identifier for the caller; its form depends on the provider.

        - `user_agent: optional string or null`

      - `AttestedDeviceActor object`

        An attested mobile device authenticated via Apple App Attest.

        - `type: optional "attested_device_actor"`

          default: attested_device_actor

        - `external_client_id: string`

        - `kid_hash: string`

        - `ip_address: optional string or null`

        - `user_agent: optional string or null`

    - `resync_uuid: string`

      UUID identifying the directory resync run that completed.

    - `id: optional string`

      Unique identifier for the activity e.g. 'activity_abcd1234'

    - `created_at: optional string`

      When this activity occurred.

      format: date-time

    - `organization_id: optional string or null`

      Organization ID this activity is associated with

    - `organization_uuid: optional string or null`

      Organization UUID where the activity occurred. Null when the activity is not tied to an organization (for example, login and logout events or calls to the Compliance API).

  - `OrgDirectoryResyncFailed object`

    Organization directory resync failed.

    - `type: optional "org_directory_resync_failed"`

      default: org_directory_resync_failed

    - `actor: APIActor or UserActor or UnauthenticatedUserActor or 9 more`

      - `APIActor object`

        - `type: optional "api_actor"`

          default: api_actor

        - `api_key_id: string`

        - `ip_address: string`

        - `user_agent: string`

      - `UserActor object`

        - `type: optional "user_actor"`

          default: user_actor

        - `email_address: string`

          format: email

        - `ip_address: string`

        - `user_agent: string`

        - `user_id: string`

      - `UnauthenticatedUserActor object`

        - `type: optional "unauthenticated_user_actor"`

          default: unauthenticated_user_actor

        - `ip_address: string`

        - `user_agent: string`

        - `unauthenticated_email_address: optional string or null`

          format: email

      - `AnthropicActor object`

        - `type: optional "anthropic_actor"`

          default: anthropic_actor

        - `email_address: optional string or null`

          format: email

      - `SystemActor object`

        Automated background processing performed by Anthropic systems, acting
        without a user or customer credential.

        - `type: optional "system_actor"`

          default: system_actor

        - `service: optional string or null`

          Name of the automated process that performed the action, when known.

      - `AgentActor object`

        An agent acting under its own identity rather than a user's.

        - `type: optional "agent_actor"`

          default: agent_actor

        - `agent_id: string`

          The agent's ID, such as "cagt_01HX...".

      - `AdminAPIKeyActor object`

        - `type: optional "admin_api_key_actor"`

          default: admin_api_key_actor

        - `admin_api_key_id: string`

        - `ip_address: string`

        - `user_agent: string`

      - `ServiceAccountActor object`

        - `type: optional "service_account_actor"`

          default: service_account_actor

        - `ip_address: string`

        - `service_account_id: string`

        - `user_agent: string`

      - `ScimDirectorySyncActor object`

        - `type: optional "scim_directory_sync_actor"`

          default: scim_directory_sync_actor

        - `directory_id: string`

        - `workos_event_id: string`

        - `idp_connection_type: optional string or null`

      - `FederatedIdentityActor object`

        A federated external workload authenticated via a verified OIDC token.

        Carries the verified issuer, subject, and audience claims from the
        presented JWT.

        - `type: optional "federated_identity_actor"`

          default: federated_identity_actor

        - `issuer: string`

        - `subject: string`

        - `audience: optional array of string`

        - `ip_address: optional string or null`

        - `user_agent: optional string or null`

      - `FederatedActor object`

        An external identity asserted by a trusted provider — a cloud-provider
        gateway or a customer-registered federation issuer — acting without an
        Anthropic-provisioned account or service account.

        - `type: optional "federated_actor"`

          default: federated_actor

        - `provider: Aws or Azure or Gcp or Oidc`

          - `Aws object`

            Asserting party: the AWS account the organization is bound to.

            - `type: optional "aws"`

              default: aws

            - `account_id: string`

            - `signed_principal: string`

              The AWS-signed ARN of the IAM principal that requested the token.

          - `Azure object`

            Asserting party: the Azure subscription the organization is bound to.

            - `type: optional "azure"`

              default: azure

            - `subscription_id: string`

          - `Gcp object`

            Asserting party: the GCP project the organization is bound to.

            - `type: optional "gcp"`

              default: gcp

            - `project_number: string`

          - `Oidc object`

            Asserting party: a customer-registered OIDC federation issuer.

            - `type: optional "oidc"`

              default: oidc

            - `issuer: optional string or null`

              The federation issuer's URL. Null when the presented credential failed verification.

        - `ip_address: optional string or null`

        - `subject: optional string or null`

          The provider's verified identifier for the caller; its form depends on the provider.

        - `user_agent: optional string or null`

      - `AttestedDeviceActor object`

        An attested mobile device authenticated via Apple App Attest.

        - `type: optional "attested_device_actor"`

          default: attested_device_actor

        - `external_client_id: string`

        - `kid_hash: string`

        - `ip_address: optional string or null`

        - `user_agent: optional string or null`

    - `resync_uuid: string`

      UUID identifying the directory resync run that failed.

    - `id: optional string`

      Unique identifier for the activity e.g. 'activity_abcd1234'

    - `created_at: optional string`

      When this activity occurred.

      format: date-time

    - `organization_id: optional string or null`

      Organization ID this activity is associated with

    - `organization_uuid: optional string or null`

      Organization UUID where the activity occurred. Null when the activity is not tied to an organization (for example, login and logout events or calls to the Compliance API).

  - `OrgDirectoryResyncStarted object`

    Organization directory resync was started asynchronously.

    - `type: optional "org_directory_resync_started"`

      default: org_directory_resync_started

    - `actor: APIActor or UserActor or UnauthenticatedUserActor or 9 more`

      - `APIActor object`

        - `type: optional "api_actor"`

          default: api_actor

        - `api_key_id: string`

        - `ip_address: string`

        - `user_agent: string`

      - `UserActor object`

        - `type: optional "user_actor"`

          default: user_actor

        - `email_address: string`

          format: email

        - `ip_address: string`

        - `user_agent: string`

        - `user_id: string`

      - `UnauthenticatedUserActor object`

        - `type: optional "unauthenticated_user_actor"`

          default: unauthenticated_user_actor

        - `ip_address: string`

        - `user_agent: string`

        - `unauthenticated_email_address: optional string or null`

          format: email

      - `AnthropicActor object`

        - `type: optional "anthropic_actor"`

          default: anthropic_actor

        - `email_address: optional string or null`

          format: email

      - `SystemActor object`

        Automated background processing performed by Anthropic systems, acting
        without a user or customer credential.

        - `type: optional "system_actor"`

          default: system_actor

        - `service: optional string or null`

          Name of the automated process that performed the action, when known.

      - `AgentActor object`

        An agent acting under its own identity rather than a user's.

        - `type: optional "agent_actor"`

          default: agent_actor

        - `agent_id: string`

          The agent's ID, such as "cagt_01HX...".

      - `AdminAPIKeyActor object`

        - `type: optional "admin_api_key_actor"`

          default: admin_api_key_actor

        - `admin_api_key_id: string`

        - `ip_address: string`

        - `user_agent: string`

      - `ServiceAccountActor object`

        - `type: optional "service_account_actor"`

          default: service_account_actor

        - `ip_address: string`

        - `service_account_id: string`

        - `user_agent: string`

      - `ScimDirectorySyncActor object`

        - `type: optional "scim_directory_sync_actor"`

          default: scim_directory_sync_actor

        - `directory_id: string`

        - `workos_event_id: string`

        - `idp_connection_type: optional string or null`

      - `FederatedIdentityActor object`

        A federated external workload authenticated via a verified OIDC token.

        Carries the verified issuer, subject, and audience claims from the
        presented JWT.

        - `type: optional "federated_identity_actor"`

          default: federated_identity_actor

        - `issuer: string`

        - `subject: string`

        - `audience: optional array of string`

        - `ip_address: optional string or null`

        - `user_agent: optional string or null`

      - `FederatedActor object`

        An external identity asserted by a trusted provider — a cloud-provider
        gateway or a customer-registered federation issuer — acting without an
        Anthropic-provisioned account or service account.

        - `type: optional "federated_actor"`

          default: federated_actor

        - `provider: Aws or Azure or Gcp or Oidc`

          - `Aws object`

            Asserting party: the AWS account the organization is bound to.

            - `type: optional "aws"`

              default: aws

            - `account_id: string`

            - `signed_principal: string`

              The AWS-signed ARN of the IAM principal that requested the token.

          - `Azure object`

            Asserting party: the Azure subscription the organization is bound to.

            - `type: optional "azure"`

              default: azure

            - `subscription_id: string`

          - `Gcp object`

            Asserting party: the GCP project the organization is bound to.

            - `type: optional "gcp"`

              default: gcp

            - `project_number: string`

          - `Oidc object`

            Asserting party: a customer-registered OIDC federation issuer.

            - `type: optional "oidc"`

              default: oidc

            - `issuer: optional string or null`

              The federation issuer's URL. Null when the presented credential failed verification.

        - `ip_address: optional string or null`

        - `subject: optional string or null`

          The provider's verified identifier for the caller; its form depends on the provider.

        - `user_agent: optional string or null`

      - `AttestedDeviceActor object`

        An attested mobile device authenticated via Apple App Attest.

        - `type: optional "attested_device_actor"`

          default: attested_device_actor

        - `external_client_id: string`

        - `kid_hash: string`

        - `ip_address: optional string or null`

        - `user_agent: optional string or null`

    - `resync_uuid: string`

      UUID identifying this directory resync run

    - `id: optional string`

      Unique identifier for the activity e.g. 'activity_abcd1234'

    - `created_at: optional string`

      When this activity occurred.

      format: date-time

    - `organization_id: optional string or null`

      Organization ID this activity is associated with

    - `organization_uuid: optional string or null`

      Organization UUID where the activity occurred. Null when the activity is not tied to an organization (for example, login and logout events or calls to the Compliance API).

    - `sync_destinations: optional array of string`

      Sync destinations the resync targets (for example, accounts and rbac)

  - `OrgDirectorySyncActivated object`

    Organization directory sync was activated.

    - `type: optional "org_directory_sync_activated"`

      default: org_directory_sync_activated

    - `actor: APIActor or UserActor or UnauthenticatedUserActor or 9 more`

      - `APIActor object`

        - `type: optional "api_actor"`

          default: api_actor

        - `api_key_id: string`

        - `ip_address: string`

        - `user_agent: string`

      - `UserActor object`

        - `type: optional "user_actor"`

          default: user_actor

        - `email_address: string`

          format: email

        - `ip_address: string`

        - `user_agent: string`

        - `user_id: string`

      - `UnauthenticatedUserActor object`

        - `type: optional "unauthenticated_user_actor"`

          default: unauthenticated_user_actor

        - `ip_address: string`

        - `user_agent: string`

        - `unauthenticated_email_address: optional string or null`

          format: email

      - `AnthropicActor object`

        - `type: optional "anthropic_actor"`

          default: anthropic_actor

        - `email_address: optional string or null`

          format: email

      - `SystemActor object`

        Automated background processing performed by Anthropic systems, acting
        without a user or customer credential.

        - `type: optional "system_actor"`

          default: system_actor

        - `service: optional string or null`

          Name of the automated process that performed the action, when known.

      - `AgentActor object`

        An agent acting under its own identity rather than a user's.

        - `type: optional "agent_actor"`

          default: agent_actor

        - `agent_id: string`

          The agent's ID, such as "cagt_01HX...".

      - `AdminAPIKeyActor object`

        - `type: optional "admin_api_key_actor"`

          default: admin_api_key_actor

        - `admin_api_key_id: string`

        - `ip_address: string`

        - `user_agent: string`

      - `ServiceAccountActor object`

        - `type: optional "service_account_actor"`

          default: service_account_actor

        - `ip_address: string`

        - `service_account_id: string`

        - `user_agent: string`

      - `ScimDirectorySyncActor object`

        - `type: optional "scim_directory_sync_actor"`

          default: scim_directory_sync_actor

        - `directory_id: string`

        - `workos_event_id: string`

        - `idp_connection_type: optional string or null`

      - `FederatedIdentityActor object`

        A federated external workload authenticated via a verified OIDC token.

        Carries the verified issuer, subject, and audience claims from the
        presented JWT.

        - `type: optional "federated_identity_actor"`

          default: federated_identity_actor

        - `issuer: string`

        - `subject: string`

        - `audience: optional array of string`

        - `ip_address: optional string or null`

        - `user_agent: optional string or null`

      - `FederatedActor object`

        An external identity asserted by a trusted provider — a cloud-provider
        gateway or a customer-registered federation issuer — acting without an
        Anthropic-provisioned account or service account.

        - `type: optional "federated_actor"`

          default: federated_actor

        - `provider: Aws or Azure or Gcp or Oidc`

          - `Aws object`

            Asserting party: the AWS account the organization is bound to.

            - `type: optional "aws"`

              default: aws

            - `account_id: string`

            - `signed_principal: string`

              The AWS-signed ARN of the IAM principal that requested the token.

          - `Azure object`

            Asserting party: the Azure subscription the organization is bound to.

            - `type: optional "azure"`

              default: azure

            - `subscription_id: string`

          - `Gcp object`

            Asserting party: the GCP project the organization is bound to.

            - `type: optional "gcp"`

              default: gcp

            - `project_number: string`

          - `Oidc object`

            Asserting party: a customer-registered OIDC federation issuer.

            - `type: optional "oidc"`

              default: oidc

            - `issuer: optional string or null`

              The federation issuer's URL. Null when the presented credential failed verification.

        - `ip_address: optional string or null`

        - `subject: optional string or null`

          The provider's verified identifier for the caller; its form depends on the provider.

        - `user_agent: optional string or null`

      - `AttestedDeviceActor object`

        An attested mobile device authenticated via Apple App Attest.

        - `type: optional "attested_device_actor"`

          default: attested_device_actor

        - `external_client_id: string`

        - `kid_hash: string`

        - `ip_address: optional string or null`

        - `user_agent: optional string or null`

    - `id: optional string`

      Unique identifier for the activity e.g. 'activity_abcd1234'

    - `created_at: optional string`

      When this activity occurred.

      format: date-time

    - `organization_id: optional string or null`

      Organization ID this activity is associated with

    - `organization_uuid: optional string or null`

      Organization UUID where the activity occurred. Null when the activity is not tied to an organization (for example, login and logout events or calls to the Compliance API).

  - `OrgDirectorySyncAddInitiated object`

    Organization directory sync setup was initiated.

    - `type: optional "org_directory_sync_add_initiated"`

      default: org_directory_sync_add_initiated

    - `actor: APIActor or UserActor or UnauthenticatedUserActor or 9 more`

      - `APIActor object`

        - `type: optional "api_actor"`

          default: api_actor

        - `api_key_id: string`

        - `ip_address: string`

        - `user_agent: string`

      - `UserActor object`

        - `type: optional "user_actor"`

          default: user_actor

        - `email_address: string`

          format: email

        - `ip_address: string`

        - `user_agent: string`

        - `user_id: string`

      - `UnauthenticatedUserActor object`

        - `type: optional "unauthenticated_user_actor"`

          default: unauthenticated_user_actor

        - `ip_address: string`

        - `user_agent: string`

        - `unauthenticated_email_address: optional string or null`

          format: email

      - `AnthropicActor object`

        - `type: optional "anthropic_actor"`

          default: anthropic_actor

        - `email_address: optional string or null`

          format: email

      - `SystemActor object`

        Automated background processing performed by Anthropic systems, acting
        without a user or customer credential.

        - `type: optional "system_actor"`

          default: system_actor

        - `service: optional string or null`

          Name of the automated process that performed the action, when known.

      - `AgentActor object`

        An agent acting under its own identity rather than a user's.

        - `type: optional "agent_actor"`

          default: agent_actor

        - `agent_id: string`

          The agent's ID, such as "cagt_01HX...".

      - `AdminAPIKeyActor object`

        - `type: optional "admin_api_key_actor"`

          default: admin_api_key_actor

        - `admin_api_key_id: string`

        - `ip_address: string`

        - `user_agent: string`

      - `ServiceAccountActor object`

        - `type: optional "service_account_actor"`

          default: service_account_actor

        - `ip_address: string`

        - `service_account_id: string`

        - `user_agent: string`

      - `ScimDirectorySyncActor object`

        - `type: optional "scim_directory_sync_actor"`

          default: scim_directory_sync_actor

        - `directory_id: string`

        - `workos_event_id: string`

        - `idp_connection_type: optional string or null`

      - `FederatedIdentityActor object`

        A federated external workload authenticated via a verified OIDC token.

        Carries the verified issuer, subject, and audience claims from the
        presented JWT.

        - `type: optional "federated_identity_actor"`

          default: federated_identity_actor

        - `issuer: string`

        - `subject: string`

        - `audience: optional array of string`

        - `ip_address: optional string or null`

        - `user_agent: optional string or null`

      - `FederatedActor object`

        An external identity asserted by a trusted provider — a cloud-provider
        gateway or a customer-registered federation issuer — acting without an
        Anthropic-provisioned account or service account.

        - `type: optional "federated_actor"`

          default: federated_actor

        - `provider: Aws or Azure or Gcp or Oidc`

          - `Aws object`

            Asserting party: the AWS account the organization is bound to.

            - `type: optional "aws"`

              default: aws

            - `account_id: string`

            - `signed_principal: string`

              The AWS-signed ARN of the IAM principal that requested the token.

          - `Azure object`

            Asserting party: the Azure subscription the organization is bound to.

            - `type: optional "azure"`

              default: azure

            - `subscription_id: string`

          - `Gcp object`

            Asserting party: the GCP project the organization is bound to.

            - `type: optional "gcp"`

              default: gcp

            - `project_number: string`

          - `Oidc object`

            Asserting party: a customer-registered OIDC federation issuer.

            - `type: optional "oidc"`

              default: oidc

            - `issuer: optional string or null`

              The federation issuer's URL. Null when the presented credential failed verification.

        - `ip_address: optional string or null`

        - `subject: optional string or null`

          The provider's verified identifier for the caller; its form depends on the provider.

        - `user_agent: optional string or null`

      - `AttestedDeviceActor object`

        An attested mobile device authenticated via Apple App Attest.

        - `type: optional "attested_device_actor"`

          default: attested_device_actor

        - `external_client_id: string`

        - `kid_hash: string`

        - `ip_address: optional string or null`

        - `user_agent: optional string or null`

    - `id: optional string`

      Unique identifier for the activity e.g. 'activity_abcd1234'

    - `created_at: optional string`

      When this activity occurred.

      format: date-time

    - `organization_id: optional string or null`

      Organization ID this activity is associated with

    - `organization_uuid: optional string or null`

      Organization UUID where the activity occurred. Null when the activity is not tied to an organization (for example, login and logout events or calls to the Compliance API).

  - `OrgDirectorySyncDeleted object`

    Organization directory sync was deleted.

    - `type: optional "org_directory_sync_deleted"`

      default: org_directory_sync_deleted

    - `actor: APIActor or UserActor or UnauthenticatedUserActor or 9 more`

      - `APIActor object`

        - `type: optional "api_actor"`

          default: api_actor

        - `api_key_id: string`

        - `ip_address: string`

        - `user_agent: string`

      - `UserActor object`

        - `type: optional "user_actor"`

          default: user_actor

        - `email_address: string`

          format: email

        - `ip_address: string`

        - `user_agent: string`

        - `user_id: string`

      - `UnauthenticatedUserActor object`

        - `type: optional "unauthenticated_user_actor"`

          default: unauthenticated_user_actor

        - `ip_address: string`

        - `user_agent: string`

        - `unauthenticated_email_address: optional string or null`

          format: email

      - `AnthropicActor object`

        - `type: optional "anthropic_actor"`

          default: anthropic_actor

        - `email_address: optional string or null`

          format: email

      - `SystemActor object`

        Automated background processing performed by Anthropic systems, acting
        without a user or customer credential.

        - `type: optional "system_actor"`

          default: system_actor

        - `service: optional string or null`

          Name of the automated process that performed the action, when known.

      - `AgentActor object`

        An agent acting under its own identity rather than a user's.

        - `type: optional "agent_actor"`

          default: agent_actor

        - `agent_id: string`

          The agent's ID, such as "cagt_01HX...".

      - `AdminAPIKeyActor object`

        - `type: optional "admin_api_key_actor"`

          default: admin_api_key_actor

        - `admin_api_key_id: string`

        - `ip_address: string`

        - `user_agent: string`

      - `ServiceAccountActor object`

        - `type: optional "service_account_actor"`

          default: service_account_actor

        - `ip_address: string`

        - `service_account_id: string`

        - `user_agent: string`

      - `ScimDirectorySyncActor object`

        - `type: optional "scim_directory_sync_actor"`

          default: scim_directory_sync_actor

        - `directory_id: string`

        - `workos_event_id: string`

        - `idp_connection_type: optional string or null`

      - `FederatedIdentityActor object`

        A federated external workload authenticated via a verified OIDC token.

        Carries the verified issuer, subject, and audience claims from the
        presented JWT.

        - `type: optional "federated_identity_actor"`

          default: federated_identity_actor

        - `issuer: string`

        - `subject: string`

        - `audience: optional array of string`

        - `ip_address: optional string or null`

        - `user_agent: optional string or null`

      - `FederatedActor object`

        An external identity asserted by a trusted provider — a cloud-provider
        gateway or a customer-registered federation issuer — acting without an
        Anthropic-provisioned account or service account.

        - `type: optional "federated_actor"`

          default: federated_actor

        - `provider: Aws or Azure or Gcp or Oidc`

          - `Aws object`

            Asserting party: the AWS account the organization is bound to.

            - `type: optional "aws"`

              default: aws

            - `account_id: string`

            - `signed_principal: string`

              The AWS-signed ARN of the IAM principal that requested the token.

          - `Azure object`

            Asserting party: the Azure subscription the organization is bound to.

            - `type: optional "azure"`

              default: azure

            - `subscription_id: string`

          - `Gcp object`

            Asserting party: the GCP project the organization is bound to.

            - `type: optional "gcp"`

              default: gcp

            - `project_number: string`

          - `Oidc object`

            Asserting party: a customer-registered OIDC federation issuer.

            - `type: optional "oidc"`

              default: oidc

            - `issuer: optional string or null`

              The federation issuer's URL. Null when the presented credential failed verification.

        - `ip_address: optional string or null`

        - `subject: optional string or null`

          The provider's verified identifier for the caller; its form depends on the provider.

        - `user_agent: optional string or null`

      - `AttestedDeviceActor object`

        An attested mobile device authenticated via Apple App Attest.

        - `type: optional "attested_device_actor"`

          default: attested_device_actor

        - `external_client_id: string`

        - `kid_hash: string`

        - `ip_address: optional string or null`

        - `user_agent: optional string or null`

    - `id: optional string`

      Unique identifier for the activity e.g. 'activity_abcd1234'

    - `created_at: optional string`

      When this activity occurred.

      format: date-time

    - `organization_id: optional string or null`

      Organization ID this activity is associated with

    - `organization_uuid: optional string or null`

      Organization UUID where the activity occurred. Null when the activity is not tied to an organization (for example, login and logout events or calls to the Compliance API).

  - `OrgDiscoverabilityDisabled object`

    Admin disabled organization discoverability.

    - `type: optional "org_discoverability_disabled"`

      default: org_discoverability_disabled

    - `actor: APIActor or UserActor or UnauthenticatedUserActor or 9 more`

      - `APIActor object`

        - `type: optional "api_actor"`

          default: api_actor

        - `api_key_id: string`

        - `ip_address: string`

        - `user_agent: string`

      - `UserActor object`

        - `type: optional "user_actor"`

          default: user_actor

        - `email_address: string`

          format: email

        - `ip_address: string`

        - `user_agent: string`

        - `user_id: string`

      - `UnauthenticatedUserActor object`

        - `type: optional "unauthenticated_user_actor"`

          default: unauthenticated_user_actor

        - `ip_address: string`

        - `user_agent: string`

        - `unauthenticated_email_address: optional string or null`

          format: email

      - `AnthropicActor object`

        - `type: optional "anthropic_actor"`

          default: anthropic_actor

        - `email_address: optional string or null`

          format: email

      - `SystemActor object`

        Automated background processing performed by Anthropic systems, acting
        without a user or customer credential.

        - `type: optional "system_actor"`

          default: system_actor

        - `service: optional string or null`

          Name of the automated process that performed the action, when known.

      - `AgentActor object`

        An agent acting under its own identity rather than a user's.

        - `type: optional "agent_actor"`

          default: agent_actor

        - `agent_id: string`

          The agent's ID, such as "cagt_01HX...".

      - `AdminAPIKeyActor object`

        - `type: optional "admin_api_key_actor"`

          default: admin_api_key_actor

        - `admin_api_key_id: string`

        - `ip_address: string`

        - `user_agent: string`

      - `ServiceAccountActor object`

        - `type: optional "service_account_actor"`

          default: service_account_actor

        - `ip_address: string`

        - `service_account_id: string`

        - `user_agent: string`

      - `ScimDirectorySyncActor object`

        - `type: optional "scim_directory_sync_actor"`

          default: scim_directory_sync_actor

        - `directory_id: string`

        - `workos_event_id: string`

        - `idp_connection_type: optional string or null`

      - `FederatedIdentityActor object`

        A federated external workload authenticated via a verified OIDC token.

        Carries the verified issuer, subject, and audience claims from the
        presented JWT.

        - `type: optional "federated_identity_actor"`

          default: federated_identity_actor

        - `issuer: string`

        - `subject: string`

        - `audience: optional array of string`

        - `ip_address: optional string or null`

        - `user_agent: optional string or null`

      - `FederatedActor object`

        An external identity asserted by a trusted provider — a cloud-provider
        gateway or a customer-registered federation issuer — acting without an
        Anthropic-provisioned account or service account.

        - `type: optional "federated_actor"`

          default: federated_actor

        - `provider: Aws or Azure or Gcp or Oidc`

          - `Aws object`

            Asserting party: the AWS account the organization is bound to.

            - `type: optional "aws"`

              default: aws

            - `account_id: string`

            - `signed_principal: string`

              The AWS-signed ARN of the IAM principal that requested the token.

          - `Azure object`

            Asserting party: the Azure subscription the organization is bound to.

            - `type: optional "azure"`

              default: azure

            - `subscription_id: string`

          - `Gcp object`

            Asserting party: the GCP project the organization is bound to.

            - `type: optional "gcp"`

              default: gcp

            - `project_number: string`

          - `Oidc object`

            Asserting party: a customer-registered OIDC federation issuer.

            - `type: optional "oidc"`

              default: oidc

            - `issuer: optional string or null`

              The federation issuer's URL. Null when the presented credential failed verification.

        - `ip_address: optional string or null`

        - `subject: optional string or null`

          The provider's verified identifier for the caller; its form depends on the provider.

        - `user_agent: optional string or null`

      - `AttestedDeviceActor object`

        An attested mobile device authenticated via Apple App Attest.

        - `type: optional "attested_device_actor"`

          default: attested_device_actor

        - `external_client_id: string`

        - `kid_hash: string`

        - `ip_address: optional string or null`

        - `user_agent: optional string or null`

    - `id: optional string`

      Unique identifier for the activity e.g. 'activity_abcd1234'

    - `created_at: optional string`

      When this activity occurred.

      format: date-time

    - `organization_id: optional string or null`

      Organization ID this activity is associated with

    - `organization_uuid: optional string or null`

      Organization UUID where the activity occurred. Null when the activity is not tied to an organization (for example, login and logout events or calls to the Compliance API).

  - `OrgDiscoverabilityEnabled object`

    Admin enabled organization discoverability.

    - `type: optional "org_discoverability_enabled"`

      default: org_discoverability_enabled

    - `actor: APIActor or UserActor or UnauthenticatedUserActor or 9 more`

      - `APIActor object`

        - `type: optional "api_actor"`

          default: api_actor

        - `api_key_id: string`

        - `ip_address: string`

        - `user_agent: string`

      - `UserActor object`

        - `type: optional "user_actor"`

          default: user_actor

        - `email_address: string`

          format: email

        - `ip_address: string`

        - `user_agent: string`

        - `user_id: string`

      - `UnauthenticatedUserActor object`

        - `type: optional "unauthenticated_user_actor"`

          default: unauthenticated_user_actor

        - `ip_address: string`

        - `user_agent: string`

        - `unauthenticated_email_address: optional string or null`

          format: email

      - `AnthropicActor object`

        - `type: optional "anthropic_actor"`

          default: anthropic_actor

        - `email_address: optional string or null`

          format: email

      - `SystemActor object`

        Automated background processing performed by Anthropic systems, acting
        without a user or customer credential.

        - `type: optional "system_actor"`

          default: system_actor

        - `service: optional string or null`

          Name of the automated process that performed the action, when known.

      - `AgentActor object`

        An agent acting under its own identity rather than a user's.

        - `type: optional "agent_actor"`

          default: agent_actor

        - `agent_id: string`

          The agent's ID, such as "cagt_01HX...".

      - `AdminAPIKeyActor object`

        - `type: optional "admin_api_key_actor"`

          default: admin_api_key_actor

        - `admin_api_key_id: string`

        - `ip_address: string`

        - `user_agent: string`

      - `ServiceAccountActor object`

        - `type: optional "service_account_actor"`

          default: service_account_actor

        - `ip_address: string`

        - `service_account_id: string`

        - `user_agent: string`

      - `ScimDirectorySyncActor object`

        - `type: optional "scim_directory_sync_actor"`

          default: scim_directory_sync_actor

        - `directory_id: string`

        - `workos_event_id: string`

        - `idp_connection_type: optional string or null`

      - `FederatedIdentityActor object`

        A federated external workload authenticated via a verified OIDC token.

        Carries the verified issuer, subject, and audience claims from the
        presented JWT.

        - `type: optional "federated_identity_actor"`

          default: federated_identity_actor

        - `issuer: string`

        - `subject: string`

        - `audience: optional array of string`

        - `ip_address: optional string or null`

        - `user_agent: optional string or null`

      - `FederatedActor object`

        An external identity asserted by a trusted provider — a cloud-provider
        gateway or a customer-registered federation issuer — acting without an
        Anthropic-provisioned account or service account.

        - `type: optional "federated_actor"`

          default: federated_actor

        - `provider: Aws or Azure or Gcp or Oidc`

          - `Aws object`

            Asserting party: the AWS account the organization is bound to.

            - `type: optional "aws"`

              default: aws

            - `account_id: string`

            - `signed_principal: string`

              The AWS-signed ARN of the IAM principal that requested the token.

          - `Azure object`

            Asserting party: the Azure subscription the organization is bound to.

            - `type: optional "azure"`

              default: azure

            - `subscription_id: string`

          - `Gcp object`

            Asserting party: the GCP project the organization is bound to.

            - `type: optional "gcp"`

              default: gcp

            - `project_number: string`

          - `Oidc object`

            Asserting party: a customer-registered OIDC federation issuer.

            - `type: optional "oidc"`

              default: oidc

            - `issuer: optional string or null`

              The federation issuer's URL. Null when the presented credential failed verification.

        - `ip_address: optional string or null`

        - `subject: optional string or null`

          The provider's verified identifier for the caller; its form depends on the provider.

        - `user_agent: optional string or null`

      - `AttestedDeviceActor object`

        An attested mobile device authenticated via Apple App Attest.

        - `type: optional "attested_device_actor"`

          default: attested_device_actor

        - `external_client_id: string`

        - `kid_hash: string`

        - `ip_address: optional string or null`

        - `user_agent: optional string or null`

    - `id: optional string`

      Unique identifier for the activity e.g. 'activity_abcd1234'

    - `created_at: optional string`

      When this activity occurred.

      format: date-time

    - `organization_id: optional string or null`

      Organization ID this activity is associated with

    - `organization_uuid: optional string or null`

      Organization UUID where the activity occurred. Null when the activity is not tied to an organization (for example, login and logout events or calls to the Compliance API).

  - `OrgDiscoverabilitySettingsUpdated object`

    Admin updated organization discoverability settings.

    - `type: optional "org_discoverability_settings_updated"`

      default: org_discoverability_settings_updated

    - `actor: APIActor or UserActor or UnauthenticatedUserActor or 9 more`

      - `APIActor object`

        - `type: optional "api_actor"`

          default: api_actor

        - `api_key_id: string`

        - `ip_address: string`

        - `user_agent: string`

      - `UserActor object`

        - `type: optional "user_actor"`

          default: user_actor

        - `email_address: string`

          format: email

        - `ip_address: string`

        - `user_agent: string`

        - `user_id: string`

      - `UnauthenticatedUserActor object`

        - `type: optional "unauthenticated_user_actor"`

          default: unauthenticated_user_actor

        - `ip_address: string`

        - `user_agent: string`

        - `unauthenticated_email_address: optional string or null`

          format: email

      - `AnthropicActor object`

        - `type: optional "anthropic_actor"`

          default: anthropic_actor

        - `email_address: optional string or null`

          format: email

      - `SystemActor object`

        Automated background processing performed by Anthropic systems, acting
        without a user or customer credential.

        - `type: optional "system_actor"`

          default: system_actor

        - `service: optional string or null`

          Name of the automated process that performed the action, when known.

      - `AgentActor object`

        An agent acting under its own identity rather than a user's.

        - `type: optional "agent_actor"`

          default: agent_actor

        - `agent_id: string`

          The agent's ID, such as "cagt_01HX...".

      - `AdminAPIKeyActor object`

        - `type: optional "admin_api_key_actor"`

          default: admin_api_key_actor

        - `admin_api_key_id: string`

        - `ip_address: string`

        - `user_agent: string`

      - `ServiceAccountActor object`

        - `type: optional "service_account_actor"`

          default: service_account_actor

        - `ip_address: string`

        - `service_account_id: string`

        - `user_agent: string`

      - `ScimDirectorySyncActor object`

        - `type: optional "scim_directory_sync_actor"`

          default: scim_directory_sync_actor

        - `directory_id: string`

        - `workos_event_id: string`

        - `idp_connection_type: optional string or null`

      - `FederatedIdentityActor object`

        A federated external workload authenticated via a verified OIDC token.

        Carries the verified issuer, subject, and audience claims from the
        presented JWT.

        - `type: optional "federated_identity_actor"`

          default: federated_identity_actor

        - `issuer: string`

        - `subject: string`

        - `audience: optional array of string`

        - `ip_address: optional string or null`

        - `user_agent: optional string or null`

      - `FederatedActor object`

        An external identity asserted by a trusted provider — a cloud-provider
        gateway or a customer-registered federation issuer — acting without an
        Anthropic-provisioned account or service account.

        - `type: optional "federated_actor"`

          default: federated_actor

        - `provider: Aws or Azure or Gcp or Oidc`

          - `Aws object`

            Asserting party: the AWS account the organization is bound to.

            - `type: optional "aws"`

              default: aws

            - `account_id: string`

            - `signed_principal: string`

              The AWS-signed ARN of the IAM principal that requested the token.

          - `Azure object`

            Asserting party: the Azure subscription the organization is bound to.

            - `type: optional "azure"`

              default: azure

            - `subscription_id: string`

          - `Gcp object`

            Asserting party: the GCP project the organization is bound to.

            - `type: optional "gcp"`

              default: gcp

            - `project_number: string`

          - `Oidc object`

            Asserting party: a customer-registered OIDC federation issuer.

            - `type: optional "oidc"`

              default: oidc

            - `issuer: optional string or null`

              The federation issuer's URL. Null when the presented credential failed verification.

        - `ip_address: optional string or null`

        - `subject: optional string or null`

          The provider's verified identifier for the caller; its form depends on the provider.

        - `user_agent: optional string or null`

      - `AttestedDeviceActor object`

        An attested mobile device authenticated via Apple App Attest.

        - `type: optional "attested_device_actor"`

          default: attested_device_actor

        - `external_client_id: string`

        - `kid_hash: string`

        - `ip_address: optional string or null`

        - `user_agent: optional string or null`

    - `id: optional string`

      Unique identifier for the activity e.g. 'activity_abcd1234'

    - `created_at: optional string`

      When this activity occurred.

      format: date-time

    - `organization_id: optional string or null`

      Organization ID this activity is associated with

    - `organization_uuid: optional string or null`

      Organization UUID where the activity occurred. Null when the activity is not tied to an organization (for example, login and logout events or calls to the Compliance API).

  - `OrgDomainAddInitiated object`

    Organization domain verification was initiated.

    - `type: optional "org_domain_add_initiated"`

      default: org_domain_add_initiated

    - `actor: APIActor or UserActor or UnauthenticatedUserActor or 9 more`

      - `APIActor object`

        - `type: optional "api_actor"`

          default: api_actor

        - `api_key_id: string`

        - `ip_address: string`

        - `user_agent: string`

      - `UserActor object`

        - `type: optional "user_actor"`

          default: user_actor

        - `email_address: string`

          format: email

        - `ip_address: string`

        - `user_agent: string`

        - `user_id: string`

      - `UnauthenticatedUserActor object`

        - `type: optional "unauthenticated_user_actor"`

          default: unauthenticated_user_actor

        - `ip_address: string`

        - `user_agent: string`

        - `unauthenticated_email_address: optional string or null`

          format: email

      - `AnthropicActor object`

        - `type: optional "anthropic_actor"`

          default: anthropic_actor

        - `email_address: optional string or null`

          format: email

      - `SystemActor object`

        Automated background processing performed by Anthropic systems, acting
        without a user or customer credential.

        - `type: optional "system_actor"`

          default: system_actor

        - `service: optional string or null`

          Name of the automated process that performed the action, when known.

      - `AgentActor object`

        An agent acting under its own identity rather than a user's.

        - `type: optional "agent_actor"`

          default: agent_actor

        - `agent_id: string`

          The agent's ID, such as "cagt_01HX...".

      - `AdminAPIKeyActor object`

        - `type: optional "admin_api_key_actor"`

          default: admin_api_key_actor

        - `admin_api_key_id: string`

        - `ip_address: string`

        - `user_agent: string`

      - `ServiceAccountActor object`

        - `type: optional "service_account_actor"`

          default: service_account_actor

        - `ip_address: string`

        - `service_account_id: string`

        - `user_agent: string`

      - `ScimDirectorySyncActor object`

        - `type: optional "scim_directory_sync_actor"`

          default: scim_directory_sync_actor

        - `directory_id: string`

        - `workos_event_id: string`

        - `idp_connection_type: optional string or null`

      - `FederatedIdentityActor object`

        A federated external workload authenticated via a verified OIDC token.

        Carries the verified issuer, subject, and audience claims from the
        presented JWT.

        - `type: optional "federated_identity_actor"`

          default: federated_identity_actor

        - `issuer: string`

        - `subject: string`

        - `audience: optional array of string`

        - `ip_address: optional string or null`

        - `user_agent: optional string or null`

      - `FederatedActor object`

        An external identity asserted by a trusted provider — a cloud-provider
        gateway or a customer-registered federation issuer — acting without an
        Anthropic-provisioned account or service account.

        - `type: optional "federated_actor"`

          default: federated_actor

        - `provider: Aws or Azure or Gcp or Oidc`

          - `Aws object`

            Asserting party: the AWS account the organization is bound to.

            - `type: optional "aws"`

              default: aws

            - `account_id: string`

            - `signed_principal: string`

              The AWS-signed ARN of the IAM principal that requested the token.

          - `Azure object`

            Asserting party: the Azure subscription the organization is bound to.

            - `type: optional "azure"`

              default: azure

            - `subscription_id: string`

          - `Gcp object`

            Asserting party: the GCP project the organization is bound to.

            - `type: optional "gcp"`

              default: gcp

            - `project_number: string`

          - `Oidc object`

            Asserting party: a customer-registered OIDC federation issuer.

            - `type: optional "oidc"`

              default: oidc

            - `issuer: optional string or null`

              The federation issuer's URL. Null when the presented credential failed verification.

        - `ip_address: optional string or null`

        - `subject: optional string or null`

          The provider's verified identifier for the caller; its form depends on the provider.

        - `user_agent: optional string or null`

      - `AttestedDeviceActor object`

        An attested mobile device authenticated via Apple App Attest.

        - `type: optional "attested_device_actor"`

          default: attested_device_actor

        - `external_client_id: string`

        - `kid_hash: string`

        - `ip_address: optional string or null`

        - `user_agent: optional string or null`

    - `id: optional string`

      Unique identifier for the activity e.g. 'activity_abcd1234'

    - `created_at: optional string`

      When this activity occurred.

      format: date-time

    - `organization_id: optional string or null`

      Organization ID this activity is associated with

    - `organization_uuid: optional string or null`

      Organization UUID where the activity occurred. Null when the activity is not tied to an organization (for example, login and logout events or calls to the Compliance API).

  - `OrgDomainRemoved object`

    Organization domain was removed.

    - `type: optional "org_domain_removed"`

      default: org_domain_removed

    - `actor: APIActor or UserActor or UnauthenticatedUserActor or 9 more`

      - `APIActor object`

        - `type: optional "api_actor"`

          default: api_actor

        - `api_key_id: string`

        - `ip_address: string`

        - `user_agent: string`

      - `UserActor object`

        - `type: optional "user_actor"`

          default: user_actor

        - `email_address: string`

          format: email

        - `ip_address: string`

        - `user_agent: string`

        - `user_id: string`

      - `UnauthenticatedUserActor object`

        - `type: optional "unauthenticated_user_actor"`

          default: unauthenticated_user_actor

        - `ip_address: string`

        - `user_agent: string`

        - `unauthenticated_email_address: optional string or null`

          format: email

      - `AnthropicActor object`

        - `type: optional "anthropic_actor"`

          default: anthropic_actor

        - `email_address: optional string or null`

          format: email

      - `SystemActor object`

        Automated background processing performed by Anthropic systems, acting
        without a user or customer credential.

        - `type: optional "system_actor"`

          default: system_actor

        - `service: optional string or null`

          Name of the automated process that performed the action, when known.

      - `AgentActor object`

        An agent acting under its own identity rather than a user's.

        - `type: optional "agent_actor"`

          default: agent_actor

        - `agent_id: string`

          The agent's ID, such as "cagt_01HX...".

      - `AdminAPIKeyActor object`

        - `type: optional "admin_api_key_actor"`

          default: admin_api_key_actor

        - `admin_api_key_id: string`

        - `ip_address: string`

        - `user_agent: string`

      - `ServiceAccountActor object`

        - `type: optional "service_account_actor"`

          default: service_account_actor

        - `ip_address: string`

        - `service_account_id: string`

        - `user_agent: string`

      - `ScimDirectorySyncActor object`

        - `type: optional "scim_directory_sync_actor"`

          default: scim_directory_sync_actor

        - `directory_id: string`

        - `workos_event_id: string`

        - `idp_connection_type: optional string or null`

      - `FederatedIdentityActor object`

        A federated external workload authenticated via a verified OIDC token.

        Carries the verified issuer, subject, and audience claims from the
        presented JWT.

        - `type: optional "federated_identity_actor"`

          default: federated_identity_actor

        - `issuer: string`

        - `subject: string`

        - `audience: optional array of string`

        - `ip_address: optional string or null`

        - `user_agent: optional string or null`

      - `FederatedActor object`

        An external identity asserted by a trusted provider — a cloud-provider
        gateway or a customer-registered federation issuer — acting without an
        Anthropic-provisioned account or service account.

        - `type: optional "federated_actor"`

          default: federated_actor

        - `provider: Aws or Azure or Gcp or Oidc`

          - `Aws object`

            Asserting party: the AWS account the organization is bound to.

            - `type: optional "aws"`

              default: aws

            - `account_id: string`

            - `signed_principal: string`

              The AWS-signed ARN of the IAM principal that requested the token.

          - `Azure object`

            Asserting party: the Azure subscription the organization is bound to.

            - `type: optional "azure"`

              default: azure

            - `subscription_id: string`

          - `Gcp object`

            Asserting party: the GCP project the organization is bound to.

            - `type: optional "gcp"`

              default: gcp

            - `project_number: string`

          - `Oidc object`

            Asserting party: a customer-registered OIDC federation issuer.

            - `type: optional "oidc"`

              default: oidc

            - `issuer: optional string or null`

              The federation issuer's URL. Null when the presented credential failed verification.

        - `ip_address: optional string or null`

        - `subject: optional string or null`

          The provider's verified identifier for the caller; its form depends on the provider.

        - `user_agent: optional string or null`

      - `AttestedDeviceActor object`

        An attested mobile device authenticated via Apple App Attest.

        - `type: optional "attested_device_actor"`

          default: attested_device_actor

        - `external_client_id: string`

        - `kid_hash: string`

        - `ip_address: optional string or null`

        - `user_agent: optional string or null`

    - `id: optional string`

      Unique identifier for the activity e.g. 'activity_abcd1234'

    - `created_at: optional string`

      When this activity occurred.

      format: date-time

    - `domain: optional string or null`

      The email domain that was removed from the organization, e.g. "example.com".

    - `organization_id: optional string or null`

      Organization ID this activity is associated with

    - `organization_uuid: optional string or null`

      Organization UUID where the activity occurred. Null when the activity is not tied to an organization (for example, login and logout events or calls to the Compliance API).

  - `OrgDomainSSOEnforcementUpdated object`

    A verified domain's single sign-on requirement changed, per surface.

    - `type: optional "org_domain_sso_enforcement_updated"`

      default: org_domain_sso_enforcement_updated

    - `actor: APIActor or UserActor or UnauthenticatedUserActor or 9 more`

      - `APIActor object`

        - `type: optional "api_actor"`

          default: api_actor

        - `api_key_id: string`

        - `ip_address: string`

        - `user_agent: string`

      - `UserActor object`

        - `type: optional "user_actor"`

          default: user_actor

        - `email_address: string`

          format: email

        - `ip_address: string`

        - `user_agent: string`

        - `user_id: string`

      - `UnauthenticatedUserActor object`

        - `type: optional "unauthenticated_user_actor"`

          default: unauthenticated_user_actor

        - `ip_address: string`

        - `user_agent: string`

        - `unauthenticated_email_address: optional string or null`

          format: email

      - `AnthropicActor object`

        - `type: optional "anthropic_actor"`

          default: anthropic_actor

        - `email_address: optional string or null`

          format: email

      - `SystemActor object`

        Automated background processing performed by Anthropic systems, acting
        without a user or customer credential.

        - `type: optional "system_actor"`

          default: system_actor

        - `service: optional string or null`

          Name of the automated process that performed the action, when known.

      - `AgentActor object`

        An agent acting under its own identity rather than a user's.

        - `type: optional "agent_actor"`

          default: agent_actor

        - `agent_id: string`

          The agent's ID, such as "cagt_01HX...".

      - `AdminAPIKeyActor object`

        - `type: optional "admin_api_key_actor"`

          default: admin_api_key_actor

        - `admin_api_key_id: string`

        - `ip_address: string`

        - `user_agent: string`

      - `ServiceAccountActor object`

        - `type: optional "service_account_actor"`

          default: service_account_actor

        - `ip_address: string`

        - `service_account_id: string`

        - `user_agent: string`

      - `ScimDirectorySyncActor object`

        - `type: optional "scim_directory_sync_actor"`

          default: scim_directory_sync_actor

        - `directory_id: string`

        - `workos_event_id: string`

        - `idp_connection_type: optional string or null`

      - `FederatedIdentityActor object`

        A federated external workload authenticated via a verified OIDC token.

        Carries the verified issuer, subject, and audience claims from the
        presented JWT.

        - `type: optional "federated_identity_actor"`

          default: federated_identity_actor

        - `issuer: string`

        - `subject: string`

        - `audience: optional array of string`

        - `ip_address: optional string or null`

        - `user_agent: optional string or null`

      - `FederatedActor object`

        An external identity asserted by a trusted provider — a cloud-provider
        gateway or a customer-registered federation issuer — acting without an
        Anthropic-provisioned account or service account.

        - `type: optional "federated_actor"`

          default: federated_actor

        - `provider: Aws or Azure or Gcp or Oidc`

          - `Aws object`

            Asserting party: the AWS account the organization is bound to.

            - `type: optional "aws"`

              default: aws

            - `account_id: string`

            - `signed_principal: string`

              The AWS-signed ARN of the IAM principal that requested the token.

          - `Azure object`

            Asserting party: the Azure subscription the organization is bound to.

            - `type: optional "azure"`

              default: azure

            - `subscription_id: string`

          - `Gcp object`

            Asserting party: the GCP project the organization is bound to.

            - `type: optional "gcp"`

              default: gcp

            - `project_number: string`

          - `Oidc object`

            Asserting party: a customer-registered OIDC federation issuer.

            - `type: optional "oidc"`

              default: oidc

            - `issuer: optional string or null`

              The federation issuer's URL. Null when the presented credential failed verification.

        - `ip_address: optional string or null`

        - `subject: optional string or null`

          The provider's verified identifier for the caller; its form depends on the provider.

        - `user_agent: optional string or null`

      - `AttestedDeviceActor object`

        An attested mobile device authenticated via Apple App Attest.

        - `type: optional "attested_device_actor"`

          default: attested_device_actor

        - `external_client_id: string`

        - `kid_hash: string`

        - `ip_address: optional string or null`

        - `user_agent: optional string or null`

    - `claudeai_sso_enforced: boolean`

      Whether single sign-on is required on claude.ai after the change.

    - `console_sso_enforced: boolean`

      Whether single sign-on is required on the Console after the change.

    - `domain: string`

      The verified domain whose requirement changed.

    - `previous_claudeai_sso_enforced: boolean`

      Whether single sign-on was required on claude.ai before the change.

    - `previous_console_sso_enforced: boolean`

      Whether single sign-on was required on the Console before the change.

    - `id: optional string`

      Unique identifier for the activity e.g. 'activity_abcd1234'

    - `created_at: optional string`

      When this activity occurred.

      format: date-time

    - `idp_connection_ids: optional array of string`

      The identity provider connections (e.g. "idpc_01Ab...") the domain routes to at the time of the change, in the order they were added to the domain. Empty if it routes to none.

    - `organization_id: optional string or null`

      Organization ID this activity is associated with

    - `organization_uuid: optional string or null`

      Organization UUID where the activity occurred. Null when the activity is not tied to an organization (for example, login and logout events or calls to the Compliance API).

  - `OrgDomainSSORoutingUpdated object`

    A verified domain's single sign-on routing was saved or changed. Lists the identity provider connections the domain's users sign in through before and after; the two lists are the same when a save changed nothing.

    - `type: optional "org_domain_sso_routing_updated"`

      default: org_domain_sso_routing_updated

    - `actor: APIActor or UserActor or UnauthenticatedUserActor or 9 more`

      - `APIActor object`

        - `type: optional "api_actor"`

          default: api_actor

        - `api_key_id: string`

        - `ip_address: string`

        - `user_agent: string`

      - `UserActor object`

        - `type: optional "user_actor"`

          default: user_actor

        - `email_address: string`

          format: email

        - `ip_address: string`

        - `user_agent: string`

        - `user_id: string`

      - `UnauthenticatedUserActor object`

        - `type: optional "unauthenticated_user_actor"`

          default: unauthenticated_user_actor

        - `ip_address: string`

        - `user_agent: string`

        - `unauthenticated_email_address: optional string or null`

          format: email

      - `AnthropicActor object`

        - `type: optional "anthropic_actor"`

          default: anthropic_actor

        - `email_address: optional string or null`

          format: email

      - `SystemActor object`

        Automated background processing performed by Anthropic systems, acting
        without a user or customer credential.

        - `type: optional "system_actor"`

          default: system_actor

        - `service: optional string or null`

          Name of the automated process that performed the action, when known.

      - `AgentActor object`

        An agent acting under its own identity rather than a user's.

        - `type: optional "agent_actor"`

          default: agent_actor

        - `agent_id: string`

          The agent's ID, such as "cagt_01HX...".

      - `AdminAPIKeyActor object`

        - `type: optional "admin_api_key_actor"`

          default: admin_api_key_actor

        - `admin_api_key_id: string`

        - `ip_address: string`

        - `user_agent: string`

      - `ServiceAccountActor object`

        - `type: optional "service_account_actor"`

          default: service_account_actor

        - `ip_address: string`

        - `service_account_id: string`

        - `user_agent: string`

      - `ScimDirectorySyncActor object`

        - `type: optional "scim_directory_sync_actor"`

          default: scim_directory_sync_actor

        - `directory_id: string`

        - `workos_event_id: string`

        - `idp_connection_type: optional string or null`

      - `FederatedIdentityActor object`

        A federated external workload authenticated via a verified OIDC token.

        Carries the verified issuer, subject, and audience claims from the
        presented JWT.

        - `type: optional "federated_identity_actor"`

          default: federated_identity_actor

        - `issuer: string`

        - `subject: string`

        - `audience: optional array of string`

        - `ip_address: optional string or null`

        - `user_agent: optional string or null`

      - `FederatedActor object`

        An external identity asserted by a trusted provider — a cloud-provider
        gateway or a customer-registered federation issuer — acting without an
        Anthropic-provisioned account or service account.

        - `type: optional "federated_actor"`

          default: federated_actor

        - `provider: Aws or Azure or Gcp or Oidc`

          - `Aws object`

            Asserting party: the AWS account the organization is bound to.

            - `type: optional "aws"`

              default: aws

            - `account_id: string`

            - `signed_principal: string`

              The AWS-signed ARN of the IAM principal that requested the token.

          - `Azure object`

            Asserting party: the Azure subscription the organization is bound to.

            - `type: optional "azure"`

              default: azure

            - `subscription_id: string`

          - `Gcp object`

            Asserting party: the GCP project the organization is bound to.

            - `type: optional "gcp"`

              default: gcp

            - `project_number: string`

          - `Oidc object`

            Asserting party: a customer-registered OIDC federation issuer.

            - `type: optional "oidc"`

              default: oidc

            - `issuer: optional string or null`

              The federation issuer's URL. Null when the presented credential failed verification.

        - `ip_address: optional string or null`

        - `subject: optional string or null`

          The provider's verified identifier for the caller; its form depends on the provider.

        - `user_agent: optional string or null`

      - `AttestedDeviceActor object`

        An attested mobile device authenticated via Apple App Attest.

        - `type: optional "attested_device_actor"`

          default: attested_device_actor

        - `external_client_id: string`

        - `kid_hash: string`

        - `ip_address: optional string or null`

        - `user_agent: optional string or null`

    - `domain: string`

      The verified domain whose routing changed.

    - `id: optional string`

      Unique identifier for the activity e.g. 'activity_abcd1234'

    - `created_at: optional string`

      When this activity occurred.

      format: date-time

    - `idp_connection_ids: optional array of string`

      The identity provider connections (e.g. "idpc_01Ab...") the domain routes to after, in the order they were added to the domain. Empty if it routes to none.

    - `organization_id: optional string or null`

      Organization ID this activity is associated with

    - `organization_uuid: optional string or null`

      Organization UUID where the activity occurred. Null when the activity is not tied to an organization (for example, login and logout events or calls to the Compliance API).

    - `previous_idp_connection_ids: optional array of string`

      The identity provider connections (e.g. "idpc_01Ab...") the domain routed to before, in the order they were added to the domain. Empty if it routed to none.

  - `OrgDomainVerified object`

    Organization domain was verified.

    - `type: optional "org_domain_verified"`

      default: org_domain_verified

    - `actor: APIActor or UserActor or UnauthenticatedUserActor or 9 more`

      - `APIActor object`

        - `type: optional "api_actor"`

          default: api_actor

        - `api_key_id: string`

        - `ip_address: string`

        - `user_agent: string`

      - `UserActor object`

        - `type: optional "user_actor"`

          default: user_actor

        - `email_address: string`

          format: email

        - `ip_address: string`

        - `user_agent: string`

        - `user_id: string`

      - `UnauthenticatedUserActor object`

        - `type: optional "unauthenticated_user_actor"`

          default: unauthenticated_user_actor

        - `ip_address: string`

        - `user_agent: string`

        - `unauthenticated_email_address: optional string or null`

          format: email

      - `AnthropicActor object`

        - `type: optional "anthropic_actor"`

          default: anthropic_actor

        - `email_address: optional string or null`

          format: email

      - `SystemActor object`

        Automated background processing performed by Anthropic systems, acting
        without a user or customer credential.

        - `type: optional "system_actor"`

          default: system_actor

        - `service: optional string or null`

          Name of the automated process that performed the action, when known.

      - `AgentActor object`

        An agent acting under its own identity rather than a user's.

        - `type: optional "agent_actor"`

          default: agent_actor

        - `agent_id: string`

          The agent's ID, such as "cagt_01HX...".

      - `AdminAPIKeyActor object`

        - `type: optional "admin_api_key_actor"`

          default: admin_api_key_actor

        - `admin_api_key_id: string`

        - `ip_address: string`

        - `user_agent: string`

      - `ServiceAccountActor object`

        - `type: optional "service_account_actor"`

          default: service_account_actor

        - `ip_address: string`

        - `service_account_id: string`

        - `user_agent: string`

      - `ScimDirectorySyncActor object`

        - `type: optional "scim_directory_sync_actor"`

          default: scim_directory_sync_actor

        - `directory_id: string`

        - `workos_event_id: string`

        - `idp_connection_type: optional string or null`

      - `FederatedIdentityActor object`

        A federated external workload authenticated via a verified OIDC token.

        Carries the verified issuer, subject, and audience claims from the
        presented JWT.

        - `type: optional "federated_identity_actor"`

          default: federated_identity_actor

        - `issuer: string`

        - `subject: string`

        - `audience: optional array of string`

        - `ip_address: optional string or null`

        - `user_agent: optional string or null`

      - `FederatedActor object`

        An external identity asserted by a trusted provider — a cloud-provider
        gateway or a customer-registered federation issuer — acting without an
        Anthropic-provisioned account or service account.

        - `type: optional "federated_actor"`

          default: federated_actor

        - `provider: Aws or Azure or Gcp or Oidc`

          - `Aws object`

            Asserting party: the AWS account the organization is bound to.

            - `type: optional "aws"`

              default: aws

            - `account_id: string`

            - `signed_principal: string`

              The AWS-signed ARN of the IAM principal that requested the token.

          - `Azure object`

            Asserting party: the Azure subscription the organization is bound to.

            - `type: optional "azure"`

              default: azure

            - `subscription_id: string`

          - `Gcp object`

            Asserting party: the GCP project the organization is bound to.

            - `type: optional "gcp"`

              default: gcp

            - `project_number: string`

          - `Oidc object`

            Asserting party: a customer-registered OIDC federation issuer.

            - `type: optional "oidc"`

              default: oidc

            - `issuer: optional string or null`

              The federation issuer's URL. Null when the presented credential failed verification.

        - `ip_address: optional string or null`

        - `subject: optional string or null`

          The provider's verified identifier for the caller; its form depends on the provider.

        - `user_agent: optional string or null`

      - `AttestedDeviceActor object`

        An attested mobile device authenticated via Apple App Attest.

        - `type: optional "attested_device_actor"`

          default: attested_device_actor

        - `external_client_id: string`

        - `kid_hash: string`

        - `ip_address: optional string or null`

        - `user_agent: optional string or null`

    - `id: optional string`

      Unique identifier for the activity e.g. 'activity_abcd1234'

    - `created_at: optional string`

      When this activity occurred.

      format: date-time

    - `domain: optional string or null`

      The email domain that was verified for the organization, e.g. "example.com".

    - `organization_id: optional string or null`

      Organization ID this activity is associated with

    - `organization_uuid: optional string or null`

      Organization UUID where the activity occurred. Null when the activity is not tied to an organization (for example, login and logout events or calls to the Compliance API).

  - `OrgEntraTenantLinked object`

    A Microsoft Entra tenant was linked to the organization.

    - `type: optional "org_entra_tenant_linked"`

      default: org_entra_tenant_linked

    - `actor: APIActor or UserActor or UnauthenticatedUserActor or 9 more`

      - `APIActor object`

        - `type: optional "api_actor"`

          default: api_actor

        - `api_key_id: string`

        - `ip_address: string`

        - `user_agent: string`

      - `UserActor object`

        - `type: optional "user_actor"`

          default: user_actor

        - `email_address: string`

          format: email

        - `ip_address: string`

        - `user_agent: string`

        - `user_id: string`

      - `UnauthenticatedUserActor object`

        - `type: optional "unauthenticated_user_actor"`

          default: unauthenticated_user_actor

        - `ip_address: string`

        - `user_agent: string`

        - `unauthenticated_email_address: optional string or null`

          format: email

      - `AnthropicActor object`

        - `type: optional "anthropic_actor"`

          default: anthropic_actor

        - `email_address: optional string or null`

          format: email

      - `SystemActor object`

        Automated background processing performed by Anthropic systems, acting
        without a user or customer credential.

        - `type: optional "system_actor"`

          default: system_actor

        - `service: optional string or null`

          Name of the automated process that performed the action, when known.

      - `AgentActor object`

        An agent acting under its own identity rather than a user's.

        - `type: optional "agent_actor"`

          default: agent_actor

        - `agent_id: string`

          The agent's ID, such as "cagt_01HX...".

      - `AdminAPIKeyActor object`

        - `type: optional "admin_api_key_actor"`

          default: admin_api_key_actor

        - `admin_api_key_id: string`

        - `ip_address: string`

        - `user_agent: string`

      - `ServiceAccountActor object`

        - `type: optional "service_account_actor"`

          default: service_account_actor

        - `ip_address: string`

        - `service_account_id: string`

        - `user_agent: string`

      - `ScimDirectorySyncActor object`

        - `type: optional "scim_directory_sync_actor"`

          default: scim_directory_sync_actor

        - `directory_id: string`

        - `workos_event_id: string`

        - `idp_connection_type: optional string or null`

      - `FederatedIdentityActor object`

        A federated external workload authenticated via a verified OIDC token.

        Carries the verified issuer, subject, and audience claims from the
        presented JWT.

        - `type: optional "federated_identity_actor"`

          default: federated_identity_actor

        - `issuer: string`

        - `subject: string`

        - `audience: optional array of string`

        - `ip_address: optional string or null`

        - `user_agent: optional string or null`

      - `FederatedActor object`

        An external identity asserted by a trusted provider — a cloud-provider
        gateway or a customer-registered federation issuer — acting without an
        Anthropic-provisioned account or service account.

        - `type: optional "federated_actor"`

          default: federated_actor

        - `provider: Aws or Azure or Gcp or Oidc`

          - `Aws object`

            Asserting party: the AWS account the organization is bound to.

            - `type: optional "aws"`

              default: aws

            - `account_id: string`

            - `signed_principal: string`

              The AWS-signed ARN of the IAM principal that requested the token.

          - `Azure object`

            Asserting party: the Azure subscription the organization is bound to.

            - `type: optional "azure"`

              default: azure

            - `subscription_id: string`

          - `Gcp object`

            Asserting party: the GCP project the organization is bound to.

            - `type: optional "gcp"`

              default: gcp

            - `project_number: string`

          - `Oidc object`

            Asserting party: a customer-registered OIDC federation issuer.

            - `type: optional "oidc"`

              default: oidc

            - `issuer: optional string or null`

              The federation issuer's URL. Null when the presented credential failed verification.

        - `ip_address: optional string or null`

        - `subject: optional string or null`

          The provider's verified identifier for the caller; its form depends on the provider.

        - `user_agent: optional string or null`

      - `AttestedDeviceActor object`

        An attested mobile device authenticated via Apple App Attest.

        - `type: optional "attested_device_actor"`

          default: attested_device_actor

        - `external_client_id: string`

        - `kid_hash: string`

        - `ip_address: optional string or null`

        - `user_agent: optional string or null`

    - `entra_tenant_id: string`

      Directory (tenant) ID of the Microsoft Entra tenant that was linked.

    - `id: optional string`

      Unique identifier for the activity e.g. 'activity_abcd1234'

    - `created_at: optional string`

      When this activity occurred.

      format: date-time

    - `organization_id: optional string or null`

      Organization ID this activity is associated with

    - `organization_uuid: optional string or null`

      Organization UUID where the activity occurred. Null when the activity is not tied to an organization (for example, login and logout events or calls to the Compliance API).

  - `OrgEntraTenantUnlinked object`

    A Microsoft Entra tenant was unlinked from the organization.

    - `type: optional "org_entra_tenant_unlinked"`

      default: org_entra_tenant_unlinked

    - `actor: APIActor or UserActor or UnauthenticatedUserActor or 9 more`

      - `APIActor object`

        - `type: optional "api_actor"`

          default: api_actor

        - `api_key_id: string`

        - `ip_address: string`

        - `user_agent: string`

      - `UserActor object`

        - `type: optional "user_actor"`

          default: user_actor

        - `email_address: string`

          format: email

        - `ip_address: string`

        - `user_agent: string`

        - `user_id: string`

      - `UnauthenticatedUserActor object`

        - `type: optional "unauthenticated_user_actor"`

          default: unauthenticated_user_actor

        - `ip_address: string`

        - `user_agent: string`

        - `unauthenticated_email_address: optional string or null`

          format: email

      - `AnthropicActor object`

        - `type: optional "anthropic_actor"`

          default: anthropic_actor

        - `email_address: optional string or null`

          format: email

      - `SystemActor object`

        Automated background processing performed by Anthropic systems, acting
        without a user or customer credential.

        - `type: optional "system_actor"`

          default: system_actor

        - `service: optional string or null`

          Name of the automated process that performed the action, when known.

      - `AgentActor object`

        An agent acting under its own identity rather than a user's.

        - `type: optional "agent_actor"`

          default: agent_actor

        - `agent_id: string`

          The agent's ID, such as "cagt_01HX...".

      - `AdminAPIKeyActor object`

        - `type: optional "admin_api_key_actor"`

          default: admin_api_key_actor

        - `admin_api_key_id: string`

        - `ip_address: string`

        - `user_agent: string`

      - `ServiceAccountActor object`

        - `type: optional "service_account_actor"`

          default: service_account_actor

        - `ip_address: string`

        - `service_account_id: string`

        - `user_agent: string`

      - `ScimDirectorySyncActor object`

        - `type: optional "scim_directory_sync_actor"`

          default: scim_directory_sync_actor

        - `directory_id: string`

        - `workos_event_id: string`

        - `idp_connection_type: optional string or null`

      - `FederatedIdentityActor object`

        A federated external workload authenticated via a verified OIDC token.

        Carries the verified issuer, subject, and audience claims from the
        presented JWT.

        - `type: optional "federated_identity_actor"`

          default: federated_identity_actor

        - `issuer: string`

        - `subject: string`

        - `audience: optional array of string`

        - `ip_address: optional string or null`

        - `user_agent: optional string or null`

      - `FederatedActor object`

        An external identity asserted by a trusted provider — a cloud-provider
        gateway or a customer-registered federation issuer — acting without an
        Anthropic-provisioned account or service account.

        - `type: optional "federated_actor"`

          default: federated_actor

        - `provider: Aws or Azure or Gcp or Oidc`

          - `Aws object`

            Asserting party: the AWS account the organization is bound to.

            - `type: optional "aws"`

              default: aws

            - `account_id: string`

            - `signed_principal: string`

              The AWS-signed ARN of the IAM principal that requested the token.

          - `Azure object`

            Asserting party: the Azure subscription the organization is bound to.

            - `type: optional "azure"`

              default: azure

            - `subscription_id: string`

          - `Gcp object`

            Asserting party: the GCP project the organization is bound to.

            - `type: optional "gcp"`

              default: gcp

            - `project_number: string`

          - `Oidc object`

            Asserting party: a customer-registered OIDC federation issuer.

            - `type: optional "oidc"`

              default: oidc

            - `issuer: optional string or null`

              The federation issuer's URL. Null when the presented credential failed verification.

        - `ip_address: optional string or null`

        - `subject: optional string or null`

          The provider's verified identifier for the caller; its form depends on the provider.

        - `user_agent: optional string or null`

      - `AttestedDeviceActor object`

        An attested mobile device authenticated via Apple App Attest.

        - `type: optional "attested_device_actor"`

          default: attested_device_actor

        - `external_client_id: string`

        - `kid_hash: string`

        - `ip_address: optional string or null`

        - `user_agent: optional string or null`

    - `entra_tenant_id: string`

      Directory (tenant) ID of the Microsoft Entra tenant that was unlinked.

    - `id: optional string`

      Unique identifier for the activity e.g. 'activity_abcd1234'

    - `created_at: optional string`

      When this activity occurred.

      format: date-time

    - `organization_id: optional string or null`

      Organization ID this activity is associated with

    - `organization_uuid: optional string or null`

      Organization UUID where the activity occurred. Null when the activity is not tied to an organization (for example, login and logout events or calls to the Compliance API).

  - `OrgExternalKeyCreated object`

    A CMEK external key config was created.

    - `type: optional "org_external_key_created"`

      default: org_external_key_created

    - `actor: APIActor or UserActor or UnauthenticatedUserActor or 9 more`

      - `APIActor object`

        - `type: optional "api_actor"`

          default: api_actor

        - `api_key_id: string`

        - `ip_address: string`

        - `user_agent: string`

      - `UserActor object`

        - `type: optional "user_actor"`

          default: user_actor

        - `email_address: string`

          format: email

        - `ip_address: string`

        - `user_agent: string`

        - `user_id: string`

      - `UnauthenticatedUserActor object`

        - `type: optional "unauthenticated_user_actor"`

          default: unauthenticated_user_actor

        - `ip_address: string`

        - `user_agent: string`

        - `unauthenticated_email_address: optional string or null`

          format: email

      - `AnthropicActor object`

        - `type: optional "anthropic_actor"`

          default: anthropic_actor

        - `email_address: optional string or null`

          format: email

      - `SystemActor object`

        Automated background processing performed by Anthropic systems, acting
        without a user or customer credential.

        - `type: optional "system_actor"`

          default: system_actor

        - `service: optional string or null`

          Name of the automated process that performed the action, when known.

      - `AgentActor object`

        An agent acting under its own identity rather than a user's.

        - `type: optional "agent_actor"`

          default: agent_actor

        - `agent_id: string`

          The agent's ID, such as "cagt_01HX...".

      - `AdminAPIKeyActor object`

        - `type: optional "admin_api_key_actor"`

          default: admin_api_key_actor

        - `admin_api_key_id: string`

        - `ip_address: string`

        - `user_agent: string`

      - `ServiceAccountActor object`

        - `type: optional "service_account_actor"`

          default: service_account_actor

        - `ip_address: string`

        - `service_account_id: string`

        - `user_agent: string`

      - `ScimDirectorySyncActor object`

        - `type: optional "scim_directory_sync_actor"`

          default: scim_directory_sync_actor

        - `directory_id: string`

        - `workos_event_id: string`

        - `idp_connection_type: optional string or null`

      - `FederatedIdentityActor object`

        A federated external workload authenticated via a verified OIDC token.

        Carries the verified issuer, subject, and audience claims from the
        presented JWT.

        - `type: optional "federated_identity_actor"`

          default: federated_identity_actor

        - `issuer: string`

        - `subject: string`

        - `audience: optional array of string`

        - `ip_address: optional string or null`

        - `user_agent: optional string or null`

      - `FederatedActor object`

        An external identity asserted by a trusted provider — a cloud-provider
        gateway or a customer-registered federation issuer — acting without an
        Anthropic-provisioned account or service account.

        - `type: optional "federated_actor"`

          default: federated_actor

        - `provider: Aws or Azure or Gcp or Oidc`

          - `Aws object`

            Asserting party: the AWS account the organization is bound to.

            - `type: optional "aws"`

              default: aws

            - `account_id: string`

            - `signed_principal: string`

              The AWS-signed ARN of the IAM principal that requested the token.

          - `Azure object`

            Asserting party: the Azure subscription the organization is bound to.

            - `type: optional "azure"`

              default: azure

            - `subscription_id: string`

          - `Gcp object`

            Asserting party: the GCP project the organization is bound to.

            - `type: optional "gcp"`

              default: gcp

            - `project_number: string`

          - `Oidc object`

            Asserting party: a customer-registered OIDC federation issuer.

            - `type: optional "oidc"`

              default: oidc

            - `issuer: optional string or null`

              The federation issuer's URL. Null when the presented credential failed verification.

        - `ip_address: optional string or null`

        - `subject: optional string or null`

          The provider's verified identifier for the caller; its form depends on the provider.

        - `user_agent: optional string or null`

      - `AttestedDeviceActor object`

        An attested mobile device authenticated via Apple App Attest.

        - `type: optional "attested_device_actor"`

          default: attested_device_actor

        - `external_client_id: string`

        - `kid_hash: string`

        - `ip_address: optional string or null`

        - `user_agent: optional string or null`

    - `external_key_id: string`

      Tagged ID of the created external key config

    - `provider: "aws" or "azure" or "gcp" or "unspecified"`

      KMS provider backing the key

      - `"aws"`

      - `"azure"`

      - `"gcp"`

      - `"unspecified"`

    - `id: optional string`

      Unique identifier for the activity e.g. 'activity_abcd1234'

    - `created_at: optional string`

      When this activity occurred.

      format: date-time

    - `organization_id: optional string or null`

      Organization ID this activity is associated with

    - `organization_uuid: optional string or null`

      Organization UUID where the activity occurred. Null when the activity is not tied to an organization (for example, login and logout events or calls to the Compliance API).

    - `user_profile_id: optional string or null`

      Tagged ID of the user profile the key is bound to; null when it is not bound to one

  - `OrgExternalKeyDeleted object`

    A CMEK external key config was deleted.

    - `type: optional "org_external_key_deleted"`

      default: org_external_key_deleted

    - `actor: APIActor or UserActor or UnauthenticatedUserActor or 9 more`

      - `APIActor object`

        - `type: optional "api_actor"`

          default: api_actor

        - `api_key_id: string`

        - `ip_address: string`

        - `user_agent: string`

      - `UserActor object`

        - `type: optional "user_actor"`

          default: user_actor

        - `email_address: string`

          format: email

        - `ip_address: string`

        - `user_agent: string`

        - `user_id: string`

      - `UnauthenticatedUserActor object`

        - `type: optional "unauthenticated_user_actor"`

          default: unauthenticated_user_actor

        - `ip_address: string`

        - `user_agent: string`

        - `unauthenticated_email_address: optional string or null`

          format: email

      - `AnthropicActor object`

        - `type: optional "anthropic_actor"`

          default: anthropic_actor

        - `email_address: optional string or null`

          format: email

      - `SystemActor object`

        Automated background processing performed by Anthropic systems, acting
        without a user or customer credential.

        - `type: optional "system_actor"`

          default: system_actor

        - `service: optional string or null`

          Name of the automated process that performed the action, when known.

      - `AgentActor object`

        An agent acting under its own identity rather than a user's.

        - `type: optional "agent_actor"`

          default: agent_actor

        - `agent_id: string`

          The agent's ID, such as "cagt_01HX...".

      - `AdminAPIKeyActor object`

        - `type: optional "admin_api_key_actor"`

          default: admin_api_key_actor

        - `admin_api_key_id: string`

        - `ip_address: string`

        - `user_agent: string`

      - `ServiceAccountActor object`

        - `type: optional "service_account_actor"`

          default: service_account_actor

        - `ip_address: string`

        - `service_account_id: string`

        - `user_agent: string`

      - `ScimDirectorySyncActor object`

        - `type: optional "scim_directory_sync_actor"`

          default: scim_directory_sync_actor

        - `directory_id: string`

        - `workos_event_id: string`

        - `idp_connection_type: optional string or null`

      - `FederatedIdentityActor object`

        A federated external workload authenticated via a verified OIDC token.

        Carries the verified issuer, subject, and audience claims from the
        presented JWT.

        - `type: optional "federated_identity_actor"`

          default: federated_identity_actor

        - `issuer: string`

        - `subject: string`

        - `audience: optional array of string`

        - `ip_address: optional string or null`

        - `user_agent: optional string or null`

      - `FederatedActor object`

        An external identity asserted by a trusted provider — a cloud-provider
        gateway or a customer-registered federation issuer — acting without an
        Anthropic-provisioned account or service account.

        - `type: optional "federated_actor"`

          default: federated_actor

        - `provider: Aws or Azure or Gcp or Oidc`

          - `Aws object`

            Asserting party: the AWS account the organization is bound to.

            - `type: optional "aws"`

              default: aws

            - `account_id: string`

            - `signed_principal: string`

              The AWS-signed ARN of the IAM principal that requested the token.

          - `Azure object`

            Asserting party: the Azure subscription the organization is bound to.

            - `type: optional "azure"`

              default: azure

            - `subscription_id: string`

          - `Gcp object`

            Asserting party: the GCP project the organization is bound to.

            - `type: optional "gcp"`

              default: gcp

            - `project_number: string`

          - `Oidc object`

            Asserting party: a customer-registered OIDC federation issuer.

            - `type: optional "oidc"`

              default: oidc

            - `issuer: optional string or null`

              The federation issuer's URL. Null when the presented credential failed verification.

        - `ip_address: optional string or null`

        - `subject: optional string or null`

          The provider's verified identifier for the caller; its form depends on the provider.

        - `user_agent: optional string or null`

      - `AttestedDeviceActor object`

        An attested mobile device authenticated via Apple App Attest.

        - `type: optional "attested_device_actor"`

          default: attested_device_actor

        - `external_client_id: string`

        - `kid_hash: string`

        - `ip_address: optional string or null`

        - `user_agent: optional string or null`

    - `external_key_id: string`

      Tagged ID of the deleted external key config

    - `id: optional string`

      Unique identifier for the activity e.g. 'activity_abcd1234'

    - `created_at: optional string`

      When this activity occurred.

      format: date-time

    - `organization_id: optional string or null`

      Organization ID this activity is associated with

    - `organization_uuid: optional string or null`

      Organization UUID where the activity occurred. Null when the activity is not tied to an organization (for example, login and logout events or calls to the Compliance API).

  - `OrgExternalKeyUpdated object`

    A CMEK external key config was updated.

    - `type: optional "org_external_key_updated"`

      default: org_external_key_updated

    - `actor: APIActor or UserActor or UnauthenticatedUserActor or 9 more`

      - `APIActor object`

        - `type: optional "api_actor"`

          default: api_actor

        - `api_key_id: string`

        - `ip_address: string`

        - `user_agent: string`

      - `UserActor object`

        - `type: optional "user_actor"`

          default: user_actor

        - `email_address: string`

          format: email

        - `ip_address: string`

        - `user_agent: string`

        - `user_id: string`

      - `UnauthenticatedUserActor object`

        - `type: optional "unauthenticated_user_actor"`

          default: unauthenticated_user_actor

        - `ip_address: string`

        - `user_agent: string`

        - `unauthenticated_email_address: optional string or null`

          format: email

      - `AnthropicActor object`

        - `type: optional "anthropic_actor"`

          default: anthropic_actor

        - `email_address: optional string or null`

          format: email

      - `SystemActor object`

        Automated background processing performed by Anthropic systems, acting
        without a user or customer credential.

        - `type: optional "system_actor"`

          default: system_actor

        - `service: optional string or null`

          Name of the automated process that performed the action, when known.

      - `AgentActor object`

        An agent acting under its own identity rather than a user's.

        - `type: optional "agent_actor"`

          default: agent_actor

        - `agent_id: string`

          The agent's ID, such as "cagt_01HX...".

      - `AdminAPIKeyActor object`

        - `type: optional "admin_api_key_actor"`

          default: admin_api_key_actor

        - `admin_api_key_id: string`

        - `ip_address: string`

        - `user_agent: string`

      - `ServiceAccountActor object`

        - `type: optional "service_account_actor"`

          default: service_account_actor

        - `ip_address: string`

        - `service_account_id: string`

        - `user_agent: string`

      - `ScimDirectorySyncActor object`

        - `type: optional "scim_directory_sync_actor"`

          default: scim_directory_sync_actor

        - `directory_id: string`

        - `workos_event_id: string`

        - `idp_connection_type: optional string or null`

      - `FederatedIdentityActor object`

        A federated external workload authenticated via a verified OIDC token.

        Carries the verified issuer, subject, and audience claims from the
        presented JWT.

        - `type: optional "federated_identity_actor"`

          default: federated_identity_actor

        - `issuer: string`

        - `subject: string`

        - `audience: optional array of string`

        - `ip_address: optional string or null`

        - `user_agent: optional string or null`

      - `FederatedActor object`

        An external identity asserted by a trusted provider — a cloud-provider
        gateway or a customer-registered federation issuer — acting without an
        Anthropic-provisioned account or service account.

        - `type: optional "federated_actor"`

          default: federated_actor

        - `provider: Aws or Azure or Gcp or Oidc`

          - `Aws object`

            Asserting party: the AWS account the organization is bound to.

            - `type: optional "aws"`

              default: aws

            - `account_id: string`

            - `signed_principal: string`

              The AWS-signed ARN of the IAM principal that requested the token.

          - `Azure object`

            Asserting party: the Azure subscription the organization is bound to.

            - `type: optional "azure"`

              default: azure

            - `subscription_id: string`

          - `Gcp object`

            Asserting party: the GCP project the organization is bound to.

            - `type: optional "gcp"`

              default: gcp

            - `project_number: string`

          - `Oidc object`

            Asserting party: a customer-registered OIDC federation issuer.

            - `type: optional "oidc"`

              default: oidc

            - `issuer: optional string or null`

              The federation issuer's URL. Null when the presented credential failed verification.

        - `ip_address: optional string or null`

        - `subject: optional string or null`

          The provider's verified identifier for the caller; its form depends on the provider.

        - `user_agent: optional string or null`

      - `AttestedDeviceActor object`

        An attested mobile device authenticated via Apple App Attest.

        - `type: optional "attested_device_actor"`

          default: attested_device_actor

        - `external_client_id: string`

        - `kid_hash: string`

        - `ip_address: optional string or null`

        - `user_agent: optional string or null`

    - `external_key_id: string`

      Tagged ID of the updated external key config

    - `id: optional string`

      Unique identifier for the activity e.g. 'activity_abcd1234'

    - `created_at: optional string`

      When this activity occurred.

      format: date-time

    - `organization_id: optional string or null`

      Organization ID this activity is associated with

    - `organization_uuid: optional string or null`

      Organization UUID where the activity occurred. Null when the activity is not tied to an organization (for example, login and logout events or calls to the Compliance API).

    - `updates: optional array of object`

      The field-level changes applied in this update

      - `type: "display_name" or "geo" or "provider_config" or "unspecified"`

        The external key config field that changed

        - `"display_name"`

        - `"geo"`

        - `"provider_config"`

        - `"unspecified"`

      - `current_value: string`

        Field value immediately after this change

      - `previous_value: string`

        Field value immediately before this change

  - `OrgExternalKeyValidated object`

    A CMEK external key config was validated against the customer's KMS.

    - `type: optional "org_external_key_validated"`

      default: org_external_key_validated

    - `actor: APIActor or UserActor or UnauthenticatedUserActor or 9 more`

      - `APIActor object`

        - `type: optional "api_actor"`

          default: api_actor

        - `api_key_id: string`

        - `ip_address: string`

        - `user_agent: string`

      - `UserActor object`

        - `type: optional "user_actor"`

          default: user_actor

        - `email_address: string`

          format: email

        - `ip_address: string`

        - `user_agent: string`

        - `user_id: string`

      - `UnauthenticatedUserActor object`

        - `type: optional "unauthenticated_user_actor"`

          default: unauthenticated_user_actor

        - `ip_address: string`

        - `user_agent: string`

        - `unauthenticated_email_address: optional string or null`

          format: email

      - `AnthropicActor object`

        - `type: optional "anthropic_actor"`

          default: anthropic_actor

        - `email_address: optional string or null`

          format: email

      - `SystemActor object`

        Automated background processing performed by Anthropic systems, acting
        without a user or customer credential.

        - `type: optional "system_actor"`

          default: system_actor

        - `service: optional string or null`

          Name of the automated process that performed the action, when known.

      - `AgentActor object`

        An agent acting under its own identity rather than a user's.

        - `type: optional "agent_actor"`

          default: agent_actor

        - `agent_id: string`

          The agent's ID, such as "cagt_01HX...".

      - `AdminAPIKeyActor object`

        - `type: optional "admin_api_key_actor"`

          default: admin_api_key_actor

        - `admin_api_key_id: string`

        - `ip_address: string`

        - `user_agent: string`

      - `ServiceAccountActor object`

        - `type: optional "service_account_actor"`

          default: service_account_actor

        - `ip_address: string`

        - `service_account_id: string`

        - `user_agent: string`

      - `ScimDirectorySyncActor object`

        - `type: optional "scim_directory_sync_actor"`

          default: scim_directory_sync_actor

        - `directory_id: string`

        - `workos_event_id: string`

        - `idp_connection_type: optional string or null`

      - `FederatedIdentityActor object`

        A federated external workload authenticated via a verified OIDC token.

        Carries the verified issuer, subject, and audience claims from the
        presented JWT.

        - `type: optional "federated_identity_actor"`

          default: federated_identity_actor

        - `issuer: string`

        - `subject: string`

        - `audience: optional array of string`

        - `ip_address: optional string or null`

        - `user_agent: optional string or null`

      - `FederatedActor object`

        An external identity asserted by a trusted provider — a cloud-provider
        gateway or a customer-registered federation issuer — acting without an
        Anthropic-provisioned account or service account.

        - `type: optional "federated_actor"`

          default: federated_actor

        - `provider: Aws or Azure or Gcp or Oidc`

          - `Aws object`

            Asserting party: the AWS account the organization is bound to.

            - `type: optional "aws"`

              default: aws

            - `account_id: string`

            - `signed_principal: string`

              The AWS-signed ARN of the IAM principal that requested the token.

          - `Azure object`

            Asserting party: the Azure subscription the organization is bound to.

            - `type: optional "azure"`

              default: azure

            - `subscription_id: string`

          - `Gcp object`

            Asserting party: the GCP project the organization is bound to.

            - `type: optional "gcp"`

              default: gcp

            - `project_number: string`

          - `Oidc object`

            Asserting party: a customer-registered OIDC federation issuer.

            - `type: optional "oidc"`

              default: oidc

            - `issuer: optional string or null`

              The federation issuer's URL. Null when the presented credential failed verification.

        - `ip_address: optional string or null`

        - `subject: optional string or null`

          The provider's verified identifier for the caller; its form depends on the provider.

        - `user_agent: optional string or null`

      - `AttestedDeviceActor object`

        An attested mobile device authenticated via Apple App Attest.

        - `type: optional "attested_device_actor"`

          default: attested_device_actor

        - `external_client_id: string`

        - `kid_hash: string`

        - `ip_address: optional string or null`

        - `user_agent: optional string or null`

    - `external_key_id: string`

      Tagged ID of the validated external key config

    - `validation_result: "failure" or "success" or "unspecified"`

      Outcome of the encrypt/decrypt roundtrip

      - `"failure"`

      - `"success"`

      - `"unspecified"`

    - `id: optional string`

      Unique identifier for the activity e.g. 'activity_abcd1234'

    - `created_at: optional string`

      When this activity occurred.

      format: date-time

    - `organization_id: optional string or null`

      Organization ID this activity is associated with

    - `organization_uuid: optional string or null`

      Organization UUID where the activity occurred. Null when the activity is not tied to an organization (for example, login and logout events or calls to the Compliance API).

  - `OrgExternalStorageActivated object`

    An organization activated its External Storage after the storage passed verification.

    - `type: optional "org_external_storage_activated"`

      default: org_external_storage_activated

    - `actor: APIActor or UserActor or UnauthenticatedUserActor or 9 more`

      - `APIActor object`

        - `type: optional "api_actor"`

          default: api_actor

        - `api_key_id: string`

        - `ip_address: string`

        - `user_agent: string`

      - `UserActor object`

        - `type: optional "user_actor"`

          default: user_actor

        - `email_address: string`

          format: email

        - `ip_address: string`

        - `user_agent: string`

        - `user_id: string`

      - `UnauthenticatedUserActor object`

        - `type: optional "unauthenticated_user_actor"`

          default: unauthenticated_user_actor

        - `ip_address: string`

        - `user_agent: string`

        - `unauthenticated_email_address: optional string or null`

          format: email

      - `AnthropicActor object`

        - `type: optional "anthropic_actor"`

          default: anthropic_actor

        - `email_address: optional string or null`

          format: email

      - `SystemActor object`

        Automated background processing performed by Anthropic systems, acting
        without a user or customer credential.

        - `type: optional "system_actor"`

          default: system_actor

        - `service: optional string or null`

          Name of the automated process that performed the action, when known.

      - `AgentActor object`

        An agent acting under its own identity rather than a user's.

        - `type: optional "agent_actor"`

          default: agent_actor

        - `agent_id: string`

          The agent's ID, such as "cagt_01HX...".

      - `AdminAPIKeyActor object`

        - `type: optional "admin_api_key_actor"`

          default: admin_api_key_actor

        - `admin_api_key_id: string`

        - `ip_address: string`

        - `user_agent: string`

      - `ServiceAccountActor object`

        - `type: optional "service_account_actor"`

          default: service_account_actor

        - `ip_address: string`

        - `service_account_id: string`

        - `user_agent: string`

      - `ScimDirectorySyncActor object`

        - `type: optional "scim_directory_sync_actor"`

          default: scim_directory_sync_actor

        - `directory_id: string`

        - `workos_event_id: string`

        - `idp_connection_type: optional string or null`

      - `FederatedIdentityActor object`

        A federated external workload authenticated via a verified OIDC token.

        Carries the verified issuer, subject, and audience claims from the
        presented JWT.

        - `type: optional "federated_identity_actor"`

          default: federated_identity_actor

        - `issuer: string`

        - `subject: string`

        - `audience: optional array of string`

        - `ip_address: optional string or null`

        - `user_agent: optional string or null`

      - `FederatedActor object`

        An external identity asserted by a trusted provider — a cloud-provider
        gateway or a customer-registered federation issuer — acting without an
        Anthropic-provisioned account or service account.

        - `type: optional "federated_actor"`

          default: federated_actor

        - `provider: Aws or Azure or Gcp or Oidc`

          - `Aws object`

            Asserting party: the AWS account the organization is bound to.

            - `type: optional "aws"`

              default: aws

            - `account_id: string`

            - `signed_principal: string`

              The AWS-signed ARN of the IAM principal that requested the token.

          - `Azure object`

            Asserting party: the Azure subscription the organization is bound to.

            - `type: optional "azure"`

              default: azure

            - `subscription_id: string`

          - `Gcp object`

            Asserting party: the GCP project the organization is bound to.

            - `type: optional "gcp"`

              default: gcp

            - `project_number: string`

          - `Oidc object`

            Asserting party: a customer-registered OIDC federation issuer.

            - `type: optional "oidc"`

              default: oidc

            - `issuer: optional string or null`

              The federation issuer's URL. Null when the presented credential failed verification.

        - `ip_address: optional string or null`

        - `subject: optional string or null`

          The provider's verified identifier for the caller; its form depends on the provider.

        - `user_agent: optional string or null`

      - `AttestedDeviceActor object`

        An attested mobile device authenticated via Apple App Attest.

        - `type: optional "attested_device_actor"`

          default: attested_device_actor

        - `external_client_id: string`

        - `kid_hash: string`

        - `ip_address: optional string or null`

        - `user_agent: optional string or null`

    - `external_storage_id: string`

      Tagged ID of the activated External Storage

    - `id: optional string`

      Unique identifier for the activity e.g. 'activity_abcd1234'

    - `created_at: optional string`

      When this activity occurred.

      format: date-time

    - `organization_id: optional string or null`

      Organization ID this activity is associated with

    - `organization_uuid: optional string or null`

      Organization UUID where the activity occurred. Null when the activity is not tied to an organization (for example, login and logout events or calls to the Compliance API).

  - `OrgExternalStorageCreated object`

    An organization registered a storage bucket it owns as External Storage.

    - `type: optional "org_external_storage_created"`

      default: org_external_storage_created

    - `actor: APIActor or UserActor or UnauthenticatedUserActor or 9 more`

      - `APIActor object`

        - `type: optional "api_actor"`

          default: api_actor

        - `api_key_id: string`

        - `ip_address: string`

        - `user_agent: string`

      - `UserActor object`

        - `type: optional "user_actor"`

          default: user_actor

        - `email_address: string`

          format: email

        - `ip_address: string`

        - `user_agent: string`

        - `user_id: string`

      - `UnauthenticatedUserActor object`

        - `type: optional "unauthenticated_user_actor"`

          default: unauthenticated_user_actor

        - `ip_address: string`

        - `user_agent: string`

        - `unauthenticated_email_address: optional string or null`

          format: email

      - `AnthropicActor object`

        - `type: optional "anthropic_actor"`

          default: anthropic_actor

        - `email_address: optional string or null`

          format: email

      - `SystemActor object`

        Automated background processing performed by Anthropic systems, acting
        without a user or customer credential.

        - `type: optional "system_actor"`

          default: system_actor

        - `service: optional string or null`

          Name of the automated process that performed the action, when known.

      - `AgentActor object`

        An agent acting under its own identity rather than a user's.

        - `type: optional "agent_actor"`

          default: agent_actor

        - `agent_id: string`

          The agent's ID, such as "cagt_01HX...".

      - `AdminAPIKeyActor object`

        - `type: optional "admin_api_key_actor"`

          default: admin_api_key_actor

        - `admin_api_key_id: string`

        - `ip_address: string`

        - `user_agent: string`

      - `ServiceAccountActor object`

        - `type: optional "service_account_actor"`

          default: service_account_actor

        - `ip_address: string`

        - `service_account_id: string`

        - `user_agent: string`

      - `ScimDirectorySyncActor object`

        - `type: optional "scim_directory_sync_actor"`

          default: scim_directory_sync_actor

        - `directory_id: string`

        - `workos_event_id: string`

        - `idp_connection_type: optional string or null`

      - `FederatedIdentityActor object`

        A federated external workload authenticated via a verified OIDC token.

        Carries the verified issuer, subject, and audience claims from the
        presented JWT.

        - `type: optional "federated_identity_actor"`

          default: federated_identity_actor

        - `issuer: string`

        - `subject: string`

        - `audience: optional array of string`

        - `ip_address: optional string or null`

        - `user_agent: optional string or null`

      - `FederatedActor object`

        An external identity asserted by a trusted provider — a cloud-provider
        gateway or a customer-registered federation issuer — acting without an
        Anthropic-provisioned account or service account.

        - `type: optional "federated_actor"`

          default: federated_actor

        - `provider: Aws or Azure or Gcp or Oidc`

          - `Aws object`

            Asserting party: the AWS account the organization is bound to.

            - `type: optional "aws"`

              default: aws

            - `account_id: string`

            - `signed_principal: string`

              The AWS-signed ARN of the IAM principal that requested the token.

          - `Azure object`

            Asserting party: the Azure subscription the organization is bound to.

            - `type: optional "azure"`

              default: azure

            - `subscription_id: string`

          - `Gcp object`

            Asserting party: the GCP project the organization is bound to.

            - `type: optional "gcp"`

              default: gcp

            - `project_number: string`

          - `Oidc object`

            Asserting party: a customer-registered OIDC federation issuer.

            - `type: optional "oidc"`

              default: oidc

            - `issuer: optional string or null`

              The federation issuer's URL. Null when the presented credential failed verification.

        - `ip_address: optional string or null`

        - `subject: optional string or null`

          The provider's verified identifier for the caller; its form depends on the provider.

        - `user_agent: optional string or null`

      - `AttestedDeviceActor object`

        An attested mobile device authenticated via Apple App Attest.

        - `type: optional "attested_device_actor"`

          default: attested_device_actor

        - `external_client_id: string`

        - `kid_hash: string`

        - `ip_address: optional string or null`

        - `user_agent: optional string or null`

    - `external_storage_id: string`

      Tagged ID of the created External Storage

    - `provider_config: Aws or Gcp`

      The bucket's cloud provider and its settings there

      - `Aws object`

        An Amazon S3 bucket registered as External Storage.

        - `type: optional "aws"`

          default: aws

        - `account_id: string`

          ID of the AWS account that owns the bucket

        - `bucket_name: string`

          Name of the storage bucket

        - `region: string`

          AWS region of the bucket

      - `Gcp object`

        A Google Cloud Storage bucket registered as External Storage.

        - `type: optional "gcp"`

          default: gcp

        - `bucket_name: string`

          Name of the storage bucket

        - `project_number: string`

          Project number of the Google Cloud project that holds the bucket

        - `region: string`

          Google Cloud region of the bucket

    - `id: optional string`

      Unique identifier for the activity e.g. 'activity_abcd1234'

    - `created_at: optional string`

      When this activity occurred.

      format: date-time

    - `display_name: optional string or null`

      Display name of the External Storage; absent when none was set

    - `organization_id: optional string or null`

      Organization ID this activity is associated with

    - `organization_uuid: optional string or null`

      Organization UUID where the activity occurred. Null when the activity is not tied to an organization (for example, login and logout events or calls to the Compliance API).

    - `user_profile_id: optional string or null`

      Tagged ID of the user profile the External Storage is bound to; absent when it is not bound to one

  - `OrgExternalStorageDeleted object`

    An organization deleted its External Storage.

    - `type: optional "org_external_storage_deleted"`

      default: org_external_storage_deleted

    - `actor: APIActor or UserActor or UnauthenticatedUserActor or 9 more`

      - `APIActor object`

        - `type: optional "api_actor"`

          default: api_actor

        - `api_key_id: string`

        - `ip_address: string`

        - `user_agent: string`

      - `UserActor object`

        - `type: optional "user_actor"`

          default: user_actor

        - `email_address: string`

          format: email

        - `ip_address: string`

        - `user_agent: string`

        - `user_id: string`

      - `UnauthenticatedUserActor object`

        - `type: optional "unauthenticated_user_actor"`

          default: unauthenticated_user_actor

        - `ip_address: string`

        - `user_agent: string`

        - `unauthenticated_email_address: optional string or null`

          format: email

      - `AnthropicActor object`

        - `type: optional "anthropic_actor"`

          default: anthropic_actor

        - `email_address: optional string or null`

          format: email

      - `SystemActor object`

        Automated background processing performed by Anthropic systems, acting
        without a user or customer credential.

        - `type: optional "system_actor"`

          default: system_actor

        - `service: optional string or null`

          Name of the automated process that performed the action, when known.

      - `AgentActor object`

        An agent acting under its own identity rather than a user's.

        - `type: optional "agent_actor"`

          default: agent_actor

        - `agent_id: string`

          The agent's ID, such as "cagt_01HX...".

      - `AdminAPIKeyActor object`

        - `type: optional "admin_api_key_actor"`

          default: admin_api_key_actor

        - `admin_api_key_id: string`

        - `ip_address: string`

        - `user_agent: string`

      - `ServiceAccountActor object`

        - `type: optional "service_account_actor"`

          default: service_account_actor

        - `ip_address: string`

        - `service_account_id: string`

        - `user_agent: string`

      - `ScimDirectorySyncActor object`

        - `type: optional "scim_directory_sync_actor"`

          default: scim_directory_sync_actor

        - `directory_id: string`

        - `workos_event_id: string`

        - `idp_connection_type: optional string or null`

      - `FederatedIdentityActor object`

        A federated external workload authenticated via a verified OIDC token.

        Carries the verified issuer, subject, and audience claims from the
        presented JWT.

        - `type: optional "federated_identity_actor"`

          default: federated_identity_actor

        - `issuer: string`

        - `subject: string`

        - `audience: optional array of string`

        - `ip_address: optional string or null`

        - `user_agent: optional string or null`

      - `FederatedActor object`

        An external identity asserted by a trusted provider — a cloud-provider
        gateway or a customer-registered federation issuer — acting without an
        Anthropic-provisioned account or service account.

        - `type: optional "federated_actor"`

          default: federated_actor

        - `provider: Aws or Azure or Gcp or Oidc`

          - `Aws object`

            Asserting party: the AWS account the organization is bound to.

            - `type: optional "aws"`

              default: aws

            - `account_id: string`

            - `signed_principal: string`

              The AWS-signed ARN of the IAM principal that requested the token.

          - `Azure object`

            Asserting party: the Azure subscription the organization is bound to.

            - `type: optional "azure"`

              default: azure

            - `subscription_id: string`

          - `Gcp object`

            Asserting party: the GCP project the organization is bound to.

            - `type: optional "gcp"`

              default: gcp

            - `project_number: string`

          - `Oidc object`

            Asserting party: a customer-registered OIDC federation issuer.

            - `type: optional "oidc"`

              default: oidc

            - `issuer: optional string or null`

              The federation issuer's URL. Null when the presented credential failed verification.

        - `ip_address: optional string or null`

        - `subject: optional string or null`

          The provider's verified identifier for the caller; its form depends on the provider.

        - `user_agent: optional string or null`

      - `AttestedDeviceActor object`

        An attested mobile device authenticated via Apple App Attest.

        - `type: optional "attested_device_actor"`

          default: attested_device_actor

        - `external_client_id: string`

        - `kid_hash: string`

        - `ip_address: optional string or null`

        - `user_agent: optional string or null`

    - `external_storage_id: string`

      Tagged ID of the deleted External Storage

    - `id: optional string`

      Unique identifier for the activity e.g. 'activity_abcd1234'

    - `created_at: optional string`

      When this activity occurred.

      format: date-time

    - `organization_id: optional string or null`

      Organization ID this activity is associated with

    - `organization_uuid: optional string or null`

      Organization UUID where the activity occurred. Null when the activity is not tied to an organization (for example, login and logout events or calls to the Compliance API).

  - `OrgExternalStorageDraining object`

    External Storage began draining: the workspace update or archive that detached it left no workspace using it. Once that detach takes effect, no new data goes to the storage's bucket; the data already in the bucket is kept until it expires.

    - `type: optional "org_external_storage_draining"`

      default: org_external_storage_draining

    - `actor: APIActor or UserActor or UnauthenticatedUserActor or 9 more`

      - `APIActor object`

        - `type: optional "api_actor"`

          default: api_actor

        - `api_key_id: string`

        - `ip_address: string`

        - `user_agent: string`

      - `UserActor object`

        - `type: optional "user_actor"`

          default: user_actor

        - `email_address: string`

          format: email

        - `ip_address: string`

        - `user_agent: string`

        - `user_id: string`

      - `UnauthenticatedUserActor object`

        - `type: optional "unauthenticated_user_actor"`

          default: unauthenticated_user_actor

        - `ip_address: string`

        - `user_agent: string`

        - `unauthenticated_email_address: optional string or null`

          format: email

      - `AnthropicActor object`

        - `type: optional "anthropic_actor"`

          default: anthropic_actor

        - `email_address: optional string or null`

          format: email

      - `SystemActor object`

        Automated background processing performed by Anthropic systems, acting
        without a user or customer credential.

        - `type: optional "system_actor"`

          default: system_actor

        - `service: optional string or null`

          Name of the automated process that performed the action, when known.

      - `AgentActor object`

        An agent acting under its own identity rather than a user's.

        - `type: optional "agent_actor"`

          default: agent_actor

        - `agent_id: string`

          The agent's ID, such as "cagt_01HX...".

      - `AdminAPIKeyActor object`

        - `type: optional "admin_api_key_actor"`

          default: admin_api_key_actor

        - `admin_api_key_id: string`

        - `ip_address: string`

        - `user_agent: string`

      - `ServiceAccountActor object`

        - `type: optional "service_account_actor"`

          default: service_account_actor

        - `ip_address: string`

        - `service_account_id: string`

        - `user_agent: string`

      - `ScimDirectorySyncActor object`

        - `type: optional "scim_directory_sync_actor"`

          default: scim_directory_sync_actor

        - `directory_id: string`

        - `workos_event_id: string`

        - `idp_connection_type: optional string or null`

      - `FederatedIdentityActor object`

        A federated external workload authenticated via a verified OIDC token.

        Carries the verified issuer, subject, and audience claims from the
        presented JWT.

        - `type: optional "federated_identity_actor"`

          default: federated_identity_actor

        - `issuer: string`

        - `subject: string`

        - `audience: optional array of string`

        - `ip_address: optional string or null`

        - `user_agent: optional string or null`

      - `FederatedActor object`

        An external identity asserted by a trusted provider — a cloud-provider
        gateway or a customer-registered federation issuer — acting without an
        Anthropic-provisioned account or service account.

        - `type: optional "federated_actor"`

          default: federated_actor

        - `provider: Aws or Azure or Gcp or Oidc`

          - `Aws object`

            Asserting party: the AWS account the organization is bound to.

            - `type: optional "aws"`

              default: aws

            - `account_id: string`

            - `signed_principal: string`

              The AWS-signed ARN of the IAM principal that requested the token.

          - `Azure object`

            Asserting party: the Azure subscription the organization is bound to.

            - `type: optional "azure"`

              default: azure

            - `subscription_id: string`

          - `Gcp object`

            Asserting party: the GCP project the organization is bound to.

            - `type: optional "gcp"`

              default: gcp

            - `project_number: string`

          - `Oidc object`

            Asserting party: a customer-registered OIDC federation issuer.

            - `type: optional "oidc"`

              default: oidc

            - `issuer: optional string or null`

              The federation issuer's URL. Null when the presented credential failed verification.

        - `ip_address: optional string or null`

        - `subject: optional string or null`

          The provider's verified identifier for the caller; its form depends on the provider.

        - `user_agent: optional string or null`

      - `AttestedDeviceActor object`

        An attested mobile device authenticated via Apple App Attest.

        - `type: optional "attested_device_actor"`

          default: attested_device_actor

        - `external_client_id: string`

        - `kid_hash: string`

        - `ip_address: optional string or null`

        - `user_agent: optional string or null`

    - `external_storage_id: string`

      Tagged ID of the draining External Storage

    - `id: optional string`

      Unique identifier for the activity e.g. 'activity_abcd1234'

    - `created_at: optional string`

      When this activity occurred.

      format: date-time

    - `organization_id: optional string or null`

      Organization ID this activity is associated with

    - `organization_uuid: optional string or null`

      Organization UUID where the activity occurred. Null when the activity is not tied to an organization (for example, login and logout events or calls to the Compliance API).

  - `OrgExternalStorageUpdated object`

    An organization updated its External Storage.

    - `type: optional "org_external_storage_updated"`

      default: org_external_storage_updated

    - `actor: APIActor or UserActor or UnauthenticatedUserActor or 9 more`

      - `APIActor object`

        - `type: optional "api_actor"`

          default: api_actor

        - `api_key_id: string`

        - `ip_address: string`

        - `user_agent: string`

      - `UserActor object`

        - `type: optional "user_actor"`

          default: user_actor

        - `email_address: string`

          format: email

        - `ip_address: string`

        - `user_agent: string`

        - `user_id: string`

      - `UnauthenticatedUserActor object`

        - `type: optional "unauthenticated_user_actor"`

          default: unauthenticated_user_actor

        - `ip_address: string`

        - `user_agent: string`

        - `unauthenticated_email_address: optional string or null`

          format: email

      - `AnthropicActor object`

        - `type: optional "anthropic_actor"`

          default: anthropic_actor

        - `email_address: optional string or null`

          format: email

      - `SystemActor object`

        Automated background processing performed by Anthropic systems, acting
        without a user or customer credential.

        - `type: optional "system_actor"`

          default: system_actor

        - `service: optional string or null`

          Name of the automated process that performed the action, when known.

      - `AgentActor object`

        An agent acting under its own identity rather than a user's.

        - `type: optional "agent_actor"`

          default: agent_actor

        - `agent_id: string`

          The agent's ID, such as "cagt_01HX...".

      - `AdminAPIKeyActor object`

        - `type: optional "admin_api_key_actor"`

          default: admin_api_key_actor

        - `admin_api_key_id: string`

        - `ip_address: string`

        - `user_agent: string`

      - `ServiceAccountActor object`

        - `type: optional "service_account_actor"`

          default: service_account_actor

        - `ip_address: string`

        - `service_account_id: string`

        - `user_agent: string`

      - `ScimDirectorySyncActor object`

        - `type: optional "scim_directory_sync_actor"`

          default: scim_directory_sync_actor

        - `directory_id: string`

        - `workos_event_id: string`

        - `idp_connection_type: optional string or null`

      - `FederatedIdentityActor object`

        A federated external workload authenticated via a verified OIDC token.

        Carries the verified issuer, subject, and audience claims from the
        presented JWT.

        - `type: optional "federated_identity_actor"`

          default: federated_identity_actor

        - `issuer: string`

        - `subject: string`

        - `audience: optional array of string`

        - `ip_address: optional string or null`

        - `user_agent: optional string or null`

      - `FederatedActor object`

        An external identity asserted by a trusted provider — a cloud-provider
        gateway or a customer-registered federation issuer — acting without an
        Anthropic-provisioned account or service account.

        - `type: optional "federated_actor"`

          default: federated_actor

        - `provider: Aws or Azure or Gcp or Oidc`

          - `Aws object`

            Asserting party: the AWS account the organization is bound to.

            - `type: optional "aws"`

              default: aws

            - `account_id: string`

            - `signed_principal: string`

              The AWS-signed ARN of the IAM principal that requested the token.

          - `Azure object`

            Asserting party: the Azure subscription the organization is bound to.

            - `type: optional "azure"`

              default: azure

            - `subscription_id: string`

          - `Gcp object`

            Asserting party: the GCP project the organization is bound to.

            - `type: optional "gcp"`

              default: gcp

            - `project_number: string`

          - `Oidc object`

            Asserting party: a customer-registered OIDC federation issuer.

            - `type: optional "oidc"`

              default: oidc

            - `issuer: optional string or null`

              The federation issuer's URL. Null when the presented credential failed verification.

        - `ip_address: optional string or null`

        - `subject: optional string or null`

          The provider's verified identifier for the caller; its form depends on the provider.

        - `user_agent: optional string or null`

      - `AttestedDeviceActor object`

        An attested mobile device authenticated via Apple App Attest.

        - `type: optional "attested_device_actor"`

          default: attested_device_actor

        - `external_client_id: string`

        - `kid_hash: string`

        - `ip_address: optional string or null`

        - `user_agent: optional string or null`

    - `external_storage_id: string`

      Tagged ID of the updated External Storage

    - `id: optional string`

      Unique identifier for the activity e.g. 'activity_abcd1234'

    - `created_at: optional string`

      When this activity occurred.

      format: date-time

    - `organization_id: optional string or null`

      Organization ID this activity is associated with

    - `organization_uuid: optional string or null`

      Organization UUID where the activity occurred. Null when the activity is not tied to an organization (for example, login and logout events or calls to the Compliance API).

    - `updates: optional array of object`

      The fields this update set, including any set to the value they already had

      - `type: "display_name" or "unspecified"`

        The External Storage field the update set

        - `"display_name"`

        - `"unspecified"`

      - `current_value: optional string or null`

        Field value after the update; absent when the field has no value

      - `previous_value: optional string or null`

        Field value before the update; absent when the field had no value

  - `OrgHipaaArtifactsTermsAccepted object`

    An owner of the organization accepted the terms for using artifacts with the HIPAA configuration enabled.

    - `type: optional "org_hipaa_artifacts_terms_accepted"`

      default: org_hipaa_artifacts_terms_accepted

    - `actor: APIActor or UserActor or UnauthenticatedUserActor or 9 more`

      - `APIActor object`

        - `type: optional "api_actor"`

          default: api_actor

        - `api_key_id: string`

        - `ip_address: string`

        - `user_agent: string`

      - `UserActor object`

        - `type: optional "user_actor"`

          default: user_actor

        - `email_address: string`

          format: email

        - `ip_address: string`

        - `user_agent: string`

        - `user_id: string`

      - `UnauthenticatedUserActor object`

        - `type: optional "unauthenticated_user_actor"`

          default: unauthenticated_user_actor

        - `ip_address: string`

        - `user_agent: string`

        - `unauthenticated_email_address: optional string or null`

          format: email

      - `AnthropicActor object`

        - `type: optional "anthropic_actor"`

          default: anthropic_actor

        - `email_address: optional string or null`

          format: email

      - `SystemActor object`

        Automated background processing performed by Anthropic systems, acting
        without a user or customer credential.

        - `type: optional "system_actor"`

          default: system_actor

        - `service: optional string or null`

          Name of the automated process that performed the action, when known.

      - `AgentActor object`

        An agent acting under its own identity rather than a user's.

        - `type: optional "agent_actor"`

          default: agent_actor

        - `agent_id: string`

          The agent's ID, such as "cagt_01HX...".

      - `AdminAPIKeyActor object`

        - `type: optional "admin_api_key_actor"`

          default: admin_api_key_actor

        - `admin_api_key_id: string`

        - `ip_address: string`

        - `user_agent: string`

      - `ServiceAccountActor object`

        - `type: optional "service_account_actor"`

          default: service_account_actor

        - `ip_address: string`

        - `service_account_id: string`

        - `user_agent: string`

      - `ScimDirectorySyncActor object`

        - `type: optional "scim_directory_sync_actor"`

          default: scim_directory_sync_actor

        - `directory_id: string`

        - `workos_event_id: string`

        - `idp_connection_type: optional string or null`

      - `FederatedIdentityActor object`

        A federated external workload authenticated via a verified OIDC token.

        Carries the verified issuer, subject, and audience claims from the
        presented JWT.

        - `type: optional "federated_identity_actor"`

          default: federated_identity_actor

        - `issuer: string`

        - `subject: string`

        - `audience: optional array of string`

        - `ip_address: optional string or null`

        - `user_agent: optional string or null`

      - `FederatedActor object`

        An external identity asserted by a trusted provider — a cloud-provider
        gateway or a customer-registered federation issuer — acting without an
        Anthropic-provisioned account or service account.

        - `type: optional "federated_actor"`

          default: federated_actor

        - `provider: Aws or Azure or Gcp or Oidc`

          - `Aws object`

            Asserting party: the AWS account the organization is bound to.

            - `type: optional "aws"`

              default: aws

            - `account_id: string`

            - `signed_principal: string`

              The AWS-signed ARN of the IAM principal that requested the token.

          - `Azure object`

            Asserting party: the Azure subscription the organization is bound to.

            - `type: optional "azure"`

              default: azure

            - `subscription_id: string`

          - `Gcp object`

            Asserting party: the GCP project the organization is bound to.

            - `type: optional "gcp"`

              default: gcp

            - `project_number: string`

          - `Oidc object`

            Asserting party: a customer-registered OIDC federation issuer.

            - `type: optional "oidc"`

              default: oidc

            - `issuer: optional string or null`

              The federation issuer's URL. Null when the presented credential failed verification.

        - `ip_address: optional string or null`

        - `subject: optional string or null`

          The provider's verified identifier for the caller; its form depends on the provider.

        - `user_agent: optional string or null`

      - `AttestedDeviceActor object`

        An attested mobile device authenticated via Apple App Attest.

        - `type: optional "attested_device_actor"`

          default: attested_device_actor

        - `external_client_id: string`

        - `kid_hash: string`

        - `ip_address: optional string or null`

        - `user_agent: optional string or null`

    - `terms_content_hash: string`

      SHA-256 digest (hex) of the terms that were accepted.

    - `terms_version_label: string`

      Version label of the terms that were accepted, e.g. "2026-10-02".

    - `id: optional string`

      Unique identifier for the activity e.g. 'activity_abcd1234'

    - `created_at: optional string`

      When this activity occurred.

      format: date-time

    - `organization_id: optional string or null`

      Organization ID this activity is associated with

    - `organization_uuid: optional string or null`

      Organization UUID where the activity occurred. Null when the activity is not tied to an organization (for example, login and logout events or calls to the Compliance API).

  - `OrgHipaaClaudeCodeCoworkRestrictionsDeferred object`

    The HIPAA configuration for Claude Code (local mode) and Cowork (local mode) was left off for the organization when the configuration launched, and stays off until it is applied.

    - `type: optional "org_hipaa_claude_code_cowork_restrictions_deferred"`

      default: org_hipaa_claude_code_cowork_restrictions_deferred

    - `actor: APIActor or UserActor or UnauthenticatedUserActor or 9 more`

      - `APIActor object`

        - `type: optional "api_actor"`

          default: api_actor

        - `api_key_id: string`

        - `ip_address: string`

        - `user_agent: string`

      - `UserActor object`

        - `type: optional "user_actor"`

          default: user_actor

        - `email_address: string`

          format: email

        - `ip_address: string`

        - `user_agent: string`

        - `user_id: string`

      - `UnauthenticatedUserActor object`

        - `type: optional "unauthenticated_user_actor"`

          default: unauthenticated_user_actor

        - `ip_address: string`

        - `user_agent: string`

        - `unauthenticated_email_address: optional string or null`

          format: email

      - `AnthropicActor object`

        - `type: optional "anthropic_actor"`

          default: anthropic_actor

        - `email_address: optional string or null`

          format: email

      - `SystemActor object`

        Automated background processing performed by Anthropic systems, acting
        without a user or customer credential.

        - `type: optional "system_actor"`

          default: system_actor

        - `service: optional string or null`

          Name of the automated process that performed the action, when known.

      - `AgentActor object`

        An agent acting under its own identity rather than a user's.

        - `type: optional "agent_actor"`

          default: agent_actor

        - `agent_id: string`

          The agent's ID, such as "cagt_01HX...".

      - `AdminAPIKeyActor object`

        - `type: optional "admin_api_key_actor"`

          default: admin_api_key_actor

        - `admin_api_key_id: string`

        - `ip_address: string`

        - `user_agent: string`

      - `ServiceAccountActor object`

        - `type: optional "service_account_actor"`

          default: service_account_actor

        - `ip_address: string`

        - `service_account_id: string`

        - `user_agent: string`

      - `ScimDirectorySyncActor object`

        - `type: optional "scim_directory_sync_actor"`

          default: scim_directory_sync_actor

        - `directory_id: string`

        - `workos_event_id: string`

        - `idp_connection_type: optional string or null`

      - `FederatedIdentityActor object`

        A federated external workload authenticated via a verified OIDC token.

        Carries the verified issuer, subject, and audience claims from the
        presented JWT.

        - `type: optional "federated_identity_actor"`

          default: federated_identity_actor

        - `issuer: string`

        - `subject: string`

        - `audience: optional array of string`

        - `ip_address: optional string or null`

        - `user_agent: optional string or null`

      - `FederatedActor object`

        An external identity asserted by a trusted provider — a cloud-provider
        gateway or a customer-registered federation issuer — acting without an
        Anthropic-provisioned account or service account.

        - `type: optional "federated_actor"`

          default: federated_actor

        - `provider: Aws or Azure or Gcp or Oidc`

          - `Aws object`

            Asserting party: the AWS account the organization is bound to.

            - `type: optional "aws"`

              default: aws

            - `account_id: string`

            - `signed_principal: string`

              The AWS-signed ARN of the IAM principal that requested the token.

          - `Azure object`

            Asserting party: the Azure subscription the organization is bound to.

            - `type: optional "azure"`

              default: azure

            - `subscription_id: string`

          - `Gcp object`

            Asserting party: the GCP project the organization is bound to.

            - `type: optional "gcp"`

              default: gcp

            - `project_number: string`

          - `Oidc object`

            Asserting party: a customer-registered OIDC federation issuer.

            - `type: optional "oidc"`

              default: oidc

            - `issuer: optional string or null`

              The federation issuer's URL. Null when the presented credential failed verification.

        - `ip_address: optional string or null`

        - `subject: optional string or null`

          The provider's verified identifier for the caller; its form depends on the provider.

        - `user_agent: optional string or null`

      - `AttestedDeviceActor object`

        An attested mobile device authenticated via Apple App Attest.

        - `type: optional "attested_device_actor"`

          default: attested_device_actor

        - `external_client_id: string`

        - `kid_hash: string`

        - `ip_address: optional string or null`

        - `user_agent: optional string or null`

    - `id: optional string`

      Unique identifier for the activity e.g. 'activity_abcd1234'

    - `created_at: optional string`

      When this activity occurred.

      format: date-time

    - `organization_id: optional string or null`

      Organization ID this activity is associated with

    - `organization_uuid: optional string or null`

      Organization UUID where the activity occurred. Null when the activity is not tied to an organization (for example, login and logout events or calls to the Compliance API).

  - `OrgHipaaClaudeCodeCoworkRestrictionsEnabled object`

    The HIPAA configuration was applied to Claude Code (local mode) and Cowork (local mode) for the organization.

    - `type: optional "org_hipaa_claude_code_cowork_restrictions_enabled"`

      default: org_hipaa_claude_code_cowork_restrictions_enabled

    - `actor: APIActor or UserActor or UnauthenticatedUserActor or 9 more`

      - `APIActor object`

        - `type: optional "api_actor"`

          default: api_actor

        - `api_key_id: string`

        - `ip_address: string`

        - `user_agent: string`

      - `UserActor object`

        - `type: optional "user_actor"`

          default: user_actor

        - `email_address: string`

          format: email

        - `ip_address: string`

        - `user_agent: string`

        - `user_id: string`

      - `UnauthenticatedUserActor object`

        - `type: optional "unauthenticated_user_actor"`

          default: unauthenticated_user_actor

        - `ip_address: string`

        - `user_agent: string`

        - `unauthenticated_email_address: optional string or null`

          format: email

      - `AnthropicActor object`

        - `type: optional "anthropic_actor"`

          default: anthropic_actor

        - `email_address: optional string or null`

          format: email

      - `SystemActor object`

        Automated background processing performed by Anthropic systems, acting
        without a user or customer credential.

        - `type: optional "system_actor"`

          default: system_actor

        - `service: optional string or null`

          Name of the automated process that performed the action, when known.

      - `AgentActor object`

        An agent acting under its own identity rather than a user's.

        - `type: optional "agent_actor"`

          default: agent_actor

        - `agent_id: string`

          The agent's ID, such as "cagt_01HX...".

      - `AdminAPIKeyActor object`

        - `type: optional "admin_api_key_actor"`

          default: admin_api_key_actor

        - `admin_api_key_id: string`

        - `ip_address: string`

        - `user_agent: string`

      - `ServiceAccountActor object`

        - `type: optional "service_account_actor"`

          default: service_account_actor

        - `ip_address: string`

        - `service_account_id: string`

        - `user_agent: string`

      - `ScimDirectorySyncActor object`

        - `type: optional "scim_directory_sync_actor"`

          default: scim_directory_sync_actor

        - `directory_id: string`

        - `workos_event_id: string`

        - `idp_connection_type: optional string or null`

      - `FederatedIdentityActor object`

        A federated external workload authenticated via a verified OIDC token.

        Carries the verified issuer, subject, and audience claims from the
        presented JWT.

        - `type: optional "federated_identity_actor"`

          default: federated_identity_actor

        - `issuer: string`

        - `subject: string`

        - `audience: optional array of string`

        - `ip_address: optional string or null`

        - `user_agent: optional string or null`

      - `FederatedActor object`

        An external identity asserted by a trusted provider — a cloud-provider
        gateway or a customer-registered federation issuer — acting without an
        Anthropic-provisioned account or service account.

        - `type: optional "federated_actor"`

          default: federated_actor

        - `provider: Aws or Azure or Gcp or Oidc`

          - `Aws object`

            Asserting party: the AWS account the organization is bound to.

            - `type: optional "aws"`

              default: aws

            - `account_id: string`

            - `signed_principal: string`

              The AWS-signed ARN of the IAM principal that requested the token.

          - `Azure object`

            Asserting party: the Azure subscription the organization is bound to.

            - `type: optional "azure"`

              default: azure

            - `subscription_id: string`

          - `Gcp object`

            Asserting party: the GCP project the organization is bound to.

            - `type: optional "gcp"`

              default: gcp

            - `project_number: string`

          - `Oidc object`

            Asserting party: a customer-registered OIDC federation issuer.

            - `type: optional "oidc"`

              default: oidc

            - `issuer: optional string or null`

              The federation issuer's URL. Null when the presented credential failed verification.

        - `ip_address: optional string or null`

        - `subject: optional string or null`

          The provider's verified identifier for the caller; its form depends on the provider.

        - `user_agent: optional string or null`

      - `AttestedDeviceActor object`

        An attested mobile device authenticated via Apple App Attest.

        - `type: optional "attested_device_actor"`

          default: attested_device_actor

        - `external_client_id: string`

        - `kid_hash: string`

        - `ip_address: optional string or null`

        - `user_agent: optional string or null`

    - `reason: "admin_opt_in" or "enabled_by_anthropic" or "unspecified"`

      Why the HIPAA configuration was applied: "admin_opt_in" when an administrator of the organization applied it, "enabled_by_anthropic" when Anthropic applied it for the organization.

      - `"admin_opt_in"`

      - `"enabled_by_anthropic"`

      - `"unspecified"`

    - `id: optional string`

      Unique identifier for the activity e.g. 'activity_abcd1234'

    - `created_at: optional string`

      When this activity occurred.

      format: date-time

    - `organization_id: optional string or null`

      Organization ID this activity is associated with

    - `organization_uuid: optional string or null`

      Organization UUID where the activity occurred. Null when the activity is not tied to an organization (for example, login and logout events or calls to the Compliance API).

  - `OrgHipaaFullConfigurationEnabled object`

    The unified HIPAA configuration, which extends the HIPAA configuration to unified Claude, Claude Code cloud sessions and other cloud features, was enabled for the organization.

    - `type: optional "org_hipaa_full_configuration_enabled"`

      default: org_hipaa_full_configuration_enabled

    - `actor: APIActor or UserActor or UnauthenticatedUserActor or 9 more`

      - `APIActor object`

        - `type: optional "api_actor"`

          default: api_actor

        - `api_key_id: string`

        - `ip_address: string`

        - `user_agent: string`

      - `UserActor object`

        - `type: optional "user_actor"`

          default: user_actor

        - `email_address: string`

          format: email

        - `ip_address: string`

        - `user_agent: string`

        - `user_id: string`

      - `UnauthenticatedUserActor object`

        - `type: optional "unauthenticated_user_actor"`

          default: unauthenticated_user_actor

        - `ip_address: string`

        - `user_agent: string`

        - `unauthenticated_email_address: optional string or null`

          format: email

      - `AnthropicActor object`

        - `type: optional "anthropic_actor"`

          default: anthropic_actor

        - `email_address: optional string or null`

          format: email

      - `SystemActor object`

        Automated background processing performed by Anthropic systems, acting
        without a user or customer credential.

        - `type: optional "system_actor"`

          default: system_actor

        - `service: optional string or null`

          Name of the automated process that performed the action, when known.

      - `AgentActor object`

        An agent acting under its own identity rather than a user's.

        - `type: optional "agent_actor"`

          default: agent_actor

        - `agent_id: string`

          The agent's ID, such as "cagt_01HX...".

      - `AdminAPIKeyActor object`

        - `type: optional "admin_api_key_actor"`

          default: admin_api_key_actor

        - `admin_api_key_id: string`

        - `ip_address: string`

        - `user_agent: string`

      - `ServiceAccountActor object`

        - `type: optional "service_account_actor"`

          default: service_account_actor

        - `ip_address: string`

        - `service_account_id: string`

        - `user_agent: string`

      - `ScimDirectorySyncActor object`

        - `type: optional "scim_directory_sync_actor"`

          default: scim_directory_sync_actor

        - `directory_id: string`

        - `workos_event_id: string`

        - `idp_connection_type: optional string or null`

      - `FederatedIdentityActor object`

        A federated external workload authenticated via a verified OIDC token.

        Carries the verified issuer, subject, and audience claims from the
        presented JWT.

        - `type: optional "federated_identity_actor"`

          default: federated_identity_actor

        - `issuer: string`

        - `subject: string`

        - `audience: optional array of string`

        - `ip_address: optional string or null`

        - `user_agent: optional string or null`

      - `FederatedActor object`

        An external identity asserted by a trusted provider — a cloud-provider
        gateway or a customer-registered federation issuer — acting without an
        Anthropic-provisioned account or service account.

        - `type: optional "federated_actor"`

          default: federated_actor

        - `provider: Aws or Azure or Gcp or Oidc`

          - `Aws object`

            Asserting party: the AWS account the organization is bound to.

            - `type: optional "aws"`

              default: aws

            - `account_id: string`

            - `signed_principal: string`

              The AWS-signed ARN of the IAM principal that requested the token.

          - `Azure object`

            Asserting party: the Azure subscription the organization is bound to.

            - `type: optional "azure"`

              default: azure

            - `subscription_id: string`

          - `Gcp object`

            Asserting party: the GCP project the organization is bound to.

            - `type: optional "gcp"`

              default: gcp

            - `project_number: string`

          - `Oidc object`

            Asserting party: a customer-registered OIDC federation issuer.

            - `type: optional "oidc"`

              default: oidc

            - `issuer: optional string or null`

              The federation issuer's URL. Null when the presented credential failed verification.

        - `ip_address: optional string or null`

        - `subject: optional string or null`

          The provider's verified identifier for the caller; its form depends on the provider.

        - `user_agent: optional string or null`

      - `AttestedDeviceActor object`

        An attested mobile device authenticated via Apple App Attest.

        - `type: optional "attested_device_actor"`

          default: attested_device_actor

        - `external_client_id: string`

        - `kid_hash: string`

        - `ip_address: optional string or null`

        - `user_agent: optional string or null`

    - `reason: "admin_opt_in" or "enabled_by_anthropic" or "unspecified"`

      Why the unified HIPAA configuration was enabled: "admin_opt_in" when an administrator of the organization enabled it, "enabled_by_anthropic" when Anthropic enabled it for the organization.

      - `"admin_opt_in"`

      - `"enabled_by_anthropic"`

      - `"unspecified"`

    - `id: optional string`

      Unique identifier for the activity e.g. 'activity_abcd1234'

    - `acknowledgement_version_label: optional string or null`

      Version label of the acknowledgement text that the administrator was shown and agreed to when enabling the unified HIPAA configuration; absent when Anthropic enabled the configuration.

    - `baa_content_hash: optional string or null`

      SHA-256 digest (hex) of the Business Associate Agreement that the administrator accepted when enabling the unified HIPAA configuration; absent when no agreement was accepted at that step, for example because Anthropic enabled the configuration.

    - `baa_version_label: optional string or null`

      Version label of the Business Associate Agreement that the administrator accepted when enabling the unified HIPAA configuration, e.g. "2026-05-06"; absent when no agreement was accepted at that step, for example because Anthropic enabled the configuration.

    - `created_at: optional string`

      When this activity occurred.

      format: date-time

    - `organization_id: optional string or null`

      Organization ID this activity is associated with

    - `organization_uuid: optional string or null`

      Organization UUID where the activity occurred. Null when the activity is not tied to an organization (for example, login and logout events or calls to the Compliance API).

  - `OrgHipaaSelfServeEnabled object`

    A primary owner accepted the Business Associate Agreement and enabled the HIPAA configuration for the organization through the self-serve flow.

    - `type: optional "org_hipaa_self_serve_enabled"`

      default: org_hipaa_self_serve_enabled

    - `actor: APIActor or UserActor or UnauthenticatedUserActor or 9 more`

      - `APIActor object`

        - `type: optional "api_actor"`

          default: api_actor

        - `api_key_id: string`

        - `ip_address: string`

        - `user_agent: string`

      - `UserActor object`

        - `type: optional "user_actor"`

          default: user_actor

        - `email_address: string`

          format: email

        - `ip_address: string`

        - `user_agent: string`

        - `user_id: string`

      - `UnauthenticatedUserActor object`

        - `type: optional "unauthenticated_user_actor"`

          default: unauthenticated_user_actor

        - `ip_address: string`

        - `user_agent: string`

        - `unauthenticated_email_address: optional string or null`

          format: email

      - `AnthropicActor object`

        - `type: optional "anthropic_actor"`

          default: anthropic_actor

        - `email_address: optional string or null`

          format: email

      - `SystemActor object`

        Automated background processing performed by Anthropic systems, acting
        without a user or customer credential.

        - `type: optional "system_actor"`

          default: system_actor

        - `service: optional string or null`

          Name of the automated process that performed the action, when known.

      - `AgentActor object`

        An agent acting under its own identity rather than a user's.

        - `type: optional "agent_actor"`

          default: agent_actor

        - `agent_id: string`

          The agent's ID, such as "cagt_01HX...".

      - `AdminAPIKeyActor object`

        - `type: optional "admin_api_key_actor"`

          default: admin_api_key_actor

        - `admin_api_key_id: string`

        - `ip_address: string`

        - `user_agent: string`

      - `ServiceAccountActor object`

        - `type: optional "service_account_actor"`

          default: service_account_actor

        - `ip_address: string`

        - `service_account_id: string`

        - `user_agent: string`

      - `ScimDirectorySyncActor object`

        - `type: optional "scim_directory_sync_actor"`

          default: scim_directory_sync_actor

        - `directory_id: string`

        - `workos_event_id: string`

        - `idp_connection_type: optional string or null`

      - `FederatedIdentityActor object`

        A federated external workload authenticated via a verified OIDC token.

        Carries the verified issuer, subject, and audience claims from the
        presented JWT.

        - `type: optional "federated_identity_actor"`

          default: federated_identity_actor

        - `issuer: string`

        - `subject: string`

        - `audience: optional array of string`

        - `ip_address: optional string or null`

        - `user_agent: optional string or null`

      - `FederatedActor object`

        An external identity asserted by a trusted provider — a cloud-provider
        gateway or a customer-registered federation issuer — acting without an
        Anthropic-provisioned account or service account.

        - `type: optional "federated_actor"`

          default: federated_actor

        - `provider: Aws or Azure or Gcp or Oidc`

          - `Aws object`

            Asserting party: the AWS account the organization is bound to.

            - `type: optional "aws"`

              default: aws

            - `account_id: string`

            - `signed_principal: string`

              The AWS-signed ARN of the IAM principal that requested the token.

          - `Azure object`

            Asserting party: the Azure subscription the organization is bound to.

            - `type: optional "azure"`

              default: azure

            - `subscription_id: string`

          - `Gcp object`

            Asserting party: the GCP project the organization is bound to.

            - `type: optional "gcp"`

              default: gcp

            - `project_number: string`

          - `Oidc object`

            Asserting party: a customer-registered OIDC federation issuer.

            - `type: optional "oidc"`

              default: oidc

            - `issuer: optional string or null`

              The federation issuer's URL. Null when the presented credential failed verification.

        - `ip_address: optional string or null`

        - `subject: optional string or null`

          The provider's verified identifier for the caller; its form depends on the provider.

        - `user_agent: optional string or null`

      - `AttestedDeviceActor object`

        An attested mobile device authenticated via Apple App Attest.

        - `type: optional "attested_device_actor"`

          default: attested_device_actor

        - `external_client_id: string`

        - `kid_hash: string`

        - `ip_address: optional string or null`

        - `user_agent: optional string or null`

    - `baa_content_hash: string`

      SHA-256 digest (hex) of the Business Associate Agreement that was accepted.

    - `baa_version_label: string`

      Version label of the Business Associate Agreement that was accepted, e.g. "2026-05-06".

    - `setup_guide_content_hash: string`

      SHA-256 digest (hex) of the HIPAA setup guide that was current when the HIPAA configuration was enabled.

    - `id: optional string`

      Unique identifier for the activity e.g. 'activity_abcd1234'

    - `created_at: optional string`

      When this activity occurred.

      format: date-time

    - `organization_id: optional string or null`

      Organization ID this activity is associated with

    - `organization_uuid: optional string or null`

      Organization UUID where the activity occurred. Null when the activity is not tied to an organization (for example, login and logout events or calls to the Compliance API).

  - `OrgIPRestrictionCreated object`

    Organization IP restriction was created.

    - `type: optional "org_ip_restriction_created"`

      default: org_ip_restriction_created

    - `actor: APIActor or UserActor or UnauthenticatedUserActor or 9 more`

      - `APIActor object`

        - `type: optional "api_actor"`

          default: api_actor

        - `api_key_id: string`

        - `ip_address: string`

        - `user_agent: string`

      - `UserActor object`

        - `type: optional "user_actor"`

          default: user_actor

        - `email_address: string`

          format: email

        - `ip_address: string`

        - `user_agent: string`

        - `user_id: string`

      - `UnauthenticatedUserActor object`

        - `type: optional "unauthenticated_user_actor"`

          default: unauthenticated_user_actor

        - `ip_address: string`

        - `user_agent: string`

        - `unauthenticated_email_address: optional string or null`

          format: email

      - `AnthropicActor object`

        - `type: optional "anthropic_actor"`

          default: anthropic_actor

        - `email_address: optional string or null`

          format: email

      - `SystemActor object`

        Automated background processing performed by Anthropic systems, acting
        without a user or customer credential.

        - `type: optional "system_actor"`

          default: system_actor

        - `service: optional string or null`

          Name of the automated process that performed the action, when known.

      - `AgentActor object`

        An agent acting under its own identity rather than a user's.

        - `type: optional "agent_actor"`

          default: agent_actor

        - `agent_id: string`

          The agent's ID, such as "cagt_01HX...".

      - `AdminAPIKeyActor object`

        - `type: optional "admin_api_key_actor"`

          default: admin_api_key_actor

        - `admin_api_key_id: string`

        - `ip_address: string`

        - `user_agent: string`

      - `ServiceAccountActor object`

        - `type: optional "service_account_actor"`

          default: service_account_actor

        - `ip_address: string`

        - `service_account_id: string`

        - `user_agent: string`

      - `ScimDirectorySyncActor object`

        - `type: optional "scim_directory_sync_actor"`

          default: scim_directory_sync_actor

        - `directory_id: string`

        - `workos_event_id: string`

        - `idp_connection_type: optional string or null`

      - `FederatedIdentityActor object`

        A federated external workload authenticated via a verified OIDC token.

        Carries the verified issuer, subject, and audience claims from the
        presented JWT.

        - `type: optional "federated_identity_actor"`

          default: federated_identity_actor

        - `issuer: string`

        - `subject: string`

        - `audience: optional array of string`

        - `ip_address: optional string or null`

        - `user_agent: optional string or null`

      - `FederatedActor object`

        An external identity asserted by a trusted provider — a cloud-provider
        gateway or a customer-registered federation issuer — acting without an
        Anthropic-provisioned account or service account.

        - `type: optional "federated_actor"`

          default: federated_actor

        - `provider: Aws or Azure or Gcp or Oidc`

          - `Aws object`

            Asserting party: the AWS account the organization is bound to.

            - `type: optional "aws"`

              default: aws

            - `account_id: string`

            - `signed_principal: string`

              The AWS-signed ARN of the IAM principal that requested the token.

          - `Azure object`

            Asserting party: the Azure subscription the organization is bound to.

            - `type: optional "azure"`

              default: azure

            - `subscription_id: string`

          - `Gcp object`

            Asserting party: the GCP project the organization is bound to.

            - `type: optional "gcp"`

              default: gcp

            - `project_number: string`

          - `Oidc object`

            Asserting party: a customer-registered OIDC federation issuer.

            - `type: optional "oidc"`

              default: oidc

            - `issuer: optional string or null`

              The federation issuer's URL. Null when the presented credential failed verification.

        - `ip_address: optional string or null`

        - `subject: optional string or null`

          The provider's verified identifier for the caller; its form depends on the provider.

        - `user_agent: optional string or null`

      - `AttestedDeviceActor object`

        An attested mobile device authenticated via Apple App Attest.

        - `type: optional "attested_device_actor"`

          default: attested_device_actor

        - `external_client_id: string`

        - `kid_hash: string`

        - `ip_address: optional string or null`

        - `user_agent: optional string or null`

    - `id: optional string`

      Unique identifier for the activity e.g. 'activity_abcd1234'

    - `created_at: optional string`

      When this activity occurred.

      format: date-time

    - `ip_range: optional string or null`

      The IP range added to the allowlist, e.g. "192.0.2.0/24", which is not enforced while it is inactive or the IP allowlist is turned off; absent for activities recorded before this field was added.

    - `ip_range_active: optional boolean or null`

      Whether the IP range is active on the allowlist (true) or saved but inactive (false) when it was added; absent for activities recorded before this field was added.

    - `organization_id: optional string or null`

      Organization ID this activity is associated with

    - `organization_uuid: optional string or null`

      Organization UUID where the activity occurred. Null when the activity is not tied to an organization (for example, login and logout events or calls to the Compliance API).

  - `OrgIPRestrictionDeleted object`

    Organization IP restriction was deleted.

    - `type: optional "org_ip_restriction_deleted"`

      default: org_ip_restriction_deleted

    - `actor: APIActor or UserActor or UnauthenticatedUserActor or 9 more`

      - `APIActor object`

        - `type: optional "api_actor"`

          default: api_actor

        - `api_key_id: string`

        - `ip_address: string`

        - `user_agent: string`

      - `UserActor object`

        - `type: optional "user_actor"`

          default: user_actor

        - `email_address: string`

          format: email

        - `ip_address: string`

        - `user_agent: string`

        - `user_id: string`

      - `UnauthenticatedUserActor object`

        - `type: optional "unauthenticated_user_actor"`

          default: unauthenticated_user_actor

        - `ip_address: string`

        - `user_agent: string`

        - `unauthenticated_email_address: optional string or null`

          format: email

      - `AnthropicActor object`

        - `type: optional "anthropic_actor"`

          default: anthropic_actor

        - `email_address: optional string or null`

          format: email

      - `SystemActor object`

        Automated background processing performed by Anthropic systems, acting
        without a user or customer credential.

        - `type: optional "system_actor"`

          default: system_actor

        - `service: optional string or null`

          Name of the automated process that performed the action, when known.

      - `AgentActor object`

        An agent acting under its own identity rather than a user's.

        - `type: optional "agent_actor"`

          default: agent_actor

        - `agent_id: string`

          The agent's ID, such as "cagt_01HX...".

      - `AdminAPIKeyActor object`

        - `type: optional "admin_api_key_actor"`

          default: admin_api_key_actor

        - `admin_api_key_id: string`

        - `ip_address: string`

        - `user_agent: string`

      - `ServiceAccountActor object`

        - `type: optional "service_account_actor"`

          default: service_account_actor

        - `ip_address: string`

        - `service_account_id: string`

        - `user_agent: string`

      - `ScimDirectorySyncActor object`

        - `type: optional "scim_directory_sync_actor"`

          default: scim_directory_sync_actor

        - `directory_id: string`

        - `workos_event_id: string`

        - `idp_connection_type: optional string or null`

      - `FederatedIdentityActor object`

        A federated external workload authenticated via a verified OIDC token.

        Carries the verified issuer, subject, and audience claims from the
        presented JWT.

        - `type: optional "federated_identity_actor"`

          default: federated_identity_actor

        - `issuer: string`

        - `subject: string`

        - `audience: optional array of string`

        - `ip_address: optional string or null`

        - `user_agent: optional string or null`

      - `FederatedActor object`

        An external identity asserted by a trusted provider — a cloud-provider
        gateway or a customer-registered federation issuer — acting without an
        Anthropic-provisioned account or service account.

        - `type: optional "federated_actor"`

          default: federated_actor

        - `provider: Aws or Azure or Gcp or Oidc`

          - `Aws object`

            Asserting party: the AWS account the organization is bound to.

            - `type: optional "aws"`

              default: aws

            - `account_id: string`

            - `signed_principal: string`

              The AWS-signed ARN of the IAM principal that requested the token.

          - `Azure object`

            Asserting party: the Azure subscription the organization is bound to.

            - `type: optional "azure"`

              default: azure

            - `subscription_id: string`

          - `Gcp object`

            Asserting party: the GCP project the organization is bound to.

            - `type: optional "gcp"`

              default: gcp

            - `project_number: string`

          - `Oidc object`

            Asserting party: a customer-registered OIDC federation issuer.

            - `type: optional "oidc"`

              default: oidc

            - `issuer: optional string or null`

              The federation issuer's URL. Null when the presented credential failed verification.

        - `ip_address: optional string or null`

        - `subject: optional string or null`

          The provider's verified identifier for the caller; its form depends on the provider.

        - `user_agent: optional string or null`

      - `AttestedDeviceActor object`

        An attested mobile device authenticated via Apple App Attest.

        - `type: optional "attested_device_actor"`

          default: attested_device_actor

        - `external_client_id: string`

        - `kid_hash: string`

        - `ip_address: optional string or null`

        - `user_agent: optional string or null`

    - `id: optional string`

      Unique identifier for the activity e.g. 'activity_abcd1234'

    - `created_at: optional string`

      When this activity occurred.

      format: date-time

    - `ip_range: optional string or null`

      The IP range removed from the allowlist, e.g. "192.0.2.0/24"; absent for activities recorded before this field was added.

    - `ip_range_active: optional boolean or null`

      Whether the IP range was active on the allowlist (true) or saved but inactive (false) before it was removed; absent for activities recorded before this field was added.

    - `organization_id: optional string or null`

      Organization ID this activity is associated with

    - `organization_uuid: optional string or null`

      Organization UUID where the activity occurred. Null when the activity is not tied to an organization (for example, login and logout events or calls to the Compliance API).

  - `OrgIPRestrictionUpdated object`

    Organization IP restriction was updated.

    - `type: optional "org_ip_restriction_updated"`

      default: org_ip_restriction_updated

    - `actor: APIActor or UserActor or UnauthenticatedUserActor or 9 more`

      - `APIActor object`

        - `type: optional "api_actor"`

          default: api_actor

        - `api_key_id: string`

        - `ip_address: string`

        - `user_agent: string`

      - `UserActor object`

        - `type: optional "user_actor"`

          default: user_actor

        - `email_address: string`

          format: email

        - `ip_address: string`

        - `user_agent: string`

        - `user_id: string`

      - `UnauthenticatedUserActor object`

        - `type: optional "unauthenticated_user_actor"`

          default: unauthenticated_user_actor

        - `ip_address: string`

        - `user_agent: string`

        - `unauthenticated_email_address: optional string or null`

          format: email

      - `AnthropicActor object`

        - `type: optional "anthropic_actor"`

          default: anthropic_actor

        - `email_address: optional string or null`

          format: email

      - `SystemActor object`

        Automated background processing performed by Anthropic systems, acting
        without a user or customer credential.

        - `type: optional "system_actor"`

          default: system_actor

        - `service: optional string or null`

          Name of the automated process that performed the action, when known.

      - `AgentActor object`

        An agent acting under its own identity rather than a user's.

        - `type: optional "agent_actor"`

          default: agent_actor

        - `agent_id: string`

          The agent's ID, such as "cagt_01HX...".

      - `AdminAPIKeyActor object`

        - `type: optional "admin_api_key_actor"`

          default: admin_api_key_actor

        - `admin_api_key_id: string`

        - `ip_address: string`

        - `user_agent: string`

      - `ServiceAccountActor object`

        - `type: optional "service_account_actor"`

          default: service_account_actor

        - `ip_address: string`

        - `service_account_id: string`

        - `user_agent: string`

      - `ScimDirectorySyncActor object`

        - `type: optional "scim_directory_sync_actor"`

          default: scim_directory_sync_actor

        - `directory_id: string`

        - `workos_event_id: string`

        - `idp_connection_type: optional string or null`

      - `FederatedIdentityActor object`

        A federated external workload authenticated via a verified OIDC token.

        Carries the verified issuer, subject, and audience claims from the
        presented JWT.

        - `type: optional "federated_identity_actor"`

          default: federated_identity_actor

        - `issuer: string`

        - `subject: string`

        - `audience: optional array of string`

        - `ip_address: optional string or null`

        - `user_agent: optional string or null`

      - `FederatedActor object`

        An external identity asserted by a trusted provider — a cloud-provider
        gateway or a customer-registered federation issuer — acting without an
        Anthropic-provisioned account or service account.

        - `type: optional "federated_actor"`

          default: federated_actor

        - `provider: Aws or Azure or Gcp or Oidc`

          - `Aws object`

            Asserting party: the AWS account the organization is bound to.

            - `type: optional "aws"`

              default: aws

            - `account_id: string`

            - `signed_principal: string`

              The AWS-signed ARN of the IAM principal that requested the token.

          - `Azure object`

            Asserting party: the Azure subscription the organization is bound to.

            - `type: optional "azure"`

              default: azure

            - `subscription_id: string`

          - `Gcp object`

            Asserting party: the GCP project the organization is bound to.

            - `type: optional "gcp"`

              default: gcp

            - `project_number: string`

          - `Oidc object`

            Asserting party: a customer-registered OIDC federation issuer.

            - `type: optional "oidc"`

              default: oidc

            - `issuer: optional string or null`

              The federation issuer's URL. Null when the presented credential failed verification.

        - `ip_address: optional string or null`

        - `subject: optional string or null`

          The provider's verified identifier for the caller; its form depends on the provider.

        - `user_agent: optional string or null`

      - `AttestedDeviceActor object`

        An attested mobile device authenticated via Apple App Attest.

        - `type: optional "attested_device_actor"`

          default: attested_device_actor

        - `external_client_id: string`

        - `kid_hash: string`

        - `ip_address: optional string or null`

        - `user_agent: optional string or null`

    - `id: optional string`

      Unique identifier for the activity e.g. 'activity_abcd1234'

    - `created_at: optional string`

      When this activity occurred.

      format: date-time

    - `ip_allowlist_console_enforced: optional boolean or null`

      Whether the organization's IP allowlist also applies to its IP allowlist settings page (true), or people who can change the allowlist may open that page from any address (false), after this change; absent when the change was not to this setting, and for activities recorded before this field was added.

    - `ip_allowlist_enabled: optional boolean or null`

      Whether the organization's IP allowlist is turned on (true) or off (false) after this change; absent when the change did not turn the IP allowlist on or off, and for activities recorded before this field was added.

    - `ip_range: optional string or null`

      The IP range this change applied to, as it is after the change, e.g. "192.0.2.0/24"; absent when the change was not to an individual IP range, and for activities recorded before this field was added.

    - `ip_range_active: optional boolean or null`

      Whether the IP range is active on the allowlist (true) or saved but inactive (false) after this change; absent when the change did not turn the range on or off.

    - `organization_id: optional string or null`

      Organization ID this activity is associated with

    - `organization_uuid: optional string or null`

      Organization UUID where the activity occurred. Null when the activity is not tied to an organization (for example, login and logout events or calls to the Compliance API).

    - `previous_ip_range: optional string or null`

      The IP range before this change; absent unless the range itself was changed.

  - `OrgIdpConnectionCreated object`

    An identity provider connection was added to the parent organization.

    - `type: optional "org_idp_connection_created"`

      default: org_idp_connection_created

    - `actor: APIActor or UserActor or UnauthenticatedUserActor or 9 more`

      - `APIActor object`

        - `type: optional "api_actor"`

          default: api_actor

        - `api_key_id: string`

        - `ip_address: string`

        - `user_agent: string`

      - `UserActor object`

        - `type: optional "user_actor"`

          default: user_actor

        - `email_address: string`

          format: email

        - `ip_address: string`

        - `user_agent: string`

        - `user_id: string`

      - `UnauthenticatedUserActor object`

        - `type: optional "unauthenticated_user_actor"`

          default: unauthenticated_user_actor

        - `ip_address: string`

        - `user_agent: string`

        - `unauthenticated_email_address: optional string or null`

          format: email

      - `AnthropicActor object`

        - `type: optional "anthropic_actor"`

          default: anthropic_actor

        - `email_address: optional string or null`

          format: email

      - `SystemActor object`

        Automated background processing performed by Anthropic systems, acting
        without a user or customer credential.

        - `type: optional "system_actor"`

          default: system_actor

        - `service: optional string or null`

          Name of the automated process that performed the action, when known.

      - `AgentActor object`

        An agent acting under its own identity rather than a user's.

        - `type: optional "agent_actor"`

          default: agent_actor

        - `agent_id: string`

          The agent's ID, such as "cagt_01HX...".

      - `AdminAPIKeyActor object`

        - `type: optional "admin_api_key_actor"`

          default: admin_api_key_actor

        - `admin_api_key_id: string`

        - `ip_address: string`

        - `user_agent: string`

      - `ServiceAccountActor object`

        - `type: optional "service_account_actor"`

          default: service_account_actor

        - `ip_address: string`

        - `service_account_id: string`

        - `user_agent: string`

      - `ScimDirectorySyncActor object`

        - `type: optional "scim_directory_sync_actor"`

          default: scim_directory_sync_actor

        - `directory_id: string`

        - `workos_event_id: string`

        - `idp_connection_type: optional string or null`

      - `FederatedIdentityActor object`

        A federated external workload authenticated via a verified OIDC token.

        Carries the verified issuer, subject, and audience claims from the
        presented JWT.

        - `type: optional "federated_identity_actor"`

          default: federated_identity_actor

        - `issuer: string`

        - `subject: string`

        - `audience: optional array of string`

        - `ip_address: optional string or null`

        - `user_agent: optional string or null`

      - `FederatedActor object`

        An external identity asserted by a trusted provider — a cloud-provider
        gateway or a customer-registered federation issuer — acting without an
        Anthropic-provisioned account or service account.

        - `type: optional "federated_actor"`

          default: federated_actor

        - `provider: Aws or Azure or Gcp or Oidc`

          - `Aws object`

            Asserting party: the AWS account the organization is bound to.

            - `type: optional "aws"`

              default: aws

            - `account_id: string`

            - `signed_principal: string`

              The AWS-signed ARN of the IAM principal that requested the token.

          - `Azure object`

            Asserting party: the Azure subscription the organization is bound to.

            - `type: optional "azure"`

              default: azure

            - `subscription_id: string`

          - `Gcp object`

            Asserting party: the GCP project the organization is bound to.

            - `type: optional "gcp"`

              default: gcp

            - `project_number: string`

          - `Oidc object`

            Asserting party: a customer-registered OIDC federation issuer.

            - `type: optional "oidc"`

              default: oidc

            - `issuer: optional string or null`

              The federation issuer's URL. Null when the presented credential failed verification.

        - `ip_address: optional string or null`

        - `subject: optional string or null`

          The provider's verified identifier for the caller; its form depends on the provider.

        - `user_agent: optional string or null`

      - `AttestedDeviceActor object`

        An attested mobile device authenticated via Apple App Attest.

        - `type: optional "attested_device_actor"`

          default: attested_device_actor

        - `external_client_id: string`

        - `kid_hash: string`

        - `ip_address: optional string or null`

        - `user_agent: optional string or null`

    - `display_name: string`

      The display name the administrator gave the connection.

    - `idp_connection_id: string`

      The identity provider connection that was created, e.g. "idpc_01Ab...".

    - `id: optional string`

      Unique identifier for the activity e.g. 'activity_abcd1234'

    - `created_at: optional string`

      When this activity occurred.

      format: date-time

    - `organization_id: optional string or null`

      Organization ID this activity is associated with

    - `organization_uuid: optional string or null`

      Organization UUID where the activity occurred. Null when the activity is not tied to an organization (for example, login and logout events or calls to the Compliance API).

  - `OrgIdpConnectionDeleted object`

    An identity provider connection was removed from the parent organization, along with the settings that referenced it.

    - `type: optional "org_idp_connection_deleted"`

      default: org_idp_connection_deleted

    - `actor: APIActor or UserActor or UnauthenticatedUserActor or 9 more`

      - `APIActor object`

        - `type: optional "api_actor"`

          default: api_actor

        - `api_key_id: string`

        - `ip_address: string`

        - `user_agent: string`

      - `UserActor object`

        - `type: optional "user_actor"`

          default: user_actor

        - `email_address: string`

          format: email

        - `ip_address: string`

        - `user_agent: string`

        - `user_id: string`

      - `UnauthenticatedUserActor object`

        - `type: optional "unauthenticated_user_actor"`

          default: unauthenticated_user_actor

        - `ip_address: string`

        - `user_agent: string`

        - `unauthenticated_email_address: optional string or null`

          format: email

      - `AnthropicActor object`

        - `type: optional "anthropic_actor"`

          default: anthropic_actor

        - `email_address: optional string or null`

          format: email

      - `SystemActor object`

        Automated background processing performed by Anthropic systems, acting
        without a user or customer credential.

        - `type: optional "system_actor"`

          default: system_actor

        - `service: optional string or null`

          Name of the automated process that performed the action, when known.

      - `AgentActor object`

        An agent acting under its own identity rather than a user's.

        - `type: optional "agent_actor"`

          default: agent_actor

        - `agent_id: string`

          The agent's ID, such as "cagt_01HX...".

      - `AdminAPIKeyActor object`

        - `type: optional "admin_api_key_actor"`

          default: admin_api_key_actor

        - `admin_api_key_id: string`

        - `ip_address: string`

        - `user_agent: string`

      - `ServiceAccountActor object`

        - `type: optional "service_account_actor"`

          default: service_account_actor

        - `ip_address: string`

        - `service_account_id: string`

        - `user_agent: string`

      - `ScimDirectorySyncActor object`

        - `type: optional "scim_directory_sync_actor"`

          default: scim_directory_sync_actor

        - `directory_id: string`

        - `workos_event_id: string`

        - `idp_connection_type: optional string or null`

      - `FederatedIdentityActor object`

        A federated external workload authenticated via a verified OIDC token.

        Carries the verified issuer, subject, and audience claims from the
        presented JWT.

        - `type: optional "federated_identity_actor"`

          default: federated_identity_actor

        - `issuer: string`

        - `subject: string`

        - `audience: optional array of string`

        - `ip_address: optional string or null`

        - `user_agent: optional string or null`

      - `FederatedActor object`

        An external identity asserted by a trusted provider — a cloud-provider
        gateway or a customer-registered federation issuer — acting without an
        Anthropic-provisioned account or service account.

        - `type: optional "federated_actor"`

          default: federated_actor

        - `provider: Aws or Azure or Gcp or Oidc`

          - `Aws object`

            Asserting party: the AWS account the organization is bound to.

            - `type: optional "aws"`

              default: aws

            - `account_id: string`

            - `signed_principal: string`

              The AWS-signed ARN of the IAM principal that requested the token.

          - `Azure object`

            Asserting party: the Azure subscription the organization is bound to.

            - `type: optional "azure"`

              default: azure

            - `subscription_id: string`

          - `Gcp object`

            Asserting party: the GCP project the organization is bound to.

            - `type: optional "gcp"`

              default: gcp

            - `project_number: string`

          - `Oidc object`

            Asserting party: a customer-registered OIDC federation issuer.

            - `type: optional "oidc"`

              default: oidc

            - `issuer: optional string or null`

              The federation issuer's URL. Null when the presented credential failed verification.

        - `ip_address: optional string or null`

        - `subject: optional string or null`

          The provider's verified identifier for the caller; its form depends on the provider.

        - `user_agent: optional string or null`

      - `AttestedDeviceActor object`

        An attested mobile device authenticated via Apple App Attest.

        - `type: optional "attested_device_actor"`

          default: attested_device_actor

        - `external_client_id: string`

        - `kid_hash: string`

        - `ip_address: optional string or null`

        - `user_agent: optional string or null`

    - `directory_removed: boolean`

      Whether a directory sync connection was removed with the connection.

    - `display_name: string`

      The connection's display name at the time of deletion.

    - `idp_connection_id: string`

      The identity provider connection that was deleted, e.g. "idpc_01Ab...".

    - `id: optional string`

      Unique identifier for the activity e.g. 'activity_abcd1234'

    - `created_at: optional string`

      When this activity occurred.

      format: date-time

    - `organization_id: optional string or null`

      Organization ID this activity is associated with

    - `organization_uuid: optional string or null`

      Organization UUID where the activity occurred. Null when the activity is not tied to an organization (for example, login and logout events or calls to the Compliance API).

    - `role_mappings_removed: optional array of object`

      Group-to-role mappings that were removed with the connection.

      - `idp_group_name: string`

        Name of the identity provider group the mapping matched.

      - `role: string`

        The role members of the group were given.

      - `organization_uuid: optional string or null`

        The UUID of the organization the mapping belonged to. Not set on events recorded before this field existed.

      - `organization_id: string`

        **Deprecated**

        The organization the mapping belonged to, e.g. "org_01Ab...". Deprecated: use organization_uuid instead.

    - `seat_tier_mappings_removed: optional array of object`

      Group-to-seat-tier mappings that were removed with the connection.

      - `idp_group_name: string`

        Name of the identity provider group the mapping matched.

      - `seat_tier: string`

        The seat tier members of the group were given.

      - `organization_uuid: optional string or null`

        The UUID of the organization the mapping belonged to. Not set on events recorded before this field existed.

      - `organization_id: string`

        **Deprecated**

        The organization the mapping belonged to, e.g. "org_01Ab...". Deprecated: use organization_uuid instead.

    - `unrouted_domains: optional array of string`

      Verified domains whose single sign-on was routed through this connection; they no longer route anywhere.

  - `OrgIdpConnectionUpdated object`

    An identity provider connection's settings were changed.

    - `type: optional "org_idp_connection_updated"`

      default: org_idp_connection_updated

    - `action: "renamed" or "shown_at_sign_in_changed" or "sso_restricted_to_scim_directory_members_changed" or "unspecified"`

      Which setting was changed.

      - `"renamed"`

      - `"shown_at_sign_in_changed"`

      - `"sso_restricted_to_scim_directory_members_changed"`

      - `"unspecified"`

    - `actor: APIActor or UserActor or UnauthenticatedUserActor or 9 more`

      - `APIActor object`

        - `type: optional "api_actor"`

          default: api_actor

        - `api_key_id: string`

        - `ip_address: string`

        - `user_agent: string`

      - `UserActor object`

        - `type: optional "user_actor"`

          default: user_actor

        - `email_address: string`

          format: email

        - `ip_address: string`

        - `user_agent: string`

        - `user_id: string`

      - `UnauthenticatedUserActor object`

        - `type: optional "unauthenticated_user_actor"`

          default: unauthenticated_user_actor

        - `ip_address: string`

        - `user_agent: string`

        - `unauthenticated_email_address: optional string or null`

          format: email

      - `AnthropicActor object`

        - `type: optional "anthropic_actor"`

          default: anthropic_actor

        - `email_address: optional string or null`

          format: email

      - `SystemActor object`

        Automated background processing performed by Anthropic systems, acting
        without a user or customer credential.

        - `type: optional "system_actor"`

          default: system_actor

        - `service: optional string or null`

          Name of the automated process that performed the action, when known.

      - `AgentActor object`

        An agent acting under its own identity rather than a user's.

        - `type: optional "agent_actor"`

          default: agent_actor

        - `agent_id: string`

          The agent's ID, such as "cagt_01HX...".

      - `AdminAPIKeyActor object`

        - `type: optional "admin_api_key_actor"`

          default: admin_api_key_actor

        - `admin_api_key_id: string`

        - `ip_address: string`

        - `user_agent: string`

      - `ServiceAccountActor object`

        - `type: optional "service_account_actor"`

          default: service_account_actor

        - `ip_address: string`

        - `service_account_id: string`

        - `user_agent: string`

      - `ScimDirectorySyncActor object`

        - `type: optional "scim_directory_sync_actor"`

          default: scim_directory_sync_actor

        - `directory_id: string`

        - `workos_event_id: string`

        - `idp_connection_type: optional string or null`

      - `FederatedIdentityActor object`

        A federated external workload authenticated via a verified OIDC token.

        Carries the verified issuer, subject, and audience claims from the
        presented JWT.

        - `type: optional "federated_identity_actor"`

          default: federated_identity_actor

        - `issuer: string`

        - `subject: string`

        - `audience: optional array of string`

        - `ip_address: optional string or null`

        - `user_agent: optional string or null`

      - `FederatedActor object`

        An external identity asserted by a trusted provider — a cloud-provider
        gateway or a customer-registered federation issuer — acting without an
        Anthropic-provisioned account or service account.

        - `type: optional "federated_actor"`

          default: federated_actor

        - `provider: Aws or Azure or Gcp or Oidc`

          - `Aws object`

            Asserting party: the AWS account the organization is bound to.

            - `type: optional "aws"`

              default: aws

            - `account_id: string`

            - `signed_principal: string`

              The AWS-signed ARN of the IAM principal that requested the token.

          - `Azure object`

            Asserting party: the Azure subscription the organization is bound to.

            - `type: optional "azure"`

              default: azure

            - `subscription_id: string`

          - `Gcp object`

            Asserting party: the GCP project the organization is bound to.

            - `type: optional "gcp"`

              default: gcp

            - `project_number: string`

          - `Oidc object`

            Asserting party: a customer-registered OIDC federation issuer.

            - `type: optional "oidc"`

              default: oidc

            - `issuer: optional string or null`

              The federation issuer's URL. Null when the presented credential failed verification.

        - `ip_address: optional string or null`

        - `subject: optional string or null`

          The provider's verified identifier for the caller; its form depends on the provider.

        - `user_agent: optional string or null`

      - `AttestedDeviceActor object`

        An attested mobile device authenticated via Apple App Attest.

        - `type: optional "attested_device_actor"`

          default: attested_device_actor

        - `external_client_id: string`

        - `kid_hash: string`

        - `ip_address: optional string or null`

        - `user_agent: optional string or null`

    - `display_name: string`

      The connection's display name after the change.

    - `idp_connection_id: string`

      The identity provider connection that was changed, e.g. "idpc_01Ab...".

    - `id: optional string`

      Unique identifier for the activity e.g. 'activity_abcd1234'

    - `created_at: optional string`

      When this activity occurred.

      format: date-time

    - `organization_id: optional string or null`

      Organization ID this activity is associated with

    - `organization_uuid: optional string or null`

      Organization UUID where the activity occurred. Null when the activity is not tied to an organization (for example, login and logout events or calls to the Compliance API).

    - `shown_at_sign_in: optional boolean or null`

      After the change, whether the sign-in page offers the connection. Set only when action is shown_at_sign_in_changed.

    - `sso_restricted_to_scim_directory_members: optional boolean or null`

      After the change, whether sign-in with the connection is limited to the people its SCIM directory lists as active, apart from primary owners and parent organization owners. Set only when action is sso_restricted_to_scim_directory_members_changed.

  - `OrgInviteLinkDisabled object`

    Organization invite link was disabled.

    - `type: optional "org_invite_link_disabled"`

      default: org_invite_link_disabled

    - `actor: APIActor or UserActor or UnauthenticatedUserActor or 9 more`

      - `APIActor object`

        - `type: optional "api_actor"`

          default: api_actor

        - `api_key_id: string`

        - `ip_address: string`

        - `user_agent: string`

      - `UserActor object`

        - `type: optional "user_actor"`

          default: user_actor

        - `email_address: string`

          format: email

        - `ip_address: string`

        - `user_agent: string`

        - `user_id: string`

      - `UnauthenticatedUserActor object`

        - `type: optional "unauthenticated_user_actor"`

          default: unauthenticated_user_actor

        - `ip_address: string`

        - `user_agent: string`

        - `unauthenticated_email_address: optional string or null`

          format: email

      - `AnthropicActor object`

        - `type: optional "anthropic_actor"`

          default: anthropic_actor

        - `email_address: optional string or null`

          format: email

      - `SystemActor object`

        Automated background processing performed by Anthropic systems, acting
        without a user or customer credential.

        - `type: optional "system_actor"`

          default: system_actor

        - `service: optional string or null`

          Name of the automated process that performed the action, when known.

      - `AgentActor object`

        An agent acting under its own identity rather than a user's.

        - `type: optional "agent_actor"`

          default: agent_actor

        - `agent_id: string`

          The agent's ID, such as "cagt_01HX...".

      - `AdminAPIKeyActor object`

        - `type: optional "admin_api_key_actor"`

          default: admin_api_key_actor

        - `admin_api_key_id: string`

        - `ip_address: string`

        - `user_agent: string`

      - `ServiceAccountActor object`

        - `type: optional "service_account_actor"`

          default: service_account_actor

        - `ip_address: string`

        - `service_account_id: string`

        - `user_agent: string`

      - `ScimDirectorySyncActor object`

        - `type: optional "scim_directory_sync_actor"`

          default: scim_directory_sync_actor

        - `directory_id: string`

        - `workos_event_id: string`

        - `idp_connection_type: optional string or null`

      - `FederatedIdentityActor object`

        A federated external workload authenticated via a verified OIDC token.

        Carries the verified issuer, subject, and audience claims from the
        presented JWT.

        - `type: optional "federated_identity_actor"`

          default: federated_identity_actor

        - `issuer: string`

        - `subject: string`

        - `audience: optional array of string`

        - `ip_address: optional string or null`

        - `user_agent: optional string or null`

      - `FederatedActor object`

        An external identity asserted by a trusted provider — a cloud-provider
        gateway or a customer-registered federation issuer — acting without an
        Anthropic-provisioned account or service account.

        - `type: optional "federated_actor"`

          default: federated_actor

        - `provider: Aws or Azure or Gcp or Oidc`

          - `Aws object`

            Asserting party: the AWS account the organization is bound to.

            - `type: optional "aws"`

              default: aws

            - `account_id: string`

            - `signed_principal: string`

              The AWS-signed ARN of the IAM principal that requested the token.

          - `Azure object`

            Asserting party: the Azure subscription the organization is bound to.

            - `type: optional "azure"`

              default: azure

            - `subscription_id: string`

          - `Gcp object`

            Asserting party: the GCP project the organization is bound to.

            - `type: optional "gcp"`

              default: gcp

            - `project_number: string`

          - `Oidc object`

            Asserting party: a customer-registered OIDC federation issuer.

            - `type: optional "oidc"`

              default: oidc

            - `issuer: optional string or null`

              The federation issuer's URL. Null when the presented credential failed verification.

        - `ip_address: optional string or null`

        - `subject: optional string or null`

          The provider's verified identifier for the caller; its form depends on the provider.

        - `user_agent: optional string or null`

      - `AttestedDeviceActor object`

        An attested mobile device authenticated via Apple App Attest.

        - `type: optional "attested_device_actor"`

          default: attested_device_actor

        - `external_client_id: string`

        - `kid_hash: string`

        - `ip_address: optional string or null`

        - `user_agent: optional string or null`

    - `id: optional string`

      Unique identifier for the activity e.g. 'activity_abcd1234'

    - `created_at: optional string`

      When this activity occurred.

      format: date-time

    - `organization_id: optional string or null`

      Organization ID this activity is associated with

    - `organization_uuid: optional string or null`

      Organization UUID where the activity occurred. Null when the activity is not tied to an organization (for example, login and logout events or calls to the Compliance API).

  - `OrgInviteLinkGenerated object`

    Organization invite link was generated.

    - `type: optional "org_invite_link_generated"`

      default: org_invite_link_generated

    - `actor: APIActor or UserActor or UnauthenticatedUserActor or 9 more`

      - `APIActor object`

        - `type: optional "api_actor"`

          default: api_actor

        - `api_key_id: string`

        - `ip_address: string`

        - `user_agent: string`

      - `UserActor object`

        - `type: optional "user_actor"`

          default: user_actor

        - `email_address: string`

          format: email

        - `ip_address: string`

        - `user_agent: string`

        - `user_id: string`

      - `UnauthenticatedUserActor object`

        - `type: optional "unauthenticated_user_actor"`

          default: unauthenticated_user_actor

        - `ip_address: string`

        - `user_agent: string`

        - `unauthenticated_email_address: optional string or null`

          format: email

      - `AnthropicActor object`

        - `type: optional "anthropic_actor"`

          default: anthropic_actor

        - `email_address: optional string or null`

          format: email

      - `SystemActor object`

        Automated background processing performed by Anthropic systems, acting
        without a user or customer credential.

        - `type: optional "system_actor"`

          default: system_actor

        - `service: optional string or null`

          Name of the automated process that performed the action, when known.

      - `AgentActor object`

        An agent acting under its own identity rather than a user's.

        - `type: optional "agent_actor"`

          default: agent_actor

        - `agent_id: string`

          The agent's ID, such as "cagt_01HX...".

      - `AdminAPIKeyActor object`

        - `type: optional "admin_api_key_actor"`

          default: admin_api_key_actor

        - `admin_api_key_id: string`

        - `ip_address: string`

        - `user_agent: string`

      - `ServiceAccountActor object`

        - `type: optional "service_account_actor"`

          default: service_account_actor

        - `ip_address: string`

        - `service_account_id: string`

        - `user_agent: string`

      - `ScimDirectorySyncActor object`

        - `type: optional "scim_directory_sync_actor"`

          default: scim_directory_sync_actor

        - `directory_id: string`

        - `workos_event_id: string`

        - `idp_connection_type: optional string or null`

      - `FederatedIdentityActor object`

        A federated external workload authenticated via a verified OIDC token.

        Carries the verified issuer, subject, and audience claims from the
        presented JWT.

        - `type: optional "federated_identity_actor"`

          default: federated_identity_actor

        - `issuer: string`

        - `subject: string`

        - `audience: optional array of string`

        - `ip_address: optional string or null`

        - `user_agent: optional string or null`

      - `FederatedActor object`

        An external identity asserted by a trusted provider — a cloud-provider
        gateway or a customer-registered federation issuer — acting without an
        Anthropic-provisioned account or service account.

        - `type: optional "federated_actor"`

          default: federated_actor

        - `provider: Aws or Azure or Gcp or Oidc`

          - `Aws object`

            Asserting party: the AWS account the organization is bound to.

            - `type: optional "aws"`

              default: aws

            - `account_id: string`

            - `signed_principal: string`

              The AWS-signed ARN of the IAM principal that requested the token.

          - `Azure object`

            Asserting party: the Azure subscription the organization is bound to.

            - `type: optional "azure"`

              default: azure

            - `subscription_id: string`

          - `Gcp object`

            Asserting party: the GCP project the organization is bound to.

            - `type: optional "gcp"`

              default: gcp

            - `project_number: string`

          - `Oidc object`

            Asserting party: a customer-registered OIDC federation issuer.

            - `type: optional "oidc"`

              default: oidc

            - `issuer: optional string or null`

              The federation issuer's URL. Null when the presented credential failed verification.

        - `ip_address: optional string or null`

        - `subject: optional string or null`

          The provider's verified identifier for the caller; its form depends on the provider.

        - `user_agent: optional string or null`

      - `AttestedDeviceActor object`

        An attested mobile device authenticated via Apple App Attest.

        - `type: optional "attested_device_actor"`

          default: attested_device_actor

        - `external_client_id: string`

        - `kid_hash: string`

        - `ip_address: optional string or null`

        - `user_agent: optional string or null`

    - `id: optional string`

      Unique identifier for the activity e.g. 'activity_abcd1234'

    - `created_at: optional string`

      When this activity occurred.

      format: date-time

    - `organization_id: optional string or null`

      Organization ID this activity is associated with

    - `organization_uuid: optional string or null`

      Organization UUID where the activity occurred. Null when the activity is not tied to an organization (for example, login and logout events or calls to the Compliance API).

  - `OrgInviteLinkRegenerated object`

    Organization invite link was regenerated (previous link invalidated).

    - `type: optional "org_invite_link_regenerated"`

      default: org_invite_link_regenerated

    - `actor: APIActor or UserActor or UnauthenticatedUserActor or 9 more`

      - `APIActor object`

        - `type: optional "api_actor"`

          default: api_actor

        - `api_key_id: string`

        - `ip_address: string`

        - `user_agent: string`

      - `UserActor object`

        - `type: optional "user_actor"`

          default: user_actor

        - `email_address: string`

          format: email

        - `ip_address: string`

        - `user_agent: string`

        - `user_id: string`

      - `UnauthenticatedUserActor object`

        - `type: optional "unauthenticated_user_actor"`

          default: unauthenticated_user_actor

        - `ip_address: string`

        - `user_agent: string`

        - `unauthenticated_email_address: optional string or null`

          format: email

      - `AnthropicActor object`

        - `type: optional "anthropic_actor"`

          default: anthropic_actor

        - `email_address: optional string or null`

          format: email

      - `SystemActor object`

        Automated background processing performed by Anthropic systems, acting
        without a user or customer credential.

        - `type: optional "system_actor"`

          default: system_actor

        - `service: optional string or null`

          Name of the automated process that performed the action, when known.

      - `AgentActor object`

        An agent acting under its own identity rather than a user's.

        - `type: optional "agent_actor"`

          default: agent_actor

        - `agent_id: string`

          The agent's ID, such as "cagt_01HX...".

      - `AdminAPIKeyActor object`

        - `type: optional "admin_api_key_actor"`

          default: admin_api_key_actor

        - `admin_api_key_id: string`

        - `ip_address: string`

        - `user_agent: string`

      - `ServiceAccountActor object`

        - `type: optional "service_account_actor"`

          default: service_account_actor

        - `ip_address: string`

        - `service_account_id: string`

        - `user_agent: string`

      - `ScimDirectorySyncActor object`

        - `type: optional "scim_directory_sync_actor"`

          default: scim_directory_sync_actor

        - `directory_id: string`

        - `workos_event_id: string`

        - `idp_connection_type: optional string or null`

      - `FederatedIdentityActor object`

        A federated external workload authenticated via a verified OIDC token.

        Carries the verified issuer, subject, and audience claims from the
        presented JWT.

        - `type: optional "federated_identity_actor"`

          default: federated_identity_actor

        - `issuer: string`

        - `subject: string`

        - `audience: optional array of string`

        - `ip_address: optional string or null`

        - `user_agent: optional string or null`

      - `FederatedActor object`

        An external identity asserted by a trusted provider — a cloud-provider
        gateway or a customer-registered federation issuer — acting without an
        Anthropic-provisioned account or service account.

        - `type: optional "federated_actor"`

          default: federated_actor

        - `provider: Aws or Azure or Gcp or Oidc`

          - `Aws object`

            Asserting party: the AWS account the organization is bound to.

            - `type: optional "aws"`

              default: aws

            - `account_id: string`

            - `signed_principal: string`

              The AWS-signed ARN of the IAM principal that requested the token.

          - `Azure object`

            Asserting party: the Azure subscription the organization is bound to.

            - `type: optional "azure"`

              default: azure

            - `subscription_id: string`

          - `Gcp object`

            Asserting party: the GCP project the organization is bound to.

            - `type: optional "gcp"`

              default: gcp

            - `project_number: string`

          - `Oidc object`

            Asserting party: a customer-registered OIDC federation issuer.

            - `type: optional "oidc"`

              default: oidc

            - `issuer: optional string or null`

              The federation issuer's URL. Null when the presented credential failed verification.

        - `ip_address: optional string or null`

        - `subject: optional string or null`

          The provider's verified identifier for the caller; its form depends on the provider.

        - `user_agent: optional string or null`

      - `AttestedDeviceActor object`

        An attested mobile device authenticated via Apple App Attest.

        - `type: optional "attested_device_actor"`

          default: attested_device_actor

        - `external_client_id: string`

        - `kid_hash: string`

        - `ip_address: optional string or null`

        - `user_agent: optional string or null`

    - `id: optional string`

      Unique identifier for the activity e.g. 'activity_abcd1234'

    - `created_at: optional string`

      When this activity occurred.

      format: date-time

    - `organization_id: optional string or null`

      Organization ID this activity is associated with

    - `organization_uuid: optional string or null`

      Organization UUID where the activity occurred. Null when the activity is not tied to an organization (for example, login and logout events or calls to the Compliance API).

  - `OrgInviteViewed object`

    An organization invite was viewed.

    - `type: optional "org_invite_viewed"`

      default: org_invite_viewed

    - `actor: APIActor or UserActor or UnauthenticatedUserActor or 9 more`

      - `APIActor object`

        - `type: optional "api_actor"`

          default: api_actor

        - `api_key_id: string`

        - `ip_address: string`

        - `user_agent: string`

      - `UserActor object`

        - `type: optional "user_actor"`

          default: user_actor

        - `email_address: string`

          format: email

        - `ip_address: string`

        - `user_agent: string`

        - `user_id: string`

      - `UnauthenticatedUserActor object`

        - `type: optional "unauthenticated_user_actor"`

          default: unauthenticated_user_actor

        - `ip_address: string`

        - `user_agent: string`

        - `unauthenticated_email_address: optional string or null`

          format: email

      - `AnthropicActor object`

        - `type: optional "anthropic_actor"`

          default: anthropic_actor

        - `email_address: optional string or null`

          format: email

      - `SystemActor object`

        Automated background processing performed by Anthropic systems, acting
        without a user or customer credential.

        - `type: optional "system_actor"`

          default: system_actor

        - `service: optional string or null`

          Name of the automated process that performed the action, when known.

      - `AgentActor object`

        An agent acting under its own identity rather than a user's.

        - `type: optional "agent_actor"`

          default: agent_actor

        - `agent_id: string`

          The agent's ID, such as "cagt_01HX...".

      - `AdminAPIKeyActor object`

        - `type: optional "admin_api_key_actor"`

          default: admin_api_key_actor

        - `admin_api_key_id: string`

        - `ip_address: string`

        - `user_agent: string`

      - `ServiceAccountActor object`

        - `type: optional "service_account_actor"`

          default: service_account_actor

        - `ip_address: string`

        - `service_account_id: string`

        - `user_agent: string`

      - `ScimDirectorySyncActor object`

        - `type: optional "scim_directory_sync_actor"`

          default: scim_directory_sync_actor

        - `directory_id: string`

        - `workos_event_id: string`

        - `idp_connection_type: optional string or null`

      - `FederatedIdentityActor object`

        A federated external workload authenticated via a verified OIDC token.

        Carries the verified issuer, subject, and audience claims from the
        presented JWT.

        - `type: optional "federated_identity_actor"`

          default: federated_identity_actor

        - `issuer: string`

        - `subject: string`

        - `audience: optional array of string`

        - `ip_address: optional string or null`

        - `user_agent: optional string or null`

      - `FederatedActor object`

        An external identity asserted by a trusted provider — a cloud-provider
        gateway or a customer-registered federation issuer — acting without an
        Anthropic-provisioned account or service account.

        - `type: optional "federated_actor"`

          default: federated_actor

        - `provider: Aws or Azure or Gcp or Oidc`

          - `Aws object`

            Asserting party: the AWS account the organization is bound to.

            - `type: optional "aws"`

              default: aws

            - `account_id: string`

            - `signed_principal: string`

              The AWS-signed ARN of the IAM principal that requested the token.

          - `Azure object`

            Asserting party: the Azure subscription the organization is bound to.

            - `type: optional "azure"`

              default: azure

            - `subscription_id: string`

          - `Gcp object`

            Asserting party: the GCP project the organization is bound to.

            - `type: optional "gcp"`

              default: gcp

            - `project_number: string`

          - `Oidc object`

            Asserting party: a customer-registered OIDC federation issuer.

            - `type: optional "oidc"`

              default: oidc

            - `issuer: optional string or null`

              The federation issuer's URL. Null when the presented credential failed verification.

        - `ip_address: optional string or null`

        - `subject: optional string or null`

          The provider's verified identifier for the caller; its form depends on the provider.

        - `user_agent: optional string or null`

      - `AttestedDeviceActor object`

        An attested mobile device authenticated via Apple App Attest.

        - `type: optional "attested_device_actor"`

          default: attested_device_actor

        - `external_client_id: string`

        - `kid_hash: string`

        - `ip_address: optional string or null`

        - `user_agent: optional string or null`

    - `invite_id: string`

      Tagged ID of the viewed invite

    - `id: optional string`

      Unique identifier for the activity e.g. 'activity_abcd1234'

    - `created_at: optional string`

      When this activity occurred.

      format: date-time

    - `organization_id: optional string or null`

      Organization ID this activity is associated with

    - `organization_uuid: optional string or null`

      Organization UUID where the activity occurred. Null when the activity is not tied to an organization (for example, login and logout events or calls to the Compliance API).

  - `OrgInvitesListed object`

    Organization invites were listed.

    - `type: optional "org_invites_listed"`

      default: org_invites_listed

    - `actor: APIActor or UserActor or UnauthenticatedUserActor or 9 more`

      - `APIActor object`

        - `type: optional "api_actor"`

          default: api_actor

        - `api_key_id: string`

        - `ip_address: string`

        - `user_agent: string`

      - `UserActor object`

        - `type: optional "user_actor"`

          default: user_actor

        - `email_address: string`

          format: email

        - `ip_address: string`

        - `user_agent: string`

        - `user_id: string`

      - `UnauthenticatedUserActor object`

        - `type: optional "unauthenticated_user_actor"`

          default: unauthenticated_user_actor

        - `ip_address: string`

        - `user_agent: string`

        - `unauthenticated_email_address: optional string or null`

          format: email

      - `AnthropicActor object`

        - `type: optional "anthropic_actor"`

          default: anthropic_actor

        - `email_address: optional string or null`

          format: email

      - `SystemActor object`

        Automated background processing performed by Anthropic systems, acting
        without a user or customer credential.

        - `type: optional "system_actor"`

          default: system_actor

        - `service: optional string or null`

          Name of the automated process that performed the action, when known.

      - `AgentActor object`

        An agent acting under its own identity rather than a user's.

        - `type: optional "agent_actor"`

          default: agent_actor

        - `agent_id: string`

          The agent's ID, such as "cagt_01HX...".

      - `AdminAPIKeyActor object`

        - `type: optional "admin_api_key_actor"`

          default: admin_api_key_actor

        - `admin_api_key_id: string`

        - `ip_address: string`

        - `user_agent: string`

      - `ServiceAccountActor object`

        - `type: optional "service_account_actor"`

          default: service_account_actor

        - `ip_address: string`

        - `service_account_id: string`

        - `user_agent: string`

      - `ScimDirectorySyncActor object`

        - `type: optional "scim_directory_sync_actor"`

          default: scim_directory_sync_actor

        - `directory_id: string`

        - `workos_event_id: string`

        - `idp_connection_type: optional string or null`

      - `FederatedIdentityActor object`

        A federated external workload authenticated via a verified OIDC token.

        Carries the verified issuer, subject, and audience claims from the
        presented JWT.

        - `type: optional "federated_identity_actor"`

          default: federated_identity_actor

        - `issuer: string`

        - `subject: string`

        - `audience: optional array of string`

        - `ip_address: optional string or null`

        - `user_agent: optional string or null`

      - `FederatedActor object`

        An external identity asserted by a trusted provider — a cloud-provider
        gateway or a customer-registered federation issuer — acting without an
        Anthropic-provisioned account or service account.

        - `type: optional "federated_actor"`

          default: federated_actor

        - `provider: Aws or Azure or Gcp or Oidc`

          - `Aws object`

            Asserting party: the AWS account the organization is bound to.

            - `type: optional "aws"`

              default: aws

            - `account_id: string`

            - `signed_principal: string`

              The AWS-signed ARN of the IAM principal that requested the token.

          - `Azure object`

            Asserting party: the Azure subscription the organization is bound to.

            - `type: optional "azure"`

              default: azure

            - `subscription_id: string`

          - `Gcp object`

            Asserting party: the GCP project the organization is bound to.

            - `type: optional "gcp"`

              default: gcp

            - `project_number: string`

          - `Oidc object`

            Asserting party: a customer-registered OIDC federation issuer.

            - `type: optional "oidc"`

              default: oidc

            - `issuer: optional string or null`

              The federation issuer's URL. Null when the presented credential failed verification.

        - `ip_address: optional string or null`

        - `subject: optional string or null`

          The provider's verified identifier for the caller; its form depends on the provider.

        - `user_agent: optional string or null`

      - `AttestedDeviceActor object`

        An attested mobile device authenticated via Apple App Attest.

        - `type: optional "attested_device_actor"`

          default: attested_device_actor

        - `external_client_id: string`

        - `kid_hash: string`

        - `ip_address: optional string or null`

        - `user_agent: optional string or null`

    - `id: optional string`

      Unique identifier for the activity e.g. 'activity_abcd1234'

    - `created_at: optional string`

      When this activity occurred.

      format: date-time

    - `organization_id: optional string or null`

      Organization ID this activity is associated with

    - `organization_uuid: optional string or null`

      Organization UUID where the activity occurred. Null when the activity is not tied to an organization (for example, login and logout events or calls to the Compliance API).

  - `OrgJoinProposalDecided object`

    Approve or reject decision on a parent-org join proposal.

    - `type: optional "org_join_proposal_decided"`

      default: org_join_proposal_decided

    - `actor: APIActor or UserActor or UnauthenticatedUserActor or 9 more`

      - `APIActor object`

        - `type: optional "api_actor"`

          default: api_actor

        - `api_key_id: string`

        - `ip_address: string`

        - `user_agent: string`

      - `UserActor object`

        - `type: optional "user_actor"`

          default: user_actor

        - `email_address: string`

          format: email

        - `ip_address: string`

        - `user_agent: string`

        - `user_id: string`

      - `UnauthenticatedUserActor object`

        - `type: optional "unauthenticated_user_actor"`

          default: unauthenticated_user_actor

        - `ip_address: string`

        - `user_agent: string`

        - `unauthenticated_email_address: optional string or null`

          format: email

      - `AnthropicActor object`

        - `type: optional "anthropic_actor"`

          default: anthropic_actor

        - `email_address: optional string or null`

          format: email

      - `SystemActor object`

        Automated background processing performed by Anthropic systems, acting
        without a user or customer credential.

        - `type: optional "system_actor"`

          default: system_actor

        - `service: optional string or null`

          Name of the automated process that performed the action, when known.

      - `AgentActor object`

        An agent acting under its own identity rather than a user's.

        - `type: optional "agent_actor"`

          default: agent_actor

        - `agent_id: string`

          The agent's ID, such as "cagt_01HX...".

      - `AdminAPIKeyActor object`

        - `type: optional "admin_api_key_actor"`

          default: admin_api_key_actor

        - `admin_api_key_id: string`

        - `ip_address: string`

        - `user_agent: string`

      - `ServiceAccountActor object`

        - `type: optional "service_account_actor"`

          default: service_account_actor

        - `ip_address: string`

        - `service_account_id: string`

        - `user_agent: string`

      - `ScimDirectorySyncActor object`

        - `type: optional "scim_directory_sync_actor"`

          default: scim_directory_sync_actor

        - `directory_id: string`

        - `workos_event_id: string`

        - `idp_connection_type: optional string or null`

      - `FederatedIdentityActor object`

        A federated external workload authenticated via a verified OIDC token.

        Carries the verified issuer, subject, and audience claims from the
        presented JWT.

        - `type: optional "federated_identity_actor"`

          default: federated_identity_actor

        - `issuer: string`

        - `subject: string`

        - `audience: optional array of string`

        - `ip_address: optional string or null`

        - `user_agent: optional string or null`

      - `FederatedActor object`

        An external identity asserted by a trusted provider — a cloud-provider
        gateway or a customer-registered federation issuer — acting without an
        Anthropic-provisioned account or service account.

        - `type: optional "federated_actor"`

          default: federated_actor

        - `provider: Aws or Azure or Gcp or Oidc`

          - `Aws object`

            Asserting party: the AWS account the organization is bound to.

            - `type: optional "aws"`

              default: aws

            - `account_id: string`

            - `signed_principal: string`

              The AWS-signed ARN of the IAM principal that requested the token.

          - `Azure object`

            Asserting party: the Azure subscription the organization is bound to.

            - `type: optional "azure"`

              default: azure

            - `subscription_id: string`

          - `Gcp object`

            Asserting party: the GCP project the organization is bound to.

            - `type: optional "gcp"`

              default: gcp

            - `project_number: string`

          - `Oidc object`

            Asserting party: a customer-registered OIDC federation issuer.

            - `type: optional "oidc"`

              default: oidc

            - `issuer: optional string or null`

              The federation issuer's URL. Null when the presented credential failed verification.

        - `ip_address: optional string or null`

        - `subject: optional string or null`

          The provider's verified identifier for the caller; its form depends on the provider.

        - `user_agent: optional string or null`

      - `AttestedDeviceActor object`

        An attested mobile device authenticated via Apple App Attest.

        - `type: optional "attested_device_actor"`

          default: attested_device_actor

        - `external_client_id: string`

        - `kid_hash: string`

        - `ip_address: optional string or null`

        - `user_agent: optional string or null`

    - `approved: boolean`

    - `id: optional string`

      Unique identifier for the activity e.g. 'activity_abcd1234'

    - `created_at: optional string`

      When this activity occurred.

      format: date-time

    - `incoming_organization_uuid: optional string or null`

      The UUID of the organization proposed to join the parent organization. Not set on events recorded before this field existed.

    - `organization_id: optional string or null`

      Organization ID this activity is associated with

    - `organization_uuid: optional string or null`

      Organization UUID where the activity occurred. Null when the activity is not tied to an organization (for example, login and logout events or calls to the Compliance API).

    - `incoming_organization_id: optional string or null`

      **Deprecated**

      The organization proposed to join the parent organization, e.g. "org_01HX...". Not set on events recorded before this field existed. Deprecated: use incoming_organization_uuid instead.

  - `OrgJoinRequestApproved object`

    Admin approved a join request.

    - `type: optional "org_join_request_approved"`

      default: org_join_request_approved

    - `actor: APIActor or UserActor or UnauthenticatedUserActor or 9 more`

      - `APIActor object`

        - `type: optional "api_actor"`

          default: api_actor

        - `api_key_id: string`

        - `ip_address: string`

        - `user_agent: string`

      - `UserActor object`

        - `type: optional "user_actor"`

          default: user_actor

        - `email_address: string`

          format: email

        - `ip_address: string`

        - `user_agent: string`

        - `user_id: string`

      - `UnauthenticatedUserActor object`

        - `type: optional "unauthenticated_user_actor"`

          default: unauthenticated_user_actor

        - `ip_address: string`

        - `user_agent: string`

        - `unauthenticated_email_address: optional string or null`

          format: email

      - `AnthropicActor object`

        - `type: optional "anthropic_actor"`

          default: anthropic_actor

        - `email_address: optional string or null`

          format: email

      - `SystemActor object`

        Automated background processing performed by Anthropic systems, acting
        without a user or customer credential.

        - `type: optional "system_actor"`

          default: system_actor

        - `service: optional string or null`

          Name of the automated process that performed the action, when known.

      - `AgentActor object`

        An agent acting under its own identity rather than a user's.

        - `type: optional "agent_actor"`

          default: agent_actor

        - `agent_id: string`

          The agent's ID, such as "cagt_01HX...".

      - `AdminAPIKeyActor object`

        - `type: optional "admin_api_key_actor"`

          default: admin_api_key_actor

        - `admin_api_key_id: string`

        - `ip_address: string`

        - `user_agent: string`

      - `ServiceAccountActor object`

        - `type: optional "service_account_actor"`

          default: service_account_actor

        - `ip_address: string`

        - `service_account_id: string`

        - `user_agent: string`

      - `ScimDirectorySyncActor object`

        - `type: optional "scim_directory_sync_actor"`

          default: scim_directory_sync_actor

        - `directory_id: string`

        - `workos_event_id: string`

        - `idp_connection_type: optional string or null`

      - `FederatedIdentityActor object`

        A federated external workload authenticated via a verified OIDC token.

        Carries the verified issuer, subject, and audience claims from the
        presented JWT.

        - `type: optional "federated_identity_actor"`

          default: federated_identity_actor

        - `issuer: string`

        - `subject: string`

        - `audience: optional array of string`

        - `ip_address: optional string or null`

        - `user_agent: optional string or null`

      - `FederatedActor object`

        An external identity asserted by a trusted provider — a cloud-provider
        gateway or a customer-registered federation issuer — acting without an
        Anthropic-provisioned account or service account.

        - `type: optional "federated_actor"`

          default: federated_actor

        - `provider: Aws or Azure or Gcp or Oidc`

          - `Aws object`

            Asserting party: the AWS account the organization is bound to.

            - `type: optional "aws"`

              default: aws

            - `account_id: string`

            - `signed_principal: string`

              The AWS-signed ARN of the IAM principal that requested the token.

          - `Azure object`

            Asserting party: the Azure subscription the organization is bound to.

            - `type: optional "azure"`

              default: azure

            - `subscription_id: string`

          - `Gcp object`

            Asserting party: the GCP project the organization is bound to.

            - `type: optional "gcp"`

              default: gcp

            - `project_number: string`

          - `Oidc object`

            Asserting party: a customer-registered OIDC federation issuer.

            - `type: optional "oidc"`

              default: oidc

            - `issuer: optional string or null`

              The federation issuer's URL. Null when the presented credential failed verification.

        - `ip_address: optional string or null`

        - `subject: optional string or null`

          The provider's verified identifier for the caller; its form depends on the provider.

        - `user_agent: optional string or null`

      - `AttestedDeviceActor object`

        An attested mobile device authenticated via Apple App Attest.

        - `type: optional "attested_device_actor"`

          default: attested_device_actor

        - `external_client_id: string`

        - `kid_hash: string`

        - `ip_address: optional string or null`

        - `user_agent: optional string or null`

    - `id: optional string`

      Unique identifier for the activity e.g. 'activity_abcd1234'

    - `created_at: optional string`

      When this activity occurred.

      format: date-time

    - `organization_id: optional string or null`

      Organization ID this activity is associated with

    - `organization_uuid: optional string or null`

      Organization UUID where the activity occurred. Null when the activity is not tied to an organization (for example, login and logout events or calls to the Compliance API).

  - `OrgJoinRequestCreated object`

    User requested to join an organization.

    - `type: optional "org_join_request_created"`

      default: org_join_request_created

    - `actor: APIActor or UserActor or UnauthenticatedUserActor or 9 more`

      - `APIActor object`

        - `type: optional "api_actor"`

          default: api_actor

        - `api_key_id: string`

        - `ip_address: string`

        - `user_agent: string`

      - `UserActor object`

        - `type: optional "user_actor"`

          default: user_actor

        - `email_address: string`

          format: email

        - `ip_address: string`

        - `user_agent: string`

        - `user_id: string`

      - `UnauthenticatedUserActor object`

        - `type: optional "unauthenticated_user_actor"`

          default: unauthenticated_user_actor

        - `ip_address: string`

        - `user_agent: string`

        - `unauthenticated_email_address: optional string or null`

          format: email

      - `AnthropicActor object`

        - `type: optional "anthropic_actor"`

          default: anthropic_actor

        - `email_address: optional string or null`

          format: email

      - `SystemActor object`

        Automated background processing performed by Anthropic systems, acting
        without a user or customer credential.

        - `type: optional "system_actor"`

          default: system_actor

        - `service: optional string or null`

          Name of the automated process that performed the action, when known.

      - `AgentActor object`

        An agent acting under its own identity rather than a user's.

        - `type: optional "agent_actor"`

          default: agent_actor

        - `agent_id: string`

          The agent's ID, such as "cagt_01HX...".

      - `AdminAPIKeyActor object`

        - `type: optional "admin_api_key_actor"`

          default: admin_api_key_actor

        - `admin_api_key_id: string`

        - `ip_address: string`

        - `user_agent: string`

      - `ServiceAccountActor object`

        - `type: optional "service_account_actor"`

          default: service_account_actor

        - `ip_address: string`

        - `service_account_id: string`

        - `user_agent: string`

      - `ScimDirectorySyncActor object`

        - `type: optional "scim_directory_sync_actor"`

          default: scim_directory_sync_actor

        - `directory_id: string`

        - `workos_event_id: string`

        - `idp_connection_type: optional string or null`

      - `FederatedIdentityActor object`

        A federated external workload authenticated via a verified OIDC token.

        Carries the verified issuer, subject, and audience claims from the
        presented JWT.

        - `type: optional "federated_identity_actor"`

          default: federated_identity_actor

        - `issuer: string`

        - `subject: string`

        - `audience: optional array of string`

        - `ip_address: optional string or null`

        - `user_agent: optional string or null`

      - `FederatedActor object`

        An external identity asserted by a trusted provider — a cloud-provider
        gateway or a customer-registered federation issuer — acting without an
        Anthropic-provisioned account or service account.

        - `type: optional "federated_actor"`

          default: federated_actor

        - `provider: Aws or Azure or Gcp or Oidc`

          - `Aws object`

            Asserting party: the AWS account the organization is bound to.

            - `type: optional "aws"`

              default: aws

            - `account_id: string`

            - `signed_principal: string`

              The AWS-signed ARN of the IAM principal that requested the token.

          - `Azure object`

            Asserting party: the Azure subscription the organization is bound to.

            - `type: optional "azure"`

              default: azure

            - `subscription_id: string`

          - `Gcp object`

            Asserting party: the GCP project the organization is bound to.

            - `type: optional "gcp"`

              default: gcp

            - `project_number: string`

          - `Oidc object`

            Asserting party: a customer-registered OIDC federation issuer.

            - `type: optional "oidc"`

              default: oidc

            - `issuer: optional string or null`

              The federation issuer's URL. Null when the presented credential failed verification.

        - `ip_address: optional string or null`

        - `subject: optional string or null`

          The provider's verified identifier for the caller; its form depends on the provider.

        - `user_agent: optional string or null`

      - `AttestedDeviceActor object`

        An attested mobile device authenticated via Apple App Attest.

        - `type: optional "attested_device_actor"`

          default: attested_device_actor

        - `external_client_id: string`

        - `kid_hash: string`

        - `ip_address: optional string or null`

        - `user_agent: optional string or null`

    - `id: optional string`

      Unique identifier for the activity e.g. 'activity_abcd1234'

    - `created_at: optional string`

      When this activity occurred.

      format: date-time

    - `organization_id: optional string or null`

      Organization ID this activity is associated with

    - `organization_uuid: optional string or null`

      Organization UUID where the activity occurred. Null when the activity is not tied to an organization (for example, login and logout events or calls to the Compliance API).

  - `OrgJoinRequestDismissed object`

    Admin dismissed a join request.

    - `type: optional "org_join_request_dismissed"`

      default: org_join_request_dismissed

    - `actor: APIActor or UserActor or UnauthenticatedUserActor or 9 more`

      - `APIActor object`

        - `type: optional "api_actor"`

          default: api_actor

        - `api_key_id: string`

        - `ip_address: string`

        - `user_agent: string`

      - `UserActor object`

        - `type: optional "user_actor"`

          default: user_actor

        - `email_address: string`

          format: email

        - `ip_address: string`

        - `user_agent: string`

        - `user_id: string`

      - `UnauthenticatedUserActor object`

        - `type: optional "unauthenticated_user_actor"`

          default: unauthenticated_user_actor

        - `ip_address: string`

        - `user_agent: string`

        - `unauthenticated_email_address: optional string or null`

          format: email

      - `AnthropicActor object`

        - `type: optional "anthropic_actor"`

          default: anthropic_actor

        - `email_address: optional string or null`

          format: email

      - `SystemActor object`

        Automated background processing performed by Anthropic systems, acting
        without a user or customer credential.

        - `type: optional "system_actor"`

          default: system_actor

        - `service: optional string or null`

          Name of the automated process that performed the action, when known.

      - `AgentActor object`

        An agent acting under its own identity rather than a user's.

        - `type: optional "agent_actor"`

          default: agent_actor

        - `agent_id: string`

          The agent's ID, such as "cagt_01HX...".

      - `AdminAPIKeyActor object`

        - `type: optional "admin_api_key_actor"`

          default: admin_api_key_actor

        - `admin_api_key_id: string`

        - `ip_address: string`

        - `user_agent: string`

      - `ServiceAccountActor object`

        - `type: optional "service_account_actor"`

          default: service_account_actor

        - `ip_address: string`

        - `service_account_id: string`

        - `user_agent: string`

      - `ScimDirectorySyncActor object`

        - `type: optional "scim_directory_sync_actor"`

          default: scim_directory_sync_actor

        - `directory_id: string`

        - `workos_event_id: string`

        - `idp_connection_type: optional string or null`

      - `FederatedIdentityActor object`

        A federated external workload authenticated via a verified OIDC token.

        Carries the verified issuer, subject, and audience claims from the
        presented JWT.

        - `type: optional "federated_identity_actor"`

          default: federated_identity_actor

        - `issuer: string`

        - `subject: string`

        - `audience: optional array of string`

        - `ip_address: optional string or null`

        - `user_agent: optional string or null`

      - `FederatedActor object`

        An external identity asserted by a trusted provider — a cloud-provider
        gateway or a customer-registered federation issuer — acting without an
        Anthropic-provisioned account or service account.

        - `type: optional "federated_actor"`

          default: federated_actor

        - `provider: Aws or Azure or Gcp or Oidc`

          - `Aws object`

            Asserting party: the AWS account the organization is bound to.

            - `type: optional "aws"`

              default: aws

            - `account_id: string`

            - `signed_principal: string`

              The AWS-signed ARN of the IAM principal that requested the token.

          - `Azure object`

            Asserting party: the Azure subscription the organization is bound to.

            - `type: optional "azure"`

              default: azure

            - `subscription_id: string`

          - `Gcp object`

            Asserting party: the GCP project the organization is bound to.

            - `type: optional "gcp"`

              default: gcp

            - `project_number: string`

          - `Oidc object`

            Asserting party: a customer-registered OIDC federation issuer.

            - `type: optional "oidc"`

              default: oidc

            - `issuer: optional string or null`

              The federation issuer's URL. Null when the presented credential failed verification.

        - `ip_address: optional string or null`

        - `subject: optional string or null`

          The provider's verified identifier for the caller; its form depends on the provider.

        - `user_agent: optional string or null`

      - `AttestedDeviceActor object`

        An attested mobile device authenticated via Apple App Attest.

        - `type: optional "attested_device_actor"`

          default: attested_device_actor

        - `external_client_id: string`

        - `kid_hash: string`

        - `ip_address: optional string or null`

        - `user_agent: optional string or null`

    - `id: optional string`

      Unique identifier for the activity e.g. 'activity_abcd1234'

    - `created_at: optional string`

      When this activity occurred.

      format: date-time

    - `organization_id: optional string or null`

      Organization ID this activity is associated with

    - `organization_uuid: optional string or null`

      Organization UUID where the activity occurred. Null when the activity is not tied to an organization (for example, login and logout events or calls to the Compliance API).

  - `OrgJoinRequestInstantApproved object`

    Join request was instantly approved.

    - `type: optional "org_join_request_instant_approved"`

      default: org_join_request_instant_approved

    - `actor: APIActor or UserActor or UnauthenticatedUserActor or 9 more`

      - `APIActor object`

        - `type: optional "api_actor"`

          default: api_actor

        - `api_key_id: string`

        - `ip_address: string`

        - `user_agent: string`

      - `UserActor object`

        - `type: optional "user_actor"`

          default: user_actor

        - `email_address: string`

          format: email

        - `ip_address: string`

        - `user_agent: string`

        - `user_id: string`

      - `UnauthenticatedUserActor object`

        - `type: optional "unauthenticated_user_actor"`

          default: unauthenticated_user_actor

        - `ip_address: string`

        - `user_agent: string`

        - `unauthenticated_email_address: optional string or null`

          format: email

      - `AnthropicActor object`

        - `type: optional "anthropic_actor"`

          default: anthropic_actor

        - `email_address: optional string or null`

          format: email

      - `SystemActor object`

        Automated background processing performed by Anthropic systems, acting
        without a user or customer credential.

        - `type: optional "system_actor"`

          default: system_actor

        - `service: optional string or null`

          Name of the automated process that performed the action, when known.

      - `AgentActor object`

        An agent acting under its own identity rather than a user's.

        - `type: optional "agent_actor"`

          default: agent_actor

        - `agent_id: string`

          The agent's ID, such as "cagt_01HX...".

      - `AdminAPIKeyActor object`

        - `type: optional "admin_api_key_actor"`

          default: admin_api_key_actor

        - `admin_api_key_id: string`

        - `ip_address: string`

        - `user_agent: string`

      - `ServiceAccountActor object`

        - `type: optional "service_account_actor"`

          default: service_account_actor

        - `ip_address: string`

        - `service_account_id: string`

        - `user_agent: string`

      - `ScimDirectorySyncActor object`

        - `type: optional "scim_directory_sync_actor"`

          default: scim_directory_sync_actor

        - `directory_id: string`

        - `workos_event_id: string`

        - `idp_connection_type: optional string or null`

      - `FederatedIdentityActor object`

        A federated external workload authenticated via a verified OIDC token.

        Carries the verified issuer, subject, and audience claims from the
        presented JWT.

        - `type: optional "federated_identity_actor"`

          default: federated_identity_actor

        - `issuer: string`

        - `subject: string`

        - `audience: optional array of string`

        - `ip_address: optional string or null`

        - `user_agent: optional string or null`

      - `FederatedActor object`

        An external identity asserted by a trusted provider — a cloud-provider
        gateway or a customer-registered federation issuer — acting without an
        Anthropic-provisioned account or service account.

        - `type: optional "federated_actor"`

          default: federated_actor

        - `provider: Aws or Azure or Gcp or Oidc`

          - `Aws object`

            Asserting party: the AWS account the organization is bound to.

            - `type: optional "aws"`

              default: aws

            - `account_id: string`

            - `signed_principal: string`

              The AWS-signed ARN of the IAM principal that requested the token.

          - `Azure object`

            Asserting party: the Azure subscription the organization is bound to.

            - `type: optional "azure"`

              default: azure

            - `subscription_id: string`

          - `Gcp object`

            Asserting party: the GCP project the organization is bound to.

            - `type: optional "gcp"`

              default: gcp

            - `project_number: string`

          - `Oidc object`

            Asserting party: a customer-registered OIDC federation issuer.

            - `type: optional "oidc"`

              default: oidc

            - `issuer: optional string or null`

              The federation issuer's URL. Null when the presented credential failed verification.

        - `ip_address: optional string or null`

        - `subject: optional string or null`

          The provider's verified identifier for the caller; its form depends on the provider.

        - `user_agent: optional string or null`

      - `AttestedDeviceActor object`

        An attested mobile device authenticated via Apple App Attest.

        - `type: optional "attested_device_actor"`

          default: attested_device_actor

        - `external_client_id: string`

        - `kid_hash: string`

        - `ip_address: optional string or null`

        - `user_agent: optional string or null`

    - `id: optional string`

      Unique identifier for the activity e.g. 'activity_abcd1234'

    - `created_at: optional string`

      When this activity occurred.

      format: date-time

    - `organization_id: optional string or null`

      Organization ID this activity is associated with

    - `organization_uuid: optional string or null`

      Organization UUID where the activity occurred. Null when the activity is not tied to an organization (for example, login and logout events or calls to the Compliance API).

  - `OrgJoinRequestsBulkDismissed object`

    Admin bulk-dismissed join requests.

    - `type: optional "org_join_requests_bulk_dismissed"`

      default: org_join_requests_bulk_dismissed

    - `actor: APIActor or UserActor or UnauthenticatedUserActor or 9 more`

      - `APIActor object`

        - `type: optional "api_actor"`

          default: api_actor

        - `api_key_id: string`

        - `ip_address: string`

        - `user_agent: string`

      - `UserActor object`

        - `type: optional "user_actor"`

          default: user_actor

        - `email_address: string`

          format: email

        - `ip_address: string`

        - `user_agent: string`

        - `user_id: string`

      - `UnauthenticatedUserActor object`

        - `type: optional "unauthenticated_user_actor"`

          default: unauthenticated_user_actor

        - `ip_address: string`

        - `user_agent: string`

        - `unauthenticated_email_address: optional string or null`

          format: email

      - `AnthropicActor object`

        - `type: optional "anthropic_actor"`

          default: anthropic_actor

        - `email_address: optional string or null`

          format: email

      - `SystemActor object`

        Automated background processing performed by Anthropic systems, acting
        without a user or customer credential.

        - `type: optional "system_actor"`

          default: system_actor

        - `service: optional string or null`

          Name of the automated process that performed the action, when known.

      - `AgentActor object`

        An agent acting under its own identity rather than a user's.

        - `type: optional "agent_actor"`

          default: agent_actor

        - `agent_id: string`

          The agent's ID, such as "cagt_01HX...".

      - `AdminAPIKeyActor object`

        - `type: optional "admin_api_key_actor"`

          default: admin_api_key_actor

        - `admin_api_key_id: string`

        - `ip_address: string`

        - `user_agent: string`

      - `ServiceAccountActor object`

        - `type: optional "service_account_actor"`

          default: service_account_actor

        - `ip_address: string`

        - `service_account_id: string`

        - `user_agent: string`

      - `ScimDirectorySyncActor object`

        - `type: optional "scim_directory_sync_actor"`

          default: scim_directory_sync_actor

        - `directory_id: string`

        - `workos_event_id: string`

        - `idp_connection_type: optional string or null`

      - `FederatedIdentityActor object`

        A federated external workload authenticated via a verified OIDC token.

        Carries the verified issuer, subject, and audience claims from the
        presented JWT.

        - `type: optional "federated_identity_actor"`

          default: federated_identity_actor

        - `issuer: string`

        - `subject: string`

        - `audience: optional array of string`

        - `ip_address: optional string or null`

        - `user_agent: optional string or null`

      - `FederatedActor object`

        An external identity asserted by a trusted provider — a cloud-provider
        gateway or a customer-registered federation issuer — acting without an
        Anthropic-provisioned account or service account.

        - `type: optional "federated_actor"`

          default: federated_actor

        - `provider: Aws or Azure or Gcp or Oidc`

          - `Aws object`

            Asserting party: the AWS account the organization is bound to.

            - `type: optional "aws"`

              default: aws

            - `account_id: string`

            - `signed_principal: string`

              The AWS-signed ARN of the IAM principal that requested the token.

          - `Azure object`

            Asserting party: the Azure subscription the organization is bound to.

            - `type: optional "azure"`

              default: azure

            - `subscription_id: string`

          - `Gcp object`

            Asserting party: the GCP project the organization is bound to.

            - `type: optional "gcp"`

              default: gcp

            - `project_number: string`

          - `Oidc object`

            Asserting party: a customer-registered OIDC federation issuer.

            - `type: optional "oidc"`

              default: oidc

            - `issuer: optional string or null`

              The federation issuer's URL. Null when the presented credential failed verification.

        - `ip_address: optional string or null`

        - `subject: optional string or null`

          The provider's verified identifier for the caller; its form depends on the provider.

        - `user_agent: optional string or null`

      - `AttestedDeviceActor object`

        An attested mobile device authenticated via Apple App Attest.

        - `type: optional "attested_device_actor"`

          default: attested_device_actor

        - `external_client_id: string`

        - `kid_hash: string`

        - `ip_address: optional string or null`

        - `user_agent: optional string or null`

    - `id: optional string`

      Unique identifier for the activity e.g. 'activity_abcd1234'

    - `created_at: optional string`

      When this activity occurred.

      format: date-time

    - `organization_id: optional string or null`

      Organization ID this activity is associated with

    - `organization_uuid: optional string or null`

      Organization UUID where the activity occurred. Null when the activity is not tied to an organization (for example, login and logout events or calls to the Compliance API).

  - `OrgLibrarySubmissionCreated object`

    A member submitted one of their own skills or plugins for publication into the organization library.

    - `type: optional "org_library_submission_created"`

      default: org_library_submission_created

    - `actor: APIActor or UserActor or UnauthenticatedUserActor or 9 more`

      - `APIActor object`

        - `type: optional "api_actor"`

          default: api_actor

        - `api_key_id: string`

        - `ip_address: string`

        - `user_agent: string`

      - `UserActor object`

        - `type: optional "user_actor"`

          default: user_actor

        - `email_address: string`

          format: email

        - `ip_address: string`

        - `user_agent: string`

        - `user_id: string`

      - `UnauthenticatedUserActor object`

        - `type: optional "unauthenticated_user_actor"`

          default: unauthenticated_user_actor

        - `ip_address: string`

        - `user_agent: string`

        - `unauthenticated_email_address: optional string or null`

          format: email

      - `AnthropicActor object`

        - `type: optional "anthropic_actor"`

          default: anthropic_actor

        - `email_address: optional string or null`

          format: email

      - `SystemActor object`

        Automated background processing performed by Anthropic systems, acting
        without a user or customer credential.

        - `type: optional "system_actor"`

          default: system_actor

        - `service: optional string or null`

          Name of the automated process that performed the action, when known.

      - `AgentActor object`

        An agent acting under its own identity rather than a user's.

        - `type: optional "agent_actor"`

          default: agent_actor

        - `agent_id: string`

          The agent's ID, such as "cagt_01HX...".

      - `AdminAPIKeyActor object`

        - `type: optional "admin_api_key_actor"`

          default: admin_api_key_actor

        - `admin_api_key_id: string`

        - `ip_address: string`

        - `user_agent: string`

      - `ServiceAccountActor object`

        - `type: optional "service_account_actor"`

          default: service_account_actor

        - `ip_address: string`

        - `service_account_id: string`

        - `user_agent: string`

      - `ScimDirectorySyncActor object`

        - `type: optional "scim_directory_sync_actor"`

          default: scim_directory_sync_actor

        - `directory_id: string`

        - `workos_event_id: string`

        - `idp_connection_type: optional string or null`

      - `FederatedIdentityActor object`

        A federated external workload authenticated via a verified OIDC token.

        Carries the verified issuer, subject, and audience claims from the
        presented JWT.

        - `type: optional "federated_identity_actor"`

          default: federated_identity_actor

        - `issuer: string`

        - `subject: string`

        - `audience: optional array of string`

        - `ip_address: optional string or null`

        - `user_agent: optional string or null`

      - `FederatedActor object`

        An external identity asserted by a trusted provider — a cloud-provider
        gateway or a customer-registered federation issuer — acting without an
        Anthropic-provisioned account or service account.

        - `type: optional "federated_actor"`

          default: federated_actor

        - `provider: Aws or Azure or Gcp or Oidc`

          - `Aws object`

            Asserting party: the AWS account the organization is bound to.

            - `type: optional "aws"`

              default: aws

            - `account_id: string`

            - `signed_principal: string`

              The AWS-signed ARN of the IAM principal that requested the token.

          - `Azure object`

            Asserting party: the Azure subscription the organization is bound to.

            - `type: optional "azure"`

              default: azure

            - `subscription_id: string`

          - `Gcp object`

            Asserting party: the GCP project the organization is bound to.

            - `type: optional "gcp"`

              default: gcp

            - `project_number: string`

          - `Oidc object`

            Asserting party: a customer-registered OIDC federation issuer.

            - `type: optional "oidc"`

              default: oidc

            - `issuer: optional string or null`

              The federation issuer's URL. Null when the presented credential failed verification.

        - `ip_address: optional string or null`

        - `subject: optional string or null`

          The provider's verified identifier for the caller; its form depends on the provider.

        - `user_agent: optional string or null`

      - `AttestedDeviceActor object`

        An attested mobile device authenticated via Apple App Attest.

        - `type: optional "attested_device_actor"`

          default: attested_device_actor

        - `external_client_id: string`

        - `kid_hash: string`

        - `ip_address: optional string or null`

        - `user_agent: optional string or null`

    - `library_submission_id: string`

      The submission.

    - `publish_policy: "off" or "open" or "review" or "unspecified"`

      The organization's Publishing setting when the submission was made: "review" (Requires review) or "open" (Open). Any decision, and whether a reviewer made it, is recorded as org_library_submission_resolved with the same library_submission_id.

      - `"off"`

      - `"open"`

      - `"review"`

      - `"unspecified"`

    - `source_kind: "plugin" or "skill" or "unspecified"`

      Whether the item was submitted as a skill or as a plugin.

      - `"plugin"`

      - `"skill"`

      - `"unspecified"`

    - `source_plugin_id: string`

      The member's own skill or plugin that was submitted.

    - `source_plugin_version_id: string`

      The exact version that was submitted.

    - `id: optional string`

      Unique identifier for the activity e.g. 'activity_abcd1234'

    - `created_at: optional string`

      When this activity occurred.

      format: date-time

    - `organization_id: optional string or null`

      Organization ID this activity is associated with

    - `organization_uuid: optional string or null`

      Organization UUID where the activity occurred. Null when the activity is not tied to an organization (for example, login and logout events or calls to the Compliance API).

    - `updates_published_plugin_id: optional string or null`

      The existing library entry this submission proposes to update; unset for a new entry.

  - `OrgLibrarySubmissionResolved object`

    A member's submission of a skill or plugin to the organization library was accepted or denied, or an accepted one finished publishing.

    - `type: optional "org_library_submission_resolved"`

      default: org_library_submission_resolved

    - `actor: APIActor or UserActor or UnauthenticatedUserActor or 9 more`

      - `APIActor object`

        - `type: optional "api_actor"`

          default: api_actor

        - `api_key_id: string`

        - `ip_address: string`

        - `user_agent: string`

      - `UserActor object`

        - `type: optional "user_actor"`

          default: user_actor

        - `email_address: string`

          format: email

        - `ip_address: string`

        - `user_agent: string`

        - `user_id: string`

      - `UnauthenticatedUserActor object`

        - `type: optional "unauthenticated_user_actor"`

          default: unauthenticated_user_actor

        - `ip_address: string`

        - `user_agent: string`

        - `unauthenticated_email_address: optional string or null`

          format: email

      - `AnthropicActor object`

        - `type: optional "anthropic_actor"`

          default: anthropic_actor

        - `email_address: optional string or null`

          format: email

      - `SystemActor object`

        Automated background processing performed by Anthropic systems, acting
        without a user or customer credential.

        - `type: optional "system_actor"`

          default: system_actor

        - `service: optional string or null`

          Name of the automated process that performed the action, when known.

      - `AgentActor object`

        An agent acting under its own identity rather than a user's.

        - `type: optional "agent_actor"`

          default: agent_actor

        - `agent_id: string`

          The agent's ID, such as "cagt_01HX...".

      - `AdminAPIKeyActor object`

        - `type: optional "admin_api_key_actor"`

          default: admin_api_key_actor

        - `admin_api_key_id: string`

        - `ip_address: string`

        - `user_agent: string`

      - `ServiceAccountActor object`

        - `type: optional "service_account_actor"`

          default: service_account_actor

        - `ip_address: string`

        - `service_account_id: string`

        - `user_agent: string`

      - `ScimDirectorySyncActor object`

        - `type: optional "scim_directory_sync_actor"`

          default: scim_directory_sync_actor

        - `directory_id: string`

        - `workos_event_id: string`

        - `idp_connection_type: optional string or null`

      - `FederatedIdentityActor object`

        A federated external workload authenticated via a verified OIDC token.

        Carries the verified issuer, subject, and audience claims from the
        presented JWT.

        - `type: optional "federated_identity_actor"`

          default: federated_identity_actor

        - `issuer: string`

        - `subject: string`

        - `audience: optional array of string`

        - `ip_address: optional string or null`

        - `user_agent: optional string or null`

      - `FederatedActor object`

        An external identity asserted by a trusted provider — a cloud-provider
        gateway or a customer-registered federation issuer — acting without an
        Anthropic-provisioned account or service account.

        - `type: optional "federated_actor"`

          default: federated_actor

        - `provider: Aws or Azure or Gcp or Oidc`

          - `Aws object`

            Asserting party: the AWS account the organization is bound to.

            - `type: optional "aws"`

              default: aws

            - `account_id: string`

            - `signed_principal: string`

              The AWS-signed ARN of the IAM principal that requested the token.

          - `Azure object`

            Asserting party: the Azure subscription the organization is bound to.

            - `type: optional "azure"`

              default: azure

            - `subscription_id: string`

          - `Gcp object`

            Asserting party: the GCP project the organization is bound to.

            - `type: optional "gcp"`

              default: gcp

            - `project_number: string`

          - `Oidc object`

            Asserting party: a customer-registered OIDC federation issuer.

            - `type: optional "oidc"`

              default: oidc

            - `issuer: optional string or null`

              The federation issuer's URL. Null when the presented credential failed verification.

        - `ip_address: optional string or null`

        - `subject: optional string or null`

          The provider's verified identifier for the caller; its form depends on the provider.

        - `user_agent: optional string or null`

      - `AttestedDeviceActor object`

        An attested mobile device authenticated via Apple App Attest.

        - `type: optional "attested_device_actor"`

          default: attested_device_actor

        - `external_client_id: string`

        - `kid_hash: string`

        - `ip_address: optional string or null`

        - `user_agent: optional string or null`

    - `audience: "groups" or "organization" or "unspecified"`

      Who can see the published entry: the whole organization, or only the groups in installation_preference_group_ids. Unspecified on a denial, and on an accepted update to an existing library entry that kept that entry's audience.

      - `"groups"`

      - `"organization"`

      - `"unspecified"`

    - `content_hash: string`

      SHA-256 digest (hex) of the submitted version's archive, as submitted. Set only on a record whose publish_completed is true, and may be empty even there. A digest of the content, never the content itself.

    - `decision: "accepted" or "denied" or "unspecified"`

      Whether the submission was accepted into the library or denied.

      - `"accepted"`

      - `"denied"`

      - `"unspecified"`

    - `destination_marketplace_id: string`

      The marketplace the submission was accepted into. Empty on a denial.

    - `publish_completed: boolean`

      Whether publication had completed when this record was written. If it completed with the acceptance, there is one accepted record and this is true. Otherwise this is false, and if publication completes later, a second accepted record with the same library_submission_id follows with this set to true.

    - `published_plugin_version_id: string`

      The published version. Empty when publish_completed is false.

    - `source_plugin_id: string`

      The member's own skill or plugin that was submitted.

    - `source_plugin_version_id: string`

      The exact version that was decided on.

    - `id: optional string`

      Unique identifier for the activity e.g. 'activity_abcd1234'

    - `attestations: optional array of object`

      Legal attestations given with the decision, such as "safe_for_phi"; empty when none were given, and on a second accepted record.

      - `type: string`

        Attestation type, such as "safe_for_phi" (acceptance of the HIPAA notice shown for the change).

      - `content_hash: string`

        Digest of the legal text that was accepted, identifying its version, as the actor's client reported it (not verified against a known document).

    - `created_at: optional string`

      When this activity occurred.

      format: date-time

    - `installation_preference: optional string or null`

      The installation preference the submission was accepted with: "available", "auto_install" or "required". Unset on a denial, and when an update to an existing library entry was accepted without one.

    - `installation_preference_group_ids: optional array of string`

      The groups chosen to receive the accepted entry at its installation_preference; when audience is "groups" they are the only members who can see it. Empty on a denial and when no groups were chosen.

    - `library_submission_id: optional string or null`

      The submission that was decided on.

    - `organization_id: optional string or null`

      Organization ID this activity is associated with

    - `organization_uuid: optional string or null`

      Organization UUID where the activity occurred. Null when the activity is not tied to an organization (for example, login and logout events or calls to the Compliance API).

    - `publish_policy: optional "off" or "open" or "review" or "unspecified" or null`

      How this submission was resolved, whatever the organization's setting: "review" when a library reviewer accepted or denied it, "open" when it was accepted on submission with no reviewer.

      - `"off"`

      - `"open"`

      - `"review"`

      - `"unspecified"`

    - `reviewed_by_user_id: optional string or null`

      The library reviewer who made the decision; unset when the submission was accepted without review (publish_policy "open"), or if the reviewer's account had been deleted when this record was written.

    - `submitted_by_user_id: optional string or null`

      The member who made the submission.

  - `OrgLibrarySubmissionWithdrawn object`

    A pending submission to the organization library was withdrawn before any reviewer decided on it.

    - `type: optional "org_library_submission_withdrawn"`

      default: org_library_submission_withdrawn

    - `actor: APIActor or UserActor or UnauthenticatedUserActor or 9 more`

      - `APIActor object`

        - `type: optional "api_actor"`

          default: api_actor

        - `api_key_id: string`

        - `ip_address: string`

        - `user_agent: string`

      - `UserActor object`

        - `type: optional "user_actor"`

          default: user_actor

        - `email_address: string`

          format: email

        - `ip_address: string`

        - `user_agent: string`

        - `user_id: string`

      - `UnauthenticatedUserActor object`

        - `type: optional "unauthenticated_user_actor"`

          default: unauthenticated_user_actor

        - `ip_address: string`

        - `user_agent: string`

        - `unauthenticated_email_address: optional string or null`

          format: email

      - `AnthropicActor object`

        - `type: optional "anthropic_actor"`

          default: anthropic_actor

        - `email_address: optional string or null`

          format: email

      - `SystemActor object`

        Automated background processing performed by Anthropic systems, acting
        without a user or customer credential.

        - `type: optional "system_actor"`

          default: system_actor

        - `service: optional string or null`

          Name of the automated process that performed the action, when known.

      - `AgentActor object`

        An agent acting under its own identity rather than a user's.

        - `type: optional "agent_actor"`

          default: agent_actor

        - `agent_id: string`

          The agent's ID, such as "cagt_01HX...".

      - `AdminAPIKeyActor object`

        - `type: optional "admin_api_key_actor"`

          default: admin_api_key_actor

        - `admin_api_key_id: string`

        - `ip_address: string`

        - `user_agent: string`

      - `ServiceAccountActor object`

        - `type: optional "service_account_actor"`

          default: service_account_actor

        - `ip_address: string`

        - `service_account_id: string`

        - `user_agent: string`

      - `ScimDirectorySyncActor object`

        - `type: optional "scim_directory_sync_actor"`

          default: scim_directory_sync_actor

        - `directory_id: string`

        - `workos_event_id: string`

        - `idp_connection_type: optional string or null`

      - `FederatedIdentityActor object`

        A federated external workload authenticated via a verified OIDC token.

        Carries the verified issuer, subject, and audience claims from the
        presented JWT.

        - `type: optional "federated_identity_actor"`

          default: federated_identity_actor

        - `issuer: string`

        - `subject: string`

        - `audience: optional array of string`

        - `ip_address: optional string or null`

        - `user_agent: optional string or null`

      - `FederatedActor object`

        An external identity asserted by a trusted provider — a cloud-provider
        gateway or a customer-registered federation issuer — acting without an
        Anthropic-provisioned account or service account.

        - `type: optional "federated_actor"`

          default: federated_actor

        - `provider: Aws or Azure or Gcp or Oidc`

          - `Aws object`

            Asserting party: the AWS account the organization is bound to.

            - `type: optional "aws"`

              default: aws

            - `account_id: string`

            - `signed_principal: string`

              The AWS-signed ARN of the IAM principal that requested the token.

          - `Azure object`

            Asserting party: the Azure subscription the organization is bound to.

            - `type: optional "azure"`

              default: azure

            - `subscription_id: string`

          - `Gcp object`

            Asserting party: the GCP project the organization is bound to.

            - `type: optional "gcp"`

              default: gcp

            - `project_number: string`

          - `Oidc object`

            Asserting party: a customer-registered OIDC federation issuer.

            - `type: optional "oidc"`

              default: oidc

            - `issuer: optional string or null`

              The federation issuer's URL. Null when the presented credential failed verification.

        - `ip_address: optional string or null`

        - `subject: optional string or null`

          The provider's verified identifier for the caller; its form depends on the provider.

        - `user_agent: optional string or null`

      - `AttestedDeviceActor object`

        An attested mobile device authenticated via Apple App Attest.

        - `type: optional "attested_device_actor"`

          default: attested_device_actor

        - `external_client_id: string`

        - `kid_hash: string`

        - `ip_address: optional string or null`

        - `user_agent: optional string or null`

    - `library_submission_id: string`

      The submission.

    - `reason: "requester" or "source_removed" or "unspecified"`

      Why the submission was withdrawn.

      - `"requester"`

      - `"source_removed"`

      - `"unspecified"`

    - `source_kind: "plugin" or "skill" or "unspecified"`

      Whether the withdrawn item had been submitted as a skill or as a plugin.

      - `"plugin"`

      - `"skill"`

      - `"unspecified"`

    - `source_plugin_id: string`

      The member's own skill or plugin that had been submitted.

    - `source_plugin_version_id: string`

      The version that had been submitted.

    - `id: optional string`

      Unique identifier for the activity e.g. 'activity_abcd1234'

    - `created_at: optional string`

      When this activity occurred.

      format: date-time

    - `organization_id: optional string or null`

      Organization ID this activity is associated with

    - `organization_uuid: optional string or null`

      Organization UUID where the activity occurred. Null when the activity is not tied to an organization (for example, login and logout events or calls to the Compliance API).

  - `OrgMagicLinkSecondFactorToggled object`

    Organization magic link second factor was toggled.

    - `type: optional "org_magic_link_second_factor_toggled"`

      default: org_magic_link_second_factor_toggled

    - `actor: APIActor or UserActor or UnauthenticatedUserActor or 9 more`

      - `APIActor object`

        - `type: optional "api_actor"`

          default: api_actor

        - `api_key_id: string`

        - `ip_address: string`

        - `user_agent: string`

      - `UserActor object`

        - `type: optional "user_actor"`

          default: user_actor

        - `email_address: string`

          format: email

        - `ip_address: string`

        - `user_agent: string`

        - `user_id: string`

      - `UnauthenticatedUserActor object`

        - `type: optional "unauthenticated_user_actor"`

          default: unauthenticated_user_actor

        - `ip_address: string`

        - `user_agent: string`

        - `unauthenticated_email_address: optional string or null`

          format: email

      - `AnthropicActor object`

        - `type: optional "anthropic_actor"`

          default: anthropic_actor

        - `email_address: optional string or null`

          format: email

      - `SystemActor object`

        Automated background processing performed by Anthropic systems, acting
        without a user or customer credential.

        - `type: optional "system_actor"`

          default: system_actor

        - `service: optional string or null`

          Name of the automated process that performed the action, when known.

      - `AgentActor object`

        An agent acting under its own identity rather than a user's.

        - `type: optional "agent_actor"`

          default: agent_actor

        - `agent_id: string`

          The agent's ID, such as "cagt_01HX...".

      - `AdminAPIKeyActor object`

        - `type: optional "admin_api_key_actor"`

          default: admin_api_key_actor

        - `admin_api_key_id: string`

        - `ip_address: string`

        - `user_agent: string`

      - `ServiceAccountActor object`

        - `type: optional "service_account_actor"`

          default: service_account_actor

        - `ip_address: string`

        - `service_account_id: string`

        - `user_agent: string`

      - `ScimDirectorySyncActor object`

        - `type: optional "scim_directory_sync_actor"`

          default: scim_directory_sync_actor

        - `directory_id: string`

        - `workos_event_id: string`

        - `idp_connection_type: optional string or null`

      - `FederatedIdentityActor object`

        A federated external workload authenticated via a verified OIDC token.

        Carries the verified issuer, subject, and audience claims from the
        presented JWT.

        - `type: optional "federated_identity_actor"`

          default: federated_identity_actor

        - `issuer: string`

        - `subject: string`

        - `audience: optional array of string`

        - `ip_address: optional string or null`

        - `user_agent: optional string or null`

      - `FederatedActor object`

        An external identity asserted by a trusted provider — a cloud-provider
        gateway or a customer-registered federation issuer — acting without an
        Anthropic-provisioned account or service account.

        - `type: optional "federated_actor"`

          default: federated_actor

        - `provider: Aws or Azure or Gcp or Oidc`

          - `Aws object`

            Asserting party: the AWS account the organization is bound to.

            - `type: optional "aws"`

              default: aws

            - `account_id: string`

            - `signed_principal: string`

              The AWS-signed ARN of the IAM principal that requested the token.

          - `Azure object`

            Asserting party: the Azure subscription the organization is bound to.

            - `type: optional "azure"`

              default: azure

            - `subscription_id: string`

          - `Gcp object`

            Asserting party: the GCP project the organization is bound to.

            - `type: optional "gcp"`

              default: gcp

            - `project_number: string`

          - `Oidc object`

            Asserting party: a customer-registered OIDC federation issuer.

            - `type: optional "oidc"`

              default: oidc

            - `issuer: optional string or null`

              The federation issuer's URL. Null when the presented credential failed verification.

        - `ip_address: optional string or null`

        - `subject: optional string or null`

          The provider's verified identifier for the caller; its form depends on the provider.

        - `user_agent: optional string or null`

      - `AttestedDeviceActor object`

        An attested mobile device authenticated via Apple App Attest.

        - `type: optional "attested_device_actor"`

          default: attested_device_actor

        - `external_client_id: string`

        - `kid_hash: string`

        - `ip_address: optional string or null`

        - `user_agent: optional string or null`

    - `enabled: boolean`

      Whether members signing in with SSO must also complete a magic link as a second factor, after this change.

    - `id: optional string`

      Unique identifier for the activity e.g. 'activity_abcd1234'

    - `created_at: optional string`

      When this activity occurred.

      format: date-time

    - `organization_id: optional string or null`

      Organization ID this activity is associated with

    - `organization_uuid: optional string or null`

      Organization UUID where the activity occurred. Null when the activity is not tied to an organization (for example, login and logout events or calls to the Compliance API).

  - `OrgMemberAvatarRemoved object`

    An administrator removed another member's profile picture.

    - `type: optional "org_member_avatar_removed"`

      default: org_member_avatar_removed

    - `actor: APIActor or UserActor or UnauthenticatedUserActor or 9 more`

      - `APIActor object`

        - `type: optional "api_actor"`

          default: api_actor

        - `api_key_id: string`

        - `ip_address: string`

        - `user_agent: string`

      - `UserActor object`

        - `type: optional "user_actor"`

          default: user_actor

        - `email_address: string`

          format: email

        - `ip_address: string`

        - `user_agent: string`

        - `user_id: string`

      - `UnauthenticatedUserActor object`

        - `type: optional "unauthenticated_user_actor"`

          default: unauthenticated_user_actor

        - `ip_address: string`

        - `user_agent: string`

        - `unauthenticated_email_address: optional string or null`

          format: email

      - `AnthropicActor object`

        - `type: optional "anthropic_actor"`

          default: anthropic_actor

        - `email_address: optional string or null`

          format: email

      - `SystemActor object`

        Automated background processing performed by Anthropic systems, acting
        without a user or customer credential.

        - `type: optional "system_actor"`

          default: system_actor

        - `service: optional string or null`

          Name of the automated process that performed the action, when known.

      - `AgentActor object`

        An agent acting under its own identity rather than a user's.

        - `type: optional "agent_actor"`

          default: agent_actor

        - `agent_id: string`

          The agent's ID, such as "cagt_01HX...".

      - `AdminAPIKeyActor object`

        - `type: optional "admin_api_key_actor"`

          default: admin_api_key_actor

        - `admin_api_key_id: string`

        - `ip_address: string`

        - `user_agent: string`

      - `ServiceAccountActor object`

        - `type: optional "service_account_actor"`

          default: service_account_actor

        - `ip_address: string`

        - `service_account_id: string`

        - `user_agent: string`

      - `ScimDirectorySyncActor object`

        - `type: optional "scim_directory_sync_actor"`

          default: scim_directory_sync_actor

        - `directory_id: string`

        - `workos_event_id: string`

        - `idp_connection_type: optional string or null`

      - `FederatedIdentityActor object`

        A federated external workload authenticated via a verified OIDC token.

        Carries the verified issuer, subject, and audience claims from the
        presented JWT.

        - `type: optional "federated_identity_actor"`

          default: federated_identity_actor

        - `issuer: string`

        - `subject: string`

        - `audience: optional array of string`

        - `ip_address: optional string or null`

        - `user_agent: optional string or null`

      - `FederatedActor object`

        An external identity asserted by a trusted provider — a cloud-provider
        gateway or a customer-registered federation issuer — acting without an
        Anthropic-provisioned account or service account.

        - `type: optional "federated_actor"`

          default: federated_actor

        - `provider: Aws or Azure or Gcp or Oidc`

          - `Aws object`

            Asserting party: the AWS account the organization is bound to.

            - `type: optional "aws"`

              default: aws

            - `account_id: string`

            - `signed_principal: string`

              The AWS-signed ARN of the IAM principal that requested the token.

          - `Azure object`

            Asserting party: the Azure subscription the organization is bound to.

            - `type: optional "azure"`

              default: azure

            - `subscription_id: string`

          - `Gcp object`

            Asserting party: the GCP project the organization is bound to.

            - `type: optional "gcp"`

              default: gcp

            - `project_number: string`

          - `Oidc object`

            Asserting party: a customer-registered OIDC federation issuer.

            - `type: optional "oidc"`

              default: oidc

            - `issuer: optional string or null`

              The federation issuer's URL. Null when the presented credential failed verification.

        - `ip_address: optional string or null`

        - `subject: optional string or null`

          The provider's verified identifier for the caller; its form depends on the provider.

        - `user_agent: optional string or null`

      - `AttestedDeviceActor object`

        An attested mobile device authenticated via Apple App Attest.

        - `type: optional "attested_device_actor"`

          default: attested_device_actor

        - `external_client_id: string`

        - `kid_hash: string`

        - `ip_address: optional string or null`

        - `user_agent: optional string or null`

    - `user_id: string`

      Tagged ID of the member whose profile picture was removed.

    - `id: optional string`

      Unique identifier for the activity e.g. 'activity_abcd1234'

    - `created_at: optional string`

      When this activity occurred.

      format: date-time

    - `organization_id: optional string or null`

      Organization ID this activity is associated with

    - `organization_uuid: optional string or null`

      Organization UUID where the activity occurred. Null when the activity is not tied to an organization (for example, login and logout events or calls to the Compliance API).

  - `OrgMemberInvitesDisabled object`

    Admin disabled member invites for the organization.

    - `type: optional "org_member_invites_disabled"`

      default: org_member_invites_disabled

    - `actor: APIActor or UserActor or UnauthenticatedUserActor or 9 more`

      - `APIActor object`

        - `type: optional "api_actor"`

          default: api_actor

        - `api_key_id: string`

        - `ip_address: string`

        - `user_agent: string`

      - `UserActor object`

        - `type: optional "user_actor"`

          default: user_actor

        - `email_address: string`

          format: email

        - `ip_address: string`

        - `user_agent: string`

        - `user_id: string`

      - `UnauthenticatedUserActor object`

        - `type: optional "unauthenticated_user_actor"`

          default: unauthenticated_user_actor

        - `ip_address: string`

        - `user_agent: string`

        - `unauthenticated_email_address: optional string or null`

          format: email

      - `AnthropicActor object`

        - `type: optional "anthropic_actor"`

          default: anthropic_actor

        - `email_address: optional string or null`

          format: email

      - `SystemActor object`

        Automated background processing performed by Anthropic systems, acting
        without a user or customer credential.

        - `type: optional "system_actor"`

          default: system_actor

        - `service: optional string or null`

          Name of the automated process that performed the action, when known.

      - `AgentActor object`

        An agent acting under its own identity rather than a user's.

        - `type: optional "agent_actor"`

          default: agent_actor

        - `agent_id: string`

          The agent's ID, such as "cagt_01HX...".

      - `AdminAPIKeyActor object`

        - `type: optional "admin_api_key_actor"`

          default: admin_api_key_actor

        - `admin_api_key_id: string`

        - `ip_address: string`

        - `user_agent: string`

      - `ServiceAccountActor object`

        - `type: optional "service_account_actor"`

          default: service_account_actor

        - `ip_address: string`

        - `service_account_id: string`

        - `user_agent: string`

      - `ScimDirectorySyncActor object`

        - `type: optional "scim_directory_sync_actor"`

          default: scim_directory_sync_actor

        - `directory_id: string`

        - `workos_event_id: string`

        - `idp_connection_type: optional string or null`

      - `FederatedIdentityActor object`

        A federated external workload authenticated via a verified OIDC token.

        Carries the verified issuer, subject, and audience claims from the
        presented JWT.

        - `type: optional "federated_identity_actor"`

          default: federated_identity_actor

        - `issuer: string`

        - `subject: string`

        - `audience: optional array of string`

        - `ip_address: optional string or null`

        - `user_agent: optional string or null`

      - `FederatedActor object`

        An external identity asserted by a trusted provider — a cloud-provider
        gateway or a customer-registered federation issuer — acting without an
        Anthropic-provisioned account or service account.

        - `type: optional "federated_actor"`

          default: federated_actor

        - `provider: Aws or Azure or Gcp or Oidc`

          - `Aws object`

            Asserting party: the AWS account the organization is bound to.

            - `type: optional "aws"`

              default: aws

            - `account_id: string`

            - `signed_principal: string`

              The AWS-signed ARN of the IAM principal that requested the token.

          - `Azure object`

            Asserting party: the Azure subscription the organization is bound to.

            - `type: optional "azure"`

              default: azure

            - `subscription_id: string`

          - `Gcp object`

            Asserting party: the GCP project the organization is bound to.

            - `type: optional "gcp"`

              default: gcp

            - `project_number: string`

          - `Oidc object`

            Asserting party: a customer-registered OIDC federation issuer.

            - `type: optional "oidc"`

              default: oidc

            - `issuer: optional string or null`

              The federation issuer's URL. Null when the presented credential failed verification.

        - `ip_address: optional string or null`

        - `subject: optional string or null`

          The provider's verified identifier for the caller; its form depends on the provider.

        - `user_agent: optional string or null`

      - `AttestedDeviceActor object`

        An attested mobile device authenticated via Apple App Attest.

        - `type: optional "attested_device_actor"`

          default: attested_device_actor

        - `external_client_id: string`

        - `kid_hash: string`

        - `ip_address: optional string or null`

        - `user_agent: optional string or null`

    - `id: optional string`

      Unique identifier for the activity e.g. 'activity_abcd1234'

    - `created_at: optional string`

      When this activity occurred.

      format: date-time

    - `organization_id: optional string or null`

      Organization ID this activity is associated with

    - `organization_uuid: optional string or null`

      Organization UUID where the activity occurred. Null when the activity is not tied to an organization (for example, login and logout events or calls to the Compliance API).

  - `OrgMemberInvitesEnabled object`

    Admin enabled member invites for the organization.

    - `type: optional "org_member_invites_enabled"`

      default: org_member_invites_enabled

    - `actor: APIActor or UserActor or UnauthenticatedUserActor or 9 more`

      - `APIActor object`

        - `type: optional "api_actor"`

          default: api_actor

        - `api_key_id: string`

        - `ip_address: string`

        - `user_agent: string`

      - `UserActor object`

        - `type: optional "user_actor"`

          default: user_actor

        - `email_address: string`

          format: email

        - `ip_address: string`

        - `user_agent: string`

        - `user_id: string`

      - `UnauthenticatedUserActor object`

        - `type: optional "unauthenticated_user_actor"`

          default: unauthenticated_user_actor

        - `ip_address: string`

        - `user_agent: string`

        - `unauthenticated_email_address: optional string or null`

          format: email

      - `AnthropicActor object`

        - `type: optional "anthropic_actor"`

          default: anthropic_actor

        - `email_address: optional string or null`

          format: email

      - `SystemActor object`

        Automated background processing performed by Anthropic systems, acting
        without a user or customer credential.

        - `type: optional "system_actor"`

          default: system_actor

        - `service: optional string or null`

          Name of the automated process that performed the action, when known.

      - `AgentActor object`

        An agent acting under its own identity rather than a user's.

        - `type: optional "agent_actor"`

          default: agent_actor

        - `agent_id: string`

          The agent's ID, such as "cagt_01HX...".

      - `AdminAPIKeyActor object`

        - `type: optional "admin_api_key_actor"`

          default: admin_api_key_actor

        - `admin_api_key_id: string`

        - `ip_address: string`

        - `user_agent: string`

      - `ServiceAccountActor object`

        - `type: optional "service_account_actor"`

          default: service_account_actor

        - `ip_address: string`

        - `service_account_id: string`

        - `user_agent: string`

      - `ScimDirectorySyncActor object`

        - `type: optional "scim_directory_sync_actor"`

          default: scim_directory_sync_actor

        - `directory_id: string`

        - `workos_event_id: string`

        - `idp_connection_type: optional string or null`

      - `FederatedIdentityActor object`

        A federated external workload authenticated via a verified OIDC token.

        Carries the verified issuer, subject, and audience claims from the
        presented JWT.

        - `type: optional "federated_identity_actor"`

          default: federated_identity_actor

        - `issuer: string`

        - `subject: string`

        - `audience: optional array of string`

        - `ip_address: optional string or null`

        - `user_agent: optional string or null`

      - `FederatedActor object`

        An external identity asserted by a trusted provider — a cloud-provider
        gateway or a customer-registered federation issuer — acting without an
        Anthropic-provisioned account or service account.

        - `type: optional "federated_actor"`

          default: federated_actor

        - `provider: Aws or Azure or Gcp or Oidc`

          - `Aws object`

            Asserting party: the AWS account the organization is bound to.

            - `type: optional "aws"`

              default: aws

            - `account_id: string`

            - `signed_principal: string`

              The AWS-signed ARN of the IAM principal that requested the token.

          - `Azure object`

            Asserting party: the Azure subscription the organization is bound to.

            - `type: optional "azure"`

              default: azure

            - `subscription_id: string`

          - `Gcp object`

            Asserting party: the GCP project the organization is bound to.

            - `type: optional "gcp"`

              default: gcp

            - `project_number: string`

          - `Oidc object`

            Asserting party: a customer-registered OIDC federation issuer.

            - `type: optional "oidc"`

              default: oidc

            - `issuer: optional string or null`

              The federation issuer's URL. Null when the presented credential failed verification.

        - `ip_address: optional string or null`

        - `subject: optional string or null`

          The provider's verified identifier for the caller; its form depends on the provider.

        - `user_agent: optional string or null`

      - `AttestedDeviceActor object`

        An attested mobile device authenticated via Apple App Attest.

        - `type: optional "attested_device_actor"`

          default: attested_device_actor

        - `external_client_id: string`

        - `kid_hash: string`

        - `ip_address: optional string or null`

        - `user_agent: optional string or null`

    - `id: optional string`

      Unique identifier for the activity e.g. 'activity_abcd1234'

    - `created_at: optional string`

      When this activity occurred.

      format: date-time

    - `organization_id: optional string or null`

      Organization ID this activity is associated with

    - `organization_uuid: optional string or null`

      Organization UUID where the activity occurred. Null when the activity is not tied to an organization (for example, login and logout events or calls to the Compliance API).

  - `OrgMembersExported object`

    Organization members list was exported as CSV.

    - `type: optional "org_members_exported"`

      default: org_members_exported

    - `actor: APIActor or UserActor or UnauthenticatedUserActor or 9 more`

      - `APIActor object`

        - `type: optional "api_actor"`

          default: api_actor

        - `api_key_id: string`

        - `ip_address: string`

        - `user_agent: string`

      - `UserActor object`

        - `type: optional "user_actor"`

          default: user_actor

        - `email_address: string`

          format: email

        - `ip_address: string`

        - `user_agent: string`

        - `user_id: string`

      - `UnauthenticatedUserActor object`

        - `type: optional "unauthenticated_user_actor"`

          default: unauthenticated_user_actor

        - `ip_address: string`

        - `user_agent: string`

        - `unauthenticated_email_address: optional string or null`

          format: email

      - `AnthropicActor object`

        - `type: optional "anthropic_actor"`

          default: anthropic_actor

        - `email_address: optional string or null`

          format: email

      - `SystemActor object`

        Automated background processing performed by Anthropic systems, acting
        without a user or customer credential.

        - `type: optional "system_actor"`

          default: system_actor

        - `service: optional string or null`

          Name of the automated process that performed the action, when known.

      - `AgentActor object`

        An agent acting under its own identity rather than a user's.

        - `type: optional "agent_actor"`

          default: agent_actor

        - `agent_id: string`

          The agent's ID, such as "cagt_01HX...".

      - `AdminAPIKeyActor object`

        - `type: optional "admin_api_key_actor"`

          default: admin_api_key_actor

        - `admin_api_key_id: string`

        - `ip_address: string`

        - `user_agent: string`

      - `ServiceAccountActor object`

        - `type: optional "service_account_actor"`

          default: service_account_actor

        - `ip_address: string`

        - `service_account_id: string`

        - `user_agent: string`

      - `ScimDirectorySyncActor object`

        - `type: optional "scim_directory_sync_actor"`

          default: scim_directory_sync_actor

        - `directory_id: string`

        - `workos_event_id: string`

        - `idp_connection_type: optional string or null`

      - `FederatedIdentityActor object`

        A federated external workload authenticated via a verified OIDC token.

        Carries the verified issuer, subject, and audience claims from the
        presented JWT.

        - `type: optional "federated_identity_actor"`

          default: federated_identity_actor

        - `issuer: string`

        - `subject: string`

        - `audience: optional array of string`

        - `ip_address: optional string or null`

        - `user_agent: optional string or null`

      - `FederatedActor object`

        An external identity asserted by a trusted provider — a cloud-provider
        gateway or a customer-registered federation issuer — acting without an
        Anthropic-provisioned account or service account.

        - `type: optional "federated_actor"`

          default: federated_actor

        - `provider: Aws or Azure or Gcp or Oidc`

          - `Aws object`

            Asserting party: the AWS account the organization is bound to.

            - `type: optional "aws"`

              default: aws

            - `account_id: string`

            - `signed_principal: string`

              The AWS-signed ARN of the IAM principal that requested the token.

          - `Azure object`

            Asserting party: the Azure subscription the organization is bound to.

            - `type: optional "azure"`

              default: azure

            - `subscription_id: string`

          - `Gcp object`

            Asserting party: the GCP project the organization is bound to.

            - `type: optional "gcp"`

              default: gcp

            - `project_number: string`

          - `Oidc object`

            Asserting party: a customer-registered OIDC federation issuer.

            - `type: optional "oidc"`

              default: oidc

            - `issuer: optional string or null`

              The federation issuer's URL. Null when the presented credential failed verification.

        - `ip_address: optional string or null`

        - `subject: optional string or null`

          The provider's verified identifier for the caller; its form depends on the provider.

        - `user_agent: optional string or null`

      - `AttestedDeviceActor object`

        An attested mobile device authenticated via Apple App Attest.

        - `type: optional "attested_device_actor"`

          default: attested_device_actor

        - `external_client_id: string`

        - `kid_hash: string`

        - `ip_address: optional string or null`

        - `user_agent: optional string or null`

    - `id: optional string`

      Unique identifier for the activity e.g. 'activity_abcd1234'

    - `created_at: optional string`

      When this activity occurred.

      format: date-time

    - `organization_id: optional string or null`

      Organization ID this activity is associated with

    - `organization_uuid: optional string or null`

      Organization UUID where the activity occurred. Null when the activity is not tied to an organization (for example, login and logout events or calls to the Compliance API).

  - `OrgModelDefaultUpdated object`

    An organization or role default model setting was changed by an administrator.

    - `type: optional "org_model_default_updated"`

      default: org_model_default_updated

    - `action: "cleared" or "set" or "unspecified"`

      Whether the default model was set or cleared

      - `"cleared"`

      - `"set"`

      - `"unspecified"`

    - `actor: APIActor or UserActor or UnauthenticatedUserActor or 9 more`

      - `APIActor object`

        - `type: optional "api_actor"`

          default: api_actor

        - `api_key_id: string`

        - `ip_address: string`

        - `user_agent: string`

      - `UserActor object`

        - `type: optional "user_actor"`

          default: user_actor

        - `email_address: string`

          format: email

        - `ip_address: string`

        - `user_agent: string`

        - `user_id: string`

      - `UnauthenticatedUserActor object`

        - `type: optional "unauthenticated_user_actor"`

          default: unauthenticated_user_actor

        - `ip_address: string`

        - `user_agent: string`

        - `unauthenticated_email_address: optional string or null`

          format: email

      - `AnthropicActor object`

        - `type: optional "anthropic_actor"`

          default: anthropic_actor

        - `email_address: optional string or null`

          format: email

      - `SystemActor object`

        Automated background processing performed by Anthropic systems, acting
        without a user or customer credential.

        - `type: optional "system_actor"`

          default: system_actor

        - `service: optional string or null`

          Name of the automated process that performed the action, when known.

      - `AgentActor object`

        An agent acting under its own identity rather than a user's.

        - `type: optional "agent_actor"`

          default: agent_actor

        - `agent_id: string`

          The agent's ID, such as "cagt_01HX...".

      - `AdminAPIKeyActor object`

        - `type: optional "admin_api_key_actor"`

          default: admin_api_key_actor

        - `admin_api_key_id: string`

        - `ip_address: string`

        - `user_agent: string`

      - `ServiceAccountActor object`

        - `type: optional "service_account_actor"`

          default: service_account_actor

        - `ip_address: string`

        - `service_account_id: string`

        - `user_agent: string`

      - `ScimDirectorySyncActor object`

        - `type: optional "scim_directory_sync_actor"`

          default: scim_directory_sync_actor

        - `directory_id: string`

        - `workos_event_id: string`

        - `idp_connection_type: optional string or null`

      - `FederatedIdentityActor object`

        A federated external workload authenticated via a verified OIDC token.

        Carries the verified issuer, subject, and audience claims from the
        presented JWT.

        - `type: optional "federated_identity_actor"`

          default: federated_identity_actor

        - `issuer: string`

        - `subject: string`

        - `audience: optional array of string`

        - `ip_address: optional string or null`

        - `user_agent: optional string or null`

      - `FederatedActor object`

        An external identity asserted by a trusted provider — a cloud-provider
        gateway or a customer-registered federation issuer — acting without an
        Anthropic-provisioned account or service account.

        - `type: optional "federated_actor"`

          default: federated_actor

        - `provider: Aws or Azure or Gcp or Oidc`

          - `Aws object`

            Asserting party: the AWS account the organization is bound to.

            - `type: optional "aws"`

              default: aws

            - `account_id: string`

            - `signed_principal: string`

              The AWS-signed ARN of the IAM principal that requested the token.

          - `Azure object`

            Asserting party: the Azure subscription the organization is bound to.

            - `type: optional "azure"`

              default: azure

            - `subscription_id: string`

          - `Gcp object`

            Asserting party: the GCP project the organization is bound to.

            - `type: optional "gcp"`

              default: gcp

            - `project_number: string`

          - `Oidc object`

            Asserting party: a customer-registered OIDC federation issuer.

            - `type: optional "oidc"`

              default: oidc

            - `issuer: optional string or null`

              The federation issuer's URL. Null when the presented credential failed verification.

        - `ip_address: optional string or null`

        - `subject: optional string or null`

          The provider's verified identifier for the caller; its form depends on the provider.

        - `user_agent: optional string or null`

      - `AttestedDeviceActor object`

        An attested mobile device authenticated via Apple App Attest.

        - `type: optional "attested_device_actor"`

          default: attested_device_actor

        - `external_client_id: string`

        - `kid_hash: string`

        - `ip_address: optional string or null`

        - `user_agent: optional string or null`

    - `override_user_selection: boolean`

      Whether the default is enforced as a fixed default, resetting members' own model selections at the start of each new conversation

    - `principal_id: string`

      Tagged ID of the organization or role the default applies to

    - `principal_type: "org" or "rbac_role" or "unspecified"`

      Whether the default applies to the whole organization or to a single role

      - `"org"`

      - `"rbac_role"`

      - `"unspecified"`

    - `id: optional string`

      Unique identifier for the activity e.g. 'activity_abcd1234'

    - `created_at: optional string`

      When this activity occurred.

      format: date-time

    - `default_model: optional string or null`

      The model set as the default, when the action is set

    - `model_access: optional array of object`

      The per-model access overrides set for this principal; absent when no overrides are configured

      - `api_name: string`

        The model the decision applies to

      - `enabled: boolean`

        Whether members with this principal may select the model

      - `max_effort_level: optional string or null`

        The highest effort level members may select for this model, when capped

    - `organization_id: optional string or null`

      Organization ID this activity is associated with

    - `organization_uuid: optional string or null`

      Organization UUID where the activity occurred. Null when the activity is not tied to an organization (for example, login and logout events or calls to the Compliance API).

  - `OrgModelLowAgenticModeUpdated object`

    An administrator turned efficient mode for unified Chat and Cowork on or off for an organization or a role.

    - `type: optional "org_model_low_agentic_mode_updated"`

      default: org_model_low_agentic_mode_updated

    - `actor: APIActor or UserActor or UnauthenticatedUserActor or 9 more`

      - `APIActor object`

        - `type: optional "api_actor"`

          default: api_actor

        - `api_key_id: string`

        - `ip_address: string`

        - `user_agent: string`

      - `UserActor object`

        - `type: optional "user_actor"`

          default: user_actor

        - `email_address: string`

          format: email

        - `ip_address: string`

        - `user_agent: string`

        - `user_id: string`

      - `UnauthenticatedUserActor object`

        - `type: optional "unauthenticated_user_actor"`

          default: unauthenticated_user_actor

        - `ip_address: string`

        - `user_agent: string`

        - `unauthenticated_email_address: optional string or null`

          format: email

      - `AnthropicActor object`

        - `type: optional "anthropic_actor"`

          default: anthropic_actor

        - `email_address: optional string or null`

          format: email

      - `SystemActor object`

        Automated background processing performed by Anthropic systems, acting
        without a user or customer credential.

        - `type: optional "system_actor"`

          default: system_actor

        - `service: optional string or null`

          Name of the automated process that performed the action, when known.

      - `AgentActor object`

        An agent acting under its own identity rather than a user's.

        - `type: optional "agent_actor"`

          default: agent_actor

        - `agent_id: string`

          The agent's ID, such as "cagt_01HX...".

      - `AdminAPIKeyActor object`

        - `type: optional "admin_api_key_actor"`

          default: admin_api_key_actor

        - `admin_api_key_id: string`

        - `ip_address: string`

        - `user_agent: string`

      - `ServiceAccountActor object`

        - `type: optional "service_account_actor"`

          default: service_account_actor

        - `ip_address: string`

        - `service_account_id: string`

        - `user_agent: string`

      - `ScimDirectorySyncActor object`

        - `type: optional "scim_directory_sync_actor"`

          default: scim_directory_sync_actor

        - `directory_id: string`

        - `workos_event_id: string`

        - `idp_connection_type: optional string or null`

      - `FederatedIdentityActor object`

        A federated external workload authenticated via a verified OIDC token.

        Carries the verified issuer, subject, and audience claims from the
        presented JWT.

        - `type: optional "federated_identity_actor"`

          default: federated_identity_actor

        - `issuer: string`

        - `subject: string`

        - `audience: optional array of string`

        - `ip_address: optional string or null`

        - `user_agent: optional string or null`

      - `FederatedActor object`

        An external identity asserted by a trusted provider — a cloud-provider
        gateway or a customer-registered federation issuer — acting without an
        Anthropic-provisioned account or service account.

        - `type: optional "federated_actor"`

          default: federated_actor

        - `provider: Aws or Azure or Gcp or Oidc`

          - `Aws object`

            Asserting party: the AWS account the organization is bound to.

            - `type: optional "aws"`

              default: aws

            - `account_id: string`

            - `signed_principal: string`

              The AWS-signed ARN of the IAM principal that requested the token.

          - `Azure object`

            Asserting party: the Azure subscription the organization is bound to.

            - `type: optional "azure"`

              default: azure

            - `subscription_id: string`

          - `Gcp object`

            Asserting party: the GCP project the organization is bound to.

            - `type: optional "gcp"`

              default: gcp

            - `project_number: string`

          - `Oidc object`

            Asserting party: a customer-registered OIDC federation issuer.

            - `type: optional "oidc"`

              default: oidc

            - `issuer: optional string or null`

              The federation issuer's URL. Null when the presented credential failed verification.

        - `ip_address: optional string or null`

        - `subject: optional string or null`

          The provider's verified identifier for the caller; its form depends on the provider.

        - `user_agent: optional string or null`

      - `AttestedDeviceActor object`

        An attested mobile device authenticated via Apple App Attest.

        - `type: optional "attested_device_actor"`

          default: attested_device_actor

        - `external_client_id: string`

        - `kid_hash: string`

        - `ip_address: optional string or null`

        - `user_agent: optional string or null`

    - `enabled: boolean`

      Whether efficient mode for unified Chat and Cowork is now turned on for the organization or role

    - `principal_id: string`

      Tagged ID of the organization or role the change applies to

    - `principal_type: "org" or "rbac_role" or "unspecified"`

      Whether the change applies to the whole organization or to a single role

      - `"org"`

      - `"rbac_role"`

      - `"unspecified"`

    - `id: optional string`

      Unique identifier for the activity e.g. 'activity_abcd1234'

    - `created_at: optional string`

      When this activity occurred.

      format: date-time

    - `organization_id: optional string or null`

      Organization ID this activity is associated with

    - `organization_uuid: optional string or null`

      Organization UUID where the activity occurred. Null when the activity is not tied to an organization (for example, login and logout events or calls to the Compliance API).

  - `OrgModelRouterUpdated object`

    An administrator turned the model router for unified Chat and Cowork on or off for an organization or a role.

    - `type: optional "org_model_router_updated"`

      default: org_model_router_updated

    - `actor: APIActor or UserActor or UnauthenticatedUserActor or 9 more`

      - `APIActor object`

        - `type: optional "api_actor"`

          default: api_actor

        - `api_key_id: string`

        - `ip_address: string`

        - `user_agent: string`

      - `UserActor object`

        - `type: optional "user_actor"`

          default: user_actor

        - `email_address: string`

          format: email

        - `ip_address: string`

        - `user_agent: string`

        - `user_id: string`

      - `UnauthenticatedUserActor object`

        - `type: optional "unauthenticated_user_actor"`

          default: unauthenticated_user_actor

        - `ip_address: string`

        - `user_agent: string`

        - `unauthenticated_email_address: optional string or null`

          format: email

      - `AnthropicActor object`

        - `type: optional "anthropic_actor"`

          default: anthropic_actor

        - `email_address: optional string or null`

          format: email

      - `SystemActor object`

        Automated background processing performed by Anthropic systems, acting
        without a user or customer credential.

        - `type: optional "system_actor"`

          default: system_actor

        - `service: optional string or null`

          Name of the automated process that performed the action, when known.

      - `AgentActor object`

        An agent acting under its own identity rather than a user's.

        - `type: optional "agent_actor"`

          default: agent_actor

        - `agent_id: string`

          The agent's ID, such as "cagt_01HX...".

      - `AdminAPIKeyActor object`

        - `type: optional "admin_api_key_actor"`

          default: admin_api_key_actor

        - `admin_api_key_id: string`

        - `ip_address: string`

        - `user_agent: string`

      - `ServiceAccountActor object`

        - `type: optional "service_account_actor"`

          default: service_account_actor

        - `ip_address: string`

        - `service_account_id: string`

        - `user_agent: string`

      - `ScimDirectorySyncActor object`

        - `type: optional "scim_directory_sync_actor"`

          default: scim_directory_sync_actor

        - `directory_id: string`

        - `workos_event_id: string`

        - `idp_connection_type: optional string or null`

      - `FederatedIdentityActor object`

        A federated external workload authenticated via a verified OIDC token.

        Carries the verified issuer, subject, and audience claims from the
        presented JWT.

        - `type: optional "federated_identity_actor"`

          default: federated_identity_actor

        - `issuer: string`

        - `subject: string`

        - `audience: optional array of string`

        - `ip_address: optional string or null`

        - `user_agent: optional string or null`

      - `FederatedActor object`

        An external identity asserted by a trusted provider — a cloud-provider
        gateway or a customer-registered federation issuer — acting without an
        Anthropic-provisioned account or service account.

        - `type: optional "federated_actor"`

          default: federated_actor

        - `provider: Aws or Azure or Gcp or Oidc`

          - `Aws object`

            Asserting party: the AWS account the organization is bound to.

            - `type: optional "aws"`

              default: aws

            - `account_id: string`

            - `signed_principal: string`

              The AWS-signed ARN of the IAM principal that requested the token.

          - `Azure object`

            Asserting party: the Azure subscription the organization is bound to.

            - `type: optional "azure"`

              default: azure

            - `subscription_id: string`

          - `Gcp object`

            Asserting party: the GCP project the organization is bound to.

            - `type: optional "gcp"`

              default: gcp

            - `project_number: string`

          - `Oidc object`

            Asserting party: a customer-registered OIDC federation issuer.

            - `type: optional "oidc"`

              default: oidc

            - `issuer: optional string or null`

              The federation issuer's URL. Null when the presented credential failed verification.

        - `ip_address: optional string or null`

        - `subject: optional string or null`

          The provider's verified identifier for the caller; its form depends on the provider.

        - `user_agent: optional string or null`

      - `AttestedDeviceActor object`

        An attested mobile device authenticated via Apple App Attest.

        - `type: optional "attested_device_actor"`

          default: attested_device_actor

        - `external_client_id: string`

        - `kid_hash: string`

        - `ip_address: optional string or null`

        - `user_agent: optional string or null`

    - `enabled: boolean`

      Whether the model router for unified Chat and Cowork is now turned on for the organization or role

    - `principal_id: string`

      Tagged ID of the organization or role the change applies to

    - `principal_type: "org" or "rbac_role" or "unspecified"`

      Whether the change applies to the whole organization or to a single role

      - `"org"`

      - `"rbac_role"`

      - `"unspecified"`

    - `id: optional string`

      Unique identifier for the activity e.g. 'activity_abcd1234'

    - `created_at: optional string`

      When this activity occurred.

      format: date-time

    - `enabled_for_admins: optional boolean or null`

      Whether the model router is now selected for the built-in Admin role. When it is selected, `enabled` is false. Null if this update did not change that selection.

    - `enabled_for_owners: optional boolean or null`

      Whether the model router is now selected for the built-in Owner and Primary Owner roles. When it is selected, `enabled` is false. Null if this update did not change that selection.

    - `organization_id: optional string or null`

      Organization ID this activity is associated with

    - `organization_uuid: optional string or null`

      Organization UUID where the activity occurred. Null when the activity is not tied to an organization (for example, login and logout events or calls to the Compliance API).

  - `OrgOfficeAgentsOtlpSettingsUpdated object`

    The organization's Office agents OpenTelemetry monitoring export settings were updated.

    - `type: optional "org_office_agents_otlp_settings_updated"`

      default: org_office_agents_otlp_settings_updated

    - `actor: APIActor or UserActor or UnauthenticatedUserActor or 9 more`

      - `APIActor object`

        - `type: optional "api_actor"`

          default: api_actor

        - `api_key_id: string`

        - `ip_address: string`

        - `user_agent: string`

      - `UserActor object`

        - `type: optional "user_actor"`

          default: user_actor

        - `email_address: string`

          format: email

        - `ip_address: string`

        - `user_agent: string`

        - `user_id: string`

      - `UnauthenticatedUserActor object`

        - `type: optional "unauthenticated_user_actor"`

          default: unauthenticated_user_actor

        - `ip_address: string`

        - `user_agent: string`

        - `unauthenticated_email_address: optional string or null`

          format: email

      - `AnthropicActor object`

        - `type: optional "anthropic_actor"`

          default: anthropic_actor

        - `email_address: optional string or null`

          format: email

      - `SystemActor object`

        Automated background processing performed by Anthropic systems, acting
        without a user or customer credential.

        - `type: optional "system_actor"`

          default: system_actor

        - `service: optional string or null`

          Name of the automated process that performed the action, when known.

      - `AgentActor object`

        An agent acting under its own identity rather than a user's.

        - `type: optional "agent_actor"`

          default: agent_actor

        - `agent_id: string`

          The agent's ID, such as "cagt_01HX...".

      - `AdminAPIKeyActor object`

        - `type: optional "admin_api_key_actor"`

          default: admin_api_key_actor

        - `admin_api_key_id: string`

        - `ip_address: string`

        - `user_agent: string`

      - `ServiceAccountActor object`

        - `type: optional "service_account_actor"`

          default: service_account_actor

        - `ip_address: string`

        - `service_account_id: string`

        - `user_agent: string`

      - `ScimDirectorySyncActor object`

        - `type: optional "scim_directory_sync_actor"`

          default: scim_directory_sync_actor

        - `directory_id: string`

        - `workos_event_id: string`

        - `idp_connection_type: optional string or null`

      - `FederatedIdentityActor object`

        A federated external workload authenticated via a verified OIDC token.

        Carries the verified issuer, subject, and audience claims from the
        presented JWT.

        - `type: optional "federated_identity_actor"`

          default: federated_identity_actor

        - `issuer: string`

        - `subject: string`

        - `audience: optional array of string`

        - `ip_address: optional string or null`

        - `user_agent: optional string or null`

      - `FederatedActor object`

        An external identity asserted by a trusted provider — a cloud-provider
        gateway or a customer-registered federation issuer — acting without an
        Anthropic-provisioned account or service account.

        - `type: optional "federated_actor"`

          default: federated_actor

        - `provider: Aws or Azure or Gcp or Oidc`

          - `Aws object`

            Asserting party: the AWS account the organization is bound to.

            - `type: optional "aws"`

              default: aws

            - `account_id: string`

            - `signed_principal: string`

              The AWS-signed ARN of the IAM principal that requested the token.

          - `Azure object`

            Asserting party: the Azure subscription the organization is bound to.

            - `type: optional "azure"`

              default: azure

            - `subscription_id: string`

          - `Gcp object`

            Asserting party: the GCP project the organization is bound to.

            - `type: optional "gcp"`

              default: gcp

            - `project_number: string`

          - `Oidc object`

            Asserting party: a customer-registered OIDC federation issuer.

            - `type: optional "oidc"`

              default: oidc

            - `issuer: optional string or null`

              The federation issuer's URL. Null when the presented credential failed verification.

        - `ip_address: optional string or null`

        - `subject: optional string or null`

          The provider's verified identifier for the caller; its form depends on the provider.

        - `user_agent: optional string or null`

      - `AttestedDeviceActor object`

        An attested mobile device authenticated via Apple App Attest.

        - `type: optional "attested_device_actor"`

          default: attested_device_actor

        - `external_client_id: string`

        - `kid_hash: string`

        - `ip_address: optional string or null`

        - `user_agent: optional string or null`

    - `id: optional string`

      Unique identifier for the activity e.g. 'activity_abcd1234'

    - `created_at: optional string`

      When this activity occurred.

      format: date-time

    - `new_otlp_protocol: optional string or null`

      The OpenTelemetry export protocol after the change. Null if the protocol is unset or was not itself modified by this update.

    - `organization_id: optional string or null`

      Organization ID this activity is associated with

    - `organization_uuid: optional string or null`

      Organization UUID where the activity occurred. Null when the activity is not tied to an organization (for example, login and logout events or calls to the Compliance API).

    - `otlp_endpoint_change: optional "changed" or "cleared" or "set" or "unspecified" or null`

      Whether the OpenTelemetry export endpoint was set, changed, or cleared. 'set' is recorded when an endpoint is saved where there was none, 'changed' when a saved endpoint is replaced by a different value, and 'cleared' when a saved endpoint is removed. Null if this update did not modify the endpoint. The endpoint itself is never included.

      - `"changed"`

      - `"cleared"`

      - `"set"`

      - `"unspecified"`

    - `otlp_headers_change: optional "cleared" or "set" or "unspecified" or null`

      Whether the OpenTelemetry export headers were set or cleared. 'set' is recorded for any non-empty submission, including resubmission of an unchanged value. Header values are never included. Null if this update did not set or clear the headers.

      - `"cleared"`

      - `"set"`

      - `"unspecified"`

    - `previous_otlp_protocol: optional string or null`

      The OpenTelemetry export protocol before the change. Null if the protocol was previously unset or was not itself modified by this update.

  - `OrgParentJoinProposalCreated object`

    Organization parent join proposal was created.

    - `type: optional "org_parent_join_proposal_created"`

      default: org_parent_join_proposal_created

    - `actor: APIActor or UserActor or UnauthenticatedUserActor or 9 more`

      - `APIActor object`

        - `type: optional "api_actor"`

          default: api_actor

        - `api_key_id: string`

        - `ip_address: string`

        - `user_agent: string`

      - `UserActor object`

        - `type: optional "user_actor"`

          default: user_actor

        - `email_address: string`

          format: email

        - `ip_address: string`

        - `user_agent: string`

        - `user_id: string`

      - `UnauthenticatedUserActor object`

        - `type: optional "unauthenticated_user_actor"`

          default: unauthenticated_user_actor

        - `ip_address: string`

        - `user_agent: string`

        - `unauthenticated_email_address: optional string or null`

          format: email

      - `AnthropicActor object`

        - `type: optional "anthropic_actor"`

          default: anthropic_actor

        - `email_address: optional string or null`

          format: email

      - `SystemActor object`

        Automated background processing performed by Anthropic systems, acting
        without a user or customer credential.

        - `type: optional "system_actor"`

          default: system_actor

        - `service: optional string or null`

          Name of the automated process that performed the action, when known.

      - `AgentActor object`

        An agent acting under its own identity rather than a user's.

        - `type: optional "agent_actor"`

          default: agent_actor

        - `agent_id: string`

          The agent's ID, such as "cagt_01HX...".

      - `AdminAPIKeyActor object`

        - `type: optional "admin_api_key_actor"`

          default: admin_api_key_actor

        - `admin_api_key_id: string`

        - `ip_address: string`

        - `user_agent: string`

      - `ServiceAccountActor object`

        - `type: optional "service_account_actor"`

          default: service_account_actor

        - `ip_address: string`

        - `service_account_id: string`

        - `user_agent: string`

      - `ScimDirectorySyncActor object`

        - `type: optional "scim_directory_sync_actor"`

          default: scim_directory_sync_actor

        - `directory_id: string`

        - `workos_event_id: string`

        - `idp_connection_type: optional string or null`

      - `FederatedIdentityActor object`

        A federated external workload authenticated via a verified OIDC token.

        Carries the verified issuer, subject, and audience claims from the
        presented JWT.

        - `type: optional "federated_identity_actor"`

          default: federated_identity_actor

        - `issuer: string`

        - `subject: string`

        - `audience: optional array of string`

        - `ip_address: optional string or null`

        - `user_agent: optional string or null`

      - `FederatedActor object`

        An external identity asserted by a trusted provider — a cloud-provider
        gateway or a customer-registered federation issuer — acting without an
        Anthropic-provisioned account or service account.

        - `type: optional "federated_actor"`

          default: federated_actor

        - `provider: Aws or Azure or Gcp or Oidc`

          - `Aws object`

            Asserting party: the AWS account the organization is bound to.

            - `type: optional "aws"`

              default: aws

            - `account_id: string`

            - `signed_principal: string`

              The AWS-signed ARN of the IAM principal that requested the token.

          - `Azure object`

            Asserting party: the Azure subscription the organization is bound to.

            - `type: optional "azure"`

              default: azure

            - `subscription_id: string`

          - `Gcp object`

            Asserting party: the GCP project the organization is bound to.

            - `type: optional "gcp"`

              default: gcp

            - `project_number: string`

          - `Oidc object`

            Asserting party: a customer-registered OIDC federation issuer.

            - `type: optional "oidc"`

              default: oidc

            - `issuer: optional string or null`

              The federation issuer's URL. Null when the presented credential failed verification.

        - `ip_address: optional string or null`

        - `subject: optional string or null`

          The provider's verified identifier for the caller; its form depends on the provider.

        - `user_agent: optional string or null`

      - `AttestedDeviceActor object`

        An attested mobile device authenticated via Apple App Attest.

        - `type: optional "attested_device_actor"`

          default: attested_device_actor

        - `external_client_id: string`

        - `kid_hash: string`

        - `ip_address: optional string or null`

        - `user_agent: optional string or null`

    - `id: optional string`

      Unique identifier for the activity e.g. 'activity_abcd1234'

    - `created_at: optional string`

      When this activity occurred.

      format: date-time

    - `incoming_organization_uuid: optional string or null`

      The UUID of the organization proposed to join the parent organization. Not set on events recorded before this field existed.

    - `organization_id: optional string or null`

      Organization ID this activity is associated with

    - `organization_uuid: optional string or null`

      Organization UUID where the activity occurred. Null when the activity is not tied to an organization (for example, login and logout events or calls to the Compliance API).

    - `incoming_organization_id: optional string or null`

      **Deprecated**

      The organization proposed to join the parent organization, e.g. "org_01HX...". Not set on events recorded before this field existed. Deprecated: use incoming_organization_uuid instead.

  - `OrgParentSearchPerformed object`

    Organization parent search was performed.

    - `type: optional "org_parent_search_performed"`

      default: org_parent_search_performed

    - `actor: APIActor or UserActor or UnauthenticatedUserActor or 9 more`

      - `APIActor object`

        - `type: optional "api_actor"`

          default: api_actor

        - `api_key_id: string`

        - `ip_address: string`

        - `user_agent: string`

      - `UserActor object`

        - `type: optional "user_actor"`

          default: user_actor

        - `email_address: string`

          format: email

        - `ip_address: string`

        - `user_agent: string`

        - `user_id: string`

      - `UnauthenticatedUserActor object`

        - `type: optional "unauthenticated_user_actor"`

          default: unauthenticated_user_actor

        - `ip_address: string`

        - `user_agent: string`

        - `unauthenticated_email_address: optional string or null`

          format: email

      - `AnthropicActor object`

        - `type: optional "anthropic_actor"`

          default: anthropic_actor

        - `email_address: optional string or null`

          format: email

      - `SystemActor object`

        Automated background processing performed by Anthropic systems, acting
        without a user or customer credential.

        - `type: optional "system_actor"`

          default: system_actor

        - `service: optional string or null`

          Name of the automated process that performed the action, when known.

      - `AgentActor object`

        An agent acting under its own identity rather than a user's.

        - `type: optional "agent_actor"`

          default: agent_actor

        - `agent_id: string`

          The agent's ID, such as "cagt_01HX...".

      - `AdminAPIKeyActor object`

        - `type: optional "admin_api_key_actor"`

          default: admin_api_key_actor

        - `admin_api_key_id: string`

        - `ip_address: string`

        - `user_agent: string`

      - `ServiceAccountActor object`

        - `type: optional "service_account_actor"`

          default: service_account_actor

        - `ip_address: string`

        - `service_account_id: string`

        - `user_agent: string`

      - `ScimDirectorySyncActor object`

        - `type: optional "scim_directory_sync_actor"`

          default: scim_directory_sync_actor

        - `directory_id: string`

        - `workos_event_id: string`

        - `idp_connection_type: optional string or null`

      - `FederatedIdentityActor object`

        A federated external workload authenticated via a verified OIDC token.

        Carries the verified issuer, subject, and audience claims from the
        presented JWT.

        - `type: optional "federated_identity_actor"`

          default: federated_identity_actor

        - `issuer: string`

        - `subject: string`

        - `audience: optional array of string`

        - `ip_address: optional string or null`

        - `user_agent: optional string or null`

      - `FederatedActor object`

        An external identity asserted by a trusted provider — a cloud-provider
        gateway or a customer-registered federation issuer — acting without an
        Anthropic-provisioned account or service account.

        - `type: optional "federated_actor"`

          default: federated_actor

        - `provider: Aws or Azure or Gcp or Oidc`

          - `Aws object`

            Asserting party: the AWS account the organization is bound to.

            - `type: optional "aws"`

              default: aws

            - `account_id: string`

            - `signed_principal: string`

              The AWS-signed ARN of the IAM principal that requested the token.

          - `Azure object`

            Asserting party: the Azure subscription the organization is bound to.

            - `type: optional "azure"`

              default: azure

            - `subscription_id: string`

          - `Gcp object`

            Asserting party: the GCP project the organization is bound to.

            - `type: optional "gcp"`

              default: gcp

            - `project_number: string`

          - `Oidc object`

            Asserting party: a customer-registered OIDC federation issuer.

            - `type: optional "oidc"`

              default: oidc

            - `issuer: optional string or null`

              The federation issuer's URL. Null when the presented credential failed verification.

        - `ip_address: optional string or null`

        - `subject: optional string or null`

          The provider's verified identifier for the caller; its form depends on the provider.

        - `user_agent: optional string or null`

      - `AttestedDeviceActor object`

        An attested mobile device authenticated via Apple App Attest.

        - `type: optional "attested_device_actor"`

          default: attested_device_actor

        - `external_client_id: string`

        - `kid_hash: string`

        - `ip_address: optional string or null`

        - `user_agent: optional string or null`

    - `id: optional string`

      Unique identifier for the activity e.g. 'activity_abcd1234'

    - `created_at: optional string`

      When this activity occurred.

      format: date-time

    - `organization_id: optional string or null`

      Organization ID this activity is associated with

    - `organization_uuid: optional string or null`

      Organization UUID where the activity occurred. Null when the activity is not tied to an organization (for example, login and logout events or calls to the Compliance API).

  - `OrgProductDataDeletionRequested object`

    Deletion of a product's data for all members of the organization was requested.

    - `type: optional "org_product_data_deletion_requested"`

      default: org_product_data_deletion_requested

    - `actor: APIActor or UserActor or UnauthenticatedUserActor or 9 more`

      - `APIActor object`

        - `type: optional "api_actor"`

          default: api_actor

        - `api_key_id: string`

        - `ip_address: string`

        - `user_agent: string`

      - `UserActor object`

        - `type: optional "user_actor"`

          default: user_actor

        - `email_address: string`

          format: email

        - `ip_address: string`

        - `user_agent: string`

        - `user_id: string`

      - `UnauthenticatedUserActor object`

        - `type: optional "unauthenticated_user_actor"`

          default: unauthenticated_user_actor

        - `ip_address: string`

        - `user_agent: string`

        - `unauthenticated_email_address: optional string or null`

          format: email

      - `AnthropicActor object`

        - `type: optional "anthropic_actor"`

          default: anthropic_actor

        - `email_address: optional string or null`

          format: email

      - `SystemActor object`

        Automated background processing performed by Anthropic systems, acting
        without a user or customer credential.

        - `type: optional "system_actor"`

          default: system_actor

        - `service: optional string or null`

          Name of the automated process that performed the action, when known.

      - `AgentActor object`

        An agent acting under its own identity rather than a user's.

        - `type: optional "agent_actor"`

          default: agent_actor

        - `agent_id: string`

          The agent's ID, such as "cagt_01HX...".

      - `AdminAPIKeyActor object`

        - `type: optional "admin_api_key_actor"`

          default: admin_api_key_actor

        - `admin_api_key_id: string`

        - `ip_address: string`

        - `user_agent: string`

      - `ServiceAccountActor object`

        - `type: optional "service_account_actor"`

          default: service_account_actor

        - `ip_address: string`

        - `service_account_id: string`

        - `user_agent: string`

      - `ScimDirectorySyncActor object`

        - `type: optional "scim_directory_sync_actor"`

          default: scim_directory_sync_actor

        - `directory_id: string`

        - `workos_event_id: string`

        - `idp_connection_type: optional string or null`

      - `FederatedIdentityActor object`

        A federated external workload authenticated via a verified OIDC token.

        Carries the verified issuer, subject, and audience claims from the
        presented JWT.

        - `type: optional "federated_identity_actor"`

          default: federated_identity_actor

        - `issuer: string`

        - `subject: string`

        - `audience: optional array of string`

        - `ip_address: optional string or null`

        - `user_agent: optional string or null`

      - `FederatedActor object`

        An external identity asserted by a trusted provider — a cloud-provider
        gateway or a customer-registered federation issuer — acting without an
        Anthropic-provisioned account or service account.

        - `type: optional "federated_actor"`

          default: federated_actor

        - `provider: Aws or Azure or Gcp or Oidc`

          - `Aws object`

            Asserting party: the AWS account the organization is bound to.

            - `type: optional "aws"`

              default: aws

            - `account_id: string`

            - `signed_principal: string`

              The AWS-signed ARN of the IAM principal that requested the token.

          - `Azure object`

            Asserting party: the Azure subscription the organization is bound to.

            - `type: optional "azure"`

              default: azure

            - `subscription_id: string`

          - `Gcp object`

            Asserting party: the GCP project the organization is bound to.

            - `type: optional "gcp"`

              default: gcp

            - `project_number: string`

          - `Oidc object`

            Asserting party: a customer-registered OIDC federation issuer.

            - `type: optional "oidc"`

              default: oidc

            - `issuer: optional string or null`

              The federation issuer's URL. Null when the presented credential failed verification.

        - `ip_address: optional string or null`

        - `subject: optional string or null`

          The provider's verified identifier for the caller; its form depends on the provider.

        - `user_agent: optional string or null`

      - `AttestedDeviceActor object`

        An attested mobile device authenticated via Apple App Attest.

        - `type: optional "attested_device_actor"`

          default: attested_device_actor

        - `external_client_id: string`

        - `kid_hash: string`

        - `ip_address: optional string or null`

        - `user_agent: optional string or null`

    - `product: "claude_duet" or "unspecified"`

      The product whose data is to be deleted.

      - `"claude_duet"`

      - `"unspecified"`

    - `id: optional string`

      Unique identifier for the activity e.g. 'activity_abcd1234'

    - `created_at: optional string`

      When this activity occurred.

      format: date-time

    - `organization_id: optional string or null`

      Organization ID this activity is associated with

    - `organization_uuid: optional string or null`

      Organization UUID where the activity occurred. Null when the activity is not tied to an organization (for example, login and logout events or calls to the Compliance API).

  - `OrgPurviewSensitivityLabelUpdated object`

    A Microsoft Purview sensitivity label was added to or removed from the organization's list of blocked labels.

    - `type: optional "org_purview_sensitivity_label_updated"`

      default: org_purview_sensitivity_label_updated

    - `action: "blocked" or "unblocked" or "unspecified"`

      "blocked" when the label was added to the organization's list of blocked labels, or "unblocked" when it was removed from it, either on its own or as part of unlinking the tenant.

      - `"blocked"`

      - `"unblocked"`

      - `"unspecified"`

    - `actor: APIActor or UserActor or UnauthenticatedUserActor or 9 more`

      - `APIActor object`

        - `type: optional "api_actor"`

          default: api_actor

        - `api_key_id: string`

        - `ip_address: string`

        - `user_agent: string`

      - `UserActor object`

        - `type: optional "user_actor"`

          default: user_actor

        - `email_address: string`

          format: email

        - `ip_address: string`

        - `user_agent: string`

        - `user_id: string`

      - `UnauthenticatedUserActor object`

        - `type: optional "unauthenticated_user_actor"`

          default: unauthenticated_user_actor

        - `ip_address: string`

        - `user_agent: string`

        - `unauthenticated_email_address: optional string or null`

          format: email

      - `AnthropicActor object`

        - `type: optional "anthropic_actor"`

          default: anthropic_actor

        - `email_address: optional string or null`

          format: email

      - `SystemActor object`

        Automated background processing performed by Anthropic systems, acting
        without a user or customer credential.

        - `type: optional "system_actor"`

          default: system_actor

        - `service: optional string or null`

          Name of the automated process that performed the action, when known.

      - `AgentActor object`

        An agent acting under its own identity rather than a user's.

        - `type: optional "agent_actor"`

          default: agent_actor

        - `agent_id: string`

          The agent's ID, such as "cagt_01HX...".

      - `AdminAPIKeyActor object`

        - `type: optional "admin_api_key_actor"`

          default: admin_api_key_actor

        - `admin_api_key_id: string`

        - `ip_address: string`

        - `user_agent: string`

      - `ServiceAccountActor object`

        - `type: optional "service_account_actor"`

          default: service_account_actor

        - `ip_address: string`

        - `service_account_id: string`

        - `user_agent: string`

      - `ScimDirectorySyncActor object`

        - `type: optional "scim_directory_sync_actor"`

          default: scim_directory_sync_actor

        - `directory_id: string`

        - `workos_event_id: string`

        - `idp_connection_type: optional string or null`

      - `FederatedIdentityActor object`

        A federated external workload authenticated via a verified OIDC token.

        Carries the verified issuer, subject, and audience claims from the
        presented JWT.

        - `type: optional "federated_identity_actor"`

          default: federated_identity_actor

        - `issuer: string`

        - `subject: string`

        - `audience: optional array of string`

        - `ip_address: optional string or null`

        - `user_agent: optional string or null`

      - `FederatedActor object`

        An external identity asserted by a trusted provider — a cloud-provider
        gateway or a customer-registered federation issuer — acting without an
        Anthropic-provisioned account or service account.

        - `type: optional "federated_actor"`

          default: federated_actor

        - `provider: Aws or Azure or Gcp or Oidc`

          - `Aws object`

            Asserting party: the AWS account the organization is bound to.

            - `type: optional "aws"`

              default: aws

            - `account_id: string`

            - `signed_principal: string`

              The AWS-signed ARN of the IAM principal that requested the token.

          - `Azure object`

            Asserting party: the Azure subscription the organization is bound to.

            - `type: optional "azure"`

              default: azure

            - `subscription_id: string`

          - `Gcp object`

            Asserting party: the GCP project the organization is bound to.

            - `type: optional "gcp"`

              default: gcp

            - `project_number: string`

          - `Oidc object`

            Asserting party: a customer-registered OIDC federation issuer.

            - `type: optional "oidc"`

              default: oidc

            - `issuer: optional string or null`

              The federation issuer's URL. Null when the presented credential failed verification.

        - `ip_address: optional string or null`

        - `subject: optional string or null`

          The provider's verified identifier for the caller; its form depends on the provider.

        - `user_agent: optional string or null`

      - `AttestedDeviceActor object`

        An attested mobile device authenticated via Apple App Attest.

        - `type: optional "attested_device_actor"`

          default: attested_device_actor

        - `external_client_id: string`

        - `kid_hash: string`

        - `ip_address: optional string or null`

        - `user_agent: optional string or null`

    - `entra_tenant_id: string`

      Directory (tenant) ID of the Microsoft Entra tenant that the label belongs to.

    - `label_id: string`

      ID of the sensitivity label in Microsoft Purview.

    - `id: optional string`

      Unique identifier for the activity e.g. 'activity_abcd1234'

    - `created_at: optional string`

      When this activity occurred.

      format: date-time

    - `organization_id: optional string or null`

      Organization ID this activity is associated with

    - `organization_uuid: optional string or null`

      Organization UUID where the activity occurred. Null when the activity is not tied to an organization (for example, login and logout events or calls to the Compliance API).

  - `OrgSSOAddInitiated object`

    Organization SSO setup was initiated.

    - `type: optional "org_sso_add_initiated"`

      default: org_sso_add_initiated

    - `actor: APIActor or UserActor or UnauthenticatedUserActor or 9 more`

      - `APIActor object`

        - `type: optional "api_actor"`

          default: api_actor

        - `api_key_id: string`

        - `ip_address: string`

        - `user_agent: string`

      - `UserActor object`

        - `type: optional "user_actor"`

          default: user_actor

        - `email_address: string`

          format: email

        - `ip_address: string`

        - `user_agent: string`

        - `user_id: string`

      - `UnauthenticatedUserActor object`

        - `type: optional "unauthenticated_user_actor"`

          default: unauthenticated_user_actor

        - `ip_address: string`

        - `user_agent: string`

        - `unauthenticated_email_address: optional string or null`

          format: email

      - `AnthropicActor object`

        - `type: optional "anthropic_actor"`

          default: anthropic_actor

        - `email_address: optional string or null`

          format: email

      - `SystemActor object`

        Automated background processing performed by Anthropic systems, acting
        without a user or customer credential.

        - `type: optional "system_actor"`

          default: system_actor

        - `service: optional string or null`

          Name of the automated process that performed the action, when known.

      - `AgentActor object`

        An agent acting under its own identity rather than a user's.

        - `type: optional "agent_actor"`

          default: agent_actor

        - `agent_id: string`

          The agent's ID, such as "cagt_01HX...".

      - `AdminAPIKeyActor object`

        - `type: optional "admin_api_key_actor"`

          default: admin_api_key_actor

        - `admin_api_key_id: string`

        - `ip_address: string`

        - `user_agent: string`

      - `ServiceAccountActor object`

        - `type: optional "service_account_actor"`

          default: service_account_actor

        - `ip_address: string`

        - `service_account_id: string`

        - `user_agent: string`

      - `ScimDirectorySyncActor object`

        - `type: optional "scim_directory_sync_actor"`

          default: scim_directory_sync_actor

        - `directory_id: string`

        - `workos_event_id: string`

        - `idp_connection_type: optional string or null`

      - `FederatedIdentityActor object`

        A federated external workload authenticated via a verified OIDC token.

        Carries the verified issuer, subject, and audience claims from the
        presented JWT.

        - `type: optional "federated_identity_actor"`

          default: federated_identity_actor

        - `issuer: string`

        - `subject: string`

        - `audience: optional array of string`

        - `ip_address: optional string or null`

        - `user_agent: optional string or null`

      - `FederatedActor object`

        An external identity asserted by a trusted provider — a cloud-provider
        gateway or a customer-registered federation issuer — acting without an
        Anthropic-provisioned account or service account.

        - `type: optional "federated_actor"`

          default: federated_actor

        - `provider: Aws or Azure or Gcp or Oidc`

          - `Aws object`

            Asserting party: the AWS account the organization is bound to.

            - `type: optional "aws"`

              default: aws

            - `account_id: string`

            - `signed_principal: string`

              The AWS-signed ARN of the IAM principal that requested the token.

          - `Azure object`

            Asserting party: the Azure subscription the organization is bound to.

            - `type: optional "azure"`

              default: azure

            - `subscription_id: string`

          - `Gcp object`

            Asserting party: the GCP project the organization is bound to.

            - `type: optional "gcp"`

              default: gcp

            - `project_number: string`

          - `Oidc object`

            Asserting party: a customer-registered OIDC federation issuer.

            - `type: optional "oidc"`

              default: oidc

            - `issuer: optional string or null`

              The federation issuer's URL. Null when the presented credential failed verification.

        - `ip_address: optional string or null`

        - `subject: optional string or null`

          The provider's verified identifier for the caller; its form depends on the provider.

        - `user_agent: optional string or null`

      - `AttestedDeviceActor object`

        An attested mobile device authenticated via Apple App Attest.

        - `type: optional "attested_device_actor"`

          default: attested_device_actor

        - `external_client_id: string`

        - `kid_hash: string`

        - `ip_address: optional string or null`

        - `user_agent: optional string or null`

    - `id: optional string`

      Unique identifier for the activity e.g. 'activity_abcd1234'

    - `created_at: optional string`

      When this activity occurred.

      format: date-time

    - `organization_id: optional string or null`

      Organization ID this activity is associated with

    - `organization_uuid: optional string or null`

      Organization UUID where the activity occurred. Null when the activity is not tied to an organization (for example, login and logout events or calls to the Compliance API).

  - `OrgSSOConnectionActivated object`

    Organization SSO connection was activated.

    - `type: optional "org_sso_connection_activated"`

      default: org_sso_connection_activated

    - `actor: APIActor or UserActor or UnauthenticatedUserActor or 9 more`

      - `APIActor object`

        - `type: optional "api_actor"`

          default: api_actor

        - `api_key_id: string`

        - `ip_address: string`

        - `user_agent: string`

      - `UserActor object`

        - `type: optional "user_actor"`

          default: user_actor

        - `email_address: string`

          format: email

        - `ip_address: string`

        - `user_agent: string`

        - `user_id: string`

      - `UnauthenticatedUserActor object`

        - `type: optional "unauthenticated_user_actor"`

          default: unauthenticated_user_actor

        - `ip_address: string`

        - `user_agent: string`

        - `unauthenticated_email_address: optional string or null`

          format: email

      - `AnthropicActor object`

        - `type: optional "anthropic_actor"`

          default: anthropic_actor

        - `email_address: optional string or null`

          format: email

      - `SystemActor object`

        Automated background processing performed by Anthropic systems, acting
        without a user or customer credential.

        - `type: optional "system_actor"`

          default: system_actor

        - `service: optional string or null`

          Name of the automated process that performed the action, when known.

      - `AgentActor object`

        An agent acting under its own identity rather than a user's.

        - `type: optional "agent_actor"`

          default: agent_actor

        - `agent_id: string`

          The agent's ID, such as "cagt_01HX...".

      - `AdminAPIKeyActor object`

        - `type: optional "admin_api_key_actor"`

          default: admin_api_key_actor

        - `admin_api_key_id: string`

        - `ip_address: string`

        - `user_agent: string`

      - `ServiceAccountActor object`

        - `type: optional "service_account_actor"`

          default: service_account_actor

        - `ip_address: string`

        - `service_account_id: string`

        - `user_agent: string`

      - `ScimDirectorySyncActor object`

        - `type: optional "scim_directory_sync_actor"`

          default: scim_directory_sync_actor

        - `directory_id: string`

        - `workos_event_id: string`

        - `idp_connection_type: optional string or null`

      - `FederatedIdentityActor object`

        A federated external workload authenticated via a verified OIDC token.

        Carries the verified issuer, subject, and audience claims from the
        presented JWT.

        - `type: optional "federated_identity_actor"`

          default: federated_identity_actor

        - `issuer: string`

        - `subject: string`

        - `audience: optional array of string`

        - `ip_address: optional string or null`

        - `user_agent: optional string or null`

      - `FederatedActor object`

        An external identity asserted by a trusted provider — a cloud-provider
        gateway or a customer-registered federation issuer — acting without an
        Anthropic-provisioned account or service account.

        - `type: optional "federated_actor"`

          default: federated_actor

        - `provider: Aws or Azure or Gcp or Oidc`

          - `Aws object`

            Asserting party: the AWS account the organization is bound to.

            - `type: optional "aws"`

              default: aws

            - `account_id: string`

            - `signed_principal: string`

              The AWS-signed ARN of the IAM principal that requested the token.

          - `Azure object`

            Asserting party: the Azure subscription the organization is bound to.

            - `type: optional "azure"`

              default: azure

            - `subscription_id: string`

          - `Gcp object`

            Asserting party: the GCP project the organization is bound to.

            - `type: optional "gcp"`

              default: gcp

            - `project_number: string`

          - `Oidc object`

            Asserting party: a customer-registered OIDC federation issuer.

            - `type: optional "oidc"`

              default: oidc

            - `issuer: optional string or null`

              The federation issuer's URL. Null when the presented credential failed verification.

        - `ip_address: optional string or null`

        - `subject: optional string or null`

          The provider's verified identifier for the caller; its form depends on the provider.

        - `user_agent: optional string or null`

      - `AttestedDeviceActor object`

        An attested mobile device authenticated via Apple App Attest.

        - `type: optional "attested_device_actor"`

          default: attested_device_actor

        - `external_client_id: string`

        - `kid_hash: string`

        - `ip_address: optional string or null`

        - `user_agent: optional string or null`

    - `id: optional string`

      Unique identifier for the activity e.g. 'activity_abcd1234'

    - `connection_id: optional string or null`

      Identifier of the SSO connection that was activated.

    - `connection_type: optional string or null`

      The type of SSO connection that was activated, e.g. "OktaSAML" or "GenericOIDC".

    - `created_at: optional string`

      When this activity occurred.

      format: date-time

    - `organization_id: optional string or null`

      Organization ID this activity is associated with

    - `organization_uuid: optional string or null`

      Organization UUID where the activity occurred. Null when the activity is not tied to an organization (for example, login and logout events or calls to the Compliance API).

  - `OrgSSOConnectionDeactivated object`

    Organization SSO connection was deactivated.

    - `type: optional "org_sso_connection_deactivated"`

      default: org_sso_connection_deactivated

    - `actor: APIActor or UserActor or UnauthenticatedUserActor or 9 more`

      - `APIActor object`

        - `type: optional "api_actor"`

          default: api_actor

        - `api_key_id: string`

        - `ip_address: string`

        - `user_agent: string`

      - `UserActor object`

        - `type: optional "user_actor"`

          default: user_actor

        - `email_address: string`

          format: email

        - `ip_address: string`

        - `user_agent: string`

        - `user_id: string`

      - `UnauthenticatedUserActor object`

        - `type: optional "unauthenticated_user_actor"`

          default: unauthenticated_user_actor

        - `ip_address: string`

        - `user_agent: string`

        - `unauthenticated_email_address: optional string or null`

          format: email

      - `AnthropicActor object`

        - `type: optional "anthropic_actor"`

          default: anthropic_actor

        - `email_address: optional string or null`

          format: email

      - `SystemActor object`

        Automated background processing performed by Anthropic systems, acting
        without a user or customer credential.

        - `type: optional "system_actor"`

          default: system_actor

        - `service: optional string or null`

          Name of the automated process that performed the action, when known.

      - `AgentActor object`

        An agent acting under its own identity rather than a user's.

        - `type: optional "agent_actor"`

          default: agent_actor

        - `agent_id: string`

          The agent's ID, such as "cagt_01HX...".

      - `AdminAPIKeyActor object`

        - `type: optional "admin_api_key_actor"`

          default: admin_api_key_actor

        - `admin_api_key_id: string`

        - `ip_address: string`

        - `user_agent: string`

      - `ServiceAccountActor object`

        - `type: optional "service_account_actor"`

          default: service_account_actor

        - `ip_address: string`

        - `service_account_id: string`

        - `user_agent: string`

      - `ScimDirectorySyncActor object`

        - `type: optional "scim_directory_sync_actor"`

          default: scim_directory_sync_actor

        - `directory_id: string`

        - `workos_event_id: string`

        - `idp_connection_type: optional string or null`

      - `FederatedIdentityActor object`

        A federated external workload authenticated via a verified OIDC token.

        Carries the verified issuer, subject, and audience claims from the
        presented JWT.

        - `type: optional "federated_identity_actor"`

          default: federated_identity_actor

        - `issuer: string`

        - `subject: string`

        - `audience: optional array of string`

        - `ip_address: optional string or null`

        - `user_agent: optional string or null`

      - `FederatedActor object`

        An external identity asserted by a trusted provider — a cloud-provider
        gateway or a customer-registered federation issuer — acting without an
        Anthropic-provisioned account or service account.

        - `type: optional "federated_actor"`

          default: federated_actor

        - `provider: Aws or Azure or Gcp or Oidc`

          - `Aws object`

            Asserting party: the AWS account the organization is bound to.

            - `type: optional "aws"`

              default: aws

            - `account_id: string`

            - `signed_principal: string`

              The AWS-signed ARN of the IAM principal that requested the token.

          - `Azure object`

            Asserting party: the Azure subscription the organization is bound to.

            - `type: optional "azure"`

              default: azure

            - `subscription_id: string`

          - `Gcp object`

            Asserting party: the GCP project the organization is bound to.

            - `type: optional "gcp"`

              default: gcp

            - `project_number: string`

          - `Oidc object`

            Asserting party: a customer-registered OIDC federation issuer.

            - `type: optional "oidc"`

              default: oidc

            - `issuer: optional string or null`

              The federation issuer's URL. Null when the presented credential failed verification.

        - `ip_address: optional string or null`

        - `subject: optional string or null`

          The provider's verified identifier for the caller; its form depends on the provider.

        - `user_agent: optional string or null`

      - `AttestedDeviceActor object`

        An attested mobile device authenticated via Apple App Attest.

        - `type: optional "attested_device_actor"`

          default: attested_device_actor

        - `external_client_id: string`

        - `kid_hash: string`

        - `ip_address: optional string or null`

        - `user_agent: optional string or null`

    - `id: optional string`

      Unique identifier for the activity e.g. 'activity_abcd1234'

    - `connection_id: optional string or null`

      Identifier of the SSO connection that was deactivated.

    - `created_at: optional string`

      When this activity occurred.

      format: date-time

    - `organization_id: optional string or null`

      Organization ID this activity is associated with

    - `organization_uuid: optional string or null`

      Organization UUID where the activity occurred. Null when the activity is not tied to an organization (for example, login and logout events or calls to the Compliance API).

  - `OrgSSOConnectionDeleted object`

    Organization SSO connection was deleted.

    - `type: optional "org_sso_connection_deleted"`

      default: org_sso_connection_deleted

    - `actor: APIActor or UserActor or UnauthenticatedUserActor or 9 more`

      - `APIActor object`

        - `type: optional "api_actor"`

          default: api_actor

        - `api_key_id: string`

        - `ip_address: string`

        - `user_agent: string`

      - `UserActor object`

        - `type: optional "user_actor"`

          default: user_actor

        - `email_address: string`

          format: email

        - `ip_address: string`

        - `user_agent: string`

        - `user_id: string`

      - `UnauthenticatedUserActor object`

        - `type: optional "unauthenticated_user_actor"`

          default: unauthenticated_user_actor

        - `ip_address: string`

        - `user_agent: string`

        - `unauthenticated_email_address: optional string or null`

          format: email

      - `AnthropicActor object`

        - `type: optional "anthropic_actor"`

          default: anthropic_actor

        - `email_address: optional string or null`

          format: email

      - `SystemActor object`

        Automated background processing performed by Anthropic systems, acting
        without a user or customer credential.

        - `type: optional "system_actor"`

          default: system_actor

        - `service: optional string or null`

          Name of the automated process that performed the action, when known.

      - `AgentActor object`

        An agent acting under its own identity rather than a user's.

        - `type: optional "agent_actor"`

          default: agent_actor

        - `agent_id: string`

          The agent's ID, such as "cagt_01HX...".

      - `AdminAPIKeyActor object`

        - `type: optional "admin_api_key_actor"`

          default: admin_api_key_actor

        - `admin_api_key_id: string`

        - `ip_address: string`

        - `user_agent: string`

      - `ServiceAccountActor object`

        - `type: optional "service_account_actor"`

          default: service_account_actor

        - `ip_address: string`

        - `service_account_id: string`

        - `user_agent: string`

      - `ScimDirectorySyncActor object`

        - `type: optional "scim_directory_sync_actor"`

          default: scim_directory_sync_actor

        - `directory_id: string`

        - `workos_event_id: string`

        - `idp_connection_type: optional string or null`

      - `FederatedIdentityActor object`

        A federated external workload authenticated via a verified OIDC token.

        Carries the verified issuer, subject, and audience claims from the
        presented JWT.

        - `type: optional "federated_identity_actor"`

          default: federated_identity_actor

        - `issuer: string`

        - `subject: string`

        - `audience: optional array of string`

        - `ip_address: optional string or null`

        - `user_agent: optional string or null`

      - `FederatedActor object`

        An external identity asserted by a trusted provider — a cloud-provider
        gateway or a customer-registered federation issuer — acting without an
        Anthropic-provisioned account or service account.

        - `type: optional "federated_actor"`

          default: federated_actor

        - `provider: Aws or Azure or Gcp or Oidc`

          - `Aws object`

            Asserting party: the AWS account the organization is bound to.

            - `type: optional "aws"`

              default: aws

            - `account_id: string`

            - `signed_principal: string`

              The AWS-signed ARN of the IAM principal that requested the token.

          - `Azure object`

            Asserting party: the Azure subscription the organization is bound to.

            - `type: optional "azure"`

              default: azure

            - `subscription_id: string`

          - `Gcp object`

            Asserting party: the GCP project the organization is bound to.

            - `type: optional "gcp"`

              default: gcp

            - `project_number: string`

          - `Oidc object`

            Asserting party: a customer-registered OIDC federation issuer.

            - `type: optional "oidc"`

              default: oidc

            - `issuer: optional string or null`

              The federation issuer's URL. Null when the presented credential failed verification.

        - `ip_address: optional string or null`

        - `subject: optional string or null`

          The provider's verified identifier for the caller; its form depends on the provider.

        - `user_agent: optional string or null`

      - `AttestedDeviceActor object`

        An attested mobile device authenticated via Apple App Attest.

        - `type: optional "attested_device_actor"`

          default: attested_device_actor

        - `external_client_id: string`

        - `kid_hash: string`

        - `ip_address: optional string or null`

        - `user_agent: optional string or null`

    - `id: optional string`

      Unique identifier for the activity e.g. 'activity_abcd1234'

    - `connection_id: optional string or null`

      Identifier of the SSO connection that was deleted.

    - `created_at: optional string`

      When this activity occurred.

      format: date-time

    - `organization_id: optional string or null`

      Organization ID this activity is associated with

    - `organization_uuid: optional string or null`

      Organization UUID where the activity occurred. Null when the activity is not tied to an organization (for example, login and logout events or calls to the Compliance API).

  - `OrgSSOGroupRoleMappingsUpdated object`

    Organization SSO group role mappings were updated.

    - `type: optional "org_sso_group_role_mappings_updated"`

      default: org_sso_group_role_mappings_updated

    - `actor: APIActor or UserActor or UnauthenticatedUserActor or 9 more`

      - `APIActor object`

        - `type: optional "api_actor"`

          default: api_actor

        - `api_key_id: string`

        - `ip_address: string`

        - `user_agent: string`

      - `UserActor object`

        - `type: optional "user_actor"`

          default: user_actor

        - `email_address: string`

          format: email

        - `ip_address: string`

        - `user_agent: string`

        - `user_id: string`

      - `UnauthenticatedUserActor object`

        - `type: optional "unauthenticated_user_actor"`

          default: unauthenticated_user_actor

        - `ip_address: string`

        - `user_agent: string`

        - `unauthenticated_email_address: optional string or null`

          format: email

      - `AnthropicActor object`

        - `type: optional "anthropic_actor"`

          default: anthropic_actor

        - `email_address: optional string or null`

          format: email

      - `SystemActor object`

        Automated background processing performed by Anthropic systems, acting
        without a user or customer credential.

        - `type: optional "system_actor"`

          default: system_actor

        - `service: optional string or null`

          Name of the automated process that performed the action, when known.

      - `AgentActor object`

        An agent acting under its own identity rather than a user's.

        - `type: optional "agent_actor"`

          default: agent_actor

        - `agent_id: string`

          The agent's ID, such as "cagt_01HX...".

      - `AdminAPIKeyActor object`

        - `type: optional "admin_api_key_actor"`

          default: admin_api_key_actor

        - `admin_api_key_id: string`

        - `ip_address: string`

        - `user_agent: string`

      - `ServiceAccountActor object`

        - `type: optional "service_account_actor"`

          default: service_account_actor

        - `ip_address: string`

        - `service_account_id: string`

        - `user_agent: string`

      - `ScimDirectorySyncActor object`

        - `type: optional "scim_directory_sync_actor"`

          default: scim_directory_sync_actor

        - `directory_id: string`

        - `workos_event_id: string`

        - `idp_connection_type: optional string or null`

      - `FederatedIdentityActor object`

        A federated external workload authenticated via a verified OIDC token.

        Carries the verified issuer, subject, and audience claims from the
        presented JWT.

        - `type: optional "federated_identity_actor"`

          default: federated_identity_actor

        - `issuer: string`

        - `subject: string`

        - `audience: optional array of string`

        - `ip_address: optional string or null`

        - `user_agent: optional string or null`

      - `FederatedActor object`

        An external identity asserted by a trusted provider — a cloud-provider
        gateway or a customer-registered federation issuer — acting without an
        Anthropic-provisioned account or service account.

        - `type: optional "federated_actor"`

          default: federated_actor

        - `provider: Aws or Azure or Gcp or Oidc`

          - `Aws object`

            Asserting party: the AWS account the organization is bound to.

            - `type: optional "aws"`

              default: aws

            - `account_id: string`

            - `signed_principal: string`

              The AWS-signed ARN of the IAM principal that requested the token.

          - `Azure object`

            Asserting party: the Azure subscription the organization is bound to.

            - `type: optional "azure"`

              default: azure

            - `subscription_id: string`

          - `Gcp object`

            Asserting party: the GCP project the organization is bound to.

            - `type: optional "gcp"`

              default: gcp

            - `project_number: string`

          - `Oidc object`

            Asserting party: a customer-registered OIDC federation issuer.

            - `type: optional "oidc"`

              default: oidc

            - `issuer: optional string or null`

              The federation issuer's URL. Null when the presented credential failed verification.

        - `ip_address: optional string or null`

        - `subject: optional string or null`

          The provider's verified identifier for the caller; its form depends on the provider.

        - `user_agent: optional string or null`

      - `AttestedDeviceActor object`

        An attested mobile device authenticated via Apple App Attest.

        - `type: optional "attested_device_actor"`

          default: attested_device_actor

        - `external_client_id: string`

        - `kid_hash: string`

        - `ip_address: optional string or null`

        - `user_agent: optional string or null`

    - `id: optional string`

      Unique identifier for the activity e.g. 'activity_abcd1234'

    - `created_at: optional string`

      When this activity occurred.

      format: date-time

    - `organization_id: optional string or null`

      Organization ID this activity is associated with

    - `organization_uuid: optional string or null`

      Organization UUID where the activity occurred. Null when the activity is not tied to an organization (for example, login and logout events or calls to the Compliance API).

  - `OrgSSOProvisioningModeChanged object`

    Organization SSO provisioning mode was changed.

    - `type: optional "org_sso_provisioning_mode_changed"`

      default: org_sso_provisioning_mode_changed

    - `actor: APIActor or UserActor or UnauthenticatedUserActor or 9 more`

      - `APIActor object`

        - `type: optional "api_actor"`

          default: api_actor

        - `api_key_id: string`

        - `ip_address: string`

        - `user_agent: string`

      - `UserActor object`

        - `type: optional "user_actor"`

          default: user_actor

        - `email_address: string`

          format: email

        - `ip_address: string`

        - `user_agent: string`

        - `user_id: string`

      - `UnauthenticatedUserActor object`

        - `type: optional "unauthenticated_user_actor"`

          default: unauthenticated_user_actor

        - `ip_address: string`

        - `user_agent: string`

        - `unauthenticated_email_address: optional string or null`

          format: email

      - `AnthropicActor object`

        - `type: optional "anthropic_actor"`

          default: anthropic_actor

        - `email_address: optional string or null`

          format: email

      - `SystemActor object`

        Automated background processing performed by Anthropic systems, acting
        without a user or customer credential.

        - `type: optional "system_actor"`

          default: system_actor

        - `service: optional string or null`

          Name of the automated process that performed the action, when known.

      - `AgentActor object`

        An agent acting under its own identity rather than a user's.

        - `type: optional "agent_actor"`

          default: agent_actor

        - `agent_id: string`

          The agent's ID, such as "cagt_01HX...".

      - `AdminAPIKeyActor object`

        - `type: optional "admin_api_key_actor"`

          default: admin_api_key_actor

        - `admin_api_key_id: string`

        - `ip_address: string`

        - `user_agent: string`

      - `ServiceAccountActor object`

        - `type: optional "service_account_actor"`

          default: service_account_actor

        - `ip_address: string`

        - `service_account_id: string`

        - `user_agent: string`

      - `ScimDirectorySyncActor object`

        - `type: optional "scim_directory_sync_actor"`

          default: scim_directory_sync_actor

        - `directory_id: string`

        - `workos_event_id: string`

        - `idp_connection_type: optional string or null`

      - `FederatedIdentityActor object`

        A federated external workload authenticated via a verified OIDC token.

        Carries the verified issuer, subject, and audience claims from the
        presented JWT.

        - `type: optional "federated_identity_actor"`

          default: federated_identity_actor

        - `issuer: string`

        - `subject: string`

        - `audience: optional array of string`

        - `ip_address: optional string or null`

        - `user_agent: optional string or null`

      - `FederatedActor object`

        An external identity asserted by a trusted provider — a cloud-provider
        gateway or a customer-registered federation issuer — acting without an
        Anthropic-provisioned account or service account.

        - `type: optional "federated_actor"`

          default: federated_actor

        - `provider: Aws or Azure or Gcp or Oidc`

          - `Aws object`

            Asserting party: the AWS account the organization is bound to.

            - `type: optional "aws"`

              default: aws

            - `account_id: string`

            - `signed_principal: string`

              The AWS-signed ARN of the IAM principal that requested the token.

          - `Azure object`

            Asserting party: the Azure subscription the organization is bound to.

            - `type: optional "azure"`

              default: azure

            - `subscription_id: string`

          - `Gcp object`

            Asserting party: the GCP project the organization is bound to.

            - `type: optional "gcp"`

              default: gcp

            - `project_number: string`

          - `Oidc object`

            Asserting party: a customer-registered OIDC federation issuer.

            - `type: optional "oidc"`

              default: oidc

            - `issuer: optional string or null`

              The federation issuer's URL. Null when the presented credential failed verification.

        - `ip_address: optional string or null`

        - `subject: optional string or null`

          The provider's verified identifier for the caller; its form depends on the provider.

        - `user_agent: optional string or null`

      - `AttestedDeviceActor object`

        An attested mobile device authenticated via Apple App Attest.

        - `type: optional "attested_device_actor"`

          default: attested_device_actor

        - `external_client_id: string`

        - `kid_hash: string`

        - `ip_address: optional string or null`

        - `user_agent: optional string or null`

    - `id: optional string`

      Unique identifier for the activity e.g. 'activity_abcd1234'

    - `created_at: optional string`

      When this activity occurred.

      format: date-time

    - `new_mode: optional string or null`

      The SSO provisioning mode after this change, e.g. "LOGIN_ONLY", "JIT_PERMISSIVE", "JIT_ADVANCED", "SCIM_PERMISSIVE", or "SCIM_ADVANCED".

    - `organization_id: optional string or null`

      Organization ID this activity is associated with

    - `organization_uuid: optional string or null`

      Organization UUID where the activity occurred. Null when the activity is not tied to an organization (for example, login and logout events or calls to the Compliance API).

    - `previous_mode: optional string or null`

      The SSO provisioning mode before this change, e.g. "LOGIN_ONLY", "JIT_PERMISSIVE", "JIT_ADVANCED", "SCIM_PERMISSIVE", or "SCIM_ADVANCED".

  - `OrgSSOScimWelcomeEmailToggled object`

    Organization SCIM-provisioned welcome email was toggled.

    - `type: optional "org_sso_scim_welcome_email_toggled"`

      default: org_sso_scim_welcome_email_toggled

    - `actor: APIActor or UserActor or UnauthenticatedUserActor or 9 more`

      - `APIActor object`

        - `type: optional "api_actor"`

          default: api_actor

        - `api_key_id: string`

        - `ip_address: string`

        - `user_agent: string`

      - `UserActor object`

        - `type: optional "user_actor"`

          default: user_actor

        - `email_address: string`

          format: email

        - `ip_address: string`

        - `user_agent: string`

        - `user_id: string`

      - `UnauthenticatedUserActor object`

        - `type: optional "unauthenticated_user_actor"`

          default: unauthenticated_user_actor

        - `ip_address: string`

        - `user_agent: string`

        - `unauthenticated_email_address: optional string or null`

          format: email

      - `AnthropicActor object`

        - `type: optional "anthropic_actor"`

          default: anthropic_actor

        - `email_address: optional string or null`

          format: email

      - `SystemActor object`

        Automated background processing performed by Anthropic systems, acting
        without a user or customer credential.

        - `type: optional "system_actor"`

          default: system_actor

        - `service: optional string or null`

          Name of the automated process that performed the action, when known.

      - `AgentActor object`

        An agent acting under its own identity rather than a user's.

        - `type: optional "agent_actor"`

          default: agent_actor

        - `agent_id: string`

          The agent's ID, such as "cagt_01HX...".

      - `AdminAPIKeyActor object`

        - `type: optional "admin_api_key_actor"`

          default: admin_api_key_actor

        - `admin_api_key_id: string`

        - `ip_address: string`

        - `user_agent: string`

      - `ServiceAccountActor object`

        - `type: optional "service_account_actor"`

          default: service_account_actor

        - `ip_address: string`

        - `service_account_id: string`

        - `user_agent: string`

      - `ScimDirectorySyncActor object`

        - `type: optional "scim_directory_sync_actor"`

          default: scim_directory_sync_actor

        - `directory_id: string`

        - `workos_event_id: string`

        - `idp_connection_type: optional string or null`

      - `FederatedIdentityActor object`

        A federated external workload authenticated via a verified OIDC token.

        Carries the verified issuer, subject, and audience claims from the
        presented JWT.

        - `type: optional "federated_identity_actor"`

          default: federated_identity_actor

        - `issuer: string`

        - `subject: string`

        - `audience: optional array of string`

        - `ip_address: optional string or null`

        - `user_agent: optional string or null`

      - `FederatedActor object`

        An external identity asserted by a trusted provider — a cloud-provider
        gateway or a customer-registered federation issuer — acting without an
        Anthropic-provisioned account or service account.

        - `type: optional "federated_actor"`

          default: federated_actor

        - `provider: Aws or Azure or Gcp or Oidc`

          - `Aws object`

            Asserting party: the AWS account the organization is bound to.

            - `type: optional "aws"`

              default: aws

            - `account_id: string`

            - `signed_principal: string`

              The AWS-signed ARN of the IAM principal that requested the token.

          - `Azure object`

            Asserting party: the Azure subscription the organization is bound to.

            - `type: optional "azure"`

              default: azure

            - `subscription_id: string`

          - `Gcp object`

            Asserting party: the GCP project the organization is bound to.

            - `type: optional "gcp"`

              default: gcp

            - `project_number: string`

          - `Oidc object`

            Asserting party: a customer-registered OIDC federation issuer.

            - `type: optional "oidc"`

              default: oidc

            - `issuer: optional string or null`

              The federation issuer's URL. Null when the presented credential failed verification.

        - `ip_address: optional string or null`

        - `subject: optional string or null`

          The provider's verified identifier for the caller; its form depends on the provider.

        - `user_agent: optional string or null`

      - `AttestedDeviceActor object`

        An attested mobile device authenticated via Apple App Attest.

        - `type: optional "attested_device_actor"`

          default: attested_device_actor

        - `external_client_id: string`

        - `kid_hash: string`

        - `ip_address: optional string or null`

        - `user_agent: optional string or null`

    - `enabled: boolean`

      Whether the SCIM welcome email is enabled after this change.

    - `id: optional string`

      Unique identifier for the activity e.g. 'activity_abcd1234'

    - `created_at: optional string`

      When this activity occurred.

      format: date-time

    - `organization_id: optional string or null`

      Organization ID this activity is associated with

    - `organization_uuid: optional string or null`

      Organization UUID where the activity occurred. Null when the activity is not tied to an organization (for example, login and logout events or calls to the Compliance API).

    - `previous_enabled: optional boolean or null`

      Whether the SCIM welcome email was enabled before this change.

  - `OrgSSOSeatTierAssignmentToggled object`

    Organization SSO seat tier assignment was toggled.

    - `type: optional "org_sso_seat_tier_assignment_toggled"`

      default: org_sso_seat_tier_assignment_toggled

    - `actor: APIActor or UserActor or UnauthenticatedUserActor or 9 more`

      - `APIActor object`

        - `type: optional "api_actor"`

          default: api_actor

        - `api_key_id: string`

        - `ip_address: string`

        - `user_agent: string`

      - `UserActor object`

        - `type: optional "user_actor"`

          default: user_actor

        - `email_address: string`

          format: email

        - `ip_address: string`

        - `user_agent: string`

        - `user_id: string`

      - `UnauthenticatedUserActor object`

        - `type: optional "unauthenticated_user_actor"`

          default: unauthenticated_user_actor

        - `ip_address: string`

        - `user_agent: string`

        - `unauthenticated_email_address: optional string or null`

          format: email

      - `AnthropicActor object`

        - `type: optional "anthropic_actor"`

          default: anthropic_actor

        - `email_address: optional string or null`

          format: email

      - `SystemActor object`

        Automated background processing performed by Anthropic systems, acting
        without a user or customer credential.

        - `type: optional "system_actor"`

          default: system_actor

        - `service: optional string or null`

          Name of the automated process that performed the action, when known.

      - `AgentActor object`

        An agent acting under its own identity rather than a user's.

        - `type: optional "agent_actor"`

          default: agent_actor

        - `agent_id: string`

          The agent's ID, such as "cagt_01HX...".

      - `AdminAPIKeyActor object`

        - `type: optional "admin_api_key_actor"`

          default: admin_api_key_actor

        - `admin_api_key_id: string`

        - `ip_address: string`

        - `user_agent: string`

      - `ServiceAccountActor object`

        - `type: optional "service_account_actor"`

          default: service_account_actor

        - `ip_address: string`

        - `service_account_id: string`

        - `user_agent: string`

      - `ScimDirectorySyncActor object`

        - `type: optional "scim_directory_sync_actor"`

          default: scim_directory_sync_actor

        - `directory_id: string`

        - `workos_event_id: string`

        - `idp_connection_type: optional string or null`

      - `FederatedIdentityActor object`

        A federated external workload authenticated via a verified OIDC token.

        Carries the verified issuer, subject, and audience claims from the
        presented JWT.

        - `type: optional "federated_identity_actor"`

          default: federated_identity_actor

        - `issuer: string`

        - `subject: string`

        - `audience: optional array of string`

        - `ip_address: optional string or null`

        - `user_agent: optional string or null`

      - `FederatedActor object`

        An external identity asserted by a trusted provider — a cloud-provider
        gateway or a customer-registered federation issuer — acting without an
        Anthropic-provisioned account or service account.

        - `type: optional "federated_actor"`

          default: federated_actor

        - `provider: Aws or Azure or Gcp or Oidc`

          - `Aws object`

            Asserting party: the AWS account the organization is bound to.

            - `type: optional "aws"`

              default: aws

            - `account_id: string`

            - `signed_principal: string`

              The AWS-signed ARN of the IAM principal that requested the token.

          - `Azure object`

            Asserting party: the Azure subscription the organization is bound to.

            - `type: optional "azure"`

              default: azure

            - `subscription_id: string`

          - `Gcp object`

            Asserting party: the GCP project the organization is bound to.

            - `type: optional "gcp"`

              default: gcp

            - `project_number: string`

          - `Oidc object`

            Asserting party: a customer-registered OIDC federation issuer.

            - `type: optional "oidc"`

              default: oidc

            - `issuer: optional string or null`

              The federation issuer's URL. Null when the presented credential failed verification.

        - `ip_address: optional string or null`

        - `subject: optional string or null`

          The provider's verified identifier for the caller; its form depends on the provider.

        - `user_agent: optional string or null`

      - `AttestedDeviceActor object`

        An attested mobile device authenticated via Apple App Attest.

        - `type: optional "attested_device_actor"`

          default: attested_device_actor

        - `external_client_id: string`

        - `kid_hash: string`

        - `ip_address: optional string or null`

        - `user_agent: optional string or null`

    - `enabled: boolean`

      Whether SSO seat tier assignment is enabled after this change.

    - `id: optional string`

      Unique identifier for the activity e.g. 'activity_abcd1234'

    - `created_at: optional string`

      When this activity occurred.

      format: date-time

    - `organization_id: optional string or null`

      Organization ID this activity is associated with

    - `organization_uuid: optional string or null`

      Organization UUID where the activity occurred. Null when the activity is not tied to an organization (for example, login and logout events or calls to the Compliance API).

    - `previous_enabled: optional boolean or null`

      Whether SSO seat tier assignment was enabled before this change.

  - `OrgSSOSeatTierMappingsUpdated object`

    Organization SSO seat tier mappings were updated.

    - `type: optional "org_sso_seat_tier_mappings_updated"`

      default: org_sso_seat_tier_mappings_updated

    - `actor: APIActor or UserActor or UnauthenticatedUserActor or 9 more`

      - `APIActor object`

        - `type: optional "api_actor"`

          default: api_actor

        - `api_key_id: string`

        - `ip_address: string`

        - `user_agent: string`

      - `UserActor object`

        - `type: optional "user_actor"`

          default: user_actor

        - `email_address: string`

          format: email

        - `ip_address: string`

        - `user_agent: string`

        - `user_id: string`

      - `UnauthenticatedUserActor object`

        - `type: optional "unauthenticated_user_actor"`

          default: unauthenticated_user_actor

        - `ip_address: string`

        - `user_agent: string`

        - `unauthenticated_email_address: optional string or null`

          format: email

      - `AnthropicActor object`

        - `type: optional "anthropic_actor"`

          default: anthropic_actor

        - `email_address: optional string or null`

          format: email

      - `SystemActor object`

        Automated background processing performed by Anthropic systems, acting
        without a user or customer credential.

        - `type: optional "system_actor"`

          default: system_actor

        - `service: optional string or null`

          Name of the automated process that performed the action, when known.

      - `AgentActor object`

        An agent acting under its own identity rather than a user's.

        - `type: optional "agent_actor"`

          default: agent_actor

        - `agent_id: string`

          The agent's ID, such as "cagt_01HX...".

      - `AdminAPIKeyActor object`

        - `type: optional "admin_api_key_actor"`

          default: admin_api_key_actor

        - `admin_api_key_id: string`

        - `ip_address: string`

        - `user_agent: string`

      - `ServiceAccountActor object`

        - `type: optional "service_account_actor"`

          default: service_account_actor

        - `ip_address: string`

        - `service_account_id: string`

        - `user_agent: string`

      - `ScimDirectorySyncActor object`

        - `type: optional "scim_directory_sync_actor"`

          default: scim_directory_sync_actor

        - `directory_id: string`

        - `workos_event_id: string`

        - `idp_connection_type: optional string or null`

      - `FederatedIdentityActor object`

        A federated external workload authenticated via a verified OIDC token.

        Carries the verified issuer, subject, and audience claims from the
        presented JWT.

        - `type: optional "federated_identity_actor"`

          default: federated_identity_actor

        - `issuer: string`

        - `subject: string`

        - `audience: optional array of string`

        - `ip_address: optional string or null`

        - `user_agent: optional string or null`

      - `FederatedActor object`

        An external identity asserted by a trusted provider — a cloud-provider
        gateway or a customer-registered federation issuer — acting without an
        Anthropic-provisioned account or service account.

        - `type: optional "federated_actor"`

          default: federated_actor

        - `provider: Aws or Azure or Gcp or Oidc`

          - `Aws object`

            Asserting party: the AWS account the organization is bound to.

            - `type: optional "aws"`

              default: aws

            - `account_id: string`

            - `signed_principal: string`

              The AWS-signed ARN of the IAM principal that requested the token.

          - `Azure object`

            Asserting party: the Azure subscription the organization is bound to.

            - `type: optional "azure"`

              default: azure

            - `subscription_id: string`

          - `Gcp object`

            Asserting party: the GCP project the organization is bound to.

            - `type: optional "gcp"`

              default: gcp

            - `project_number: string`

          - `Oidc object`

            Asserting party: a customer-registered OIDC federation issuer.

            - `type: optional "oidc"`

              default: oidc

            - `issuer: optional string or null`

              The federation issuer's URL. Null when the presented credential failed verification.

        - `ip_address: optional string or null`

        - `subject: optional string or null`

          The provider's verified identifier for the caller; its form depends on the provider.

        - `user_agent: optional string or null`

      - `AttestedDeviceActor object`

        An attested mobile device authenticated via Apple App Attest.

        - `type: optional "attested_device_actor"`

          default: attested_device_actor

        - `external_client_id: string`

        - `kid_hash: string`

        - `ip_address: optional string or null`

        - `user_agent: optional string or null`

    - `id: optional string`

      Unique identifier for the activity e.g. 'activity_abcd1234'

    - `created_at: optional string`

      When this activity occurred.

      format: date-time

    - `current_mappings: optional array of object or null`

      Identity provider group to seat tier mappings after this change.

      - `idp_group_name: string`

        Name of the identity provider group.

      - `seat_tier: optional string or null`

        Seat tier assigned to members of the identity provider group, or null if the mapping assigns no seat.

    - `organization_id: optional string or null`

      Organization ID this activity is associated with

    - `organization_uuid: optional string or null`

      Organization UUID where the activity occurred. Null when the activity is not tied to an organization (for example, login and logout events or calls to the Compliance API).

    - `previous_mappings: optional array of object or null`

      Identity provider group to seat tier mappings before this change.

      - `idp_group_name: string`

        Name of the identity provider group.

      - `seat_tier: optional string or null`

        Seat tier assigned to members of the identity provider group, or null if the mapping assigns no seat.

  - `OrgSSOToggled object`

    Organization SSO was toggled on or off.

    - `type: optional "org_sso_toggled"`

      default: org_sso_toggled

    - `actor: APIActor or UserActor or UnauthenticatedUserActor or 9 more`

      - `APIActor object`

        - `type: optional "api_actor"`

          default: api_actor

        - `api_key_id: string`

        - `ip_address: string`

        - `user_agent: string`

      - `UserActor object`

        - `type: optional "user_actor"`

          default: user_actor

        - `email_address: string`

          format: email

        - `ip_address: string`

        - `user_agent: string`

        - `user_id: string`

      - `UnauthenticatedUserActor object`

        - `type: optional "unauthenticated_user_actor"`

          default: unauthenticated_user_actor

        - `ip_address: string`

        - `user_agent: string`

        - `unauthenticated_email_address: optional string or null`

          format: email

      - `AnthropicActor object`

        - `type: optional "anthropic_actor"`

          default: anthropic_actor

        - `email_address: optional string or null`

          format: email

      - `SystemActor object`

        Automated background processing performed by Anthropic systems, acting
        without a user or customer credential.

        - `type: optional "system_actor"`

          default: system_actor

        - `service: optional string or null`

          Name of the automated process that performed the action, when known.

      - `AgentActor object`

        An agent acting under its own identity rather than a user's.

        - `type: optional "agent_actor"`

          default: agent_actor

        - `agent_id: string`

          The agent's ID, such as "cagt_01HX...".

      - `AdminAPIKeyActor object`

        - `type: optional "admin_api_key_actor"`

          default: admin_api_key_actor

        - `admin_api_key_id: string`

        - `ip_address: string`

        - `user_agent: string`

      - `ServiceAccountActor object`

        - `type: optional "service_account_actor"`

          default: service_account_actor

        - `ip_address: string`

        - `service_account_id: string`

        - `user_agent: string`

      - `ScimDirectorySyncActor object`

        - `type: optional "scim_directory_sync_actor"`

          default: scim_directory_sync_actor

        - `directory_id: string`

        - `workos_event_id: string`

        - `idp_connection_type: optional string or null`

      - `FederatedIdentityActor object`

        A federated external workload authenticated via a verified OIDC token.

        Carries the verified issuer, subject, and audience claims from the
        presented JWT.

        - `type: optional "federated_identity_actor"`

          default: federated_identity_actor

        - `issuer: string`

        - `subject: string`

        - `audience: optional array of string`

        - `ip_address: optional string or null`

        - `user_agent: optional string or null`

      - `FederatedActor object`

        An external identity asserted by a trusted provider — a cloud-provider
        gateway or a customer-registered federation issuer — acting without an
        Anthropic-provisioned account or service account.

        - `type: optional "federated_actor"`

          default: federated_actor

        - `provider: Aws or Azure or Gcp or Oidc`

          - `Aws object`

            Asserting party: the AWS account the organization is bound to.

            - `type: optional "aws"`

              default: aws

            - `account_id: string`

            - `signed_principal: string`

              The AWS-signed ARN of the IAM principal that requested the token.

          - `Azure object`

            Asserting party: the Azure subscription the organization is bound to.

            - `type: optional "azure"`

              default: azure

            - `subscription_id: string`

          - `Gcp object`

            Asserting party: the GCP project the organization is bound to.

            - `type: optional "gcp"`

              default: gcp

            - `project_number: string`

          - `Oidc object`

            Asserting party: a customer-registered OIDC federation issuer.

            - `type: optional "oidc"`

              default: oidc

            - `issuer: optional string or null`

              The federation issuer's URL. Null when the presented credential failed verification.

        - `ip_address: optional string or null`

        - `subject: optional string or null`

          The provider's verified identifier for the caller; its form depends on the provider.

        - `user_agent: optional string or null`

      - `AttestedDeviceActor object`

        An attested mobile device authenticated via Apple App Attest.

        - `type: optional "attested_device_actor"`

          default: attested_device_actor

        - `external_client_id: string`

        - `kid_hash: string`

        - `ip_address: optional string or null`

        - `user_agent: optional string or null`

    - `enabled: boolean`

      Whether SSO login is enforced after this change.

    - `id: optional string`

      Unique identifier for the activity e.g. 'activity_abcd1234'

    - `created_at: optional string`

      When this activity occurred.

      format: date-time

    - `organization_id: optional string or null`

      Organization ID this activity is associated with

    - `organization_uuid: optional string or null`

      Organization UUID where the activity occurred. Null when the activity is not tied to an organization (for example, login and logout events or calls to the Compliance API).

  - `OrgSecurityControlAttestationUpdated object`

    The organization's attestation for a security control was recorded, changed, renewed or cleared by an administrator, or was ended automatically.

    - `type: optional "org_security_control_attestation_updated"`

      default: org_security_control_attestation_updated

    - `action: "attested" or "changed" or "cleared" or 3 more`

      What happened to the attestation.

      - `"attested"`

        An administrator recorded an attestation for a control that had none.

      - `"changed"`

        An administrator replaced the attestation, either with another status or, when `status` and `previous_status` are equal, with the same status, as with `renewed`.

      - `"cleared"`

        An administrator removed the attestation.

      - `"lapsed"`

        The attestation was ended automatically, not by an administrator. This activity can be later than the change that ended the attestation, and a change that could end an attestation was not always followed by this activity.

      - `"renewed"`

        An administrator saved the attestation again with the same status. Such a save can also be recorded as `changed`.

      - `"unspecified"`

        Not used. No activity is recorded with this value.

    - `actor: APIActor or UserActor or UnauthenticatedUserActor or 9 more`

      - `APIActor object`

        - `type: optional "api_actor"`

          default: api_actor

        - `api_key_id: string`

        - `ip_address: string`

        - `user_agent: string`

      - `UserActor object`

        - `type: optional "user_actor"`

          default: user_actor

        - `email_address: string`

          format: email

        - `ip_address: string`

        - `user_agent: string`

        - `user_id: string`

      - `UnauthenticatedUserActor object`

        - `type: optional "unauthenticated_user_actor"`

          default: unauthenticated_user_actor

        - `ip_address: string`

        - `user_agent: string`

        - `unauthenticated_email_address: optional string or null`

          format: email

      - `AnthropicActor object`

        - `type: optional "anthropic_actor"`

          default: anthropic_actor

        - `email_address: optional string or null`

          format: email

      - `SystemActor object`

        Automated background processing performed by Anthropic systems, acting
        without a user or customer credential.

        - `type: optional "system_actor"`

          default: system_actor

        - `service: optional string or null`

          Name of the automated process that performed the action, when known.

      - `AgentActor object`

        An agent acting under its own identity rather than a user's.

        - `type: optional "agent_actor"`

          default: agent_actor

        - `agent_id: string`

          The agent's ID, such as "cagt_01HX...".

      - `AdminAPIKeyActor object`

        - `type: optional "admin_api_key_actor"`

          default: admin_api_key_actor

        - `admin_api_key_id: string`

        - `ip_address: string`

        - `user_agent: string`

      - `ServiceAccountActor object`

        - `type: optional "service_account_actor"`

          default: service_account_actor

        - `ip_address: string`

        - `service_account_id: string`

        - `user_agent: string`

      - `ScimDirectorySyncActor object`

        - `type: optional "scim_directory_sync_actor"`

          default: scim_directory_sync_actor

        - `directory_id: string`

        - `workos_event_id: string`

        - `idp_connection_type: optional string or null`

      - `FederatedIdentityActor object`

        A federated external workload authenticated via a verified OIDC token.

        Carries the verified issuer, subject, and audience claims from the
        presented JWT.

        - `type: optional "federated_identity_actor"`

          default: federated_identity_actor

        - `issuer: string`

        - `subject: string`

        - `audience: optional array of string`

        - `ip_address: optional string or null`

        - `user_agent: optional string or null`

      - `FederatedActor object`

        An external identity asserted by a trusted provider — a cloud-provider
        gateway or a customer-registered federation issuer — acting without an
        Anthropic-provisioned account or service account.

        - `type: optional "federated_actor"`

          default: federated_actor

        - `provider: Aws or Azure or Gcp or Oidc`

          - `Aws object`

            Asserting party: the AWS account the organization is bound to.

            - `type: optional "aws"`

              default: aws

            - `account_id: string`

            - `signed_principal: string`

              The AWS-signed ARN of the IAM principal that requested the token.

          - `Azure object`

            Asserting party: the Azure subscription the organization is bound to.

            - `type: optional "azure"`

              default: azure

            - `subscription_id: string`

          - `Gcp object`

            Asserting party: the GCP project the organization is bound to.

            - `type: optional "gcp"`

              default: gcp

            - `project_number: string`

          - `Oidc object`

            Asserting party: a customer-registered OIDC federation issuer.

            - `type: optional "oidc"`

              default: oidc

            - `issuer: optional string or null`

              The federation issuer's URL. Null when the presented credential failed verification.

        - `ip_address: optional string or null`

        - `subject: optional string or null`

          The provider's verified identifier for the caller; its form depends on the provider.

        - `user_agent: optional string or null`

      - `AttestedDeviceActor object`

        An attested mobile device authenticated via Apple App Attest.

        - `type: optional "attested_device_actor"`

          default: attested_device_actor

        - `external_client_id: string`

        - `kid_hash: string`

        - `ip_address: optional string or null`

        - `user_agent: optional string or null`

    - `control: string`

      The identifier of the security control the attestation applies to, for example "oauth_conditional_access".

    - `id: optional string`

      Unique identifier for the activity e.g. 'activity_abcd1234'

    - `created_at: optional string`

      When this activity occurred.

      format: date-time

    - `organization_id: optional string or null`

      Organization ID this activity is associated with

    - `organization_uuid: optional string or null`

      Organization UUID where the activity occurred. Null when the activity is not tied to an organization (for example, login and logout events or calls to the Compliance API).

    - `previous_status: optional "accepted_risk" or "completed" or "control_failed" or "unspecified" or null`

      The status before this change; absent when action is "attested".

      - `"accepted_risk"`

        An administrator attested that the organization accepts the risk of not meeting the control.

      - `"completed"`

        An administrator attested that the organization meets the control.

      - `"control_failed"`

        An administrator attested that the organization does not meet the control.

      - `"unspecified"`

        Not used. No activity is recorded with this value.

    - `review_date: optional string or null`

      The UTC day (ISO 8601 date) on which the attestation was due to stop taking effect; absent when it had no end date or was cleared.

    - `status: optional "accepted_risk" or "completed" or "control_failed" or "unspecified" or null`

      The attested status; absent when the attestation was cleared.

      - `"accepted_risk"`

        An administrator attested that the organization accepts the risk of not meeting the control.

      - `"completed"`

        An administrator attested that the organization meets the control.

      - `"control_failed"`

        An administrator attested that the organization does not meet the control.

      - `"unspecified"`

        Not used. No activity is recorded with this value.

  - `OrgSyncDeletingSynchronizedFilesStarted object`

    Organization started deleting synchronized files.

    - `type: optional "org_sync_deleting_synchronized_files_started"`

      default: org_sync_deleting_synchronized_files_started

    - `actor: APIActor or UserActor or UnauthenticatedUserActor or 9 more`

      - `APIActor object`

        - `type: optional "api_actor"`

          default: api_actor

        - `api_key_id: string`

        - `ip_address: string`

        - `user_agent: string`

      - `UserActor object`

        - `type: optional "user_actor"`

          default: user_actor

        - `email_address: string`

          format: email

        - `ip_address: string`

        - `user_agent: string`

        - `user_id: string`

      - `UnauthenticatedUserActor object`

        - `type: optional "unauthenticated_user_actor"`

          default: unauthenticated_user_actor

        - `ip_address: string`

        - `user_agent: string`

        - `unauthenticated_email_address: optional string or null`

          format: email

      - `AnthropicActor object`

        - `type: optional "anthropic_actor"`

          default: anthropic_actor

        - `email_address: optional string or null`

          format: email

      - `SystemActor object`

        Automated background processing performed by Anthropic systems, acting
        without a user or customer credential.

        - `type: optional "system_actor"`

          default: system_actor

        - `service: optional string or null`

          Name of the automated process that performed the action, when known.

      - `AgentActor object`

        An agent acting under its own identity rather than a user's.

        - `type: optional "agent_actor"`

          default: agent_actor

        - `agent_id: string`

          The agent's ID, such as "cagt_01HX...".

      - `AdminAPIKeyActor object`

        - `type: optional "admin_api_key_actor"`

          default: admin_api_key_actor

        - `admin_api_key_id: string`

        - `ip_address: string`

        - `user_agent: string`

      - `ServiceAccountActor object`

        - `type: optional "service_account_actor"`

          default: service_account_actor

        - `ip_address: string`

        - `service_account_id: string`

        - `user_agent: string`

      - `ScimDirectorySyncActor object`

        - `type: optional "scim_directory_sync_actor"`

          default: scim_directory_sync_actor

        - `directory_id: string`

        - `workos_event_id: string`

        - `idp_connection_type: optional string or null`

      - `FederatedIdentityActor object`

        A federated external workload authenticated via a verified OIDC token.

        Carries the verified issuer, subject, and audience claims from the
        presented JWT.

        - `type: optional "federated_identity_actor"`

          default: federated_identity_actor

        - `issuer: string`

        - `subject: string`

        - `audience: optional array of string`

        - `ip_address: optional string or null`

        - `user_agent: optional string or null`

      - `FederatedActor object`

        An external identity asserted by a trusted provider — a cloud-provider
        gateway or a customer-registered federation issuer — acting without an
        Anthropic-provisioned account or service account.

        - `type: optional "federated_actor"`

          default: federated_actor

        - `provider: Aws or Azure or Gcp or Oidc`

          - `Aws object`

            Asserting party: the AWS account the organization is bound to.

            - `type: optional "aws"`

              default: aws

            - `account_id: string`

            - `signed_principal: string`

              The AWS-signed ARN of the IAM principal that requested the token.

          - `Azure object`

            Asserting party: the Azure subscription the organization is bound to.

            - `type: optional "azure"`

              default: azure

            - `subscription_id: string`

          - `Gcp object`

            Asserting party: the GCP project the organization is bound to.

            - `type: optional "gcp"`

              default: gcp

            - `project_number: string`

          - `Oidc object`

            Asserting party: a customer-registered OIDC federation issuer.

            - `type: optional "oidc"`

              default: oidc

            - `issuer: optional string or null`

              The federation issuer's URL. Null when the presented credential failed verification.

        - `ip_address: optional string or null`

        - `subject: optional string or null`

          The provider's verified identifier for the caller; its form depends on the provider.

        - `user_agent: optional string or null`

      - `AttestedDeviceActor object`

        An attested mobile device authenticated via Apple App Attest.

        - `type: optional "attested_device_actor"`

          default: attested_device_actor

        - `external_client_id: string`

        - `kid_hash: string`

        - `ip_address: optional string or null`

        - `user_agent: optional string or null`

    - `id: optional string`

      Unique identifier for the activity e.g. 'activity_abcd1234'

    - `created_at: optional string`

      When this activity occurred.

      format: date-time

    - `organization_id: optional string or null`

      Organization ID this activity is associated with

    - `organization_uuid: optional string or null`

      Organization UUID where the activity occurred. Null when the activity is not tied to an organization (for example, login and logout events or calls to the Compliance API).

  - `OrgSyncSynchronizedFilesDeleted object`

    Organization synchronized files were deleted.

    - `type: optional "org_sync_synchronized_files_deleted"`

      default: org_sync_synchronized_files_deleted

    - `actor: APIActor or UserActor or UnauthenticatedUserActor or 9 more`

      - `APIActor object`

        - `type: optional "api_actor"`

          default: api_actor

        - `api_key_id: string`

        - `ip_address: string`

        - `user_agent: string`

      - `UserActor object`

        - `type: optional "user_actor"`

          default: user_actor

        - `email_address: string`

          format: email

        - `ip_address: string`

        - `user_agent: string`

        - `user_id: string`

      - `UnauthenticatedUserActor object`

        - `type: optional "unauthenticated_user_actor"`

          default: unauthenticated_user_actor

        - `ip_address: string`

        - `user_agent: string`

        - `unauthenticated_email_address: optional string or null`

          format: email

      - `AnthropicActor object`

        - `type: optional "anthropic_actor"`

          default: anthropic_actor

        - `email_address: optional string or null`

          format: email

      - `SystemActor object`

        Automated background processing performed by Anthropic systems, acting
        without a user or customer credential.

        - `type: optional "system_actor"`

          default: system_actor

        - `service: optional string or null`

          Name of the automated process that performed the action, when known.

      - `AgentActor object`

        An agent acting under its own identity rather than a user's.

        - `type: optional "agent_actor"`

          default: agent_actor

        - `agent_id: string`

          The agent's ID, such as "cagt_01HX...".

      - `AdminAPIKeyActor object`

        - `type: optional "admin_api_key_actor"`

          default: admin_api_key_actor

        - `admin_api_key_id: string`

        - `ip_address: string`

        - `user_agent: string`

      - `ServiceAccountActor object`

        - `type: optional "service_account_actor"`

          default: service_account_actor

        - `ip_address: string`

        - `service_account_id: string`

        - `user_agent: string`

      - `ScimDirectorySyncActor object`

        - `type: optional "scim_directory_sync_actor"`

          default: scim_directory_sync_actor

        - `directory_id: string`

        - `workos_event_id: string`

        - `idp_connection_type: optional string or null`

      - `FederatedIdentityActor object`

        A federated external workload authenticated via a verified OIDC token.

        Carries the verified issuer, subject, and audience claims from the
        presented JWT.

        - `type: optional "federated_identity_actor"`

          default: federated_identity_actor

        - `issuer: string`

        - `subject: string`

        - `audience: optional array of string`

        - `ip_address: optional string or null`

        - `user_agent: optional string or null`

      - `FederatedActor object`

        An external identity asserted by a trusted provider — a cloud-provider
        gateway or a customer-registered federation issuer — acting without an
        Anthropic-provisioned account or service account.

        - `type: optional "federated_actor"`

          default: federated_actor

        - `provider: Aws or Azure or Gcp or Oidc`

          - `Aws object`

            Asserting party: the AWS account the organization is bound to.

            - `type: optional "aws"`

              default: aws

            - `account_id: string`

            - `signed_principal: string`

              The AWS-signed ARN of the IAM principal that requested the token.

          - `Azure object`

            Asserting party: the Azure subscription the organization is bound to.

            - `type: optional "azure"`

              default: azure

            - `subscription_id: string`

          - `Gcp object`

            Asserting party: the GCP project the organization is bound to.

            - `type: optional "gcp"`

              default: gcp

            - `project_number: string`

          - `Oidc object`

            Asserting party: a customer-registered OIDC federation issuer.

            - `type: optional "oidc"`

              default: oidc

            - `issuer: optional string or null`

              The federation issuer's URL. Null when the presented credential failed verification.

        - `ip_address: optional string or null`

        - `subject: optional string or null`

          The provider's verified identifier for the caller; its form depends on the provider.

        - `user_agent: optional string or null`

      - `AttestedDeviceActor object`

        An attested mobile device authenticated via Apple App Attest.

        - `type: optional "attested_device_actor"`

          default: attested_device_actor

        - `external_client_id: string`

        - `kid_hash: string`

        - `ip_address: optional string or null`

        - `user_agent: optional string or null`

    - `id: optional string`

      Unique identifier for the activity e.g. 'activity_abcd1234'

    - `created_at: optional string`

      When this activity occurred.

      format: date-time

    - `organization_id: optional string or null`

      Organization ID this activity is associated with

    - `organization_uuid: optional string or null`

      Organization UUID where the activity occurred. Null when the activity is not tied to an organization (for example, login and logout events or calls to the Compliance API).

  - `OrgTaintAdded object`

    A compliance marker (taint) was added to an organization, for example the marker that records its HIPAA configuration.

    - `type: optional "org_taint_added"`

      default: org_taint_added

    - `actor: APIActor or UserActor or UnauthenticatedUserActor or 9 more`

      - `APIActor object`

        - `type: optional "api_actor"`

          default: api_actor

        - `api_key_id: string`

        - `ip_address: string`

        - `user_agent: string`

      - `UserActor object`

        - `type: optional "user_actor"`

          default: user_actor

        - `email_address: string`

          format: email

        - `ip_address: string`

        - `user_agent: string`

        - `user_id: string`

      - `UnauthenticatedUserActor object`

        - `type: optional "unauthenticated_user_actor"`

          default: unauthenticated_user_actor

        - `ip_address: string`

        - `user_agent: string`

        - `unauthenticated_email_address: optional string or null`

          format: email

      - `AnthropicActor object`

        - `type: optional "anthropic_actor"`

          default: anthropic_actor

        - `email_address: optional string or null`

          format: email

      - `SystemActor object`

        Automated background processing performed by Anthropic systems, acting
        without a user or customer credential.

        - `type: optional "system_actor"`

          default: system_actor

        - `service: optional string or null`

          Name of the automated process that performed the action, when known.

      - `AgentActor object`

        An agent acting under its own identity rather than a user's.

        - `type: optional "agent_actor"`

          default: agent_actor

        - `agent_id: string`

          The agent's ID, such as "cagt_01HX...".

      - `AdminAPIKeyActor object`

        - `type: optional "admin_api_key_actor"`

          default: admin_api_key_actor

        - `admin_api_key_id: string`

        - `ip_address: string`

        - `user_agent: string`

      - `ServiceAccountActor object`

        - `type: optional "service_account_actor"`

          default: service_account_actor

        - `ip_address: string`

        - `service_account_id: string`

        - `user_agent: string`

      - `ScimDirectorySyncActor object`

        - `type: optional "scim_directory_sync_actor"`

          default: scim_directory_sync_actor

        - `directory_id: string`

        - `workos_event_id: string`

        - `idp_connection_type: optional string or null`

      - `FederatedIdentityActor object`

        A federated external workload authenticated via a verified OIDC token.

        Carries the verified issuer, subject, and audience claims from the
        presented JWT.

        - `type: optional "federated_identity_actor"`

          default: federated_identity_actor

        - `issuer: string`

        - `subject: string`

        - `audience: optional array of string`

        - `ip_address: optional string or null`

        - `user_agent: optional string or null`

      - `FederatedActor object`

        An external identity asserted by a trusted provider — a cloud-provider
        gateway or a customer-registered federation issuer — acting without an
        Anthropic-provisioned account or service account.

        - `type: optional "federated_actor"`

          default: federated_actor

        - `provider: Aws or Azure or Gcp or Oidc`

          - `Aws object`

            Asserting party: the AWS account the organization is bound to.

            - `type: optional "aws"`

              default: aws

            - `account_id: string`

            - `signed_principal: string`

              The AWS-signed ARN of the IAM principal that requested the token.

          - `Azure object`

            Asserting party: the Azure subscription the organization is bound to.

            - `type: optional "azure"`

              default: azure

            - `subscription_id: string`

          - `Gcp object`

            Asserting party: the GCP project the organization is bound to.

            - `type: optional "gcp"`

              default: gcp

            - `project_number: string`

          - `Oidc object`

            Asserting party: a customer-registered OIDC federation issuer.

            - `type: optional "oidc"`

              default: oidc

            - `issuer: optional string or null`

              The federation issuer's URL. Null when the presented credential failed verification.

        - `ip_address: optional string or null`

        - `subject: optional string or null`

          The provider's verified identifier for the caller; its form depends on the provider.

        - `user_agent: optional string or null`

      - `AttestedDeviceActor object`

        An attested mobile device authenticated via Apple App Attest.

        - `type: optional "attested_device_actor"`

          default: attested_device_actor

        - `external_client_id: string`

        - `kid_hash: string`

        - `ip_address: optional string or null`

        - `user_agent: optional string or null`

    - `id: optional string`

      Unique identifier for the activity e.g. 'activity_abcd1234'

    - `created_at: optional string`

      When this activity occurred.

      format: date-time

    - `organization_id: optional string or null`

      Organization ID this activity is associated with

    - `organization_uuid: optional string or null`

      Organization UUID where the activity occurred. Null when the activity is not tied to an organization (for example, login and logout events or calls to the Compliance API).

    - `taint: optional string or null`

      The marker that was added, for example the HIPAA marker.

    - `workspace_id: optional string or null`

      Tagged ID of the workspace the marker was applied to. Unset when applied at organization scope.

  - `OrgTaintRemoved object`

    A compliance marker (taint) was removed from an organization.

    - `type: optional "org_taint_removed"`

      default: org_taint_removed

    - `actor: APIActor or UserActor or UnauthenticatedUserActor or 9 more`

      - `APIActor object`

        - `type: optional "api_actor"`

          default: api_actor

        - `api_key_id: string`

        - `ip_address: string`

        - `user_agent: string`

      - `UserActor object`

        - `type: optional "user_actor"`

          default: user_actor

        - `email_address: string`

          format: email

        - `ip_address: string`

        - `user_agent: string`

        - `user_id: string`

      - `UnauthenticatedUserActor object`

        - `type: optional "unauthenticated_user_actor"`

          default: unauthenticated_user_actor

        - `ip_address: string`

        - `user_agent: string`

        - `unauthenticated_email_address: optional string or null`

          format: email

      - `AnthropicActor object`

        - `type: optional "anthropic_actor"`

          default: anthropic_actor

        - `email_address: optional string or null`

          format: email

      - `SystemActor object`

        Automated background processing performed by Anthropic systems, acting
        without a user or customer credential.

        - `type: optional "system_actor"`

          default: system_actor

        - `service: optional string or null`

          Name of the automated process that performed the action, when known.

      - `AgentActor object`

        An agent acting under its own identity rather than a user's.

        - `type: optional "agent_actor"`

          default: agent_actor

        - `agent_id: string`

          The agent's ID, such as "cagt_01HX...".

      - `AdminAPIKeyActor object`

        - `type: optional "admin_api_key_actor"`

          default: admin_api_key_actor

        - `admin_api_key_id: string`

        - `ip_address: string`

        - `user_agent: string`

      - `ServiceAccountActor object`

        - `type: optional "service_account_actor"`

          default: service_account_actor

        - `ip_address: string`

        - `service_account_id: string`

        - `user_agent: string`

      - `ScimDirectorySyncActor object`

        - `type: optional "scim_directory_sync_actor"`

          default: scim_directory_sync_actor

        - `directory_id: string`

        - `workos_event_id: string`

        - `idp_connection_type: optional string or null`

      - `FederatedIdentityActor object`

        A federated external workload authenticated via a verified OIDC token.

        Carries the verified issuer, subject, and audience claims from the
        presented JWT.

        - `type: optional "federated_identity_actor"`

          default: federated_identity_actor

        - `issuer: string`

        - `subject: string`

        - `audience: optional array of string`

        - `ip_address: optional string or null`

        - `user_agent: optional string or null`

      - `FederatedActor object`

        An external identity asserted by a trusted provider — a cloud-provider
        gateway or a customer-registered federation issuer — acting without an
        Anthropic-provisioned account or service account.

        - `type: optional "federated_actor"`

          default: federated_actor

        - `provider: Aws or Azure or Gcp or Oidc`

          - `Aws object`

            Asserting party: the AWS account the organization is bound to.

            - `type: optional "aws"`

              default: aws

            - `account_id: string`

            - `signed_principal: string`

              The AWS-signed ARN of the IAM principal that requested the token.

          - `Azure object`

            Asserting party: the Azure subscription the organization is bound to.

            - `type: optional "azure"`

              default: azure

            - `subscription_id: string`

          - `Gcp object`

            Asserting party: the GCP project the organization is bound to.

            - `type: optional "gcp"`

              default: gcp

            - `project_number: string`

          - `Oidc object`

            Asserting party: a customer-registered OIDC federation issuer.

            - `type: optional "oidc"`

              default: oidc

            - `issuer: optional string or null`

              The federation issuer's URL. Null when the presented credential failed verification.

        - `ip_address: optional string or null`

        - `subject: optional string or null`

          The provider's verified identifier for the caller; its form depends on the provider.

        - `user_agent: optional string or null`

      - `AttestedDeviceActor object`

        An attested mobile device authenticated via Apple App Attest.

        - `type: optional "attested_device_actor"`

          default: attested_device_actor

        - `external_client_id: string`

        - `kid_hash: string`

        - `ip_address: optional string or null`

        - `user_agent: optional string or null`

    - `id: optional string`

      Unique identifier for the activity e.g. 'activity_abcd1234'

    - `created_at: optional string`

      When this activity occurred.

      format: date-time

    - `organization_id: optional string or null`

      Organization ID this activity is associated with

    - `organization_uuid: optional string or null`

      Organization UUID where the activity occurred. Null when the activity is not tied to an organization (for example, login and logout events or calls to the Compliance API).

    - `taint: optional string or null`

      The marker that was removed, for example the HIPAA marker.

  - `OrgUserDeleted object`

    User was removed from organization.

    - `type: optional "org_user_deleted"`

      default: org_user_deleted

    - `actor: APIActor or UserActor or UnauthenticatedUserActor or 9 more`

      - `APIActor object`

        - `type: optional "api_actor"`

          default: api_actor

        - `api_key_id: string`

        - `ip_address: string`

        - `user_agent: string`

      - `UserActor object`

        - `type: optional "user_actor"`

          default: user_actor

        - `email_address: string`

          format: email

        - `ip_address: string`

        - `user_agent: string`

        - `user_id: string`

      - `UnauthenticatedUserActor object`

        - `type: optional "unauthenticated_user_actor"`

          default: unauthenticated_user_actor

        - `ip_address: string`

        - `user_agent: string`

        - `unauthenticated_email_address: optional string or null`

          format: email

      - `AnthropicActor object`

        - `type: optional "anthropic_actor"`

          default: anthropic_actor

        - `email_address: optional string or null`

          format: email

      - `SystemActor object`

        Automated background processing performed by Anthropic systems, acting
        without a user or customer credential.

        - `type: optional "system_actor"`

          default: system_actor

        - `service: optional string or null`

          Name of the automated process that performed the action, when known.

      - `AgentActor object`

        An agent acting under its own identity rather than a user's.

        - `type: optional "agent_actor"`

          default: agent_actor

        - `agent_id: string`

          The agent's ID, such as "cagt_01HX...".

      - `AdminAPIKeyActor object`

        - `type: optional "admin_api_key_actor"`

          default: admin_api_key_actor

        - `admin_api_key_id: string`

        - `ip_address: string`

        - `user_agent: string`

      - `ServiceAccountActor object`

        - `type: optional "service_account_actor"`

          default: service_account_actor

        - `ip_address: string`

        - `service_account_id: string`

        - `user_agent: string`

      - `ScimDirectorySyncActor object`

        - `type: optional "scim_directory_sync_actor"`

          default: scim_directory_sync_actor

        - `directory_id: string`

        - `workos_event_id: string`

        - `idp_connection_type: optional string or null`

      - `FederatedIdentityActor object`

        A federated external workload authenticated via a verified OIDC token.

        Carries the verified issuer, subject, and audience claims from the
        presented JWT.

        - `type: optional "federated_identity_actor"`

          default: federated_identity_actor

        - `issuer: string`

        - `subject: string`

        - `audience: optional array of string`

        - `ip_address: optional string or null`

        - `user_agent: optional string or null`

      - `FederatedActor object`

        An external identity asserted by a trusted provider — a cloud-provider
        gateway or a customer-registered federation issuer — acting without an
        Anthropic-provisioned account or service account.

        - `type: optional "federated_actor"`

          default: federated_actor

        - `provider: Aws or Azure or Gcp or Oidc`

          - `Aws object`

            Asserting party: the AWS account the organization is bound to.

            - `type: optional "aws"`

              default: aws

            - `account_id: string`

            - `signed_principal: string`

              The AWS-signed ARN of the IAM principal that requested the token.

          - `Azure object`

            Asserting party: the Azure subscription the organization is bound to.

            - `type: optional "azure"`

              default: azure

            - `subscription_id: string`

          - `Gcp object`

            Asserting party: the GCP project the organization is bound to.

            - `type: optional "gcp"`

              default: gcp

            - `project_number: string`

          - `Oidc object`

            Asserting party: a customer-registered OIDC federation issuer.

            - `type: optional "oidc"`

              default: oidc

            - `issuer: optional string or null`

              The federation issuer's URL. Null when the presented credential failed verification.

        - `ip_address: optional string or null`

        - `subject: optional string or null`

          The provider's verified identifier for the caller; its form depends on the provider.

        - `user_agent: optional string or null`

      - `AttestedDeviceActor object`

        An attested mobile device authenticated via Apple App Attest.

        - `type: optional "attested_device_actor"`

          default: attested_device_actor

        - `external_client_id: string`

        - `kid_hash: string`

        - `ip_address: optional string or null`

        - `user_agent: optional string or null`

    - `id: optional string`

      Unique identifier for the activity e.g. 'activity_abcd1234'

    - `created_at: optional string`

      When this activity occurred.

      format: date-time

    - `deleted_user_email: optional string or null`

      Email address of the member who was removed, when known.

    - `deleted_user_id: optional string or null`

      Tagged ID of the member who was removed from the organization, e.g. "user_01HX...".

    - `organization_id: optional string or null`

      Organization ID this activity is associated with

    - `organization_uuid: optional string or null`

      Organization UUID where the activity occurred. Null when the activity is not tied to an organization (for example, login and logout events or calls to the Compliance API).

  - `OrgUserInviteAccepted object`

    Organization user invite was accepted.

    - `type: optional "org_user_invite_accepted"`

      default: org_user_invite_accepted

    - `actor: APIActor or UserActor or UnauthenticatedUserActor or 9 more`

      - `APIActor object`

        - `type: optional "api_actor"`

          default: api_actor

        - `api_key_id: string`

        - `ip_address: string`

        - `user_agent: string`

      - `UserActor object`

        - `type: optional "user_actor"`

          default: user_actor

        - `email_address: string`

          format: email

        - `ip_address: string`

        - `user_agent: string`

        - `user_id: string`

      - `UnauthenticatedUserActor object`

        - `type: optional "unauthenticated_user_actor"`

          default: unauthenticated_user_actor

        - `ip_address: string`

        - `user_agent: string`

        - `unauthenticated_email_address: optional string or null`

          format: email

      - `AnthropicActor object`

        - `type: optional "anthropic_actor"`

          default: anthropic_actor

        - `email_address: optional string or null`

          format: email

      - `SystemActor object`

        Automated background processing performed by Anthropic systems, acting
        without a user or customer credential.

        - `type: optional "system_actor"`

          default: system_actor

        - `service: optional string or null`

          Name of the automated process that performed the action, when known.

      - `AgentActor object`

        An agent acting under its own identity rather than a user's.

        - `type: optional "agent_actor"`

          default: agent_actor

        - `agent_id: string`

          The agent's ID, such as "cagt_01HX...".

      - `AdminAPIKeyActor object`

        - `type: optional "admin_api_key_actor"`

          default: admin_api_key_actor

        - `admin_api_key_id: string`

        - `ip_address: string`

        - `user_agent: string`

      - `ServiceAccountActor object`

        - `type: optional "service_account_actor"`

          default: service_account_actor

        - `ip_address: string`

        - `service_account_id: string`

        - `user_agent: string`

      - `ScimDirectorySyncActor object`

        - `type: optional "scim_directory_sync_actor"`

          default: scim_directory_sync_actor

        - `directory_id: string`

        - `workos_event_id: string`

        - `idp_connection_type: optional string or null`

      - `FederatedIdentityActor object`

        A federated external workload authenticated via a verified OIDC token.

        Carries the verified issuer, subject, and audience claims from the
        presented JWT.

        - `type: optional "federated_identity_actor"`

          default: federated_identity_actor

        - `issuer: string`

        - `subject: string`

        - `audience: optional array of string`

        - `ip_address: optional string or null`

        - `user_agent: optional string or null`

      - `FederatedActor object`

        An external identity asserted by a trusted provider — a cloud-provider
        gateway or a customer-registered federation issuer — acting without an
        Anthropic-provisioned account or service account.

        - `type: optional "federated_actor"`

          default: federated_actor

        - `provider: Aws or Azure or Gcp or Oidc`

          - `Aws object`

            Asserting party: the AWS account the organization is bound to.

            - `type: optional "aws"`

              default: aws

            - `account_id: string`

            - `signed_principal: string`

              The AWS-signed ARN of the IAM principal that requested the token.

          - `Azure object`

            Asserting party: the Azure subscription the organization is bound to.

            - `type: optional "azure"`

              default: azure

            - `subscription_id: string`

          - `Gcp object`

            Asserting party: the GCP project the organization is bound to.

            - `type: optional "gcp"`

              default: gcp

            - `project_number: string`

          - `Oidc object`

            Asserting party: a customer-registered OIDC federation issuer.

            - `type: optional "oidc"`

              default: oidc

            - `issuer: optional string or null`

              The federation issuer's URL. Null when the presented credential failed verification.

        - `ip_address: optional string or null`

        - `subject: optional string or null`

          The provider's verified identifier for the caller; its form depends on the provider.

        - `user_agent: optional string or null`

      - `AttestedDeviceActor object`

        An attested mobile device authenticated via Apple App Attest.

        - `type: optional "attested_device_actor"`

          default: attested_device_actor

        - `external_client_id: string`

        - `kid_hash: string`

        - `ip_address: optional string or null`

        - `user_agent: optional string or null`

    - `id: optional string`

      Unique identifier for the activity e.g. 'activity_abcd1234'

    - `created_at: optional string`

      When this activity occurred.

      format: date-time

    - `invite_id: optional string or null`

      Tagged ID of the invite that was accepted.

    - `organization_id: optional string or null`

      Organization ID this activity is associated with

    - `organization_uuid: optional string or null`

      Organization UUID where the activity occurred. Null when the activity is not tied to an organization (for example, login and logout events or calls to the Compliance API).

    - `rbac_group_ids: optional array of string or null`

      RBAC group IDs the user was added to on acceptance, as confirmed by the group service (absent on rows written before this was recorded, and when the invite carried no groups)

  - `OrgUserInviteDeleted object`

    Organization user invite was deleted.

    - `type: optional "org_user_invite_deleted"`

      default: org_user_invite_deleted

    - `actor: APIActor or UserActor or UnauthenticatedUserActor or 9 more`

      - `APIActor object`

        - `type: optional "api_actor"`

          default: api_actor

        - `api_key_id: string`

        - `ip_address: string`

        - `user_agent: string`

      - `UserActor object`

        - `type: optional "user_actor"`

          default: user_actor

        - `email_address: string`

          format: email

        - `ip_address: string`

        - `user_agent: string`

        - `user_id: string`

      - `UnauthenticatedUserActor object`

        - `type: optional "unauthenticated_user_actor"`

          default: unauthenticated_user_actor

        - `ip_address: string`

        - `user_agent: string`

        - `unauthenticated_email_address: optional string or null`

          format: email

      - `AnthropicActor object`

        - `type: optional "anthropic_actor"`

          default: anthropic_actor

        - `email_address: optional string or null`

          format: email

      - `SystemActor object`

        Automated background processing performed by Anthropic systems, acting
        without a user or customer credential.

        - `type: optional "system_actor"`

          default: system_actor

        - `service: optional string or null`

          Name of the automated process that performed the action, when known.

      - `AgentActor object`

        An agent acting under its own identity rather than a user's.

        - `type: optional "agent_actor"`

          default: agent_actor

        - `agent_id: string`

          The agent's ID, such as "cagt_01HX...".

      - `AdminAPIKeyActor object`

        - `type: optional "admin_api_key_actor"`

          default: admin_api_key_actor

        - `admin_api_key_id: string`

        - `ip_address: string`

        - `user_agent: string`

      - `ServiceAccountActor object`

        - `type: optional "service_account_actor"`

          default: service_account_actor

        - `ip_address: string`

        - `service_account_id: string`

        - `user_agent: string`

      - `ScimDirectorySyncActor object`

        - `type: optional "scim_directory_sync_actor"`

          default: scim_directory_sync_actor

        - `directory_id: string`

        - `workos_event_id: string`

        - `idp_connection_type: optional string or null`

      - `FederatedIdentityActor object`

        A federated external workload authenticated via a verified OIDC token.

        Carries the verified issuer, subject, and audience claims from the
        presented JWT.

        - `type: optional "federated_identity_actor"`

          default: federated_identity_actor

        - `issuer: string`

        - `subject: string`

        - `audience: optional array of string`

        - `ip_address: optional string or null`

        - `user_agent: optional string or null`

      - `FederatedActor object`

        An external identity asserted by a trusted provider — a cloud-provider
        gateway or a customer-registered federation issuer — acting without an
        Anthropic-provisioned account or service account.

        - `type: optional "federated_actor"`

          default: federated_actor

        - `provider: Aws or Azure or Gcp or Oidc`

          - `Aws object`

            Asserting party: the AWS account the organization is bound to.

            - `type: optional "aws"`

              default: aws

            - `account_id: string`

            - `signed_principal: string`

              The AWS-signed ARN of the IAM principal that requested the token.

          - `Azure object`

            Asserting party: the Azure subscription the organization is bound to.

            - `type: optional "azure"`

              default: azure

            - `subscription_id: string`

          - `Gcp object`

            Asserting party: the GCP project the organization is bound to.

            - `type: optional "gcp"`

              default: gcp

            - `project_number: string`

          - `Oidc object`

            Asserting party: a customer-registered OIDC federation issuer.

            - `type: optional "oidc"`

              default: oidc

            - `issuer: optional string or null`

              The federation issuer's URL. Null when the presented credential failed verification.

        - `ip_address: optional string or null`

        - `subject: optional string or null`

          The provider's verified identifier for the caller; its form depends on the provider.

        - `user_agent: optional string or null`

      - `AttestedDeviceActor object`

        An attested mobile device authenticated via Apple App Attest.

        - `type: optional "attested_device_actor"`

          default: attested_device_actor

        - `external_client_id: string`

        - `kid_hash: string`

        - `ip_address: optional string or null`

        - `user_agent: optional string or null`

    - `id: optional string`

      Unique identifier for the activity e.g. 'activity_abcd1234'

    - `created_at: optional string`

      When this activity occurred.

      format: date-time

    - `invite_id: optional string or null`

      Tagged ID of the invite that was deleted.

    - `organization_id: optional string or null`

      Organization ID this activity is associated with

    - `organization_uuid: optional string or null`

      Organization UUID where the activity occurred. Null when the activity is not tied to an organization (for example, login and logout events or calls to the Compliance API).

  - `OrgUserInviteReSent object`

    Organization user invite was re-sent.

    - `type: optional "org_user_invite_re_sent"`

      default: org_user_invite_re_sent

    - `actor: APIActor or UserActor or UnauthenticatedUserActor or 9 more`

      - `APIActor object`

        - `type: optional "api_actor"`

          default: api_actor

        - `api_key_id: string`

        - `ip_address: string`

        - `user_agent: string`

      - `UserActor object`

        - `type: optional "user_actor"`

          default: user_actor

        - `email_address: string`

          format: email

        - `ip_address: string`

        - `user_agent: string`

        - `user_id: string`

      - `UnauthenticatedUserActor object`

        - `type: optional "unauthenticated_user_actor"`

          default: unauthenticated_user_actor

        - `ip_address: string`

        - `user_agent: string`

        - `unauthenticated_email_address: optional string or null`

          format: email

      - `AnthropicActor object`

        - `type: optional "anthropic_actor"`

          default: anthropic_actor

        - `email_address: optional string or null`

          format: email

      - `SystemActor object`

        Automated background processing performed by Anthropic systems, acting
        without a user or customer credential.

        - `type: optional "system_actor"`

          default: system_actor

        - `service: optional string or null`

          Name of the automated process that performed the action, when known.

      - `AgentActor object`

        An agent acting under its own identity rather than a user's.

        - `type: optional "agent_actor"`

          default: agent_actor

        - `agent_id: string`

          The agent's ID, such as "cagt_01HX...".

      - `AdminAPIKeyActor object`

        - `type: optional "admin_api_key_actor"`

          default: admin_api_key_actor

        - `admin_api_key_id: string`

        - `ip_address: string`

        - `user_agent: string`

      - `ServiceAccountActor object`

        - `type: optional "service_account_actor"`

          default: service_account_actor

        - `ip_address: string`

        - `service_account_id: string`

        - `user_agent: string`

      - `ScimDirectorySyncActor object`

        - `type: optional "scim_directory_sync_actor"`

          default: scim_directory_sync_actor

        - `directory_id: string`

        - `workos_event_id: string`

        - `idp_connection_type: optional string or null`

      - `FederatedIdentityActor object`

        A federated external workload authenticated via a verified OIDC token.

        Carries the verified issuer, subject, and audience claims from the
        presented JWT.

        - `type: optional "federated_identity_actor"`

          default: federated_identity_actor

        - `issuer: string`

        - `subject: string`

        - `audience: optional array of string`

        - `ip_address: optional string or null`

        - `user_agent: optional string or null`

      - `FederatedActor object`

        An external identity asserted by a trusted provider — a cloud-provider
        gateway or a customer-registered federation issuer — acting without an
        Anthropic-provisioned account or service account.

        - `type: optional "federated_actor"`

          default: federated_actor

        - `provider: Aws or Azure or Gcp or Oidc`

          - `Aws object`

            Asserting party: the AWS account the organization is bound to.

            - `type: optional "aws"`

              default: aws

            - `account_id: string`

            - `signed_principal: string`

              The AWS-signed ARN of the IAM principal that requested the token.

          - `Azure object`

            Asserting party: the Azure subscription the organization is bound to.

            - `type: optional "azure"`

              default: azure

            - `subscription_id: string`

          - `Gcp object`

            Asserting party: the GCP project the organization is bound to.

            - `type: optional "gcp"`

              default: gcp

            - `project_number: string`

          - `Oidc object`

            Asserting party: a customer-registered OIDC federation issuer.

            - `type: optional "oidc"`

              default: oidc

            - `issuer: optional string or null`

              The federation issuer's URL. Null when the presented credential failed verification.

        - `ip_address: optional string or null`

        - `subject: optional string or null`

          The provider's verified identifier for the caller; its form depends on the provider.

        - `user_agent: optional string or null`

      - `AttestedDeviceActor object`

        An attested mobile device authenticated via Apple App Attest.

        - `type: optional "attested_device_actor"`

          default: attested_device_actor

        - `external_client_id: string`

        - `kid_hash: string`

        - `ip_address: optional string or null`

        - `user_agent: optional string or null`

    - `id: optional string`

      Unique identifier for the activity e.g. 'activity_abcd1234'

    - `created_at: optional string`

      When this activity occurred.

      format: date-time

    - `invited_email: optional string or null`

      Email address the invite was re-sent to.

    - `invited_role: optional string or null`

      Role the invited user will receive on joining

    - `invited_seat_tier: optional string or null`

      Seat tier the invited user will receive on joining

    - `organization_id: optional string or null`

      Organization ID this activity is associated with

    - `organization_uuid: optional string or null`

      Organization UUID where the activity occurred. Null when the activity is not tied to an organization (for example, login and logout events or calls to the Compliance API).

  - `OrgUserInviteRejected object`

    Organization user invite was rejected.

    - `type: optional "org_user_invite_rejected"`

      default: org_user_invite_rejected

    - `actor: APIActor or UserActor or UnauthenticatedUserActor or 9 more`

      - `APIActor object`

        - `type: optional "api_actor"`

          default: api_actor

        - `api_key_id: string`

        - `ip_address: string`

        - `user_agent: string`

      - `UserActor object`

        - `type: optional "user_actor"`

          default: user_actor

        - `email_address: string`

          format: email

        - `ip_address: string`

        - `user_agent: string`

        - `user_id: string`

      - `UnauthenticatedUserActor object`

        - `type: optional "unauthenticated_user_actor"`

          default: unauthenticated_user_actor

        - `ip_address: string`

        - `user_agent: string`

        - `unauthenticated_email_address: optional string or null`

          format: email

      - `AnthropicActor object`

        - `type: optional "anthropic_actor"`

          default: anthropic_actor

        - `email_address: optional string or null`

          format: email

      - `SystemActor object`

        Automated background processing performed by Anthropic systems, acting
        without a user or customer credential.

        - `type: optional "system_actor"`

          default: system_actor

        - `service: optional string or null`

          Name of the automated process that performed the action, when known.

      - `AgentActor object`

        An agent acting under its own identity rather than a user's.

        - `type: optional "agent_actor"`

          default: agent_actor

        - `agent_id: string`

          The agent's ID, such as "cagt_01HX...".

      - `AdminAPIKeyActor object`

        - `type: optional "admin_api_key_actor"`

          default: admin_api_key_actor

        - `admin_api_key_id: string`

        - `ip_address: string`

        - `user_agent: string`

      - `ServiceAccountActor object`

        - `type: optional "service_account_actor"`

          default: service_account_actor

        - `ip_address: string`

        - `service_account_id: string`

        - `user_agent: string`

      - `ScimDirectorySyncActor object`

        - `type: optional "scim_directory_sync_actor"`

          default: scim_directory_sync_actor

        - `directory_id: string`

        - `workos_event_id: string`

        - `idp_connection_type: optional string or null`

      - `FederatedIdentityActor object`

        A federated external workload authenticated via a verified OIDC token.

        Carries the verified issuer, subject, and audience claims from the
        presented JWT.

        - `type: optional "federated_identity_actor"`

          default: federated_identity_actor

        - `issuer: string`

        - `subject: string`

        - `audience: optional array of string`

        - `ip_address: optional string or null`

        - `user_agent: optional string or null`

      - `FederatedActor object`

        An external identity asserted by a trusted provider — a cloud-provider
        gateway or a customer-registered federation issuer — acting without an
        Anthropic-provisioned account or service account.

        - `type: optional "federated_actor"`

          default: federated_actor

        - `provider: Aws or Azure or Gcp or Oidc`

          - `Aws object`

            Asserting party: the AWS account the organization is bound to.

            - `type: optional "aws"`

              default: aws

            - `account_id: string`

            - `signed_principal: string`

              The AWS-signed ARN of the IAM principal that requested the token.

          - `Azure object`

            Asserting party: the Azure subscription the organization is bound to.

            - `type: optional "azure"`

              default: azure

            - `subscription_id: string`

          - `Gcp object`

            Asserting party: the GCP project the organization is bound to.

            - `type: optional "gcp"`

              default: gcp

            - `project_number: string`

          - `Oidc object`

            Asserting party: a customer-registered OIDC federation issuer.

            - `type: optional "oidc"`

              default: oidc

            - `issuer: optional string or null`

              The federation issuer's URL. Null when the presented credential failed verification.

        - `ip_address: optional string or null`

        - `subject: optional string or null`

          The provider's verified identifier for the caller; its form depends on the provider.

        - `user_agent: optional string or null`

      - `AttestedDeviceActor object`

        An attested mobile device authenticated via Apple App Attest.

        - `type: optional "attested_device_actor"`

          default: attested_device_actor

        - `external_client_id: string`

        - `kid_hash: string`

        - `ip_address: optional string or null`

        - `user_agent: optional string or null`

    - `id: optional string`

      Unique identifier for the activity e.g. 'activity_abcd1234'

    - `created_at: optional string`

      When this activity occurred.

      format: date-time

    - `invite_id: optional string or null`

      Tagged ID of the invite that was rejected.

    - `organization_id: optional string or null`

      Organization ID this activity is associated with

    - `organization_uuid: optional string or null`

      Organization UUID where the activity occurred. Null when the activity is not tied to an organization (for example, login and logout events or calls to the Compliance API).

  - `OrgUserInviteSent object`

    Organization user invite was sent.

    - `type: optional "org_user_invite_sent"`

      default: org_user_invite_sent

    - `actor: APIActor or UserActor or UnauthenticatedUserActor or 9 more`

      - `APIActor object`

        - `type: optional "api_actor"`

          default: api_actor

        - `api_key_id: string`

        - `ip_address: string`

        - `user_agent: string`

      - `UserActor object`

        - `type: optional "user_actor"`

          default: user_actor

        - `email_address: string`

          format: email

        - `ip_address: string`

        - `user_agent: string`

        - `user_id: string`

      - `UnauthenticatedUserActor object`

        - `type: optional "unauthenticated_user_actor"`

          default: unauthenticated_user_actor

        - `ip_address: string`

        - `user_agent: string`

        - `unauthenticated_email_address: optional string or null`

          format: email

      - `AnthropicActor object`

        - `type: optional "anthropic_actor"`

          default: anthropic_actor

        - `email_address: optional string or null`

          format: email

      - `SystemActor object`

        Automated background processing performed by Anthropic systems, acting
        without a user or customer credential.

        - `type: optional "system_actor"`

          default: system_actor

        - `service: optional string or null`

          Name of the automated process that performed the action, when known.

      - `AgentActor object`

        An agent acting under its own identity rather than a user's.

        - `type: optional "agent_actor"`

          default: agent_actor

        - `agent_id: string`

          The agent's ID, such as "cagt_01HX...".

      - `AdminAPIKeyActor object`

        - `type: optional "admin_api_key_actor"`

          default: admin_api_key_actor

        - `admin_api_key_id: string`

        - `ip_address: string`

        - `user_agent: string`

      - `ServiceAccountActor object`

        - `type: optional "service_account_actor"`

          default: service_account_actor

        - `ip_address: string`

        - `service_account_id: string`

        - `user_agent: string`

      - `ScimDirectorySyncActor object`

        - `type: optional "scim_directory_sync_actor"`

          default: scim_directory_sync_actor

        - `directory_id: string`

        - `workos_event_id: string`

        - `idp_connection_type: optional string or null`

      - `FederatedIdentityActor object`

        A federated external workload authenticated via a verified OIDC token.

        Carries the verified issuer, subject, and audience claims from the
        presented JWT.

        - `type: optional "federated_identity_actor"`

          default: federated_identity_actor

        - `issuer: string`

        - `subject: string`

        - `audience: optional array of string`

        - `ip_address: optional string or null`

        - `user_agent: optional string or null`

      - `FederatedActor object`

        An external identity asserted by a trusted provider — a cloud-provider
        gateway or a customer-registered federation issuer — acting without an
        Anthropic-provisioned account or service account.

        - `type: optional "federated_actor"`

          default: federated_actor

        - `provider: Aws or Azure or Gcp or Oidc`

          - `Aws object`

            Asserting party: the AWS account the organization is bound to.

            - `type: optional "aws"`

              default: aws

            - `account_id: string`

            - `signed_principal: string`

              The AWS-signed ARN of the IAM principal that requested the token.

          - `Azure object`

            Asserting party: the Azure subscription the organization is bound to.

            - `type: optional "azure"`

              default: azure

            - `subscription_id: string`

          - `Gcp object`

            Asserting party: the GCP project the organization is bound to.

            - `type: optional "gcp"`

              default: gcp

            - `project_number: string`

          - `Oidc object`

            Asserting party: a customer-registered OIDC federation issuer.

            - `type: optional "oidc"`

              default: oidc

            - `issuer: optional string or null`

              The federation issuer's URL. Null when the presented credential failed verification.

        - `ip_address: optional string or null`

        - `subject: optional string or null`

          The provider's verified identifier for the caller; its form depends on the provider.

        - `user_agent: optional string or null`

      - `AttestedDeviceActor object`

        An attested mobile device authenticated via Apple App Attest.

        - `type: optional "attested_device_actor"`

          default: attested_device_actor

        - `external_client_id: string`

        - `kid_hash: string`

        - `ip_address: optional string or null`

        - `user_agent: optional string or null`

    - `id: optional string`

      Unique identifier for the activity e.g. 'activity_abcd1234'

    - `created_at: optional string`

      When this activity occurred.

      format: date-time

    - `invited_email: optional string or null`

      Email address the invite was sent to.

    - `invited_rbac_group_ids: optional array of string or null`

      RBAC group IDs the invited user will be added to on joining

    - `invited_role: optional string or null`

      Role the invited user will receive on joining.

    - `invited_seat_tier: optional string or null`

      Seat tier the invited user will receive on joining

    - `organization_id: optional string or null`

      Organization ID this activity is associated with

    - `organization_uuid: optional string or null`

      Organization UUID where the activity occurred. Null when the activity is not tied to an organization (for example, login and logout events or calls to the Compliance API).

  - `OrgUserLeft object`

    User removed themselves from organization.

    - `type: optional "org_user_left"`

      default: org_user_left

    - `actor: APIActor or UserActor or UnauthenticatedUserActor or 9 more`

      - `APIActor object`

        - `type: optional "api_actor"`

          default: api_actor

        - `api_key_id: string`

        - `ip_address: string`

        - `user_agent: string`

      - `UserActor object`

        - `type: optional "user_actor"`

          default: user_actor

        - `email_address: string`

          format: email

        - `ip_address: string`

        - `user_agent: string`

        - `user_id: string`

      - `UnauthenticatedUserActor object`

        - `type: optional "unauthenticated_user_actor"`

          default: unauthenticated_user_actor

        - `ip_address: string`

        - `user_agent: string`

        - `unauthenticated_email_address: optional string or null`

          format: email

      - `AnthropicActor object`

        - `type: optional "anthropic_actor"`

          default: anthropic_actor

        - `email_address: optional string or null`

          format: email

      - `SystemActor object`

        Automated background processing performed by Anthropic systems, acting
        without a user or customer credential.

        - `type: optional "system_actor"`

          default: system_actor

        - `service: optional string or null`

          Name of the automated process that performed the action, when known.

      - `AgentActor object`

        An agent acting under its own identity rather than a user's.

        - `type: optional "agent_actor"`

          default: agent_actor

        - `agent_id: string`

          The agent's ID, such as "cagt_01HX...".

      - `AdminAPIKeyActor object`

        - `type: optional "admin_api_key_actor"`

          default: admin_api_key_actor

        - `admin_api_key_id: string`

        - `ip_address: string`

        - `user_agent: string`

      - `ServiceAccountActor object`

        - `type: optional "service_account_actor"`

          default: service_account_actor

        - `ip_address: string`

        - `service_account_id: string`

        - `user_agent: string`

      - `ScimDirectorySyncActor object`

        - `type: optional "scim_directory_sync_actor"`

          default: scim_directory_sync_actor

        - `directory_id: string`

        - `workos_event_id: string`

        - `idp_connection_type: optional string or null`

      - `FederatedIdentityActor object`

        A federated external workload authenticated via a verified OIDC token.

        Carries the verified issuer, subject, and audience claims from the
        presented JWT.

        - `type: optional "federated_identity_actor"`

          default: federated_identity_actor

        - `issuer: string`

        - `subject: string`

        - `audience: optional array of string`

        - `ip_address: optional string or null`

        - `user_agent: optional string or null`

      - `FederatedActor object`

        An external identity asserted by a trusted provider — a cloud-provider
        gateway or a customer-registered federation issuer — acting without an
        Anthropic-provisioned account or service account.

        - `type: optional "federated_actor"`

          default: federated_actor

        - `provider: Aws or Azure or Gcp or Oidc`

          - `Aws object`

            Asserting party: the AWS account the organization is bound to.

            - `type: optional "aws"`

              default: aws

            - `account_id: string`

            - `signed_principal: string`

              The AWS-signed ARN of the IAM principal that requested the token.

          - `Azure object`

            Asserting party: the Azure subscription the organization is bound to.

            - `type: optional "azure"`

              default: azure

            - `subscription_id: string`

          - `Gcp object`

            Asserting party: the GCP project the organization is bound to.

            - `type: optional "gcp"`

              default: gcp

            - `project_number: string`

          - `Oidc object`

            Asserting party: a customer-registered OIDC federation issuer.

            - `type: optional "oidc"`

              default: oidc

            - `issuer: optional string or null`

              The federation issuer's URL. Null when the presented credential failed verification.

        - `ip_address: optional string or null`

        - `subject: optional string or null`

          The provider's verified identifier for the caller; its form depends on the provider.

        - `user_agent: optional string or null`

      - `AttestedDeviceActor object`

        An attested mobile device authenticated via Apple App Attest.

        - `type: optional "attested_device_actor"`

          default: attested_device_actor

        - `external_client_id: string`

        - `kid_hash: string`

        - `ip_address: optional string or null`

        - `user_agent: optional string or null`

    - `id: optional string`

      Unique identifier for the activity e.g. 'activity_abcd1234'

    - `created_at: optional string`

      When this activity occurred.

      format: date-time

    - `organization_id: optional string or null`

      Organization ID this activity is associated with

    - `organization_uuid: optional string or null`

      Organization UUID where the activity occurred. Null when the activity is not tied to an organization (for example, login and logout events or calls to the Compliance API).

    - `previous_role: optional string or null`

      The role the member held in the organization before leaving, e.g. "user" or "admin".

  - `OrgUserSharesRetained object`

    A member left or was removed from the organization while projects, skills, plugins, or chats they had shared were still shared, and those shares were kept.

    - `type: optional "org_user_shares_retained"`

      default: org_user_shares_retained

    - `actor: APIActor or UserActor or UnauthenticatedUserActor or 9 more`

      - `APIActor object`

        - `type: optional "api_actor"`

          default: api_actor

        - `api_key_id: string`

        - `ip_address: string`

        - `user_agent: string`

      - `UserActor object`

        - `type: optional "user_actor"`

          default: user_actor

        - `email_address: string`

          format: email

        - `ip_address: string`

        - `user_agent: string`

        - `user_id: string`

      - `UnauthenticatedUserActor object`

        - `type: optional "unauthenticated_user_actor"`

          default: unauthenticated_user_actor

        - `ip_address: string`

        - `user_agent: string`

        - `unauthenticated_email_address: optional string or null`

          format: email

      - `AnthropicActor object`

        - `type: optional "anthropic_actor"`

          default: anthropic_actor

        - `email_address: optional string or null`

          format: email

      - `SystemActor object`

        Automated background processing performed by Anthropic systems, acting
        without a user or customer credential.

        - `type: optional "system_actor"`

          default: system_actor

        - `service: optional string or null`

          Name of the automated process that performed the action, when known.

      - `AgentActor object`

        An agent acting under its own identity rather than a user's.

        - `type: optional "agent_actor"`

          default: agent_actor

        - `agent_id: string`

          The agent's ID, such as "cagt_01HX...".

      - `AdminAPIKeyActor object`

        - `type: optional "admin_api_key_actor"`

          default: admin_api_key_actor

        - `admin_api_key_id: string`

        - `ip_address: string`

        - `user_agent: string`

      - `ServiceAccountActor object`

        - `type: optional "service_account_actor"`

          default: service_account_actor

        - `ip_address: string`

        - `service_account_id: string`

        - `user_agent: string`

      - `ScimDirectorySyncActor object`

        - `type: optional "scim_directory_sync_actor"`

          default: scim_directory_sync_actor

        - `directory_id: string`

        - `workos_event_id: string`

        - `idp_connection_type: optional string or null`

      - `FederatedIdentityActor object`

        A federated external workload authenticated via a verified OIDC token.

        Carries the verified issuer, subject, and audience claims from the
        presented JWT.

        - `type: optional "federated_identity_actor"`

          default: federated_identity_actor

        - `issuer: string`

        - `subject: string`

        - `audience: optional array of string`

        - `ip_address: optional string or null`

        - `user_agent: optional string or null`

      - `FederatedActor object`

        An external identity asserted by a trusted provider — a cloud-provider
        gateway or a customer-registered federation issuer — acting without an
        Anthropic-provisioned account or service account.

        - `type: optional "federated_actor"`

          default: federated_actor

        - `provider: Aws or Azure or Gcp or Oidc`

          - `Aws object`

            Asserting party: the AWS account the organization is bound to.

            - `type: optional "aws"`

              default: aws

            - `account_id: string`

            - `signed_principal: string`

              The AWS-signed ARN of the IAM principal that requested the token.

          - `Azure object`

            Asserting party: the Azure subscription the organization is bound to.

            - `type: optional "azure"`

              default: azure

            - `subscription_id: string`

          - `Gcp object`

            Asserting party: the GCP project the organization is bound to.

            - `type: optional "gcp"`

              default: gcp

            - `project_number: string`

          - `Oidc object`

            Asserting party: a customer-registered OIDC federation issuer.

            - `type: optional "oidc"`

              default: oidc

            - `issuer: optional string or null`

              The federation issuer's URL. Null when the presented credential failed verification.

        - `ip_address: optional string or null`

        - `subject: optional string or null`

          The provider's verified identifier for the caller; its form depends on the provider.

        - `user_agent: optional string or null`

      - `AttestedDeviceActor object`

        An attested mobile device authenticated via Apple App Attest.

        - `type: optional "attested_device_actor"`

          default: attested_device_actor

        - `external_client_id: string`

        - `kid_hash: string`

        - `ip_address: optional string or null`

        - `user_agent: optional string or null`

    - `resource_count: number`

      Number of distinct resources the member had shared that are still shared, counted up to a fixed limit, so a lower bound when `truncated` is true; it can exceed the number of IDs listed below.

    - `share_count: number`

      Number of shares kept across those resources (one per audience a resource is shared with), counted up to the same limit, so a lower bound when `truncated` is true.

    - `truncated: boolean`

      True when the ID lists do not include every still-shared resource or the counts stopped at their limit.

    - `user_id: string`

      Tagged ID of the member who left or was removed.

    - `id: optional string`

      Unique identifier for the activity e.g. 'activity_abcd1234'

    - `claude_chat_ids: optional array of string`

      Tagged IDs of chats among those resources.

    - `claude_project_ids: optional array of string`

      Tagged IDs of projects among those resources; the four ID lists hold at most the first 50 resources between them.

    - `created_at: optional string`

      When this activity occurred.

      format: date-time

    - `organization_id: optional string or null`

      Organization ID this activity is associated with

    - `organization_uuid: optional string or null`

      Organization UUID where the activity occurred. Null when the activity is not tied to an organization (for example, login and logout events or calls to the Compliance API).

    - `plugin_ids: optional array of string`

      Tagged IDs of plugins among those resources.

    - `skill_ids: optional array of string`

      Tagged IDs of skills among those resources.

  - `OrgUserTrustedDevicesRevoked object`

    An organization admin revoked a member's trusted devices and signed the member out of all active sessions.

    - `type: optional "org_user_trusted_devices_revoked"`

      default: org_user_trusted_devices_revoked

    - `actor: APIActor or UserActor or UnauthenticatedUserActor or 9 more`

      - `APIActor object`

        - `type: optional "api_actor"`

          default: api_actor

        - `api_key_id: string`

        - `ip_address: string`

        - `user_agent: string`

      - `UserActor object`

        - `type: optional "user_actor"`

          default: user_actor

        - `email_address: string`

          format: email

        - `ip_address: string`

        - `user_agent: string`

        - `user_id: string`

      - `UnauthenticatedUserActor object`

        - `type: optional "unauthenticated_user_actor"`

          default: unauthenticated_user_actor

        - `ip_address: string`

        - `user_agent: string`

        - `unauthenticated_email_address: optional string or null`

          format: email

      - `AnthropicActor object`

        - `type: optional "anthropic_actor"`

          default: anthropic_actor

        - `email_address: optional string or null`

          format: email

      - `SystemActor object`

        Automated background processing performed by Anthropic systems, acting
        without a user or customer credential.

        - `type: optional "system_actor"`

          default: system_actor

        - `service: optional string or null`

          Name of the automated process that performed the action, when known.

      - `AgentActor object`

        An agent acting under its own identity rather than a user's.

        - `type: optional "agent_actor"`

          default: agent_actor

        - `agent_id: string`

          The agent's ID, such as "cagt_01HX...".

      - `AdminAPIKeyActor object`

        - `type: optional "admin_api_key_actor"`

          default: admin_api_key_actor

        - `admin_api_key_id: string`

        - `ip_address: string`

        - `user_agent: string`

      - `ServiceAccountActor object`

        - `type: optional "service_account_actor"`

          default: service_account_actor

        - `ip_address: string`

        - `service_account_id: string`

        - `user_agent: string`

      - `ScimDirectorySyncActor object`

        - `type: optional "scim_directory_sync_actor"`

          default: scim_directory_sync_actor

        - `directory_id: string`

        - `workos_event_id: string`

        - `idp_connection_type: optional string or null`

      - `FederatedIdentityActor object`

        A federated external workload authenticated via a verified OIDC token.

        Carries the verified issuer, subject, and audience claims from the
        presented JWT.

        - `type: optional "federated_identity_actor"`

          default: federated_identity_actor

        - `issuer: string`

        - `subject: string`

        - `audience: optional array of string`

        - `ip_address: optional string or null`

        - `user_agent: optional string or null`

      - `FederatedActor object`

        An external identity asserted by a trusted provider — a cloud-provider
        gateway or a customer-registered federation issuer — acting without an
        Anthropic-provisioned account or service account.

        - `type: optional "federated_actor"`

          default: federated_actor

        - `provider: Aws or Azure or Gcp or Oidc`

          - `Aws object`

            Asserting party: the AWS account the organization is bound to.

            - `type: optional "aws"`

              default: aws

            - `account_id: string`

            - `signed_principal: string`

              The AWS-signed ARN of the IAM principal that requested the token.

          - `Azure object`

            Asserting party: the Azure subscription the organization is bound to.

            - `type: optional "azure"`

              default: azure

            - `subscription_id: string`

          - `Gcp object`

            Asserting party: the GCP project the organization is bound to.

            - `type: optional "gcp"`

              default: gcp

            - `project_number: string`

          - `Oidc object`

            Asserting party: a customer-registered OIDC federation issuer.

            - `type: optional "oidc"`

              default: oidc

            - `issuer: optional string or null`

              The federation issuer's URL. Null when the presented credential failed verification.

        - `ip_address: optional string or null`

        - `subject: optional string or null`

          The provider's verified identifier for the caller; its form depends on the provider.

        - `user_agent: optional string or null`

      - `AttestedDeviceActor object`

        An attested mobile device authenticated via Apple App Attest.

        - `type: optional "attested_device_actor"`

          default: attested_device_actor

        - `external_client_id: string`

        - `kid_hash: string`

        - `ip_address: optional string or null`

        - `user_agent: optional string or null`

    - `completed: boolean`

      Whether the operation completed fully. False records an attempt that revoked the counted credentials but failed before finishing.

    - `devices_revoked_count: number`

      Number of trusted devices revoked

    - `sessions_revoked_count: number`

      Number of active sessions the member was signed out of

    - `user_id: string`

      Tagged ID of the member whose trusted devices were revoked

    - `id: optional string`

      Unique identifier for the activity e.g. 'activity_abcd1234'

    - `created_at: optional string`

      When this activity occurred.

      format: date-time

    - `organization_id: optional string or null`

      Organization ID this activity is associated with

    - `organization_uuid: optional string or null`

      Organization UUID where the activity occurred. Null when the activity is not tied to an organization (for example, login and logout events or calls to the Compliance API).

  - `OrgUserViewed object`

    An organization user was viewed.

    - `type: optional "org_user_viewed"`

      default: org_user_viewed

    - `actor: APIActor or UserActor or UnauthenticatedUserActor or 9 more`

      - `APIActor object`

        - `type: optional "api_actor"`

          default: api_actor

        - `api_key_id: string`

        - `ip_address: string`

        - `user_agent: string`

      - `UserActor object`

        - `type: optional "user_actor"`

          default: user_actor

        - `email_address: string`

          format: email

        - `ip_address: string`

        - `user_agent: string`

        - `user_id: string`

      - `UnauthenticatedUserActor object`

        - `type: optional "unauthenticated_user_actor"`

          default: unauthenticated_user_actor

        - `ip_address: string`

        - `user_agent: string`

        - `unauthenticated_email_address: optional string or null`

          format: email

      - `AnthropicActor object`

        - `type: optional "anthropic_actor"`

          default: anthropic_actor

        - `email_address: optional string or null`

          format: email

      - `SystemActor object`

        Automated background processing performed by Anthropic systems, acting
        without a user or customer credential.

        - `type: optional "system_actor"`

          default: system_actor

        - `service: optional string or null`

          Name of the automated process that performed the action, when known.

      - `AgentActor object`

        An agent acting under its own identity rather than a user's.

        - `type: optional "agent_actor"`

          default: agent_actor

        - `agent_id: string`

          The agent's ID, such as "cagt_01HX...".

      - `AdminAPIKeyActor object`

        - `type: optional "admin_api_key_actor"`

          default: admin_api_key_actor

        - `admin_api_key_id: string`

        - `ip_address: string`

        - `user_agent: string`

      - `ServiceAccountActor object`

        - `type: optional "service_account_actor"`

          default: service_account_actor

        - `ip_address: string`

        - `service_account_id: string`

        - `user_agent: string`

      - `ScimDirectorySyncActor object`

        - `type: optional "scim_directory_sync_actor"`

          default: scim_directory_sync_actor

        - `directory_id: string`

        - `workos_event_id: string`

        - `idp_connection_type: optional string or null`

      - `FederatedIdentityActor object`

        A federated external workload authenticated via a verified OIDC token.

        Carries the verified issuer, subject, and audience claims from the
        presented JWT.

        - `type: optional "federated_identity_actor"`

          default: federated_identity_actor

        - `issuer: string`

        - `subject: string`

        - `audience: optional array of string`

        - `ip_address: optional string or null`

        - `user_agent: optional string or null`

      - `FederatedActor object`

        An external identity asserted by a trusted provider — a cloud-provider
        gateway or a customer-registered federation issuer — acting without an
        Anthropic-provisioned account or service account.

        - `type: optional "federated_actor"`

          default: federated_actor

        - `provider: Aws or Azure or Gcp or Oidc`

          - `Aws object`

            Asserting party: the AWS account the organization is bound to.

            - `type: optional "aws"`

              default: aws

            - `account_id: string`

            - `signed_principal: string`

              The AWS-signed ARN of the IAM principal that requested the token.

          - `Azure object`

            Asserting party: the Azure subscription the organization is bound to.

            - `type: optional "azure"`

              default: azure

            - `subscription_id: string`

          - `Gcp object`

            Asserting party: the GCP project the organization is bound to.

            - `type: optional "gcp"`

              default: gcp

            - `project_number: string`

          - `Oidc object`

            Asserting party: a customer-registered OIDC federation issuer.

            - `type: optional "oidc"`

              default: oidc

            - `issuer: optional string or null`

              The federation issuer's URL. Null when the presented credential failed verification.

        - `ip_address: optional string or null`

        - `subject: optional string or null`

          The provider's verified identifier for the caller; its form depends on the provider.

        - `user_agent: optional string or null`

      - `AttestedDeviceActor object`

        An attested mobile device authenticated via Apple App Attest.

        - `type: optional "attested_device_actor"`

          default: attested_device_actor

        - `external_client_id: string`

        - `kid_hash: string`

        - `ip_address: optional string or null`

        - `user_agent: optional string or null`

    - `user_id: string`

      Tagged ID of the viewed user

    - `id: optional string`

      Unique identifier for the activity e.g. 'activity_abcd1234'

    - `created_at: optional string`

      When this activity occurred.

      format: date-time

    - `organization_id: optional string or null`

      Organization ID this activity is associated with

    - `organization_uuid: optional string or null`

      Organization UUID where the activity occurred. Null when the activity is not tied to an organization (for example, login and logout events or calls to the Compliance API).

  - `OrgUsersListed object`

    Organization users were listed.

    - `type: optional "org_users_listed"`

      default: org_users_listed

    - `actor: APIActor or UserActor or UnauthenticatedUserActor or 9 more`

      - `APIActor object`

        - `type: optional "api_actor"`

          default: api_actor

        - `api_key_id: string`

        - `ip_address: string`

        - `user_agent: string`

      - `UserActor object`

        - `type: optional "user_actor"`

          default: user_actor

        - `email_address: string`

          format: email

        - `ip_address: string`

        - `user_agent: string`

        - `user_id: string`

      - `UnauthenticatedUserActor object`

        - `type: optional "unauthenticated_user_actor"`

          default: unauthenticated_user_actor

        - `ip_address: string`

        - `user_agent: string`

        - `unauthenticated_email_address: optional string or null`

          format: email

      - `AnthropicActor object`

        - `type: optional "anthropic_actor"`

          default: anthropic_actor

        - `email_address: optional string or null`

          format: email

      - `SystemActor object`

        Automated background processing performed by Anthropic systems, acting
        without a user or customer credential.

        - `type: optional "system_actor"`

          default: system_actor

        - `service: optional string or null`

          Name of the automated process that performed the action, when known.

      - `AgentActor object`

        An agent acting under its own identity rather than a user's.

        - `type: optional "agent_actor"`

          default: agent_actor

        - `agent_id: string`

          The agent's ID, such as "cagt_01HX...".

      - `AdminAPIKeyActor object`

        - `type: optional "admin_api_key_actor"`

          default: admin_api_key_actor

        - `admin_api_key_id: string`

        - `ip_address: string`

        - `user_agent: string`

      - `ServiceAccountActor object`

        - `type: optional "service_account_actor"`

          default: service_account_actor

        - `ip_address: string`

        - `service_account_id: string`

        - `user_agent: string`

      - `ScimDirectorySyncActor object`

        - `type: optional "scim_directory_sync_actor"`

          default: scim_directory_sync_actor

        - `directory_id: string`

        - `workos_event_id: string`

        - `idp_connection_type: optional string or null`

      - `FederatedIdentityActor object`

        A federated external workload authenticated via a verified OIDC token.

        Carries the verified issuer, subject, and audience claims from the
        presented JWT.

        - `type: optional "federated_identity_actor"`

          default: federated_identity_actor

        - `issuer: string`

        - `subject: string`

        - `audience: optional array of string`

        - `ip_address: optional string or null`

        - `user_agent: optional string or null`

      - `FederatedActor object`

        An external identity asserted by a trusted provider — a cloud-provider
        gateway or a customer-registered federation issuer — acting without an
        Anthropic-provisioned account or service account.

        - `type: optional "federated_actor"`

          default: federated_actor

        - `provider: Aws or Azure or Gcp or Oidc`

          - `Aws object`

            Asserting party: the AWS account the organization is bound to.

            - `type: optional "aws"`

              default: aws

            - `account_id: string`

            - `signed_principal: string`

              The AWS-signed ARN of the IAM principal that requested the token.

          - `Azure object`

            Asserting party: the Azure subscription the organization is bound to.

            - `type: optional "azure"`

              default: azure

            - `subscription_id: string`

          - `Gcp object`

            Asserting party: the GCP project the organization is bound to.

            - `type: optional "gcp"`

              default: gcp

            - `project_number: string`

          - `Oidc object`

            Asserting party: a customer-registered OIDC federation issuer.

            - `type: optional "oidc"`

              default: oidc

            - `issuer: optional string or null`

              The federation issuer's URL. Null when the presented credential failed verification.

        - `ip_address: optional string or null`

        - `subject: optional string or null`

          The provider's verified identifier for the caller; its form depends on the provider.

        - `user_agent: optional string or null`

      - `AttestedDeviceActor object`

        An attested mobile device authenticated via Apple App Attest.

        - `type: optional "attested_device_actor"`

          default: attested_device_actor

        - `external_client_id: string`

        - `kid_hash: string`

        - `ip_address: optional string or null`

        - `user_agent: optional string or null`

    - `id: optional string`

      Unique identifier for the activity e.g. 'activity_abcd1234'

    - `created_at: optional string`

      When this activity occurred.

      format: date-time

    - `organization_id: optional string or null`

      Organization ID this activity is associated with

    - `organization_uuid: optional string or null`

      Organization UUID where the activity occurred. Null when the activity is not tied to an organization (for example, login and logout events or calls to the Compliance API).

  - `OrgWarningAppealSubmitted object`

    A member sent Anthropic a request to review a usage policy warning.

    - `type: optional "org_warning_appeal_submitted"`

      default: org_warning_appeal_submitted

    - `actor: APIActor or UserActor or UnauthenticatedUserActor or 9 more`

      - `APIActor object`

        - `type: optional "api_actor"`

          default: api_actor

        - `api_key_id: string`

        - `ip_address: string`

        - `user_agent: string`

      - `UserActor object`

        - `type: optional "user_actor"`

          default: user_actor

        - `email_address: string`

          format: email

        - `ip_address: string`

        - `user_agent: string`

        - `user_id: string`

      - `UnauthenticatedUserActor object`

        - `type: optional "unauthenticated_user_actor"`

          default: unauthenticated_user_actor

        - `ip_address: string`

        - `user_agent: string`

        - `unauthenticated_email_address: optional string or null`

          format: email

      - `AnthropicActor object`

        - `type: optional "anthropic_actor"`

          default: anthropic_actor

        - `email_address: optional string or null`

          format: email

      - `SystemActor object`

        Automated background processing performed by Anthropic systems, acting
        without a user or customer credential.

        - `type: optional "system_actor"`

          default: system_actor

        - `service: optional string or null`

          Name of the automated process that performed the action, when known.

      - `AgentActor object`

        An agent acting under its own identity rather than a user's.

        - `type: optional "agent_actor"`

          default: agent_actor

        - `agent_id: string`

          The agent's ID, such as "cagt_01HX...".

      - `AdminAPIKeyActor object`

        - `type: optional "admin_api_key_actor"`

          default: admin_api_key_actor

        - `admin_api_key_id: string`

        - `ip_address: string`

        - `user_agent: string`

      - `ServiceAccountActor object`

        - `type: optional "service_account_actor"`

          default: service_account_actor

        - `ip_address: string`

        - `service_account_id: string`

        - `user_agent: string`

      - `ScimDirectorySyncActor object`

        - `type: optional "scim_directory_sync_actor"`

          default: scim_directory_sync_actor

        - `directory_id: string`

        - `workos_event_id: string`

        - `idp_connection_type: optional string or null`

      - `FederatedIdentityActor object`

        A federated external workload authenticated via a verified OIDC token.

        Carries the verified issuer, subject, and audience claims from the
        presented JWT.

        - `type: optional "federated_identity_actor"`

          default: federated_identity_actor

        - `issuer: string`

        - `subject: string`

        - `audience: optional array of string`

        - `ip_address: optional string or null`

        - `user_agent: optional string or null`

      - `FederatedActor object`

        An external identity asserted by a trusted provider — a cloud-provider
        gateway or a customer-registered federation issuer — acting without an
        Anthropic-provisioned account or service account.

        - `type: optional "federated_actor"`

          default: federated_actor

        - `provider: Aws or Azure or Gcp or Oidc`

          - `Aws object`

            Asserting party: the AWS account the organization is bound to.

            - `type: optional "aws"`

              default: aws

            - `account_id: string`

            - `signed_principal: string`

              The AWS-signed ARN of the IAM principal that requested the token.

          - `Azure object`

            Asserting party: the Azure subscription the organization is bound to.

            - `type: optional "azure"`

              default: azure

            - `subscription_id: string`

          - `Gcp object`

            Asserting party: the GCP project the organization is bound to.

            - `type: optional "gcp"`

              default: gcp

            - `project_number: string`

          - `Oidc object`

            Asserting party: a customer-registered OIDC federation issuer.

            - `type: optional "oidc"`

              default: oidc

            - `issuer: optional string or null`

              The federation issuer's URL. Null when the presented credential failed verification.

        - `ip_address: optional string or null`

        - `subject: optional string or null`

          The provider's verified identifier for the caller; its form depends on the provider.

        - `user_agent: optional string or null`

      - `AttestedDeviceActor object`

        An attested mobile device authenticated via Apple App Attest.

        - `type: optional "attested_device_actor"`

          default: attested_device_actor

        - `external_client_id: string`

        - `kid_hash: string`

        - `ip_address: optional string or null`

        - `user_agent: optional string or null`

    - `warning_appeal_id: string`

      Tagged ID of the request, e.g. "wapl_01HX...".

    - `id: optional string`

      Unique identifier for the activity e.g. 'activity_abcd1234'

    - `created_at: optional string`

      When this activity occurred.

      format: date-time

    - `organization_id: optional string or null`

      Organization ID this activity is associated with

    - `organization_uuid: optional string or null`

      Organization UUID where the activity occurred. Null when the activity is not tied to an organization (for example, login and logout events or calls to the Compliance API).

  - `OrgWorkAcrossAppsDisabled object`

    The organization's "Let Claude work across apps" setting was turned off.

    - `type: optional "org_work_across_apps_disabled"`

      default: org_work_across_apps_disabled

    - `actor: APIActor or UserActor or UnauthenticatedUserActor or 9 more`

      - `APIActor object`

        - `type: optional "api_actor"`

          default: api_actor

        - `api_key_id: string`

        - `ip_address: string`

        - `user_agent: string`

      - `UserActor object`

        - `type: optional "user_actor"`

          default: user_actor

        - `email_address: string`

          format: email

        - `ip_address: string`

        - `user_agent: string`

        - `user_id: string`

      - `UnauthenticatedUserActor object`

        - `type: optional "unauthenticated_user_actor"`

          default: unauthenticated_user_actor

        - `ip_address: string`

        - `user_agent: string`

        - `unauthenticated_email_address: optional string or null`

          format: email

      - `AnthropicActor object`

        - `type: optional "anthropic_actor"`

          default: anthropic_actor

        - `email_address: optional string or null`

          format: email

      - `SystemActor object`

        Automated background processing performed by Anthropic systems, acting
        without a user or customer credential.

        - `type: optional "system_actor"`

          default: system_actor

        - `service: optional string or null`

          Name of the automated process that performed the action, when known.

      - `AgentActor object`

        An agent acting under its own identity rather than a user's.

        - `type: optional "agent_actor"`

          default: agent_actor

        - `agent_id: string`

          The agent's ID, such as "cagt_01HX...".

      - `AdminAPIKeyActor object`

        - `type: optional "admin_api_key_actor"`

          default: admin_api_key_actor

        - `admin_api_key_id: string`

        - `ip_address: string`

        - `user_agent: string`

      - `ServiceAccountActor object`

        - `type: optional "service_account_actor"`

          default: service_account_actor

        - `ip_address: string`

        - `service_account_id: string`

        - `user_agent: string`

      - `ScimDirectorySyncActor object`

        - `type: optional "scim_directory_sync_actor"`

          default: scim_directory_sync_actor

        - `directory_id: string`

        - `workos_event_id: string`

        - `idp_connection_type: optional string or null`

      - `FederatedIdentityActor object`

        A federated external workload authenticated via a verified OIDC token.

        Carries the verified issuer, subject, and audience claims from the
        presented JWT.

        - `type: optional "federated_identity_actor"`

          default: federated_identity_actor

        - `issuer: string`

        - `subject: string`

        - `audience: optional array of string`

        - `ip_address: optional string or null`

        - `user_agent: optional string or null`

      - `FederatedActor object`

        An external identity asserted by a trusted provider — a cloud-provider
        gateway or a customer-registered federation issuer — acting without an
        Anthropic-provisioned account or service account.

        - `type: optional "federated_actor"`

          default: federated_actor

        - `provider: Aws or Azure or Gcp or Oidc`

          - `Aws object`

            Asserting party: the AWS account the organization is bound to.

            - `type: optional "aws"`

              default: aws

            - `account_id: string`

            - `signed_principal: string`

              The AWS-signed ARN of the IAM principal that requested the token.

          - `Azure object`

            Asserting party: the Azure subscription the organization is bound to.

            - `type: optional "azure"`

              default: azure

            - `subscription_id: string`

          - `Gcp object`

            Asserting party: the GCP project the organization is bound to.

            - `type: optional "gcp"`

              default: gcp

            - `project_number: string`

          - `Oidc object`

            Asserting party: a customer-registered OIDC federation issuer.

            - `type: optional "oidc"`

              default: oidc

            - `issuer: optional string or null`

              The federation issuer's URL. Null when the presented credential failed verification.

        - `ip_address: optional string or null`

        - `subject: optional string or null`

          The provider's verified identifier for the caller; its form depends on the provider.

        - `user_agent: optional string or null`

      - `AttestedDeviceActor object`

        An attested mobile device authenticated via Apple App Attest.

        - `type: optional "attested_device_actor"`

          default: attested_device_actor

        - `external_client_id: string`

        - `kid_hash: string`

        - `ip_address: optional string or null`

        - `user_agent: optional string or null`

    - `id: optional string`

      Unique identifier for the activity e.g. 'activity_abcd1234'

    - `created_at: optional string`

      When this activity occurred.

      format: date-time

    - `current_value: optional boolean or null`

      Setting value immediately after this change

    - `organization_id: optional string or null`

      Organization ID this activity is associated with

    - `organization_uuid: optional string or null`

      Organization UUID where the activity occurred. Null when the activity is not tied to an organization (for example, login and logout events or calls to the Compliance API).

    - `previous_value: optional boolean or null`

      Setting value immediately before this change

  - `OrgWorkAcrossAppsEnabled object`

    The organization's "Let Claude work across apps" setting was turned on.

    - `type: optional "org_work_across_apps_enabled"`

      default: org_work_across_apps_enabled

    - `actor: APIActor or UserActor or UnauthenticatedUserActor or 9 more`

      - `APIActor object`

        - `type: optional "api_actor"`

          default: api_actor

        - `api_key_id: string`

        - `ip_address: string`

        - `user_agent: string`

      - `UserActor object`

        - `type: optional "user_actor"`

          default: user_actor

        - `email_address: string`

          format: email

        - `ip_address: string`

        - `user_agent: string`

        - `user_id: string`

      - `UnauthenticatedUserActor object`

        - `type: optional "unauthenticated_user_actor"`

          default: unauthenticated_user_actor

        - `ip_address: string`

        - `user_agent: string`

        - `unauthenticated_email_address: optional string or null`

          format: email

      - `AnthropicActor object`

        - `type: optional "anthropic_actor"`

          default: anthropic_actor

        - `email_address: optional string or null`

          format: email

      - `SystemActor object`

        Automated background processing performed by Anthropic systems, acting
        without a user or customer credential.

        - `type: optional "system_actor"`

          default: system_actor

        - `service: optional string or null`

          Name of the automated process that performed the action, when known.

      - `AgentActor object`

        An agent acting under its own identity rather than a user's.

        - `type: optional "agent_actor"`

          default: agent_actor

        - `agent_id: string`

          The agent's ID, such as "cagt_01HX...".

      - `AdminAPIKeyActor object`

        - `type: optional "admin_api_key_actor"`

          default: admin_api_key_actor

        - `admin_api_key_id: string`

        - `ip_address: string`

        - `user_agent: string`

      - `ServiceAccountActor object`

        - `type: optional "service_account_actor"`

          default: service_account_actor

        - `ip_address: string`

        - `service_account_id: string`

        - `user_agent: string`

      - `ScimDirectorySyncActor object`

        - `type: optional "scim_directory_sync_actor"`

          default: scim_directory_sync_actor

        - `directory_id: string`

        - `workos_event_id: string`

        - `idp_connection_type: optional string or null`

      - `FederatedIdentityActor object`

        A federated external workload authenticated via a verified OIDC token.

        Carries the verified issuer, subject, and audience claims from the
        presented JWT.

        - `type: optional "federated_identity_actor"`

          default: federated_identity_actor

        - `issuer: string`

        - `subject: string`

        - `audience: optional array of string`

        - `ip_address: optional string or null`

        - `user_agent: optional string or null`

      - `FederatedActor object`

        An external identity asserted by a trusted provider — a cloud-provider
        gateway or a customer-registered federation issuer — acting without an
        Anthropic-provisioned account or service account.

        - `type: optional "federated_actor"`

          default: federated_actor

        - `provider: Aws or Azure or Gcp or Oidc`

          - `Aws object`

            Asserting party: the AWS account the organization is bound to.

            - `type: optional "aws"`

              default: aws

            - `account_id: string`

            - `signed_principal: string`

              The AWS-signed ARN of the IAM principal that requested the token.

          - `Azure object`

            Asserting party: the Azure subscription the organization is bound to.

            - `type: optional "azure"`

              default: azure

            - `subscription_id: string`

          - `Gcp object`

            Asserting party: the GCP project the organization is bound to.

            - `type: optional "gcp"`

              default: gcp

            - `project_number: string`

          - `Oidc object`

            Asserting party: a customer-registered OIDC federation issuer.

            - `type: optional "oidc"`

              default: oidc

            - `issuer: optional string or null`

              The federation issuer's URL. Null when the presented credential failed verification.

        - `ip_address: optional string or null`

        - `subject: optional string or null`

          The provider's verified identifier for the caller; its form depends on the provider.

        - `user_agent: optional string or null`

      - `AttestedDeviceActor object`

        An attested mobile device authenticated via Apple App Attest.

        - `type: optional "attested_device_actor"`

          default: attested_device_actor

        - `external_client_id: string`

        - `kid_hash: string`

        - `ip_address: optional string or null`

        - `user_agent: optional string or null`

    - `id: optional string`

      Unique identifier for the activity e.g. 'activity_abcd1234'

    - `created_at: optional string`

      When this activity occurred.

      format: date-time

    - `current_value: optional boolean or null`

      Setting value immediately after this change

    - `organization_id: optional string or null`

      Organization ID this activity is associated with

    - `organization_uuid: optional string or null`

      Organization UUID where the activity occurred. Null when the activity is not tied to an organization (for example, login and logout events or calls to the Compliance API).

    - `previous_value: optional boolean or null`

      Setting value immediately before this change

  - `OrgWorkspacePolicyUpdated object`

    An organization updated its Workspace Policy. Each member is included only when the organization is enabled for it.

    - `type: optional "org_workspace_policy_updated"`

      default: org_workspace_policy_updated

    - `actor: APIActor or UserActor or UnauthenticatedUserActor or 9 more`

      - `APIActor object`

        - `type: optional "api_actor"`

          default: api_actor

        - `api_key_id: string`

        - `ip_address: string`

        - `user_agent: string`

      - `UserActor object`

        - `type: optional "user_actor"`

          default: user_actor

        - `email_address: string`

          format: email

        - `ip_address: string`

        - `user_agent: string`

        - `user_id: string`

      - `UnauthenticatedUserActor object`

        - `type: optional "unauthenticated_user_actor"`

          default: unauthenticated_user_actor

        - `ip_address: string`

        - `user_agent: string`

        - `unauthenticated_email_address: optional string or null`

          format: email

      - `AnthropicActor object`

        - `type: optional "anthropic_actor"`

          default: anthropic_actor

        - `email_address: optional string or null`

          format: email

      - `SystemActor object`

        Automated background processing performed by Anthropic systems, acting
        without a user or customer credential.

        - `type: optional "system_actor"`

          default: system_actor

        - `service: optional string or null`

          Name of the automated process that performed the action, when known.

      - `AgentActor object`

        An agent acting under its own identity rather than a user's.

        - `type: optional "agent_actor"`

          default: agent_actor

        - `agent_id: string`

          The agent's ID, such as "cagt_01HX...".

      - `AdminAPIKeyActor object`

        - `type: optional "admin_api_key_actor"`

          default: admin_api_key_actor

        - `admin_api_key_id: string`

        - `ip_address: string`

        - `user_agent: string`

      - `ServiceAccountActor object`

        - `type: optional "service_account_actor"`

          default: service_account_actor

        - `ip_address: string`

        - `service_account_id: string`

        - `user_agent: string`

      - `ScimDirectorySyncActor object`

        - `type: optional "scim_directory_sync_actor"`

          default: scim_directory_sync_actor

        - `directory_id: string`

        - `workos_event_id: string`

        - `idp_connection_type: optional string or null`

      - `FederatedIdentityActor object`

        A federated external workload authenticated via a verified OIDC token.

        Carries the verified issuer, subject, and audience claims from the
        presented JWT.

        - `type: optional "federated_identity_actor"`

          default: federated_identity_actor

        - `issuer: string`

        - `subject: string`

        - `audience: optional array of string`

        - `ip_address: optional string or null`

        - `user_agent: optional string or null`

      - `FederatedActor object`

        An external identity asserted by a trusted provider — a cloud-provider
        gateway or a customer-registered federation issuer — acting without an
        Anthropic-provisioned account or service account.

        - `type: optional "federated_actor"`

          default: federated_actor

        - `provider: Aws or Azure or Gcp or Oidc`

          - `Aws object`

            Asserting party: the AWS account the organization is bound to.

            - `type: optional "aws"`

              default: aws

            - `account_id: string`

            - `signed_principal: string`

              The AWS-signed ARN of the IAM principal that requested the token.

          - `Azure object`

            Asserting party: the Azure subscription the organization is bound to.

            - `type: optional "azure"`

              default: azure

            - `subscription_id: string`

          - `Gcp object`

            Asserting party: the GCP project the organization is bound to.

            - `type: optional "gcp"`

              default: gcp

            - `project_number: string`

          - `Oidc object`

            Asserting party: a customer-registered OIDC federation issuer.

            - `type: optional "oidc"`

              default: oidc

            - `issuer: optional string or null`

              The federation issuer's URL. Null when the presented credential failed verification.

        - `ip_address: optional string or null`

        - `subject: optional string or null`

          The provider's verified identifier for the caller; its form depends on the provider.

        - `user_agent: optional string or null`

      - `AttestedDeviceActor object`

        An attested mobile device authenticated via Apple App Attest.

        - `type: optional "attested_device_actor"`

          default: attested_device_actor

        - `external_client_id: string`

        - `kid_hash: string`

        - `ip_address: optional string or null`

        - `user_agent: optional string or null`

    - `id: optional string`

      Unique identifier for the activity e.g. 'activity_abcd1234'

    - `created_at: optional string`

      When this activity occurred.

      format: date-time

    - `external_key: optional Optional or RequiredAny or RequiredSpecific or null`

      Whether a Workspace that retains inference data must have a customer-managed key, and which keys it may use, after the update

      - `Optional object`

        A Workspace does not have to have a customer-managed key.

        - `type: optional "optional"`

          default: optional

      - `RequiredAny object`

        A Workspace that retains inference data must have a customer-managed key; any key is allowed.

        - `type: optional "required_any"`

          default: required_any

      - `RequiredSpecific object`

        A Workspace that retains inference data must use a listed customer-managed key, or one bound to its user profile.

        - `type: optional "required_specific"`

          default: required_specific

        - `external_key_ids: optional array of string`

          Tagged IDs of the keys not bound to a user profile that a Workspace may use, in order

    - `human_review: optional Optional or RequiredEnabled or RequiredDisabled or null`

      Whether a Workspace that retains inference data must have human review on or off, after the update

      - `Optional object`

        A Workspace may have human review on or off.

        - `type: optional "optional"`

          default: optional

        - `default: "disabled" or "enabled" or "unspecified"`

          The policy's default human review setting, which neither restricts nor changes any Workspace

          - `"disabled"`

          - `"enabled"`

          - `"unspecified"`

      - `RequiredEnabled object`

        A Workspace that retains inference data must have human review on.

        - `type: optional "required_enabled"`

          default: required_enabled

      - `RequiredDisabled object`

        A Workspace that retains inference data must have human review off.

        - `type: optional "required_disabled"`

          default: required_disabled

    - `organization_id: optional string or null`

      Organization ID this activity is associated with

    - `organization_uuid: optional string or null`

      Organization UUID where the activity occurred. Null when the activity is not tied to an organization (for example, login and logout events or calls to the Compliance API).

    - `safeguards_storage: optional Optional or RequiredAny or RequiredSpecific or null`

      Whether a Workspace that retains inference data must keep its safeguards data in External Storage, and which storage it may use, after the update

      - `Optional object`

        A Workspace does not have to use External Storage for this purpose.

        - `type: optional "optional"`

          default: optional

      - `RequiredAny object`

        A Workspace that retains inference data must use External Storage for this purpose; any storage is allowed.

        - `type: optional "required_any"`

          default: required_any

      - `RequiredSpecific object`

        A Workspace that retains inference data must use listed External Storage for this purpose, or storage bound to its user profile.

        - `type: optional "required_specific"`

          default: required_specific

        - `external_storage_ids: optional array of string`

          Tagged IDs of the External Storage not bound to a user profile that a Workspace may use for this purpose, in order

    - `transcripts_storage: optional Optional or RequiredAny or RequiredSpecific or null`

      Whether a Workspace that retains inference data must keep copies of its transcripts and cases in External Storage, and which storage it may use, after the update

      - `Optional object`

        A Workspace does not have to use External Storage for this purpose.

        - `type: optional "optional"`

          default: optional

      - `RequiredAny object`

        A Workspace that retains inference data must use External Storage for this purpose; any storage is allowed.

        - `type: optional "required_any"`

          default: required_any

      - `RequiredSpecific object`

        A Workspace that retains inference data must use listed External Storage for this purpose, or storage bound to its user profile.

        - `type: optional "required_specific"`

          default: required_specific

        - `external_storage_ids: optional array of string`

          Tagged IDs of the External Storage not bound to a user profile that a Workspace may use for this purpose, in order

  - `OrganizationAddressUpdated object`

    The organization's billing or shipping address was updated.

    - `type: optional "organization_address_updated"`

      default: organization_address_updated

    - `actor: APIActor or UserActor or UnauthenticatedUserActor or 9 more`

      - `APIActor object`

        - `type: optional "api_actor"`

          default: api_actor

        - `api_key_id: string`

        - `ip_address: string`

        - `user_agent: string`

      - `UserActor object`

        - `type: optional "user_actor"`

          default: user_actor

        - `email_address: string`

          format: email

        - `ip_address: string`

        - `user_agent: string`

        - `user_id: string`

      - `UnauthenticatedUserActor object`

        - `type: optional "unauthenticated_user_actor"`

          default: unauthenticated_user_actor

        - `ip_address: string`

        - `user_agent: string`

        - `unauthenticated_email_address: optional string or null`

          format: email

      - `AnthropicActor object`

        - `type: optional "anthropic_actor"`

          default: anthropic_actor

        - `email_address: optional string or null`

          format: email

      - `SystemActor object`

        Automated background processing performed by Anthropic systems, acting
        without a user or customer credential.

        - `type: optional "system_actor"`

          default: system_actor

        - `service: optional string or null`

          Name of the automated process that performed the action, when known.

      - `AgentActor object`

        An agent acting under its own identity rather than a user's.

        - `type: optional "agent_actor"`

          default: agent_actor

        - `agent_id: string`

          The agent's ID, such as "cagt_01HX...".

      - `AdminAPIKeyActor object`

        - `type: optional "admin_api_key_actor"`

          default: admin_api_key_actor

        - `admin_api_key_id: string`

        - `ip_address: string`

        - `user_agent: string`

      - `ServiceAccountActor object`

        - `type: optional "service_account_actor"`

          default: service_account_actor

        - `ip_address: string`

        - `service_account_id: string`

        - `user_agent: string`

      - `ScimDirectorySyncActor object`

        - `type: optional "scim_directory_sync_actor"`

          default: scim_directory_sync_actor

        - `directory_id: string`

        - `workos_event_id: string`

        - `idp_connection_type: optional string or null`

      - `FederatedIdentityActor object`

        A federated external workload authenticated via a verified OIDC token.

        Carries the verified issuer, subject, and audience claims from the
        presented JWT.

        - `type: optional "federated_identity_actor"`

          default: federated_identity_actor

        - `issuer: string`

        - `subject: string`

        - `audience: optional array of string`

        - `ip_address: optional string or null`

        - `user_agent: optional string or null`

      - `FederatedActor object`

        An external identity asserted by a trusted provider — a cloud-provider
        gateway or a customer-registered federation issuer — acting without an
        Anthropic-provisioned account or service account.

        - `type: optional "federated_actor"`

          default: federated_actor

        - `provider: Aws or Azure or Gcp or Oidc`

          - `Aws object`

            Asserting party: the AWS account the organization is bound to.

            - `type: optional "aws"`

              default: aws

            - `account_id: string`

            - `signed_principal: string`

              The AWS-signed ARN of the IAM principal that requested the token.

          - `Azure object`

            Asserting party: the Azure subscription the organization is bound to.

            - `type: optional "azure"`

              default: azure

            - `subscription_id: string`

          - `Gcp object`

            Asserting party: the GCP project the organization is bound to.

            - `type: optional "gcp"`

              default: gcp

            - `project_number: string`

          - `Oidc object`

            Asserting party: a customer-registered OIDC federation issuer.

            - `type: optional "oidc"`

              default: oidc

            - `issuer: optional string or null`

              The federation issuer's URL. Null when the presented credential failed verification.

        - `ip_address: optional string or null`

        - `subject: optional string or null`

          The provider's verified identifier for the caller; its form depends on the provider.

        - `user_agent: optional string or null`

      - `AttestedDeviceActor object`

        An attested mobile device authenticated via Apple App Attest.

        - `type: optional "attested_device_actor"`

          default: attested_device_actor

        - `external_client_id: string`

        - `kid_hash: string`

        - `ip_address: optional string or null`

        - `user_agent: optional string or null`

    - `id: optional string`

      Unique identifier for the activity e.g. 'activity_abcd1234'

    - `billing_address_updated: optional boolean or null`

      Whether the billing address was updated.

    - `billing_name_updated: optional boolean or null`

      Whether the billing name was updated.

    - `created_at: optional string`

      When this activity occurred.

      format: date-time

    - `organization_id: optional string or null`

      Organization ID this activity is associated with

    - `organization_uuid: optional string or null`

      Organization UUID where the activity occurred. Null when the activity is not tied to an organization (for example, login and logout events or calls to the Compliance API).

    - `shipping_address_updated: optional boolean or null`

      Whether the shipping address was updated.

    - `shipping_name_updated: optional boolean or null`

      Whether the shipping name was updated.

  - `OrganizationIconDeleted object`

    Organization's custom icon deleted.

    - `type: optional "organization_icon_deleted"`

      default: organization_icon_deleted

    - `actor: APIActor or UserActor or UnauthenticatedUserActor or 9 more`

      - `APIActor object`

        - `type: optional "api_actor"`

          default: api_actor

        - `api_key_id: string`

        - `ip_address: string`

        - `user_agent: string`

      - `UserActor object`

        - `type: optional "user_actor"`

          default: user_actor

        - `email_address: string`

          format: email

        - `ip_address: string`

        - `user_agent: string`

        - `user_id: string`

      - `UnauthenticatedUserActor object`

        - `type: optional "unauthenticated_user_actor"`

          default: unauthenticated_user_actor

        - `ip_address: string`

        - `user_agent: string`

        - `unauthenticated_email_address: optional string or null`

          format: email

      - `AnthropicActor object`

        - `type: optional "anthropic_actor"`

          default: anthropic_actor

        - `email_address: optional string or null`

          format: email

      - `SystemActor object`

        Automated background processing performed by Anthropic systems, acting
        without a user or customer credential.

        - `type: optional "system_actor"`

          default: system_actor

        - `service: optional string or null`

          Name of the automated process that performed the action, when known.

      - `AgentActor object`

        An agent acting under its own identity rather than a user's.

        - `type: optional "agent_actor"`

          default: agent_actor

        - `agent_id: string`

          The agent's ID, such as "cagt_01HX...".

      - `AdminAPIKeyActor object`

        - `type: optional "admin_api_key_actor"`

          default: admin_api_key_actor

        - `admin_api_key_id: string`

        - `ip_address: string`

        - `user_agent: string`

      - `ServiceAccountActor object`

        - `type: optional "service_account_actor"`

          default: service_account_actor

        - `ip_address: string`

        - `service_account_id: string`

        - `user_agent: string`

      - `ScimDirectorySyncActor object`

        - `type: optional "scim_directory_sync_actor"`

          default: scim_directory_sync_actor

        - `directory_id: string`

        - `workos_event_id: string`

        - `idp_connection_type: optional string or null`

      - `FederatedIdentityActor object`

        A federated external workload authenticated via a verified OIDC token.

        Carries the verified issuer, subject, and audience claims from the
        presented JWT.

        - `type: optional "federated_identity_actor"`

          default: federated_identity_actor

        - `issuer: string`

        - `subject: string`

        - `audience: optional array of string`

        - `ip_address: optional string or null`

        - `user_agent: optional string or null`

      - `FederatedActor object`

        An external identity asserted by a trusted provider — a cloud-provider
        gateway or a customer-registered federation issuer — acting without an
        Anthropic-provisioned account or service account.

        - `type: optional "federated_actor"`

          default: federated_actor

        - `provider: Aws or Azure or Gcp or Oidc`

          - `Aws object`

            Asserting party: the AWS account the organization is bound to.

            - `type: optional "aws"`

              default: aws

            - `account_id: string`

            - `signed_principal: string`

              The AWS-signed ARN of the IAM principal that requested the token.

          - `Azure object`

            Asserting party: the Azure subscription the organization is bound to.

            - `type: optional "azure"`

              default: azure

            - `subscription_id: string`

          - `Gcp object`

            Asserting party: the GCP project the organization is bound to.

            - `type: optional "gcp"`

              default: gcp

            - `project_number: string`

          - `Oidc object`

            Asserting party: a customer-registered OIDC federation issuer.

            - `type: optional "oidc"`

              default: oidc

            - `issuer: optional string or null`

              The federation issuer's URL. Null when the presented credential failed verification.

        - `ip_address: optional string or null`

        - `subject: optional string or null`

          The provider's verified identifier for the caller; its form depends on the provider.

        - `user_agent: optional string or null`

      - `AttestedDeviceActor object`

        An attested mobile device authenticated via Apple App Attest.

        - `type: optional "attested_device_actor"`

          default: attested_device_actor

        - `external_client_id: string`

        - `kid_hash: string`

        - `ip_address: optional string or null`

        - `user_agent: optional string or null`

    - `id: optional string`

      Unique identifier for the activity e.g. 'activity_abcd1234'

    - `created_at: optional string`

      When this activity occurred.

      format: date-time

    - `organization_id: optional string or null`

      Organization ID this activity is associated with

    - `organization_uuid: optional string or null`

      Organization UUID where the activity occurred. Null when the activity is not tied to an organization (for example, login and logout events or calls to the Compliance API).

  - `OrganizationIconUpdated object`

    Organization's custom icon uploaded or replaced.

    - `type: optional "organization_icon_updated"`

      default: organization_icon_updated

    - `actor: APIActor or UserActor or UnauthenticatedUserActor or 9 more`

      - `APIActor object`

        - `type: optional "api_actor"`

          default: api_actor

        - `api_key_id: string`

        - `ip_address: string`

        - `user_agent: string`

      - `UserActor object`

        - `type: optional "user_actor"`

          default: user_actor

        - `email_address: string`

          format: email

        - `ip_address: string`

        - `user_agent: string`

        - `user_id: string`

      - `UnauthenticatedUserActor object`

        - `type: optional "unauthenticated_user_actor"`

          default: unauthenticated_user_actor

        - `ip_address: string`

        - `user_agent: string`

        - `unauthenticated_email_address: optional string or null`

          format: email

      - `AnthropicActor object`

        - `type: optional "anthropic_actor"`

          default: anthropic_actor

        - `email_address: optional string or null`

          format: email

      - `SystemActor object`

        Automated background processing performed by Anthropic systems, acting
        without a user or customer credential.

        - `type: optional "system_actor"`

          default: system_actor

        - `service: optional string or null`

          Name of the automated process that performed the action, when known.

      - `AgentActor object`

        An agent acting under its own identity rather than a user's.

        - `type: optional "agent_actor"`

          default: agent_actor

        - `agent_id: string`

          The agent's ID, such as "cagt_01HX...".

      - `AdminAPIKeyActor object`

        - `type: optional "admin_api_key_actor"`

          default: admin_api_key_actor

        - `admin_api_key_id: string`

        - `ip_address: string`

        - `user_agent: string`

      - `ServiceAccountActor object`

        - `type: optional "service_account_actor"`

          default: service_account_actor

        - `ip_address: string`

        - `service_account_id: string`

        - `user_agent: string`

      - `ScimDirectorySyncActor object`

        - `type: optional "scim_directory_sync_actor"`

          default: scim_directory_sync_actor

        - `directory_id: string`

        - `workos_event_id: string`

        - `idp_connection_type: optional string or null`

      - `FederatedIdentityActor object`

        A federated external workload authenticated via a verified OIDC token.

        Carries the verified issuer, subject, and audience claims from the
        presented JWT.

        - `type: optional "federated_identity_actor"`

          default: federated_identity_actor

        - `issuer: string`

        - `subject: string`

        - `audience: optional array of string`

        - `ip_address: optional string or null`

        - `user_agent: optional string or null`

      - `FederatedActor object`

        An external identity asserted by a trusted provider — a cloud-provider
        gateway or a customer-registered federation issuer — acting without an
        Anthropic-provisioned account or service account.

        - `type: optional "federated_actor"`

          default: federated_actor

        - `provider: Aws or Azure or Gcp or Oidc`

          - `Aws object`

            Asserting party: the AWS account the organization is bound to.

            - `type: optional "aws"`

              default: aws

            - `account_id: string`

            - `signed_principal: string`

              The AWS-signed ARN of the IAM principal that requested the token.

          - `Azure object`

            Asserting party: the Azure subscription the organization is bound to.

            - `type: optional "azure"`

              default: azure

            - `subscription_id: string`

          - `Gcp object`

            Asserting party: the GCP project the organization is bound to.

            - `type: optional "gcp"`

              default: gcp

            - `project_number: string`

          - `Oidc object`

            Asserting party: a customer-registered OIDC federation issuer.

            - `type: optional "oidc"`

              default: oidc

            - `issuer: optional string or null`

              The federation issuer's URL. Null when the presented credential failed verification.

        - `ip_address: optional string or null`

        - `subject: optional string or null`

          The provider's verified identifier for the caller; its form depends on the provider.

        - `user_agent: optional string or null`

      - `AttestedDeviceActor object`

        An attested mobile device authenticated via Apple App Attest.

        - `type: optional "attested_device_actor"`

          default: attested_device_actor

        - `external_client_id: string`

        - `kid_hash: string`

        - `ip_address: optional string or null`

        - `user_agent: optional string or null`

    - `id: optional string`

      Unique identifier for the activity e.g. 'activity_abcd1234'

    - `created_at: optional string`

      When this activity occurred.

      format: date-time

    - `organization_id: optional string or null`

      Organization ID this activity is associated with

    - `organization_uuid: optional string or null`

      Organization UUID where the activity occurred. Null when the activity is not tied to an organization (for example, login and logout events or calls to the Compliance API).

  - `ClaudeOrganizationSettingsUpdated object`

    Organization settings were updated.

    - `type: optional "claude_organization_settings_updated"`

      default: claude_organization_settings_updated

    - `actor: APIActor or UserActor or UnauthenticatedUserActor or 9 more`

      - `APIActor object`

        - `type: optional "api_actor"`

          default: api_actor

        - `api_key_id: string`

        - `ip_address: string`

        - `user_agent: string`

      - `UserActor object`

        - `type: optional "user_actor"`

          default: user_actor

        - `email_address: string`

          format: email

        - `ip_address: string`

        - `user_agent: string`

        - `user_id: string`

      - `UnauthenticatedUserActor object`

        - `type: optional "unauthenticated_user_actor"`

          default: unauthenticated_user_actor

        - `ip_address: string`

        - `user_agent: string`

        - `unauthenticated_email_address: optional string or null`

          format: email

      - `AnthropicActor object`

        - `type: optional "anthropic_actor"`

          default: anthropic_actor

        - `email_address: optional string or null`

          format: email

      - `SystemActor object`

        Automated background processing performed by Anthropic systems, acting
        without a user or customer credential.

        - `type: optional "system_actor"`

          default: system_actor

        - `service: optional string or null`

          Name of the automated process that performed the action, when known.

      - `AgentActor object`

        An agent acting under its own identity rather than a user's.

        - `type: optional "agent_actor"`

          default: agent_actor

        - `agent_id: string`

          The agent's ID, such as "cagt_01HX...".

      - `AdminAPIKeyActor object`

        - `type: optional "admin_api_key_actor"`

          default: admin_api_key_actor

        - `admin_api_key_id: string`

        - `ip_address: string`

        - `user_agent: string`

      - `ServiceAccountActor object`

        - `type: optional "service_account_actor"`

          default: service_account_actor

        - `ip_address: string`

        - `service_account_id: string`

        - `user_agent: string`

      - `ScimDirectorySyncActor object`

        - `type: optional "scim_directory_sync_actor"`

          default: scim_directory_sync_actor

        - `directory_id: string`

        - `workos_event_id: string`

        - `idp_connection_type: optional string or null`

      - `FederatedIdentityActor object`

        A federated external workload authenticated via a verified OIDC token.

        Carries the verified issuer, subject, and audience claims from the
        presented JWT.

        - `type: optional "federated_identity_actor"`

          default: federated_identity_actor

        - `issuer: string`

        - `subject: string`

        - `audience: optional array of string`

        - `ip_address: optional string or null`

        - `user_agent: optional string or null`

      - `FederatedActor object`

        An external identity asserted by a trusted provider — a cloud-provider
        gateway or a customer-registered federation issuer — acting without an
        Anthropic-provisioned account or service account.

        - `type: optional "federated_actor"`

          default: federated_actor

        - `provider: Aws or Azure or Gcp or Oidc`

          - `Aws object`

            Asserting party: the AWS account the organization is bound to.

            - `type: optional "aws"`

              default: aws

            - `account_id: string`

            - `signed_principal: string`

              The AWS-signed ARN of the IAM principal that requested the token.

          - `Azure object`

            Asserting party: the Azure subscription the organization is bound to.

            - `type: optional "azure"`

              default: azure

            - `subscription_id: string`

          - `Gcp object`

            Asserting party: the GCP project the organization is bound to.

            - `type: optional "gcp"`

              default: gcp

            - `project_number: string`

          - `Oidc object`

            Asserting party: a customer-registered OIDC federation issuer.

            - `type: optional "oidc"`

              default: oidc

            - `issuer: optional string or null`

              The federation issuer's URL. Null when the presented credential failed verification.

        - `ip_address: optional string or null`

        - `subject: optional string or null`

          The provider's verified identifier for the caller; its form depends on the provider.

        - `user_agent: optional string or null`

      - `AttestedDeviceActor object`

        An attested mobile device authenticated via Apple App Attest.

        - `type: optional "attested_device_actor"`

          default: attested_device_actor

        - `external_client_id: string`

        - `kid_hash: string`

        - `ip_address: optional string or null`

        - `user_agent: optional string or null`

    - `updates: array of Name or Capabilities or RedactContent or 187 more`

      - `Name object`

        The organization name setting was changed.

        - `type: optional "name"`

          default: name

        - `current_value: optional string or null`

          Setting value immediately after this change

        - `previous_value: optional string or null`

          Setting value immediately before this change

      - `Capabilities object`

        The organization capabilities setting was changed.

        - `type: optional "capabilities"`

          default: capabilities

        - `current_value: optional array of string or null`

          Setting value immediately after this change

        - `previous_value: optional array of string or null`

          Setting value immediately before this change

      - `RedactContent object`

        The organization content-redaction setting was changed.

        - `type: optional "redact_content"`

          default: redact_content

        - `current_value: optional boolean or null`

          Setting value immediately after this change

        - `previous_value: optional boolean or null`

          Setting value immediately before this change

      - `PublicProjectsEnabled object`

        The public projects setting was changed for the organization.

        - `type: optional "public_projects_enabled"`

          default: public_projects_enabled

        - `current_value: optional boolean or null`

          Setting value immediately after this change

        - `previous_value: optional boolean or null`

          Setting value immediately before this change

      - `WebSearchEnabled object`

        The web search setting was changed.

        - `type: optional "web_search_enabled"`

          default: web_search_enabled

        - `current_value: optional boolean or null`

          Setting value immediately after this change

        - `previous_value: optional boolean or null`

          Setting value immediately before this change

      - `GeolocationEnabled object`

        The geolocation setting was changed.

        - `type: optional "geolocation_enabled"`

          default: geolocation_enabled

        - `current_value: optional boolean or null`

          Setting value immediately after this change

        - `previous_value: optional boolean or null`

          Setting value immediately before this change

      - `EnabledSaffron object`

        The memory setting was changed for the organization.

        - `type: optional "enabled_saffron"`

          default: enabled_saffron

        - `current_value: optional boolean or null`

          Setting value immediately after this change

        - `previous_value: optional boolean or null`

          Setting value immediately before this change

      - `DataRetentionPeriods object`

        The data retention periods setting was changed for the organization.

        - `type: optional "data_retention_periods"`

          default: data_retention_periods

        - `current_value: optional array of object or null`

          Setting value immediately after this change

          - `data_type: "all" or "artifact_private" or "artifact_shared" or 2 more`

            - `"all"`

            - `"artifact_private"`

            - `"artifact_shared"`

            - `"chat"`

            - `"project"`

          - `duration: number`

            minimum: -2147483648, maximum: 2147483647

          - `timescale: "day" or "indefinite" or "month"`

            - `"day"`

            - `"indefinite"`

            - `"month"`

        - `previous_value: optional array of object or null`

          Setting value immediately before this change

          - `data_type: "all" or "artifact_private" or "artifact_shared" or 2 more`

            - `"all"`

            - `"artifact_private"`

            - `"artifact_shared"`

            - `"chat"`

            - `"project"`

          - `duration: number`

            minimum: -2147483648, maximum: 2147483647

          - `timescale: "day" or "indefinite" or "month"`

            - `"day"`

            - `"indefinite"`

            - `"month"`

      - `MembersLimit object`

        The members limit setting was changed for the organization.

        - `type: optional "members_limit"`

          default: members_limit

        - `current_value: optional number or null`

          Setting value immediately after this change

        - `previous_value: optional number or null`

          Setting value immediately before this change

      - `ClaudeAPIInArtifactsEnabled object`

        The Claude API in Artifacts setting was changed.

        - `type: optional "claude_api_in_artifacts_enabled"`

          default: claude_api_in_artifacts_enabled

        - `current_value: optional boolean or null`

          Setting value immediately after this change

        - `previous_value: optional boolean or null`

          Setting value immediately before this change

      - `SupportContactMode object`

        The support contact routing mode setting was changed for the organization.

        - `type: optional "support_contact_mode"`

          default: support_contact_mode

        - `current_value: optional "ai_support_only" or "human_support_restricted" or "unspecified" or null`

          Setting value immediately after this change

          - `"ai_support_only"`

          - `"human_support_restricted"`

          - `"unspecified"`

        - `previous_value: optional "ai_support_only" or "human_support_restricted" or "unspecified" or null`

          Setting value immediately before this change

          - `"ai_support_only"`

          - `"human_support_restricted"`

          - `"unspecified"`

      - `SupportContactAlwaysIncludeAdminsOwners object`

        The support contact always-include-admins-owners setting was changed for the organization.

        - `type: optional "support_contact_always_include_admins_owners"`

          default: support_contact_always_include_admins_owners

        - `current_value: optional boolean or null`

          Setting value immediately after this change

        - `previous_value: optional boolean or null`

          Setting value immediately before this change

      - `SupportContactDesignatedGroups object`

        The support contact designated groups setting was changed for the organization.

        - `type: optional "support_contact_designated_groups"`

          default: support_contact_designated_groups

        - `current_value: optional array of string or null`

          Setting value immediately after this change

        - `previous_value: optional array of string or null`

          Setting value immediately before this change

      - `SubscriptionItemQuotas object`

        The organization's subscription seat quotas were changed.

        - `type: optional "subscription_item_quotas"`

          default: subscription_item_quotas

        - `current_value: optional map[number] or null`

          Seat-type to quantity mapping immediately after this change. A null quantity means the item is unlimited/unmetered.

        - `previous_value: optional map[number] or null`

          Seat-type to quantity mapping immediately before this change. A null quantity means the item was unlimited/unmetered.

      - `MembersBulkSeatTierAssignment object`

        All organization members were assigned the specified seat tier.

        - `type: optional "members_bulk_seat_tier_assignment"`

          default: members_bulk_seat_tier_assignment

        - `current_value: optional string or null`

          The seat tier every member was assigned to

        - `member_count: optional number or null`

          Number of members whose seat tier was changed

        - `previous_value: optional string or null`

          Not populated; members may have held differing seat tiers before the bulk assignment

      - `ClaudeCodeWebEnabled object`

        The Claude Code cloud sessions setting was changed for the organization.

        - `type: optional "claude_code_web_enabled"`

          default: claude_code_web_enabled

        - `current_value: optional boolean or null`

          Setting value immediately after this change

        - `previous_value: optional boolean or null`

          Setting value immediately before this change

      - `ClaudeCodeDesktopBypassPermissionsEnabled object`

        The Claude Code Desktop bypass-permissions mode setting was changed for the organization.

        - `type: optional "claude_code_desktop_bypass_permissions_enabled"`

          default: claude_code_desktop_bypass_permissions_enabled

        - `current_value: optional boolean or null`

          Setting value immediately after this change

        - `previous_value: optional boolean or null`

          Setting value immediately before this change

      - `ClaudeCodeDesktopAutoPermissionsEnabled object`

        The Claude Code Desktop auto-permissions mode setting was changed for the organization.

        - `type: optional "claude_code_desktop_auto_permissions_enabled"`

          default: claude_code_desktop_auto_permissions_enabled

        - `current_value: optional boolean or null`

          Setting value immediately after this change

        - `previous_value: optional boolean or null`

          Setting value immediately before this change

      - `SkillsEnabled object`

        The Claude.ai skills setting was changed for the organization.

        - `type: optional "skills_enabled"`

          default: skills_enabled

        - `current_value: optional boolean or null`

          Setting value immediately after this change

        - `previous_value: optional boolean or null`

          Setting value immediately before this change

      - `WorkbenchCompletionFeedbackEnabled object`

        The Workbench completion feedback setting was changed for the organization.

        - `type: optional "workbench_completion_feedback_enabled"`

          default: workbench_completion_feedback_enabled

        - `current_value: optional boolean or null`

          Setting value immediately after this change

        - `previous_value: optional boolean or null`

          Setting value immediately before this change

      - `ClaudeAICompletionFeedbackEnabled object`

        The Claude.ai completion feedback setting was changed for the organization.

        - `type: optional "claude_ai_completion_feedback_enabled"`

          default: claude_ai_completion_feedback_enabled

        - `current_value: optional boolean or null`

          Setting value immediately after this change

        - `previous_value: optional boolean or null`

          Setting value immediately before this change

      - `ClaudeAIIntegrationSharingEnabled object`

        The Claude.ai integration sharing setting was changed for the organization.

        - `type: optional "claude_ai_integration_sharing_enabled"`

          default: claude_ai_integration_sharing_enabled

        - `current_value: optional boolean or null`

          Setting value immediately after this change

        - `previous_value: optional boolean or null`

          Setting value immediately before this change

      - `ClaudeAIChatSharingEnabled object`

        The Claude.ai chat sharing setting was changed for the organization.

        - `type: optional "claude_ai_chat_sharing_enabled"`

          default: claude_ai_chat_sharing_enabled

        - `current_value: optional boolean or null`

          Setting value immediately after this change

        - `previous_value: optional boolean or null`

          Setting value immediately before this change

      - `ClaudeAIChatExternalSharingEnabled object`

        The Claude.ai external chat sharing setting (inviting addresses outside the organization) was changed for the organization.

        - `type: optional "claude_ai_chat_external_sharing_enabled"`

          default: claude_ai_chat_external_sharing_enabled

        - `current_value: optional boolean or null`

          Setting value immediately after this change

        - `previous_value: optional boolean or null`

          Setting value immediately before this change

      - `ClaudeAICcrSharingEnabled object`

        The Claude.ai remote Claude Code session sharing setting was changed for the organization.

        - `type: optional "claude_ai_ccr_sharing_enabled"`

          default: claude_ai_ccr_sharing_enabled

        - `current_value: optional boolean or null`

          Setting value immediately after this change

        - `previous_value: optional boolean or null`

          Setting value immediately before this change

      - `ClaudeAICcrSupportSharingEnabled object`

        The Anthropic support access setting for Claude Code sessions was changed for the organization.

        - `type: optional "claude_ai_ccr_support_sharing_enabled"`

          default: claude_ai_ccr_support_sharing_enabled

        - `current_value: optional boolean or null`

          Setting value immediately after this change

        - `previous_value: optional boolean or null`

          Setting value immediately before this change

      - `BatchesDownloadUiVisibility object`

        The batches download UI visibility setting was changed for the organization.

        - `type: optional "batches_download_ui_visibility"`

          default: batches_download_ui_visibility

        - `current_value: optional "all" or "none" or "selected" or "unspecified" or null`

          Setting value immediately after this change

          - `"all"`

          - `"none"`

          - `"selected"`

          - `"unspecified"`

        - `previous_value: optional "all" or "none" or "selected" or "unspecified" or null`

          Setting value immediately before this change

          - `"all"`

          - `"none"`

          - `"selected"`

          - `"unspecified"`

      - `AllowedInviteDomains object`

        The allowed invite domains setting was changed for the organization.

        - `type: optional "allowed_invite_domains"`

          default: allowed_invite_domains

        - `current_value: optional array of string or null`

          Setting value immediately after this change

        - `previous_value: optional array of string or null`

          Setting value immediately before this change

      - `WebSearchAPISettings object`

        The web search API setting was changed for the organization.

        - `type: optional "web_search_api_settings"`

          default: web_search_api_settings

        - `current_value: optional object or null`

          Setting value immediately after this change

          - `domain_filters: object or null`

            Allowed/blocked domain filters shared by web_search and web_fetch tools.

            - `allowed_domains: optional array of string or null`

            - `blocked_domains: optional array of string or null`

          - `is_enabled: boolean`

        - `previous_value: optional object or null`

          Setting value immediately before this change

          - `domain_filters: object or null`

            Allowed/blocked domain filters shared by web_search and web_fetch tools.

            - `allowed_domains: optional array of string or null`

            - `blocked_domains: optional array of string or null`

          - `is_enabled: boolean`

      - `WebFetchAPISettings object`

        The web fetch API setting was changed for the organization.

        - `type: optional "web_fetch_api_settings"`

          default: web_fetch_api_settings

        - `current_value: optional object or null`

          Setting value immediately after this change

          - `domain_filters: object or null`

            Allowed/blocked domain filters shared by web_search and web_fetch tools.

            - `allowed_domains: optional array of string or null`

            - `blocked_domains: optional array of string or null`

          - `is_enabled: boolean`

        - `previous_value: optional object or null`

          Setting value immediately before this change

          - `domain_filters: object or null`

            Allowed/blocked domain filters shared by web_search and web_fetch tools.

            - `allowed_domains: optional array of string or null`

            - `blocked_domains: optional array of string or null`

          - `is_enabled: boolean`

      - `DefaultWorkspaceSettings object`

        The default workspace setting was changed for the organization.

        - `type: optional "default_workspace_settings"`

          default: default_workspace_settings

        - `current_value: optional object or null`

          Setting value immediately after this change

          - `enable_api_keys: optional boolean`

            default: true

        - `previous_value: optional object or null`

          Setting value immediately before this change

          - `enable_api_keys: optional boolean`

            default: true

      - `BatchesDownloadUiEnabledWorkspaceIDs object`

        The batches download UI enabled workspace IDs setting was changed for the organization.

        - `type: optional "batches_download_ui_enabled_workspace_ids"`

          default: batches_download_ui_enabled_workspace_ids

        - `current_value: optional array of string or null`

          Setting value immediately after this change

        - `previous_value: optional array of string or null`

          Setting value immediately before this change

      - `ClaudeCodeManagedSettings object`

        The organization's Claude Code managed settings were changed.

        The settings' contents are not returned: `previous_value` and
        `current_value` are always null. When present, `settings_uuid`,
        `previous_version` and `current_version` identify the settings and
        their version numbers before and after the change.

        - `type: optional "claude_code_managed_settings"`

          default: claude_code_managed_settings

        - `current_value: optional map[unknown] or null`

        - `current_version: optional number or null`

        - `previous_value: optional map[unknown] or null`

        - `previous_version: optional number or null`

        - `settings_uuid: optional string or null`

      - `AccountSessionDurationSeconds object`

        Tracks changes to the enterprise account session duration setting (in seconds).

        - `type: optional "account_session_duration_seconds"`

          default: account_session_duration_seconds

        - `current_value: optional number or null`

          Setting value immediately after this change

        - `previous_value: optional number or null`

          Setting value immediately before this change

      - `VcsConnections object`

        Tracks changes to VCS (GitHub, etc.) organization connections.

        - `type: optional "vcs_connections"`

          default: vcs_connections

        - `current_value: optional array of object or null`

          Setting value immediately after this change

          - `type: "github"`

            Supported Version Control System providers.

          - `org_name: string`

          - `metadata: optional map[string] or null`

          - `org_id: optional string or null`

        - `previous_value: optional array of object or null`

          Setting value immediately before this change

          - `type: "github"`

            Supported Version Control System providers.

          - `org_name: string`

          - `metadata: optional map[string] or null`

          - `org_id: optional string or null`

      - `DisabledAdminRequestTypes object`

        Tracks changes to which admin request types are disabled.

        - `type: optional "disabled_admin_request_types"`

          default: disabled_admin_request_types

        - `current_value: optional array of string or null`

          Setting value immediately after this change

        - `previous_value: optional array of string or null`

          Setting value immediately before this change

      - `MemberUsageDashboardVisible object`

        The member usage dashboard visibility setting was changed for the organization.

        - `type: optional "member_usage_dashboard_visible"`

          default: member_usage_dashboard_visible

        - `current_value: optional boolean or null`

          Setting value immediately after this change

        - `previous_value: optional boolean or null`

          Setting value immediately before this change

      - `SmartReportsEnabled object`

        The setting that turns on Smart Reports (reports on how the organization uses Claude) was changed for the organization.

        - `type: optional "smart_reports_enabled"`

          default: smart_reports_enabled

        - `current_value: optional boolean or null`

          Setting value immediately after this change

        - `previous_value: optional boolean or null`

          Setting value immediately before this change. Null means the setting had not been set for the organization, so the plan default applied.

      - `MemberUsageRingEnabled object`

        The setting that shows members a usage ring in the message box was changed for the organization.

        - `type: optional "member_usage_ring_enabled"`

          default: member_usage_ring_enabled

        - `current_value: optional boolean or null`

          Setting value immediately after this change

        - `previous_value: optional boolean or null`

          Setting value immediately before this change. Null means the setting had not been set for the organization, which reads as off.

      - `BrowserCaptchaAttemptsEnabled object`

        The setting that lets members have Claude try to get through websites' CAPTCHAs and other human checks in its browsers was changed for the organization.

        - `type: optional "browser_captcha_attempts_enabled"`

          default: browser_captcha_attempts_enabled

        - `current_value: optional boolean or null`

          Setting value immediately after this change

        - `previous_value: optional boolean or null`

          Setting value immediately before this change. Null means the setting had not been set for the organization, so the default applied.

      - `BrowserSignInCodeLookupEnabled object`

        The setting that lets members have Claude find one-time sign-in codes and offer them for approval in its browsers was changed for the organization.

        - `type: optional "browser_sign_in_code_lookup_enabled"`

          default: browser_sign_in_code_lookup_enabled

        - `current_value: optional boolean or null`

          Setting value immediately after this change

        - `previous_value: optional boolean or null`

          Setting value immediately before this change. Null means the setting had not been set for the organization, so the default applied.

      - `CodeExecutionNetworkEgressEnabled object`

        The code execution network access setting was changed for the organization.

        - `type: optional "code_execution_network_egress_enabled"`

          default: code_execution_network_egress_enabled

        - `current_value: optional boolean or null`

          Setting value immediately after this change

        - `previous_value: optional boolean or null`

          Setting value immediately before this change

      - `CodeExecutionDomainAllowlistChanged object`

        The code execution domain allowlist setting was changed for the organization.

        - `type: optional "code_execution_domain_allowlist_changed"`

          default: code_execution_domain_allowlist_changed

        - `current_value: optional array of string or null`

          Setting value immediately after this change

        - `previous_value: optional array of string or null`

          Setting value immediately before this change

      - `CodeExecutionDomainAllowlistTemplateChanged object`

        The code execution domain allowlist template setting was changed for the organization.

        - `type: optional "code_execution_domain_allowlist_template_changed"`

          default: code_execution_domain_allowlist_template_changed

        - `current_value: optional "custom" or "full_egress" or "package_managers" or "unspecified" or null`

          Setting value immediately after this change

          - `"custom"`

          - `"full_egress"`

          - `"package_managers"`

          - `"unspecified"`

        - `previous_value: optional "custom" or "full_egress" or "package_managers" or "unspecified" or null`

          Setting value immediately before this change

          - `"custom"`

          - `"full_egress"`

          - `"package_managers"`

          - `"unspecified"`

      - `ChatEnabled object`

        The chat setting was changed for the organization.

        - `type: optional "chat_enabled"`

          default: chat_enabled

        - `current_value: optional boolean or null`

          Setting value immediately after this change

        - `previous_value: optional boolean or null`

          Setting value immediately before this change

      - `ClaudeCodeQuickWebSetupEnabled object`

        The Claude Code quick web setup setting was changed for the organization.

        - `type: optional "claude_code_quick_web_setup_enabled"`

          default: claude_code_quick_web_setup_enabled

        - `current_value: optional boolean or null`

          Setting value immediately after this change

        - `previous_value: optional boolean or null`

          Setting value immediately before this change

      - `ClaudeCodeTeamMemoryMode object`

        The Claude Code team memory mode setting was changed for the organization.

        - `type: optional "claude_code_team_memory_mode"`

          default: claude_code_team_memory_mode

        - `current_value: optional "all_org_members" or "github_repo" or "off" or 2 more or null`

          Setting value immediately after this change

          - `"all_org_members"`

          - `"github_repo"`

          - `"off"`

          - `"specific_groups"`

          - `"unspecified"`

        - `previous_value: optional "all_org_members" or "github_repo" or "off" or 2 more or null`

          Setting value immediately before this change

          - `"all_org_members"`

          - `"github_repo"`

          - `"off"`

          - `"specific_groups"`

          - `"unspecified"`

      - `BrowserExtensionSettings object`

        The browser extension setting was changed for the organization.

        - `type: optional "browser_extension_settings"`

          default: browser_extension_settings

        - `current_value: optional map[unknown] or null`

          Setting value immediately after this change

        - `previous_value: optional map[unknown] or null`

          Setting value immediately before this change

      - `IsDesktopExtensionAllowlistEnabled object`

        The desktop extension allowlist setting was changed for the organization.

        - `type: optional "is_desktop_extension_allowlist_enabled"`

          default: is_desktop_extension_allowlist_enabled

        - `current_value: optional boolean or null`

          Setting value immediately after this change

        - `previous_value: optional boolean or null`

          Setting value immediately before this change

      - `AllowMemberDataExport object`

        The per-member self-serve data export setting was changed for the organization.

        - `type: optional "allow_member_data_export"`

          default: allow_member_data_export

        - `current_value: optional boolean or null`

          Setting value immediately after this change

        - `previous_value: optional boolean or null`

          Setting value immediately before this change

      - `ClaudeAIDesignEnabled object`

        The Claude Design setting was changed for the organization.

        - `type: optional "claude_ai_design_enabled"`

          default: claude_ai_design_enabled

        - `current_value: optional boolean or null`

          Setting value immediately after this change

        - `previous_value: optional boolean or null`

          Setting value immediately before this change

      - `ClaudeScienceEnabled object`

        The setting that turns the standalone Claude Science desktop app on or off for the organization was changed.

        - `type: optional "claude_science_enabled"`

          default: claude_science_enabled

        - `current_value: optional boolean or null`

          Setting value immediately after this change

        - `previous_value: optional boolean or null`

          Setting value immediately before this change

      - `ClaudeScienceMemoryEnabled object`

        The memory setting for the standalone Claude Science desktop app was changed for the organization.

        - `type: optional "claude_science_memory_enabled"`

          default: claude_science_memory_enabled

        - `current_value: optional boolean or null`

          Setting value immediately after this change

        - `previous_value: optional boolean or null`

          Setting value immediately before this change

      - `ClaudeScienceCustomConnectorsEnabled object`

        The custom connectors setting for the standalone Claude Science desktop app was changed for the organization.

        - `type: optional "claude_science_custom_connectors_enabled"`

          default: claude_science_custom_connectors_enabled

        - `current_value: optional boolean or null`

          Setting value immediately after this change

        - `previous_value: optional boolean or null`

          Setting value immediately before this change

      - `ClaudeScienceCustomSkillsEnabled object`

        The custom skills setting for the standalone Claude Science desktop app was changed for the organization.

        - `type: optional "claude_science_custom_skills_enabled"`

          default: claude_science_custom_skills_enabled

        - `current_value: optional boolean or null`

          Setting value immediately after this change

        - `previous_value: optional boolean or null`

          Setting value immediately before this change

      - `ClaudeScienceManagedNetworkAllowlistEnabled object`

        The setting that puts the network allowlist for the standalone Claude Science desktop app under the organization's management, instead of each member managing their own, was changed for the organization.

        - `type: optional "claude_science_managed_network_allowlist_enabled"`

          default: claude_science_managed_network_allowlist_enabled

        - `current_value: optional boolean or null`

          Setting value immediately after this change

        - `previous_value: optional boolean or null`

          Setting value immediately before this change

      - `ClaudeScienceSSHHostsEnabled object`

        The Claude Science SSH hosts setting was changed for the organization.

        - `type: optional "claude_science_ssh_hosts_enabled"`

          default: claude_science_ssh_hosts_enabled

        - `current_value: optional boolean or null`

          Setting value immediately after this change

        - `previous_value: optional boolean or null`

          Setting value immediately before this change

      - `ClaudeScienceModalEnabled object`

        The setting that lets members connect Modal cloud compute in the standalone Claude Science desktop app was changed for the organization.

        - `type: optional "claude_science_modal_enabled"`

          default: claude_science_modal_enabled

        - `current_value: optional boolean or null`

          Setting value immediately after this change

        - `previous_value: optional boolean or null`

          Setting value immediately before this change

      - `ClaudeScienceScientificModelEndpointsEnabled object`

        The scientific model endpoints setting for the standalone Claude Science desktop app was changed for the organization.

        - `type: optional "claude_science_scientific_model_endpoints_enabled"`

          default: claude_science_scientific_model_endpoints_enabled

        - `current_value: optional boolean or null`

          Setting value immediately after this change

        - `previous_value: optional boolean or null`

          Setting value immediately before this change

      - `ClaudeScienceNetworkAllowlistChanged object`

        The hostnames on the organization's network allowlist for the standalone Claude Science desktop app were changed. The allowlist applies to members while the organization manages it.

        - `type: optional "claude_science_network_allowlist_changed"`

          default: claude_science_network_allowlist_changed

        - `current_value: optional array of string or null`

          Setting value immediately after this change: the organization's complete saved allowlist (built-in and custom domains alike) as lowercase hostnames, each optionally prefixed with '*.'. Null means no list is saved (this change reset it), so Claude Science's built-in allowlist applies; an empty list means a list with no domains on it is saved.

        - `previous_value: optional array of string or null`

          Setting value immediately before this change: the organization's complete saved allowlist (built-in and custom domains alike) as lowercase hostnames, each optionally prefixed with '*.'. Null means no list was saved at that point (never saved, or since reset), so Claude Science's built-in allowlist applied; an empty list means a list with no domains on it had been saved.

      - `ClaudeScienceModalWorkspaceAllowlistChanged object`

        The Modal cloud compute workspace allowlist setting for the standalone Claude Science desktop app was changed for the organization.

        - `type: optional "claude_science_modal_workspace_allowlist_changed"`

          default: claude_science_modal_workspace_allowlist_changed

        - `current_value: optional array of string or null`

          Setting value immediately after this change: the Modal workspace names members can connect to. Null or an empty list means any workspace is allowed.

        - `previous_value: optional array of string or null`

          Setting value immediately before this change: the Modal workspace names members could connect to. Null or an empty list means any workspace was allowed.

      - `ClaudeSciencePackageMirrorCondaChannelChanged object`

        The Claude Science package mirror setting for the conda channel was changed for the organization.

        - `type: optional "claude_science_package_mirror_conda_channel_changed"`

          default: claude_science_package_mirror_conda_channel_changed

        - `current_value: optional string or null`

          Setting value immediately after this change: the HTTPS URL of the organization's conda channel mirror, as saved (scheme, host, any non-default port, and path; the setting does not accept a username or password, a query string or a fragment in the URL). Null means none is set.

        - `previous_value: optional string or null`

          Setting value immediately before this change: the HTTPS URL of the organization's conda channel mirror, as saved (scheme, host, any non-default port, and path; the setting does not accept a username or password, a query string or a fragment in the URL). Null means none was set.

      - `ClaudeSciencePackageMirrorPipIndexChanged object`

        The Claude Science package mirror setting for the Python package index was changed for the organization.

        - `type: optional "claude_science_package_mirror_pip_index_changed"`

          default: claude_science_package_mirror_pip_index_changed

        - `current_value: optional string or null`

          Setting value immediately after this change: the HTTPS URL of the organization's Python (pip) package index mirror, as saved (scheme, host, any non-default port, and path; the setting does not accept a username or password, a query string or a fragment in the URL). Null means none is set.

        - `previous_value: optional string or null`

          Setting value immediately before this change: the HTTPS URL of the organization's Python (pip) package index mirror, as saved (scheme, host, any non-default port, and path; the setting does not accept a username or password, a query string or a fragment in the URL). Null means none was set.

      - `ClaudeAISkillPluginsScanningEnabled object`

        The skill and plugin security scanning setting was changed for the organization.

        - `type: optional "claude_ai_skill_plugins_scanning_enabled"`

          default: claude_ai_skill_plugins_scanning_enabled

        - `current_value: optional boolean or null`

          Setting value immediately after this change

        - `previous_value: optional boolean or null`

          Setting value immediately before this change

      - `ArtifactPublishingEnabled object`

        The Artifact publishing setting was changed for the organization.

        - `type: optional "artifact_publishing_enabled"`

          default: artifact_publishing_enabled

        - `current_value: optional boolean or null`

          Setting value immediately after this change

        - `previous_value: optional boolean or null`

          Setting value immediately before this change

      - `ArtifactExternalSharingEnabled object`

        The Artifact external sharing setting was changed for the organization.

        - `type: optional "artifact_external_sharing_enabled"`

          default: artifact_external_sharing_enabled

        - `current_value: optional boolean or null`

          Setting value immediately after this change

        - `previous_value: optional boolean or null`

          Setting value immediately before this change

      - `ArtifactPresenceEnabled object`

        The Artifact presence setting was changed for the organization.

        - `type: optional "artifact_presence_enabled"`

          default: artifact_presence_enabled

        - `current_value: optional boolean or null`

          Setting value immediately after this change

        - `previous_value: optional boolean or null`

          Setting value immediately before this change

      - `ClaudeAISkillSharingEnabled object`

        The Claude.ai skill sharing setting was changed for the organization.

        - `type: optional "claude_ai_skill_sharing_enabled"`

          default: claude_ai_skill_sharing_enabled

        - `current_value: optional boolean or null`

          Setting value immediately after this change

        - `previous_value: optional boolean or null`

          Setting value immediately before this change

      - `ClaudeAISkillSharingOrgEnabled object`

        The Claude.ai organization-wide skill sharing setting was changed for the organization.

        - `type: optional "claude_ai_skill_sharing_org_enabled"`

          default: claude_ai_skill_sharing_org_enabled

        - `current_value: optional boolean or null`

          Setting value immediately after this change

        - `previous_value: optional boolean or null`

          Setting value immediately before this change

      - `ClaudeAISkillSharingGroupEnabled object`

        The Claude.ai group-based skill sharing setting was changed for the organization.

        - `type: optional "claude_ai_skill_sharing_group_enabled"`

          default: claude_ai_skill_sharing_group_enabled

        - `current_value: optional boolean or null`

          Setting value immediately after this change

        - `previous_value: optional boolean or null`

          Setting value immediately before this change

      - `ClaudeAISkillPublishPolicy object`

        The Claude.ai organization skill publish policy was changed for the organization.

        - `type: optional "claude_ai_skill_publish_policy"`

          default: claude_ai_skill_publish_policy

        - `current_value: optional "off" or "open" or "review" or "unspecified" or null`

          Setting value immediately after this change

          - `"off"`

          - `"open"`

          - `"review"`

          - `"unspecified"`

        - `previous_value: optional "off" or "open" or "review" or "unspecified" or null`

          Setting value immediately before this change

          - `"off"`

          - `"open"`

          - `"review"`

          - `"unspecified"`

      - `ClaudeCodeRemoteControlEnabled object`

        The Claude Code remote control setting was changed for the organization.

        - `type: optional "claude_code_remote_control_enabled"`

          default: claude_code_remote_control_enabled

        - `current_value: optional boolean or null`

          Setting value immediately after this change

        - `previous_value: optional boolean or null`

          Setting value immediately before this change

      - `ClaudeCodeRemoteControlDefaultEnabled object`

        The Claude Code remote control auto-enable default was changed for the organization.

        - `type: optional "claude_code_remote_control_default_enabled"`

          default: claude_code_remote_control_default_enabled

        - `current_value: optional boolean or null`

          Setting value immediately after this change

        - `previous_value: optional boolean or null`

          Setting value immediately before this change

      - `ClaudeCodeRoutinesEnabled object`

        The Claude Code routines setting was changed for the organization.

        - `type: optional "claude_code_routines_enabled"`

          default: claude_code_routines_enabled

        - `current_value: optional boolean or null`

          Setting value immediately after this change

        - `previous_value: optional boolean or null`

          Setting value immediately before this change

      - `ClaudeCodeWorkflowsEnabled object`

        The Claude Code Workflows setting was changed for the organization.

        - `type: optional "claude_code_workflows_enabled"`

          default: claude_code_workflows_enabled

        - `current_value: optional boolean or null`

          Setting value immediately after this change

        - `previous_value: optional boolean or null`

          Setting value immediately before this change

      - `FrontierServicesDataUseEnabled object`

        The frontier services data use setting was changed for the organization.

        - `type: optional "frontier_services_data_use_enabled"`

          default: frontier_services_data_use_enabled

        - `current_value: optional boolean or null`

          Setting value immediately after this change

        - `previous_value: optional boolean or null`

          Setting value immediately before this change

      - `LtiCourseProjectsEnabled object`

        The LTI course projects setting was changed for the organization.

        - `type: optional "lti_course_projects_enabled"`

          default: lti_course_projects_enabled

        - `current_value: optional boolean or null`

          Setting value immediately after this change

        - `previous_value: optional boolean or null`

          Setting value immediately before this change

      - `ClaudeAISkillCreationEnabled object`

        The Claude.ai skill creation setting was changed for the organization.

        - `type: optional "claude_ai_skill_creation_enabled"`

          default: claude_ai_skill_creation_enabled

        - `current_value: optional boolean or null`

          Setting value immediately after this change

        - `previous_value: optional boolean or null`

          Setting value immediately before this change

      - `ClaudeCodeGitHubAnalyticsEnabled object`

        The Claude Code GitHub analytics setting was changed for the organization.

        - `type: optional "claude_code_github_analytics_enabled"`

          default: claude_code_github_analytics_enabled

        - `current_value: optional boolean or null`

          Setting value immediately after this change

        - `previous_value: optional boolean or null`

          Setting value immediately before this change

      - `ClaudeCodeHideManagedEnvironments object`

        The Claude Code hide managed environments setting was changed for the organization.

        - `type: optional "claude_code_hide_managed_environments"`

          default: claude_code_hide_managed_environments

        - `current_value: optional boolean or null`

          Setting value immediately after this change

        - `previous_value: optional boolean or null`

          Setting value immediately before this change

      - `ClaudeCodeAllowSessionPoolMoves object`

        The Claude Code allow session pool moves setting was changed for the organization.

        - `type: optional "claude_code_allow_session_pool_moves"`

          default: claude_code_allow_session_pool_moves

        - `current_value: optional boolean or null`

          Setting value immediately after this change

        - `previous_value: optional boolean or null`

          Setting value immediately before this change

      - `ClaudeCodeDisableAnthropicCompute object`

        The Claude Code disable Anthropic compute setting was changed for the organization.

        - `type: optional "claude_code_disable_anthropic_compute"`

          default: claude_code_disable_anthropic_compute

        - `current_value: optional boolean or null`

          Setting value immediately after this change

        - `previous_value: optional boolean or null`

          Setting value immediately before this change

      - `ClaudeCodeMetricsLoggingEnabled object`

        The Claude Code metrics logging setting was changed for the organization.

        - `type: optional "claude_code_metrics_logging_enabled"`

          default: claude_code_metrics_logging_enabled

        - `current_value: optional boolean or null`

          Setting value immediately after this change

        - `previous_value: optional boolean or null`

          Setting value immediately before this change

      - `ClaudeCodeFastModeEnabled object`

        The Claude Code fast mode setting was changed for the organization.

        - `type: optional "claude_code_fast_mode_enabled"`

          default: claude_code_fast_mode_enabled

        - `current_value: optional boolean or null`

          Setting value immediately after this change

        - `previous_value: optional boolean or null`

          Setting value immediately before this change

      - `ClaudeCodeTrustedDevicesRequired object`

        The Claude Code trusted devices setting was changed for the organization.

        - `type: optional "claude_code_trusted_devices_required"`

          default: claude_code_trusted_devices_required

        - `current_value: optional boolean or null`

          Setting value immediately after this change

        - `previous_value: optional boolean or null`

          Setting value immediately before this change

      - `CoworkTrustedDevicesRequired object`

        The Cowork trusted devices enforcement setting was changed for the organization.

        - `type: optional "cowork_trusted_devices_required"`

          default: cowork_trusted_devices_required

        - `current_value: optional boolean or null`

          Setting value immediately after this change

        - `previous_value: optional boolean or null`

          Setting value immediately before this change

      - `InlineVisualizationsEnabled object`

        The inline visualizations setting was changed for the organization.

        - `type: optional "inline_visualizations_enabled"`

          default: inline_visualizations_enabled

        - `current_value: optional boolean or null`

          Setting value immediately after this change

        - `previous_value: optional boolean or null`

          Setting value immediately before this change

      - `OrganizationBannerSettings object`

        The organization banner setting was changed.

        - `type: optional "organization_banner_settings"`

          default: organization_banner_settings

        - `current_value: optional map[unknown] or null`

          Setting value immediately after this change

        - `previous_value: optional map[unknown] or null`

          Setting value immediately before this change

      - `ClaudeInSlackSettings object`

        The Claude in Slack setting was changed for the organization.

        - `type: optional "claude_in_slack_settings"`

          default: claude_in_slack_settings

        - `current_value: optional map[unknown] or null`

          Setting value immediately after this change

        - `previous_value: optional map[unknown] or null`

          Setting value immediately before this change

      - `ClaudeCodeDefaultWorkerEnvironmentID object`

        The Claude Code default worker environment setting was changed for the organization.

        - `type: optional "claude_code_default_worker_environment_id"`

          default: claude_code_default_worker_environment_id

        - `current_value: optional string or null`

          Setting value immediately after this change

        - `previous_value: optional string or null`

          Setting value immediately before this change

      - `ClaudeCodeDefaultWorkerPoolID object`

        The Claude Code default worker pool setting was changed for the organization.

        - `type: optional "claude_code_default_worker_pool_id"`

          default: claude_code_default_worker_pool_id

        - `current_value: optional string or null`

          Setting value immediately after this change

        - `previous_value: optional string or null`

          Setting value immediately before this change

      - `ManagedAgentsEnabled object`

        The managed agents setting was changed for the organization.

        - `type: optional "managed_agents_enabled"`

          default: managed_agents_enabled

        - `current_value: optional boolean or null`

          Setting value immediately after this change

        - `previous_value: optional boolean or null`

          Setting value immediately before this change

      - `ClaudeScienceFeaturedConnectorsDefaultChanged object`

        The organization-wide default for featured connectors in the standalone Claude Science desktop app was changed for the organization.

        - `type: optional "claude_science_featured_connectors_default_changed"`

          default: claude_science_featured_connectors_default_changed

        - `current_value: optional boolean or null`

          Setting value immediately after this change: whether featured connectors not set individually are on for members. Null means no organization-wide default is set (this change removed it), so the plan default applies.

        - `previous_value: optional boolean or null`

          Setting value immediately before this change: whether featured connectors not set individually were on for members. Null means no organization-wide default was set, so the plan default applied.

      - `ClaudeScienceFeaturedConnectorsEnabledListChanged object`

        The list of featured connectors individually turned on for members in the standalone Claude Science desktop app was changed for the organization.

        - `type: optional "claude_science_featured_connectors_enabled_list_changed"`

          default: claude_science_featured_connectors_enabled_list_changed

        - `current_value: optional array of string or null`

          Setting value immediately after this change: the ids of the featured connectors individually turned on. Null or an empty list means none.

        - `previous_value: optional array of string or null`

          Setting value immediately before this change: the ids of the featured connectors individually turned on. Null or an empty list means none.

      - `ClaudeScienceFeaturedConnectorsDisabledListChanged object`

        The list of featured connectors individually turned off for members in the standalone Claude Science desktop app was changed for the organization.

        - `type: optional "claude_science_featured_connectors_disabled_list_changed"`

          default: claude_science_featured_connectors_disabled_list_changed

        - `current_value: optional array of string or null`

          Setting value immediately after this change: the ids of the featured connectors individually turned off. Null or an empty list means none.

        - `previous_value: optional array of string or null`

          Setting value immediately before this change: the ids of the featured connectors individually turned off. Null or an empty list means none.

      - `ClaudeScienceFeaturedSkillsDefaultChanged object`

        The organization-wide default for featured skills in the standalone Claude Science desktop app was changed for the organization.

        - `type: optional "claude_science_featured_skills_default_changed"`

          default: claude_science_featured_skills_default_changed

        - `current_value: optional boolean or null`

          Setting value immediately after this change: whether featured skills not set individually are on for members. Null means no organization-wide default is set (this change removed it), so the plan default applies.

        - `previous_value: optional boolean or null`

          Setting value immediately before this change: whether featured skills not set individually were on for members. Null means no organization-wide default was set, so the plan default applied.

      - `ClaudeScienceFeaturedSkillsEnabledListChanged object`

        The list of featured skills individually turned on for members in the standalone Claude Science desktop app was changed for the organization.

        - `type: optional "claude_science_featured_skills_enabled_list_changed"`

          default: claude_science_featured_skills_enabled_list_changed

        - `current_value: optional array of string or null`

          Setting value immediately after this change: the ids of the featured skills individually turned on. Null or an empty list means none.

        - `previous_value: optional array of string or null`

          Setting value immediately before this change: the ids of the featured skills individually turned on. Null or an empty list means none.

      - `ClaudeScienceFeaturedSkillsDisabledListChanged object`

        The list of featured skills individually turned off for members in the standalone Claude Science desktop app was changed for the organization.

        - `type: optional "claude_science_featured_skills_disabled_list_changed"`

          default: claude_science_featured_skills_disabled_list_changed

        - `current_value: optional array of string or null`

          Setting value immediately after this change: the ids of the featured skills individually turned off. Null or an empty list means none.

        - `previous_value: optional array of string or null`

          Setting value immediately before this change: the ids of the featured skills individually turned off. Null or an empty list means none.

      - `FilesAPIEnabled object`

        The Files API was turned on or off for the organization.

        - `type: optional "files_api_enabled"`

          default: files_api_enabled

        - `current_value: optional boolean or null`

          Setting value immediately after this change

        - `previous_value: optional boolean or null`

          Setting value immediately before this change

      - `SkillsAPIEnabled object`

        The Skills API was turned on or off for the organization.

        - `type: optional "skills_api_enabled"`

          default: skills_api_enabled

        - `current_value: optional boolean or null`

          Setting value immediately after this change

        - `previous_value: optional boolean or null`

          Setting value immediately before this change

      - `PasswordManagerIntegrationEnabled object`

        The password manager integration setting was changed for the organization.

        - `type: optional "password_manager_integration_enabled"`

          default: password_manager_integration_enabled

        - `current_value: optional boolean or null`

          Setting value immediately after this change

        - `previous_value: optional boolean or null`

          Setting value immediately before this change

      - `APIKeyCreationEnabled object`

        The setting that allows members to create new API keys was changed for the organization.

        - `type: optional "api_key_creation_enabled"`

          default: api_key_creation_enabled

        - `current_value: optional boolean or null`

          Setting value immediately after this change

        - `previous_value: optional boolean or null`

          Setting value immediately before this change

      - `KeylessSignInEnabled object`

        The setting that allows members to use the API without an API key, by signing in to an app, was changed for the organization.

        - `type: optional "keyless_sign_in_enabled"`

          default: keyless_sign_in_enabled

        - `current_value: optional boolean or null`

          Setting value immediately after this change

        - `previous_value: optional boolean or null`

          Setting value immediately before this change. Null means the setting had not been set for the organization, so it was on.

      - `ClaudeAcademyInferenceEnabled object`

        The setting that lets members use Claude in Claude Academy was changed for the organization.

        - `type: optional "claude_academy_inference_enabled"`

          default: claude_academy_inference_enabled

        - `current_value: optional boolean or null`

          Setting value immediately after this change

        - `previous_value: optional boolean or null`

          Setting value immediately before this change

      - `ClaudeScienceLocalWorkImportEnabled object`

        The Claude Science setting that lets members access projects, sessions, and artifacts previously saved on their computer under other sign-ins, and add them to their account in the organization, was changed for the organization.

        - `type: optional "claude_science_local_work_import_enabled"`

          default: claude_science_local_work_import_enabled

        - `current_value: optional boolean or null`

          Setting value immediately after this change

        - `previous_value: optional boolean or null`

          Setting value immediately before this change

      - `ClaudeAIProjectSharingEnabled object`

        The Claude.ai project sharing setting (whether members can share projects with new recipients: people, groups, or the whole organization) was changed for the organization.

        - `type: optional "claude_ai_project_sharing_enabled"`

          default: claude_ai_project_sharing_enabled

        - `current_value: optional boolean or null`

          Setting value immediately after this change

        - `previous_value: optional boolean or null`

          Setting value immediately before this change

      - `EmailUpdatesFromAnthropicEnabled object`

        The "Email updates from Anthropic" setting was changed for the organization.

        - `type: optional "email_updates_from_anthropic_enabled"`

          default: email_updates_from_anthropic_enabled

        - `current_value: optional boolean or null`

          Setting value immediately after this change

        - `previous_value: optional boolean or null`

          Setting value immediately before this change. Null means the setting had not been set for the organization, so the default (on) applied.

      - `ClaudeSecurityOverlappingProjectsEnabled object`

        The Claude Security "Overlapping projects" setting (whether more than one project may cover the same code) was changed for the organization.

        - `type: optional "claude_security_overlapping_projects_enabled"`

          default: claude_security_overlapping_projects_enabled

        - `current_value: optional boolean or null`

          Setting value immediately after this change. Null means the setting is not set for the organization, so the default (off) applies.

        - `previous_value: optional boolean or null`

          Setting value immediately before this change. Null means the setting had not been set for the organization, so the default (off) applied.

      - `ArtifactTypeSlidesEnabled object`

        The setting that lets members create Slides, one of Anthropic's built-in Artifact types, was changed for the organization.

        - `type: optional "artifact_type_slides_enabled"`

          default: artifact_type_slides_enabled

        - `current_value: optional boolean or null`

          Setting value immediately after this change

        - `previous_value: optional boolean or null`

          Setting value immediately before this change. Null means the setting had not been set for the organization, so the plan default applied.

      - `ArtifactTypeDesignEnabled object`

        The setting that lets members create Design, one of Anthropic's built-in Artifact types and separate from the Claude Design setting, was changed for the organization.

        - `type: optional "artifact_type_design_enabled"`

          default: artifact_type_design_enabled

        - `current_value: optional boolean or null`

          Setting value immediately after this change

        - `previous_value: optional boolean or null`

          Setting value immediately before this change. Null means the setting had not been set for the organization, so the plan default applied.

      - `ArtifactTypeDesignSystemsEnabled object`

        The setting that lets members create Design systems, one of Anthropic's built-in Artifact types, was changed for the organization.

        - `type: optional "artifact_type_design_systems_enabled"`

          default: artifact_type_design_systems_enabled

        - `current_value: optional boolean or null`

          Setting value immediately after this change

        - `previous_value: optional boolean or null`

          Setting value immediately before this change. Null means the setting had not been set for the organization, so the plan default applied.

      - `ArtifactTypeDocsEnabled object`

        The setting that lets members create Claude Docs, one of Anthropic's built-in Artifact types, was changed for the organization.

        - `type: optional "artifact_type_docs_enabled"`

          default: artifact_type_docs_enabled

        - `current_value: optional boolean or null`

          Setting value immediately after this change

        - `previous_value: optional boolean or null`

          Setting value immediately before this change. Null means the setting had not been set for the organization, so the plan default applied.

      - `ClaudeSecurityCreateProjectsEnabled object`

        The Claude Security "Create projects" setting (whether members may create Claude Security projects) was changed for the organization.

        - `type: optional "claude_security_create_projects_enabled"`

          default: claude_security_create_projects_enabled

        - `current_value: optional boolean or null`

          Setting value immediately after this change. Null means the setting is not set, so its default applies.

        - `previous_value: optional boolean or null`

          Setting value immediately before this change. Null means the setting was not set, so its default applied.

      - `ClaudeSecurityViewAllProjectsEnabled object`

        The Claude Security "View all projects" setting (whether members may open every project in their workspace, including archived projects and projects not shared with them) was changed for the organization.

        - `type: optional "claude_security_view_all_projects_enabled"`

          default: claude_security_view_all_projects_enabled

        - `current_value: optional boolean or null`

          Setting value immediately after this change. Null means the setting is not set, so its default applies.

        - `previous_value: optional boolean or null`

          Setting value immediately before this change. Null means the setting was not set, so its default applied.

      - `ClaudeSecurityTriageAllProjectsEnabled object`

        The Claude Security "Triage all projects" setting (whether members who have "View all projects" may also triage findings in every project in their workspace, except archived projects) was changed for the organization.

        - `type: optional "claude_security_triage_all_projects_enabled"`

          default: claude_security_triage_all_projects_enabled

        - `current_value: optional boolean or null`

          Setting value immediately after this change. Null means the setting is not set, so its default applies.

        - `previous_value: optional boolean or null`

          Setting value immediately before this change. Null means the setting was not set, so its default applied.

      - `ArtifactTypeMotionEnabled object`

        The setting that lets members create Motion, one of Anthropic's built-in Artifact types, was changed for the organization.

        - `type: optional "artifact_type_motion_enabled"`

          default: artifact_type_motion_enabled

        - `current_value: optional boolean or null`

          Setting value immediately after this change

        - `previous_value: optional boolean or null`

          Setting value immediately before this change. Null means the setting had not been set for the organization, so the plan default applied.

      - `ClaudeAIChatOrgSharingEnabled object`

        The Claude.ai setting that lets members share a chat with everyone in the organization was changed for the organization.

        - `type: optional "claude_ai_chat_org_sharing_enabled"`

          default: claude_ai_chat_org_sharing_enabled

        - `current_value: optional boolean or null`

          Setting value immediately after this change

        - `previous_value: optional boolean or null`

          Setting value immediately before this change. Null means the setting had not been set for the organization, so the default (on) applied.

      - `ArtifactTypeDashboardsEnabled object`

        The setting that lets members create Dashboards, one of Anthropic's built-in Artifact types, was changed for the organization.

        - `type: optional "artifact_type_dashboards_enabled"`

          default: artifact_type_dashboards_enabled

        - `current_value: optional boolean or null`

          Setting value immediately after this change

        - `previous_value: optional boolean or null`

          Setting value immediately before this change. Null means the setting had not been set for the organization, so the plan default applied.

      - `BuiltInBrowserDataImportEnabled object`

        The setting that lets members import cookies and site data from other browsers into the Claude desktop app's built-in browser was changed for the organization.

        - `type: optional "built_in_browser_data_import_enabled"`

          default: built_in_browser_data_import_enabled

        - `current_value: optional boolean or null`

          Setting value immediately after this change

        - `previous_value: optional boolean or null`

          Setting value immediately before this change. Null means the setting was not set, so its default applied.

      - `ArtifactParentOrganizationInvitesEnabled object`

        The setting that allows email invitations to an artifact for people in other organizations under the same parent organization was changed for the organization.

        - `type: optional "artifact_parent_organization_invites_enabled"`

          default: artifact_parent_organization_invites_enabled

        - `current_value: optional boolean or null`

          Setting value immediately after this change

        - `previous_value: optional boolean or null`

          Setting value immediately before this change. Null means the setting had not been set for the organization, so it was off.

      - `ClaudeScienceAutoModeEnabled object`

        The setting that lets members use auto mode in the standalone Claude Science desktop app was changed for the organization. In auto mode, Claude approves its own actions instead of asking the member to approve each one.

        - `type: optional "claude_science_auto_mode_enabled"`

          default: claude_science_auto_mode_enabled

        - `current_value: optional boolean or null`

          Setting value immediately after this change

        - `previous_value: optional boolean or null`

          Setting value immediately before this change

      - `ConnectorRequestsOptedIn object`

        The organization's opt-in to connector requests, which lets members ask the organization's owners to add a connector, was changed. The "Let members request connectors" switch sets it the first time it is turned on; turning that switch off, or on again, is recorded as a `disabled_admin_request_types` change (`enable_connector` joins or leaves the list).

        - `type: optional "connector_requests_opted_in"`

          default: connector_requests_opted_in

        - `current_value: optional boolean or null`

          Setting value immediately after this change

        - `previous_value: optional boolean or null`

          Setting value immediately before this change. Null means the organization had never opted in or out.

      - `ProductFeedbackEnabled object`

        The setting that lets members share product feedback with Anthropic was changed for the organization.

        - `type: optional "product_feedback_enabled"`

          default: product_feedback_enabled

        - `current_value: optional boolean or null`

          Setting value immediately after this change

        - `previous_value: optional boolean or null`

          Setting value immediately before this change. Null means the setting had not been set for the organization.

      - `ClaudeSecurityManageAllProjectsEnabled object`

        The Claude Security "Manage all projects" setting (whether members who have "Triage all projects" may also manage every project in their workspace, including archived projects and projects not shared with them, and change any project's owner) was changed for the organization.

        - `type: optional "claude_security_manage_all_projects_enabled"`

          default: claude_security_manage_all_projects_enabled

        - `current_value: optional boolean or null`

          Setting value immediately after this change. Null means the setting is not set, so its default applies.

        - `previous_value: optional boolean or null`

          Setting value immediately before this change. Null means the setting was not set, so its default applied.

      - `ArtifactOrganizationWideSharingEnabled object`

        The artifact organization-wide sharing setting was changed for the organization.

        - `type: optional "artifact_organization_wide_sharing_enabled"`

          default: artifact_organization_wide_sharing_enabled

        - `current_value: optional boolean or null`

          Setting value immediately after this change

        - `previous_value: optional boolean or null`

          Setting value immediately before this change. Null means the setting had not been set for the organization, so the plan default applied.

      - `ArtifactOutsideOrganizationInvitesEnabled object`

        The setting that allows email invitations to an artifact for people outside the organization was changed for the organization.

        - `type: optional "artifact_outside_organization_invites_enabled"`

          default: artifact_outside_organization_invites_enabled

        - `current_value: optional boolean or null`

          Setting value immediately after this change

        - `previous_value: optional boolean or null`

          Setting value immediately before this change. Null means the setting had not been set for the organization, so the plan default applied.

      - `ClaudeDuetProactiveUsageCreditsEnabled object`

        The setting that lets Claude Duet's scheduled morning briefs and check-ins use usage credits when a member is at a usage limit was changed.

        - `type: optional "claude_duet_proactive_usage_credits_enabled"`

          default: claude_duet_proactive_usage_credits_enabled

        - `current_value: optional boolean or null`

          Setting value immediately after this change

        - `previous_value: optional boolean or null`

          Setting value immediately before this change. Null means the setting had not been set for the organization, so the organization's default applied.

      - `ArtifactPublicBrowsingEnabled object`

        The setting that lets members browse public artifacts and their creators in Explore was changed for the organization.

        - `type: optional "artifact_public_browsing_enabled"`

          default: artifact_public_browsing_enabled

        - `current_value: optional boolean or null`

          Setting value immediately after this change

        - `previous_value: optional boolean or null`

          Setting value immediately before this change. Null means the setting had not been set for the organization, so the plan default applied.

      - `ArtifactSharedBrowsingEnabled object`

        The setting that lets members browse a list of the artifacts shared across the organization was changed for the organization.

        - `type: optional "artifact_shared_browsing_enabled"`

          default: artifact_shared_browsing_enabled

        - `current_value: optional boolean or null`

          Setting value immediately after this change

        - `previous_value: optional boolean or null`

          Setting value immediately before this change. Null means the setting had not been set for the organization, so the plan default applied.

      - `ArtifactListedByDefaultEnabled object`

        The setting that lists artifacts shared across the organization by default was changed for the organization.

        - `type: optional "artifact_listed_by_default_enabled"`

          default: artifact_listed_by_default_enabled

        - `current_value: optional boolean or null`

          Setting value immediately after this change

        - `previous_value: optional boolean or null`

          Setting value immediately before this change. Null means the setting had not been set for the organization, so the plan default applied.

      - `ArtifactBadgesEnabled object`

        The Achievements setting, which shows members achievements and rankings for the artifacts shared across the organization, was changed for the organization.

        - `type: optional "artifact_badges_enabled"`

          default: artifact_badges_enabled

        - `current_value: optional boolean or null`

          Setting value immediately after this change

        - `previous_value: optional boolean or null`

          Setting value immediately before this change. Null means the setting had not been set for the organization, so the plan default applied.

      - `ArtifactListedByDefaultSince object`

        The time from which artifacts shared across the organization are listed by default was changed for the organization.

        - `type: optional "artifact_listed_by_default_since"`

          default: artifact_listed_by_default_since

        - `current_value: optional string or null`

          The time immediately after this change. Artifacts created before it are not listed by default, and 1970-01-01T00:00:00Z covers all of them.

          format: date-time

        - `previous_value: optional string or null`

          The time immediately before this change. Null means none had been set.

          format: date-time

      - `ArtifactPersonalizedRecommendationsEnabled object`

        The setting that recommends artifacts shared across the organization to each member was changed for the organization.

        - `type: optional "artifact_personalized_recommendations_enabled"`

          default: artifact_personalized_recommendations_enabled

        - `current_value: optional boolean or null`

          Setting value immediately after this change

        - `previous_value: optional boolean or null`

          Setting value immediately before this change. Null means the setting had not been set for the organization, so the plan default applied.

      - `ClaudeDesktopAutoUpdatesDisabled object`

        The Claude Desktop "Auto-updates" setting (whether the app downloads and installs new versions on its own) was changed for the organization.

        - `type: optional "claude_desktop_auto_updates_disabled"`

          default: claude_desktop_auto_updates_disabled

        - `current_value: optional boolean or null`

          Setting value immediately after this change: true means "Auto-updates" is off; false or null means it is on.

        - `previous_value: optional boolean or null`

          Setting value immediately before this change: true means "Auto-updates" was off; false or null means it was on.

      - `ClaudeDesktopLocalMcpServersDisabled object`

        The Claude Desktop "Allow local MCP servers" setting (whether members may add MCP servers that run on their computer) was changed for the organization.

        - `type: optional "claude_desktop_local_mcp_servers_disabled"`

          default: claude_desktop_local_mcp_servers_disabled

        - `current_value: optional boolean or null`

          Setting value immediately after this change: true means "Allow local MCP servers" is off; false or null means it is on.

        - `previous_value: optional boolean or null`

          Setting value immediately before this change: true means "Allow local MCP servers" was off; false or null means it was on.

      - `ClaudeDesktopExtensionsBlocked object`

        The Claude Desktop option "Block all desktop extensions" (which blocks every desktop extension, even those on the organization's desktop extension allowlist) was chosen or cleared for the organization.

        - `type: optional "claude_desktop_extensions_blocked"`

          default: claude_desktop_extensions_blocked

        - `current_value: optional boolean or null`

          Setting value immediately after this change: true means "Block all desktop extensions" is chosen; false or null means it is not.

        - `previous_value: optional boolean or null`

          Setting value immediately before this change: true means "Block all desktop extensions" was chosen; false or null means it was not.

      - `ClaudeDesktopExtensionDirectoryHidden object`

        The setting that hides the extension directory in members' Claude Desktop apps was changed for the organization, either by the "Block all desktop extensions" option, which also hides the directory, or by the "Show extension directory" switch.

        - `type: optional "claude_desktop_extension_directory_hidden"`

          default: claude_desktop_extension_directory_hidden

        - `current_value: optional boolean or null`

          Setting value immediately after this change: true means this setting hides the extension directory; false or null means it does not.

        - `previous_value: optional boolean or null`

          Setting value immediately before this change: true means this setting hid the extension directory; false or null means it did not.

      - `ClaudeDesktopWorkspaceFoldersDisabled object`

        The Claude Desktop "Allow workspace folders" setting (whether members may open folders on their computer in the app) was changed for the organization.

        - `type: optional "claude_desktop_workspace_folders_disabled"`

          default: claude_desktop_workspace_folders_disabled

        - `current_value: optional boolean or null`

          Setting value immediately after this change: true means "Allow workspace folders" is off; false or null means it is on.

        - `previous_value: optional boolean or null`

          Setting value immediately before this change: true means "Allow workspace folders" was off; false or null means it was on.

      - `ClaudeDesktopWorkspaceFoldersLimited object`

        The Claude Desktop choice between "Allow all folders" and "Allow only the folders on the list", under "Allow workspace folders", was changed for the organization.

        - `type: optional "claude_desktop_workspace_folders_limited"`

          default: claude_desktop_workspace_folders_limited

        - `current_value: optional boolean or null`

          Setting value immediately after this change: true means "Allow only the folders on the list" is chosen; false or null means "Allow all folders" is. Neither applies while "Allow workspace folders" is off.

        - `previous_value: optional boolean or null`

          Setting value immediately before this change: true means "Allow only the folders on the list" was chosen; false or null means "Allow all folders" was. Neither applied while "Allow workspace folders" was off.

      - `ClaudeDesktopAllowedFoldersChanged object`

        The Claude Desktop folder lists for "Allow only the folders on the list" were changed for the organization. The folder counts can stay the same, for example when one folder replaces another or a folder is made read-only.

        - `type: optional "claude_desktop_allowed_folders_changed"`

          default: claude_desktop_allowed_folders_changed

        - `current_value: optional object or null`

          The lists immediately after this change. Always set.

          - `mac_and_linux_all_folders: optional boolean or null`

            True means "All folders" is chosen for Mac and Linux, so that list limits nothing; false means the list applies. Always set.

          - `mac_and_linux_folder_count: optional number or null`

            Number of folders on the Mac and Linux list; 0 means "No folders" is chosen. Null or absent exactly when mac_and_linux_all_folders is true.

          - `windows_all_folders: optional boolean or null`

            True means "All folders" is chosen for Windows, so that list limits nothing; false means the list applies. Always set.

          - `windows_folder_count: optional number or null`

            Number of folders on the Windows list; 0 means "No folders" is chosen. Null or absent exactly when windows_all_folders is true.

        - `previous_value: optional object or null`

          The lists immediately before this change. Null if no lists were saved before, if the earlier lists could not be read, or if another save of the lists happened at the same time. In the last two cases, the entry may record no real change.

          - `mac_and_linux_all_folders: optional boolean or null`

            True means "All folders" is chosen for Mac and Linux, so that list limits nothing; false means the list applies. Always set.

          - `mac_and_linux_folder_count: optional number or null`

            Number of folders on the Mac and Linux list; 0 means "No folders" is chosen. Null or absent exactly when mac_and_linux_all_folders is true.

          - `windows_all_folders: optional boolean or null`

            True means "All folders" is chosen for Windows, so that list limits nothing; false means the list applies. Always set.

          - `windows_folder_count: optional number or null`

            Number of folders on the Windows list; 0 means "No folders" is chosen. Null or absent exactly when windows_all_folders is true.

      - `ClaudeDesktopOrganizationRequired object`

        The "Require this organization in Claude Desktop" setting (whether members who also belong to another organization must switch to this one in Claude Desktop) was changed for the organization.

        - `type: optional "claude_desktop_organization_required"`

          default: claude_desktop_organization_required

        - `current_value: optional boolean or null`

          Setting value immediately after this change. Null means the setting is no longer set for the organization, so it is off.

        - `previous_value: optional boolean or null`

          Setting value immediately before this change. Null means the setting had not been set for the organization, so it was off.

      - `ClaudeComputerUseEnabled object`

        The "Computer use" setting (whether members whose role allows it may let Claude see the screen and use the mouse and keyboard of their own computer) was changed for the organization.

        - `type: optional "claude_computer_use_enabled"`

          default: claude_computer_use_enabled

        - `current_value: optional boolean or null`

          Setting value immediately after this change. Always set.

        - `previous_value: optional boolean or null`

          Setting value immediately before this change. Null means the setting had not been set for the organization, so the plan default applied.

      - `ClaudeComputerUseDeniedAppsChanged object`

        The organization's list of denied apps for computer use (while in use, the apps on members' computers that Claude cannot ask to use) was changed. The entry gives only the number of app IDs (one app can have several), never the IDs or what was added or removed: the number can stay the same.

        - `type: optional "claude_computer_use_denied_apps_changed"`

          default: claude_computer_use_denied_apps_changed

        - `current_value: optional number or null`

          Number of app IDs on the list immediately after this change. 0 means the list was cleared. Always set.

        - `previous_value: optional number or null`

          Number of app IDs on the list immediately before this change. 0 means the organization had no list. Null means the stored list could not be read.

      - `ClaudeComputerUseAllowedAppsChanged object`

        The organization's list of allowed apps for computer use (while in use, the only apps on members' computers that Claude can ask to use) was changed. The entry gives only the number of app IDs (one app can have several), never the IDs or what was added or removed: the number can stay the same.

        - `type: optional "claude_computer_use_allowed_apps_changed"`

          default: claude_computer_use_allowed_apps_changed

        - `current_value: optional number or null`

          Number of app IDs on the list immediately after this change. 0 means the list allows no app. Always set.

        - `previous_value: optional number or null`

          Number of app IDs on the list immediately before this change. Null means no list had been saved, or the stored list could not be read.

      - `ClaudeComputerUseAppListMode object`

        The choice of which app list applies to computer use was changed for the organization. Changing it keeps both lists.

        - `type: optional "claude_computer_use_app_list_mode"`

          default: claude_computer_use_app_list_mode

        - `current_value: optional "allowed_apps" or "denied_apps" or "unspecified" or null`

          The saved choice immediately after this change. Always set.

          - `"allowed_apps"`

          - `"denied_apps"`

          - `"unspecified"`

        - `previous_value: optional "allowed_apps" or "denied_apps" or "unspecified" or null`

          The saved choice immediately before this change. Null means no choice had been saved, or it could not be read.

          - `"allowed_apps"`

          - `"denied_apps"`

          - `"unspecified"`

      - `ComputerAccessEnabled object`

        The "Computer access" setting (whether members whose role allows it may let Claude reach the files, apps, and browser on their own computer from scheduled tasks, Claude on the web, or Claude for iOS and Android) was changed for the organization.

        - `type: optional "computer_access_enabled"`

          default: computer_access_enabled

        - `current_value: optional boolean or null`

          Setting value immediately after this change. Null means the saved value was cleared, so the organization's default applies again.

        - `previous_value: optional boolean or null`

          Setting value immediately before this change. Null means the setting had no saved value, so the organization's default applied.

      - `AskYourOrgEnabled object`

        The "Ask your org" setting, which lets members search across the organization's connected sources, was changed for the organization.

        - `type: optional "ask_your_org_enabled"`

          default: ask_your_org_enabled

        - `current_value: optional boolean or null`

          Setting value immediately after this change

        - `previous_value: optional boolean or null`

          Setting value immediately before this change. Null means the setting had not been set for the organization.

      - `ManagedMobileAppsEnabled object`

        The organization's "Mobile app restriction" setting was changed to allow or block Claude for Intune.

        - `type: optional "managed_mobile_apps_enabled"`

          default: managed_mobile_apps_enabled

        - `current_value: optional boolean or null`

          Setting value immediately after this change. False means the setting blocks Claude for Intune (option "Block all mobile apps"). True or null means it does not (options "No restriction" and "Block unmanaged apps").

        - `previous_value: optional boolean or null`

          Setting value immediately before this change. Null means the value had never been saved, which has the same effect as true.

      - `PublicMobileAppsEnabled object`

        The organization's "Mobile app restriction" setting was changed to allow or block Claude's mobile apps other than Claude for Intune, such as Claude for iOS and Claude for Android.

        - `type: optional "public_mobile_apps_enabled"`

          default: public_mobile_apps_enabled

        - `current_value: optional boolean or null`

          Setting value immediately after this change. False means the setting blocks Claude's mobile apps other than Claude for Intune, such as Claude for iOS and Claude for Android (options "Block unmanaged apps" and "Block all mobile apps"). True or null means it does not (option "No restriction").

        - `previous_value: optional boolean or null`

          Setting value immediately before this change. Null means the value had never been saved, which has the same effect as true.

      - `ClaudeForAppleWatchEnabled object`

        The setting that turns Claude for Apple Watch on or off for the organization was changed.

        - `type: optional "claude_for_apple_watch_enabled"`

          default: claude_for_apple_watch_enabled

        - `current_value: optional boolean or null`

          Setting value immediately after this change

        - `previous_value: optional boolean or null`

          Setting value immediately before this change. Null means the setting had not been set for the organization, so the plan default applied.

      - `ArtifactTypeWhiteboardEnabled object`

        The setting that lets members create Whiteboards, one of Anthropic's built-in Artifact types, was changed for the organization.

        - `type: optional "artifact_type_whiteboard_enabled"`

          default: artifact_type_whiteboard_enabled

        - `current_value: optional boolean or null`

          Setting value immediately after this change

        - `previous_value: optional boolean or null`

          Setting value immediately before this change. Null means the setting had not been set for the organization, so the plan default applied.

      - `ArtifactTypeSheetsEnabled object`

        The setting that lets members create Sheets, one of Anthropic's built-in Artifact types, was changed for the organization.

        - `type: optional "artifact_type_sheets_enabled"`

          default: artifact_type_sheets_enabled

        - `current_value: optional boolean or null`

          Setting value immediately after this change

        - `previous_value: optional boolean or null`

          Setting value immediately before this change. Null means the setting had not been set for the organization, so the plan default applied.

      - `ClaudeDataLiveSharingEnabled object`

        The Claude Data live sharing setting, which lets a member show an artifact's viewers results from the member's own connection, was changed for the organization.

        - `type: optional "claude_data_live_sharing_enabled"`

          default: claude_data_live_sharing_enabled

        - `current_value: optional boolean or null`

          Setting value immediately after this change

        - `previous_value: optional boolean or null`

          Setting value immediately before this change. Null means the setting had not been set for the organization, so its default applied.

      - `ClaudeDataCertifiedQueriesEnabled object`

        The Claude Data certified queries setting, which lets members mark queries as trusted for Claude to reuse, was changed for the organization.

        - `type: optional "claude_data_certified_queries_enabled"`

          default: claude_data_certified_queries_enabled

        - `current_value: optional boolean or null`

          Setting value immediately after this change

        - `previous_value: optional boolean or null`

          Setting value immediately before this change. Null means the setting had not been set for the organization, so its default applied.

      - `ClaudeDataCertifiedQueriesPluginID object`

        The plugin that holds the organization's Claude Data certified queries was chosen, changed or cleared.

        - `type: optional "claude_data_certified_queries_plugin_id"`

          default: claude_data_certified_queries_plugin_id

        - `current_value: optional string or null`

          Tagged ID of the plugin chosen immediately after this change. Null means the choice was cleared.

        - `previous_value: optional string or null`

          Tagged ID of the plugin chosen immediately before this change. Null means no plugin had been chosen, or its ID had not been recorded.

      - `OrganizationInstructions object`

        The organization instructions, standing instructions for Claude that apply to every member, were added, edited or cleared. This entry shows only whether instructions were saved, never their text.

        - `type: optional "organization_instructions"`

          default: organization_instructions

        - `current_value: optional boolean or null`

          True if the organization has instructions saved immediately after this change. Read with previous_value: false then true means that instructions were added, true then true that their text was edited, and true then false that they were cleared.

        - `previous_value: optional boolean or null`

          True if the organization had instructions saved immediately before this change

      - `ConnectorFileUploadsEnabled object`

        The setting that lets members send files to connectors was changed for the organization.

        - `type: optional "connector_file_uploads_enabled"`

          default: connector_file_uploads_enabled

        - `current_value: optional boolean or null`

          Setting value immediately after this change

        - `previous_value: optional boolean or null`

          Setting value immediately before this change. Null means the setting had not been set for the organization, so the plan default applied.

      - `ConnectorFileDownloadsEnabled object`

        The setting that lets members get files from connectors was changed for the organization.

        - `type: optional "connector_file_downloads_enabled"`

          default: connector_file_downloads_enabled

        - `current_value: optional boolean or null`

          Setting value immediately after this change

        - `previous_value: optional boolean or null`

          Setting value immediately before this change. Null means the setting had not been set for the organization, so the plan default applied.

      - `SkillsOverMcpEnabled object`

        The Skills over MCP setting, which lets members use the skills that connectors serve, was changed for the organization.

        - `type: optional "skills_over_mcp_enabled"`

          default: skills_over_mcp_enabled

        - `current_value: optional boolean or null`

          Setting value immediately after this change

        - `previous_value: optional boolean or null`

          Setting value immediately before this change. Null means the setting had not been set for the organization, so the default applied.

      - `ArtifactInstallAsAppEnabled object`

        The setting that lets members install artifacts as apps in Claude Desktop was changed for the organization.

        - `type: optional "artifact_install_as_app_enabled"`

          default: artifact_install_as_app_enabled

        - `current_value: optional boolean or null`

          Setting value immediately after this change

        - `previous_value: optional boolean or null`

          Setting value immediately before this change. Null means the setting had not been set for the organization, so the plan default applied.

      - `ArtifactAppPermissionsEnabled object`

        The setting that lets installed artifact apps ask members for desktop features, such as notifications and keyboard shortcuts, was changed for the organization.

        - `type: optional "artifact_app_permissions_enabled"`

          default: artifact_app_permissions_enabled

        - `current_value: optional boolean or null`

          Setting value immediately after this change

        - `previous_value: optional boolean or null`

          Setting value immediately before this change. Null means the setting had not been set for the organization, so the plan default applied.

      - `ArtifactAppFullAccessEnabled object`

        The setting that lets installed artifact apps ask members for full access to their computer was changed for the organization.

        - `type: optional "artifact_app_full_access_enabled"`

          default: artifact_app_full_access_enabled

        - `current_value: optional boolean or null`

          Setting value immediately after this change

        - `previous_value: optional boolean or null`

          Setting value immediately before this change. Null means the setting had not been set for the organization, so the plan default applied.

      - `CoworkLiveArtifactsEnabled object`

        The "Live Artifacts in Cowork" setting (whether members may use and share the pages Cowork saves on their computer) was changed for the organization.

        - `type: optional "cowork_live_artifacts_enabled"`

          default: cowork_live_artifacts_enabled

        - `current_value: optional boolean or null`

          Setting value immediately after this change

        - `previous_value: optional boolean or null`

          Setting value immediately before this change. Null means the setting had not been set for the organization.

      - `CoworkAutoModeByDefaultEnabled object`

        The "Start new tasks in 'Automatically approve' mode" setting was changed for the organization. While it is off, new tasks don't start in that mode by default. While it is on or not set, Anthropic's default applies.

        - `type: optional "cowork_auto_mode_by_default_enabled"`

          default: cowork_auto_mode_by_default_enabled

        - `current_value: optional boolean or null`

          Setting value immediately after this change

        - `previous_value: optional boolean or null`

          Setting value immediately before this change. Null means the setting had not been set for the organization.

      - `CoordinatedProjectsEnabled object`

        The "Project coordinator" setting (whether members may work in projects that Claude coordinates, those whose `is_coordinated` is true) was changed for the organization.

        - `type: optional "coordinated_projects_enabled"`

          default: coordinated_projects_enabled

        - `current_value: optional boolean or null`

          Setting value immediately after this change

        - `previous_value: optional boolean or null`

          Setting value immediately before this change. Null means the setting had not been set for the organization, so the plan default applied.

      - `ClaudeScienceLocalExecutionEnabled object`

        The setting that lets members have Claude Science run code on their own computer, in the Claude desktop app's virtual machine, was changed for the organization.

        - `type: optional "claude_science_local_execution_enabled"`

          default: claude_science_local_execution_enabled

        - `current_value: optional boolean or null`

          Setting value immediately after this change

        - `previous_value: optional boolean or null`

          Setting value immediately before this change

      - `ClaudeScienceCloudExecutionDisabled object`

        The setting that keeps Claude Science from running code in Anthropic-hosted cloud environments was changed for the organization.

        - `type: optional "claude_science_cloud_execution_disabled"`

          default: claude_science_cloud_execution_disabled

        - `current_value: optional boolean or null`

          Setting value immediately after this change

        - `previous_value: optional boolean or null`

          Setting value immediately before this change. Null means the setting had not been set for the organization, so it did not restrict Claude Science.

      - `ClaudeScienceAutoReviewEnabled object`

        The setting that lets members turn on Claude Science auto-review was changed for the organization.

        - `type: optional "claude_science_auto_review_enabled"`

          default: claude_science_auto_review_enabled

        - `current_value: optional boolean or null`

          Setting value immediately after this change

        - `previous_value: optional boolean or null`

          Setting value immediately before this change. Null means the setting had not been set for the organization, so the default applied.

      - `ClaudeScienceSavedWorkImportEnabled object`

        The setting that lets members add Claude Science app work saved on their computer to Claude was changed for the organization.

        - `type: optional "claude_science_saved_work_import_enabled"`

          default: claude_science_saved_work_import_enabled

        - `current_value: optional boolean or null`

          Setting value immediately after this change

        - `previous_value: optional boolean or null`

          Setting value immediately before this change

      - `PluginListedWebRequestsEnabled object`

        The "Allow plugin-listed web requests" setting, which lets plugins make the web requests they list, was changed for the organization.

        - `type: optional "plugin_listed_web_requests_enabled"`

          default: plugin_listed_web_requests_enabled

        - `current_value: optional boolean or null`

          Setting value immediately after this change

        - `previous_value: optional boolean or null`

          Setting value immediately before this change. Null means the setting had not been set for the organization, so the default (off) applied.

      - `MemberChatAPIKeysEnabled object`

        The setting that lets members save their own API keys for the sites that plugins use in their chats was changed for the organization.

        - `type: optional "member_chat_api_keys_enabled"`

          default: member_chat_api_keys_enabled

        - `current_value: optional boolean or null`

          Setting value immediately after this change

        - `previous_value: optional boolean or null`

          Setting value immediately before this change. Null means the setting had not been set for the organization, so the organization's default applied.

      - `ClaudeCodePersonalEnvironmentsDisabled object`

        The Claude Code setting that stops members from creating personal Anthropic-hosted environments was changed for the organization.

        - `type: optional "claude_code_personal_environments_disabled"`

          default: claude_code_personal_environments_disabled

        - `current_value: optional boolean or null`

          Setting value immediately after this change

        - `previous_value: optional boolean or null`

          Setting value immediately before this change

      - `ClaudeCodeSelfHostedEnvironmentsEnabled object`

        The Claude Code self-hosted environments setting was changed for the organization.

        - `type: optional "claude_code_self_hosted_environments_enabled"`

          default: claude_code_self_hosted_environments_enabled

        - `current_value: optional boolean or null`

          Setting value immediately after this change

        - `previous_value: optional boolean or null`

          Setting value immediately before this change. Null or absent means the setting had not been set for the organization, so the default (off) applied.

      - `ClaudeCodeMcpEventsEnabled object`

        The setting that lets members have Claude Code watch MCP servers for events and act on them was changed for the organization.

        - `type: optional "claude_code_mcp_events_enabled"`

          default: claude_code_mcp_events_enabled

        - `current_value: optional boolean or null`

          Setting value immediately after this change

        - `previous_value: optional boolean or null`

          Setting value immediately before this change. Null means the setting had not been set for the organization, so the default applied.

      - `ClaudeCodeDesktopMobileSimulatorsEnabled object`

        The setting that lets members, and Claude on their behalf, use mobile simulators in Claude Code Desktop was changed for the organization.

        - `type: optional "claude_code_desktop_mobile_simulators_enabled"`

          default: claude_code_desktop_mobile_simulators_enabled

        - `current_value: optional boolean or null`

          Setting value immediately after this change

        - `previous_value: optional boolean or null`

          Setting value immediately before this change. Null means the setting had no saved value, so the organization's default applied.

      - `ArtifactConnectorsEnabled object`

        The setting that lets artifacts use connectors was changed for the organization.

        - `type: optional "artifact_connectors_enabled"`

          default: artifact_connectors_enabled

        - `current_value: optional boolean or null`

          Setting value immediately after this change

        - `previous_value: optional boolean or null`

          Setting value immediately before this change. Null means the setting had not been set for the organization, so its default applied.

      - `ThirdPartyInteractiveContentEnabled object`

        The setting that lets Claude display maps, images and other visual content from third-party services was changed for the organization.

        - `type: optional "third_party_interactive_content_enabled"`

          default: third_party_interactive_content_enabled

        - `current_value: optional boolean or null`

          Setting value immediately after this change

        - `previous_value: optional boolean or null`

          Setting value immediately before this change. Null means the setting had not been set for the organization, so its default applied.

      - `ClaudeMeetingsEnabled object`

        The Claude Meetings setting, which lets members add Claude to their meetings, was changed for the organization.

        - `type: optional "claude_meetings_enabled"`

          default: claude_meetings_enabled

        - `current_value: optional boolean or null`

          Setting value immediately after this change

        - `previous_value: optional boolean or null`

          Setting value immediately before this change. Null means the setting had not been set for the organization, so its default applied.

      - `ClaudeMeetingsExternalGuestsEnabled object`

        The setting that lets Claude join meetings that include people from outside the organization was changed for the organization.

        - `type: optional "claude_meetings_external_guests_enabled"`

          default: claude_meetings_external_guests_enabled

        - `current_value: optional boolean or null`

          Setting value immediately after this change

        - `previous_value: optional boolean or null`

          Setting value immediately before this change. Null means the setting had not been set for the organization, so its default applied.

      - `ClaudeMeetingsMemberConnectorsEnabled object`

        The setting that lets Claude use a member's connectors when that member asks during a meeting was changed for the organization.

        - `type: optional "claude_meetings_member_connectors_enabled"`

          default: claude_meetings_member_connectors_enabled

        - `current_value: optional boolean or null`

          Setting value immediately after this change

        - `previous_value: optional boolean or null`

          Setting value immediately before this change. Null means the setting had not been set for the organization, so its default applied.

      - `CodeExecutionEnabled object`

        The code execution setting, which lets Claude run code and create files, was changed for the organization.

        - `type: optional "code_execution_enabled"`

          default: code_execution_enabled

        - `current_value: optional boolean or null`

          Setting value immediately after this change

        - `previous_value: optional boolean or null`

          Setting value immediately before this change. Null means the setting had not been set for the organization.

      - `VoiceModeEnabled object`

        The setting that allows voice mode (spoken conversations with Claude) was changed for the organization.

        - `type: optional "voice_mode_enabled"`

          default: voice_mode_enabled

        - `current_value: optional boolean or null`

          Setting value immediately after this change

        - `previous_value: optional boolean or null`

          Setting value immediately before this change. Null means the setting had not been set for the organization, so its default applied.

      - `ClaudeMeetingsVoiceRequestsEnabled object`

        The setting that lets members ask Claude out loud, in meetings, for what needs their connectors was changed for the organization.

        - `type: optional "claude_meetings_voice_requests_enabled"`

          default: claude_meetings_voice_requests_enabled

        - `current_value: optional boolean or null`

          Setting value immediately after this change

        - `previous_value: optional boolean or null`

          Setting value immediately before this change. Null means the setting had not been set for the organization, so the plan default applied.

      - `ClaudeMeetingsTrustedGuestsEnabled object`

        The setting that allows trusted guests, people from outside the organization whom a member trusts, was changed.

        - `type: optional "claude_meetings_trusted_guests_enabled"`

          default: claude_meetings_trusted_guests_enabled

        - `current_value: optional boolean or null`

          Setting value immediately after this change

        - `previous_value: optional boolean or null`

          Setting value immediately before this change. Null means the setting had not been set for the organization, so the plan default applied.

      - `ClaudeMeetingsReplyLimitMembers object`

        The limit on how replies from members' connectors post, in meetings with only members and trusted guests, was changed.

        - `type: optional "claude_meetings_reply_limit_members"`

          default: claude_meetings_reply_limit_members

        - `current_value: optional "members_choose" or "never_post" or "require_review" or "unspecified" or null`

          Setting value immediately after this change

          - `"members_choose"`

          - `"never_post"`

          - `"require_review"`

          - `"unspecified"`

        - `previous_value: optional "members_choose" or "never_post" or "require_review" or "unspecified" or null`

          Setting value immediately before this change. Null means the setting had not been set for the organization, so members chose.

          - `"members_choose"`

          - `"never_post"`

          - `"require_review"`

          - `"unspecified"`

      - `ClaudeMeetingsReplyLimitGuests object`

        The limit on how replies from members' connectors post, in meetings with other external guests, was changed.

        - `type: optional "claude_meetings_reply_limit_guests"`

          default: claude_meetings_reply_limit_guests

        - `current_value: optional "members_choose" or "never_post" or "require_review" or "unspecified" or null`

          Setting value immediately after this change

          - `"members_choose"`

          - `"never_post"`

          - `"require_review"`

          - `"unspecified"`

        - `previous_value: optional "members_choose" or "never_post" or "require_review" or "unspecified" or null`

          Setting value immediately before this change. Null means the setting had not been set for the organization, so the default applied.

          - `"members_choose"`

          - `"never_post"`

          - `"require_review"`

          - `"unspecified"`

      - `ArtifactMotionRecordEnabled object`

        The setting that lets members record their screen, camera and microphone and add the recording to a Motion piece was changed for the organization.

        - `type: optional "artifact_motion_record_enabled"`

          default: artifact_motion_record_enabled

        - `current_value: optional boolean or null`

          Setting value immediately after this change

        - `previous_value: optional boolean or null`

          Setting value immediately before this change. Null means the setting had not been set for the organization, so the plan default applied.

      - `ClaudeMeetingsGuestCallLimit object`

        The most that Claude may do in meetings with other external guests was changed: answer, answer once a member approves it, or only transcribe.

        - `type: optional "claude_meetings_guest_call_limit"`

          default: claude_meetings_guest_call_limit

        - `current_value: optional "answers" or "asks_first" or "only_transcribes" or "unspecified" or null`

          Setting value immediately after this change

          - `"answers"`

          - `"asks_first"`

          - `"only_transcribes"`

          - `"unspecified"`

        - `previous_value: optional "answers" or "asks_first" or "only_transcribes" or "unspecified" or null`

          Setting value immediately before this change. Null means the setting had not been set for the organization, so the default applied.

          - `"answers"`

          - `"asks_first"`

          - `"only_transcribes"`

          - `"unspecified"`

      - `ClaudeMeetingsAutoJoinDefaultEnabled object`

        The setting for whether Auto-join in Claude Meetings is preselected and offered to members who have not chosen was changed for the organization.

        - `type: optional "claude_meetings_auto_join_default_enabled"`

          default: claude_meetings_auto_join_default_enabled

        - `current_value: optional boolean or null`

          Setting value immediately after this change

        - `previous_value: optional boolean or null`

          Setting value immediately before this change. Null means the setting had not been set for the organization, so it was on.

      - `ClaudeInXcodeEnabled object`

        The setting that lets members use Claude in Xcode was changed for the organization.

        - `type: optional "claude_in_xcode_enabled"`

          default: claude_in_xcode_enabled

        - `current_value: optional boolean or null`

          Setting value immediately after this change

        - `previous_value: optional boolean or null`

          Setting value immediately before this change. Null means the setting had not been set for the organization, so the default applied.

    - `id: optional string`

      Unique identifier for the activity e.g. 'activity_abcd1234'

    - `attestations: optional array of object`

      Legal attestations given with this change, such as "safe_for_phi"; empty when the request carried none.

      - `type: string`

        Attestation type, such as "safe_for_phi" (acceptance of the HIPAA notice shown for the change).

      - `content_hash: string`

        Digest of the legal text that was accepted, identifying its version, as the actor's client reported it (not verified against a known document).

    - `created_at: optional string`

      When this activity occurred.

      format: date-time

    - `organization_id: optional string or null`

      Organization ID this activity is associated with

    - `organization_uuid: optional string or null`

      Organization UUID where the activity occurred. Null when the activity is not tied to an organization (for example, login and logout events or calls to the Compliance API).

  - `OwnedProjectsAccessRestored object`

    Access to owned projects was restored.

    - `type: optional "owned_projects_access_restored"`

      default: owned_projects_access_restored

    - `actor: APIActor or UserActor or UnauthenticatedUserActor or 9 more`

      - `APIActor object`

        - `type: optional "api_actor"`

          default: api_actor

        - `api_key_id: string`

        - `ip_address: string`

        - `user_agent: string`

      - `UserActor object`

        - `type: optional "user_actor"`

          default: user_actor

        - `email_address: string`

          format: email

        - `ip_address: string`

        - `user_agent: string`

        - `user_id: string`

      - `UnauthenticatedUserActor object`

        - `type: optional "unauthenticated_user_actor"`

          default: unauthenticated_user_actor

        - `ip_address: string`

        - `user_agent: string`

        - `unauthenticated_email_address: optional string or null`

          format: email

      - `AnthropicActor object`

        - `type: optional "anthropic_actor"`

          default: anthropic_actor

        - `email_address: optional string or null`

          format: email

      - `SystemActor object`

        Automated background processing performed by Anthropic systems, acting
        without a user or customer credential.

        - `type: optional "system_actor"`

          default: system_actor

        - `service: optional string or null`

          Name of the automated process that performed the action, when known.

      - `AgentActor object`

        An agent acting under its own identity rather than a user's.

        - `type: optional "agent_actor"`

          default: agent_actor

        - `agent_id: string`

          The agent's ID, such as "cagt_01HX...".

      - `AdminAPIKeyActor object`

        - `type: optional "admin_api_key_actor"`

          default: admin_api_key_actor

        - `admin_api_key_id: string`

        - `ip_address: string`

        - `user_agent: string`

      - `ServiceAccountActor object`

        - `type: optional "service_account_actor"`

          default: service_account_actor

        - `ip_address: string`

        - `service_account_id: string`

        - `user_agent: string`

      - `ScimDirectorySyncActor object`

        - `type: optional "scim_directory_sync_actor"`

          default: scim_directory_sync_actor

        - `directory_id: string`

        - `workos_event_id: string`

        - `idp_connection_type: optional string or null`

      - `FederatedIdentityActor object`

        A federated external workload authenticated via a verified OIDC token.

        Carries the verified issuer, subject, and audience claims from the
        presented JWT.

        - `type: optional "federated_identity_actor"`

          default: federated_identity_actor

        - `issuer: string`

        - `subject: string`

        - `audience: optional array of string`

        - `ip_address: optional string or null`

        - `user_agent: optional string or null`

      - `FederatedActor object`

        An external identity asserted by a trusted provider — a cloud-provider
        gateway or a customer-registered federation issuer — acting without an
        Anthropic-provisioned account or service account.

        - `type: optional "federated_actor"`

          default: federated_actor

        - `provider: Aws or Azure or Gcp or Oidc`

          - `Aws object`

            Asserting party: the AWS account the organization is bound to.

            - `type: optional "aws"`

              default: aws

            - `account_id: string`

            - `signed_principal: string`

              The AWS-signed ARN of the IAM principal that requested the token.

          - `Azure object`

            Asserting party: the Azure subscription the organization is bound to.

            - `type: optional "azure"`

              default: azure

            - `subscription_id: string`

          - `Gcp object`

            Asserting party: the GCP project the organization is bound to.

            - `type: optional "gcp"`

              default: gcp

            - `project_number: string`

          - `Oidc object`

            Asserting party: a customer-registered OIDC federation issuer.

            - `type: optional "oidc"`

              default: oidc

            - `issuer: optional string or null`

              The federation issuer's URL. Null when the presented credential failed verification.

        - `ip_address: optional string or null`

        - `subject: optional string or null`

          The provider's verified identifier for the caller; its form depends on the provider.

        - `user_agent: optional string or null`

      - `AttestedDeviceActor object`

        An attested mobile device authenticated via Apple App Attest.

        - `type: optional "attested_device_actor"`

          default: attested_device_actor

        - `external_client_id: string`

        - `kid_hash: string`

        - `ip_address: optional string or null`

        - `user_agent: optional string or null`

    - `id: optional string`

      Unique identifier for the activity e.g. 'activity_abcd1234'

    - `created_at: optional string`

      When this activity occurred.

      format: date-time

    - `organization_id: optional string or null`

      Organization ID this activity is associated with

    - `organization_uuid: optional string or null`

      Organization UUID where the activity occurred. Null when the activity is not tied to an organization (for example, login and logout events or calls to the Compliance API).

    - `user_id: optional string or null`

      Tagged ID of the member whose access to their owned projects was restored, when known.

  - `ParentOrganizationCentralizedManagementEnrolled object`

    A parent organization was enrolled in centralized management.

    - `type: optional "parent_organization_centralized_management_enrolled"`

      default: parent_organization_centralized_management_enrolled

    - `actor: APIActor or UserActor or UnauthenticatedUserActor or 9 more`

      - `APIActor object`

        - `type: optional "api_actor"`

          default: api_actor

        - `api_key_id: string`

        - `ip_address: string`

        - `user_agent: string`

      - `UserActor object`

        - `type: optional "user_actor"`

          default: user_actor

        - `email_address: string`

          format: email

        - `ip_address: string`

        - `user_agent: string`

        - `user_id: string`

      - `UnauthenticatedUserActor object`

        - `type: optional "unauthenticated_user_actor"`

          default: unauthenticated_user_actor

        - `ip_address: string`

        - `user_agent: string`

        - `unauthenticated_email_address: optional string or null`

          format: email

      - `AnthropicActor object`

        - `type: optional "anthropic_actor"`

          default: anthropic_actor

        - `email_address: optional string or null`

          format: email

      - `SystemActor object`

        Automated background processing performed by Anthropic systems, acting
        without a user or customer credential.

        - `type: optional "system_actor"`

          default: system_actor

        - `service: optional string or null`

          Name of the automated process that performed the action, when known.

      - `AgentActor object`

        An agent acting under its own identity rather than a user's.

        - `type: optional "agent_actor"`

          default: agent_actor

        - `agent_id: string`

          The agent's ID, such as "cagt_01HX...".

      - `AdminAPIKeyActor object`

        - `type: optional "admin_api_key_actor"`

          default: admin_api_key_actor

        - `admin_api_key_id: string`

        - `ip_address: string`

        - `user_agent: string`

      - `ServiceAccountActor object`

        - `type: optional "service_account_actor"`

          default: service_account_actor

        - `ip_address: string`

        - `service_account_id: string`

        - `user_agent: string`

      - `ScimDirectorySyncActor object`

        - `type: optional "scim_directory_sync_actor"`

          default: scim_directory_sync_actor

        - `directory_id: string`

        - `workos_event_id: string`

        - `idp_connection_type: optional string or null`

      - `FederatedIdentityActor object`

        A federated external workload authenticated via a verified OIDC token.

        Carries the verified issuer, subject, and audience claims from the
        presented JWT.

        - `type: optional "federated_identity_actor"`

          default: federated_identity_actor

        - `issuer: string`

        - `subject: string`

        - `audience: optional array of string`

        - `ip_address: optional string or null`

        - `user_agent: optional string or null`

      - `FederatedActor object`

        An external identity asserted by a trusted provider — a cloud-provider
        gateway or a customer-registered federation issuer — acting without an
        Anthropic-provisioned account or service account.

        - `type: optional "federated_actor"`

          default: federated_actor

        - `provider: Aws or Azure or Gcp or Oidc`

          - `Aws object`

            Asserting party: the AWS account the organization is bound to.

            - `type: optional "aws"`

              default: aws

            - `account_id: string`

            - `signed_principal: string`

              The AWS-signed ARN of the IAM principal that requested the token.

          - `Azure object`

            Asserting party: the Azure subscription the organization is bound to.

            - `type: optional "azure"`

              default: azure

            - `subscription_id: string`

          - `Gcp object`

            Asserting party: the GCP project the organization is bound to.

            - `type: optional "gcp"`

              default: gcp

            - `project_number: string`

          - `Oidc object`

            Asserting party: a customer-registered OIDC federation issuer.

            - `type: optional "oidc"`

              default: oidc

            - `issuer: optional string or null`

              The federation issuer's URL. Null when the presented credential failed verification.

        - `ip_address: optional string or null`

        - `subject: optional string or null`

          The provider's verified identifier for the caller; its form depends on the provider.

        - `user_agent: optional string or null`

      - `AttestedDeviceActor object`

        An attested mobile device authenticated via Apple App Attest.

        - `type: optional "attested_device_actor"`

          default: attested_device_actor

        - `external_client_id: string`

        - `kid_hash: string`

        - `ip_address: optional string or null`

        - `user_agent: optional string or null`

    - `parent_organization_id: string`

      The parent organization that was enrolled in centralized management.

    - `id: optional string`

      Unique identifier for the activity e.g. 'activity_abcd1234'

    - `created_at: optional string`

      When this activity occurred.

      format: date-time

    - `members: optional array of object`

      The members granted parent-organization roles at enrollment.

      - `role: "admin" or "owner" or "unspecified"`

        The parent-organization role held.

        - `"admin"`

        - `"owner"`

        - `"unspecified"`

      - `user_id: string`

        Tagged ID of the member's account.

    - `organization_id: optional string or null`

      Organization ID this activity is associated with

    - `organization_uuid: optional string or null`

      Organization UUID where the activity occurred. Null when the activity is not tied to an organization (for example, login and logout events or calls to the Compliance API).

  - `ParentOrganizationCentralizedManagementOrganizationUpdated object`

    An organization's approval of its parent organization's Centralized Management setup changed, or its administrators were reminded to approve.

    - `type: optional "parent_organization_centralized_management_organization_updated"`

      default: parent_organization_centralized_management_organization_updated

    - `action: "approval_withdrawn" or "approved" or "force_included" or 3 more`

      How the organization's approval changed.

      - `"approval_withdrawn"`

      - `"approved"`

      - `"force_included"`

      - `"joined"`

      - `"reminder_sent"`

      - `"unspecified"`

    - `actor: APIActor or UserActor or UnauthenticatedUserActor or 9 more`

      - `APIActor object`

        - `type: optional "api_actor"`

          default: api_actor

        - `api_key_id: string`

        - `ip_address: string`

        - `user_agent: string`

      - `UserActor object`

        - `type: optional "user_actor"`

          default: user_actor

        - `email_address: string`

          format: email

        - `ip_address: string`

        - `user_agent: string`

        - `user_id: string`

      - `UnauthenticatedUserActor object`

        - `type: optional "unauthenticated_user_actor"`

          default: unauthenticated_user_actor

        - `ip_address: string`

        - `user_agent: string`

        - `unauthenticated_email_address: optional string or null`

          format: email

      - `AnthropicActor object`

        - `type: optional "anthropic_actor"`

          default: anthropic_actor

        - `email_address: optional string or null`

          format: email

      - `SystemActor object`

        Automated background processing performed by Anthropic systems, acting
        without a user or customer credential.

        - `type: optional "system_actor"`

          default: system_actor

        - `service: optional string or null`

          Name of the automated process that performed the action, when known.

      - `AgentActor object`

        An agent acting under its own identity rather than a user's.

        - `type: optional "agent_actor"`

          default: agent_actor

        - `agent_id: string`

          The agent's ID, such as "cagt_01HX...".

      - `AdminAPIKeyActor object`

        - `type: optional "admin_api_key_actor"`

          default: admin_api_key_actor

        - `admin_api_key_id: string`

        - `ip_address: string`

        - `user_agent: string`

      - `ServiceAccountActor object`

        - `type: optional "service_account_actor"`

          default: service_account_actor

        - `ip_address: string`

        - `service_account_id: string`

        - `user_agent: string`

      - `ScimDirectorySyncActor object`

        - `type: optional "scim_directory_sync_actor"`

          default: scim_directory_sync_actor

        - `directory_id: string`

        - `workos_event_id: string`

        - `idp_connection_type: optional string or null`

      - `FederatedIdentityActor object`

        A federated external workload authenticated via a verified OIDC token.

        Carries the verified issuer, subject, and audience claims from the
        presented JWT.

        - `type: optional "federated_identity_actor"`

          default: federated_identity_actor

        - `issuer: string`

        - `subject: string`

        - `audience: optional array of string`

        - `ip_address: optional string or null`

        - `user_agent: optional string or null`

      - `FederatedActor object`

        An external identity asserted by a trusted provider — a cloud-provider
        gateway or a customer-registered federation issuer — acting without an
        Anthropic-provisioned account or service account.

        - `type: optional "federated_actor"`

          default: federated_actor

        - `provider: Aws or Azure or Gcp or Oidc`

          - `Aws object`

            Asserting party: the AWS account the organization is bound to.

            - `type: optional "aws"`

              default: aws

            - `account_id: string`

            - `signed_principal: string`

              The AWS-signed ARN of the IAM principal that requested the token.

          - `Azure object`

            Asserting party: the Azure subscription the organization is bound to.

            - `type: optional "azure"`

              default: azure

            - `subscription_id: string`

          - `Gcp object`

            Asserting party: the GCP project the organization is bound to.

            - `type: optional "gcp"`

              default: gcp

            - `project_number: string`

          - `Oidc object`

            Asserting party: a customer-registered OIDC federation issuer.

            - `type: optional "oidc"`

              default: oidc

            - `issuer: optional string or null`

              The federation issuer's URL. Null when the presented credential failed verification.

        - `ip_address: optional string or null`

        - `subject: optional string or null`

          The provider's verified identifier for the caller; its form depends on the provider.

        - `user_agent: optional string or null`

      - `AttestedDeviceActor object`

        An attested mobile device authenticated via Apple App Attest.

        - `type: optional "attested_device_actor"`

          default: attested_device_actor

        - `external_client_id: string`

        - `kid_hash: string`

        - `ip_address: optional string or null`

        - `user_agent: optional string or null`

    - `parent_organization_id: string`

      The parent organization running the setup, e.g. "parent_org_01HX...".

    - `id: optional string`

      Unique identifier for the activity e.g. 'activity_abcd1234'

    - `created_at: optional string`

      When this activity occurred.

      format: date-time

    - `organization_id: optional string or null`

      Organization ID this activity is associated with

    - `organization_uuid: optional string or null`

      Organization UUID where the activity occurred. Null when the activity is not tied to an organization (for example, login and logout events or calls to the Compliance API).

    - `set_changed_at: optional string or null`

      The version of the proposed administrators the approval, withdrawal or inclusion applied to (absent for reminders).

      format: date-time

    - `target_organization_uuid: optional string or null`

      The UUID of the organization whose approval changed. Not set on events recorded before this field existed.

    - `target_organization_id: string`

      **Deprecated**

      The organization whose approval changed, e.g. "org_01HX...". Deprecated: use target_organization_uuid instead.

  - `ParentOrganizationCentralizedManagementSetupUpdated object`

    The Centralized Management setup of a parent organization changed: it was started or abandoned, its proposed administrators changed, its remaining organizations were force approved, or it completed.

    - `type: optional "parent_organization_centralized_management_setup_updated"`

      default: parent_organization_centralized_management_setup_updated

    - `action: "abandoned" or "child_joined" or "completed" or 7 more`

      How the setup changed.

      - `"abandoned"`

      - `"child_joined"`

      - `"completed"`

      - `"force_approved"`

      - `"nominee_added"`

      - `"nominee_removed"`

      - `"nominee_role_changed"`

      - `"restarted"`

      - `"started"`

      - `"unspecified"`

    - `actor: APIActor or UserActor or UnauthenticatedUserActor or 9 more`

      - `APIActor object`

        - `type: optional "api_actor"`

          default: api_actor

        - `api_key_id: string`

        - `ip_address: string`

        - `user_agent: string`

      - `UserActor object`

        - `type: optional "user_actor"`

          default: user_actor

        - `email_address: string`

          format: email

        - `ip_address: string`

        - `user_agent: string`

        - `user_id: string`

      - `UnauthenticatedUserActor object`

        - `type: optional "unauthenticated_user_actor"`

          default: unauthenticated_user_actor

        - `ip_address: string`

        - `user_agent: string`

        - `unauthenticated_email_address: optional string or null`

          format: email

      - `AnthropicActor object`

        - `type: optional "anthropic_actor"`

          default: anthropic_actor

        - `email_address: optional string or null`

          format: email

      - `SystemActor object`

        Automated background processing performed by Anthropic systems, acting
        without a user or customer credential.

        - `type: optional "system_actor"`

          default: system_actor

        - `service: optional string or null`

          Name of the automated process that performed the action, when known.

      - `AgentActor object`

        An agent acting under its own identity rather than a user's.

        - `type: optional "agent_actor"`

          default: agent_actor

        - `agent_id: string`

          The agent's ID, such as "cagt_01HX...".

      - `AdminAPIKeyActor object`

        - `type: optional "admin_api_key_actor"`

          default: admin_api_key_actor

        - `admin_api_key_id: string`

        - `ip_address: string`

        - `user_agent: string`

      - `ServiceAccountActor object`

        - `type: optional "service_account_actor"`

          default: service_account_actor

        - `ip_address: string`

        - `service_account_id: string`

        - `user_agent: string`

      - `ScimDirectorySyncActor object`

        - `type: optional "scim_directory_sync_actor"`

          default: scim_directory_sync_actor

        - `directory_id: string`

        - `workos_event_id: string`

        - `idp_connection_type: optional string or null`

      - `FederatedIdentityActor object`

        A federated external workload authenticated via a verified OIDC token.

        Carries the verified issuer, subject, and audience claims from the
        presented JWT.

        - `type: optional "federated_identity_actor"`

          default: federated_identity_actor

        - `issuer: string`

        - `subject: string`

        - `audience: optional array of string`

        - `ip_address: optional string or null`

        - `user_agent: optional string or null`

      - `FederatedActor object`

        An external identity asserted by a trusted provider — a cloud-provider
        gateway or a customer-registered federation issuer — acting without an
        Anthropic-provisioned account or service account.

        - `type: optional "federated_actor"`

          default: federated_actor

        - `provider: Aws or Azure or Gcp or Oidc`

          - `Aws object`

            Asserting party: the AWS account the organization is bound to.

            - `type: optional "aws"`

              default: aws

            - `account_id: string`

            - `signed_principal: string`

              The AWS-signed ARN of the IAM principal that requested the token.

          - `Azure object`

            Asserting party: the Azure subscription the organization is bound to.

            - `type: optional "azure"`

              default: azure

            - `subscription_id: string`

          - `Gcp object`

            Asserting party: the GCP project the organization is bound to.

            - `type: optional "gcp"`

              default: gcp

            - `project_number: string`

          - `Oidc object`

            Asserting party: a customer-registered OIDC federation issuer.

            - `type: optional "oidc"`

              default: oidc

            - `issuer: optional string or null`

              The federation issuer's URL. Null when the presented credential failed verification.

        - `ip_address: optional string or null`

        - `subject: optional string or null`

          The provider's verified identifier for the caller; its form depends on the provider.

        - `user_agent: optional string or null`

      - `AttestedDeviceActor object`

        An attested mobile device authenticated via Apple App Attest.

        - `type: optional "attested_device_actor"`

          default: attested_device_actor

        - `external_client_id: string`

        - `kid_hash: string`

        - `ip_address: optional string or null`

        - `user_agent: optional string or null`

    - `parent_organization_id: string`

      The parent organization whose setup changed, e.g. "parent_org_01HX...".

    - `id: optional string`

      Unique identifier for the activity e.g. 'activity_abcd1234'

    - `created_at: optional string`

      When this activity occurred.

      format: date-time

    - `nominated_via_organization_uuid: optional string or null`

      The UUID of the organization the administrator was proposed through (nominee_added). Not set on events recorded before this field existed.

    - `nominee_account_id: optional string or null`

      The administrator added to or removed from the proposed administrators, or whose role changed (nominee_added, nominee_removed, nominee_role_changed), e.g. "user_01HX...".

    - `nominee_role: optional "admin" or "owner" or "unspecified" or null`

      The role the administrator is proposed for (nominee_added, nominee_role_changed).

      - `"admin"`

      - `"owner"`

      - `"unspecified"`

    - `organization_id: optional string or null`

      Organization ID this activity is associated with

    - `organization_uuid: optional string or null`

      Organization UUID where the activity occurred. Null when the activity is not tied to an organization (for example, login and logout events or calls to the Compliance API).

    - `set_changed_at: optional string or null`

      When the proposed administrators last changed as of this event; events sharing this value belong to the same version of the proposed administrators.

      format: date-time

    - `nominated_via_organization_id: optional string or null`

      **Deprecated**

      The organization the administrator was proposed through (nominee_added), e.g. "org_01HX...". Deprecated: use nominated_via_organization_uuid instead.

  - `ParentOrganizationCentralizedManagementUnenrolled object`

    A parent organization was unenrolled from centralized management.

    - `type: optional "parent_organization_centralized_management_unenrolled"`

      default: parent_organization_centralized_management_unenrolled

    - `actor: APIActor or UserActor or UnauthenticatedUserActor or 9 more`

      - `APIActor object`

        - `type: optional "api_actor"`

          default: api_actor

        - `api_key_id: string`

        - `ip_address: string`

        - `user_agent: string`

      - `UserActor object`

        - `type: optional "user_actor"`

          default: user_actor

        - `email_address: string`

          format: email

        - `ip_address: string`

        - `user_agent: string`

        - `user_id: string`

      - `UnauthenticatedUserActor object`

        - `type: optional "unauthenticated_user_actor"`

          default: unauthenticated_user_actor

        - `ip_address: string`

        - `user_agent: string`

        - `unauthenticated_email_address: optional string or null`

          format: email

      - `AnthropicActor object`

        - `type: optional "anthropic_actor"`

          default: anthropic_actor

        - `email_address: optional string or null`

          format: email

      - `SystemActor object`

        Automated background processing performed by Anthropic systems, acting
        without a user or customer credential.

        - `type: optional "system_actor"`

          default: system_actor

        - `service: optional string or null`

          Name of the automated process that performed the action, when known.

      - `AgentActor object`

        An agent acting under its own identity rather than a user's.

        - `type: optional "agent_actor"`

          default: agent_actor

        - `agent_id: string`

          The agent's ID, such as "cagt_01HX...".

      - `AdminAPIKeyActor object`

        - `type: optional "admin_api_key_actor"`

          default: admin_api_key_actor

        - `admin_api_key_id: string`

        - `ip_address: string`

        - `user_agent: string`

      - `ServiceAccountActor object`

        - `type: optional "service_account_actor"`

          default: service_account_actor

        - `ip_address: string`

        - `service_account_id: string`

        - `user_agent: string`

      - `ScimDirectorySyncActor object`

        - `type: optional "scim_directory_sync_actor"`

          default: scim_directory_sync_actor

        - `directory_id: string`

        - `workos_event_id: string`

        - `idp_connection_type: optional string or null`

      - `FederatedIdentityActor object`

        A federated external workload authenticated via a verified OIDC token.

        Carries the verified issuer, subject, and audience claims from the
        presented JWT.

        - `type: optional "federated_identity_actor"`

          default: federated_identity_actor

        - `issuer: string`

        - `subject: string`

        - `audience: optional array of string`

        - `ip_address: optional string or null`

        - `user_agent: optional string or null`

      - `FederatedActor object`

        An external identity asserted by a trusted provider — a cloud-provider
        gateway or a customer-registered federation issuer — acting without an
        Anthropic-provisioned account or service account.

        - `type: optional "federated_actor"`

          default: federated_actor

        - `provider: Aws or Azure or Gcp or Oidc`

          - `Aws object`

            Asserting party: the AWS account the organization is bound to.

            - `type: optional "aws"`

              default: aws

            - `account_id: string`

            - `signed_principal: string`

              The AWS-signed ARN of the IAM principal that requested the token.

          - `Azure object`

            Asserting party: the Azure subscription the organization is bound to.

            - `type: optional "azure"`

              default: azure

            - `subscription_id: string`

          - `Gcp object`

            Asserting party: the GCP project the organization is bound to.

            - `type: optional "gcp"`

              default: gcp

            - `project_number: string`

          - `Oidc object`

            Asserting party: a customer-registered OIDC federation issuer.

            - `type: optional "oidc"`

              default: oidc

            - `issuer: optional string or null`

              The federation issuer's URL. Null when the presented credential failed verification.

        - `ip_address: optional string or null`

        - `subject: optional string or null`

          The provider's verified identifier for the caller; its form depends on the provider.

        - `user_agent: optional string or null`

      - `AttestedDeviceActor object`

        An attested mobile device authenticated via Apple App Attest.

        - `type: optional "attested_device_actor"`

          default: attested_device_actor

        - `external_client_id: string`

        - `kid_hash: string`

        - `ip_address: optional string or null`

        - `user_agent: optional string or null`

    - `parent_organization_id: string`

      The parent organization that was unenrolled from centralized management.

    - `id: optional string`

      Unique identifier for the activity e.g. 'activity_abcd1234'

    - `created_at: optional string`

      When this activity occurred.

      format: date-time

    - `members: optional array of object`

      The members whose parent-organization roles were revoked at unenrollment.

      - `role: "admin" or "owner" or "unspecified"`

        The parent-organization role held.

        - `"admin"`

        - `"owner"`

        - `"unspecified"`

      - `user_id: string`

        Tagged ID of the member's account.

    - `organization_id: optional string or null`

      Organization ID this activity is associated with

    - `organization_uuid: optional string or null`

      Organization UUID where the activity occurred. Null when the activity is not tied to an organization (for example, login and logout events or calls to the Compliance API).

  - `ParentOrganizationChildAttached object`

    An organization was attached to a parent organization.

    - `type: optional "parent_organization_child_attached"`

      default: parent_organization_child_attached

    - `actor: APIActor or UserActor or UnauthenticatedUserActor or 9 more`

      - `APIActor object`

        - `type: optional "api_actor"`

          default: api_actor

        - `api_key_id: string`

        - `ip_address: string`

        - `user_agent: string`

      - `UserActor object`

        - `type: optional "user_actor"`

          default: user_actor

        - `email_address: string`

          format: email

        - `ip_address: string`

        - `user_agent: string`

        - `user_id: string`

      - `UnauthenticatedUserActor object`

        - `type: optional "unauthenticated_user_actor"`

          default: unauthenticated_user_actor

        - `ip_address: string`

        - `user_agent: string`

        - `unauthenticated_email_address: optional string or null`

          format: email

      - `AnthropicActor object`

        - `type: optional "anthropic_actor"`

          default: anthropic_actor

        - `email_address: optional string or null`

          format: email

      - `SystemActor object`

        Automated background processing performed by Anthropic systems, acting
        without a user or customer credential.

        - `type: optional "system_actor"`

          default: system_actor

        - `service: optional string or null`

          Name of the automated process that performed the action, when known.

      - `AgentActor object`

        An agent acting under its own identity rather than a user's.

        - `type: optional "agent_actor"`

          default: agent_actor

        - `agent_id: string`

          The agent's ID, such as "cagt_01HX...".

      - `AdminAPIKeyActor object`

        - `type: optional "admin_api_key_actor"`

          default: admin_api_key_actor

        - `admin_api_key_id: string`

        - `ip_address: string`

        - `user_agent: string`

      - `ServiceAccountActor object`

        - `type: optional "service_account_actor"`

          default: service_account_actor

        - `ip_address: string`

        - `service_account_id: string`

        - `user_agent: string`

      - `ScimDirectorySyncActor object`

        - `type: optional "scim_directory_sync_actor"`

          default: scim_directory_sync_actor

        - `directory_id: string`

        - `workos_event_id: string`

        - `idp_connection_type: optional string or null`

      - `FederatedIdentityActor object`

        A federated external workload authenticated via a verified OIDC token.

        Carries the verified issuer, subject, and audience claims from the
        presented JWT.

        - `type: optional "federated_identity_actor"`

          default: federated_identity_actor

        - `issuer: string`

        - `subject: string`

        - `audience: optional array of string`

        - `ip_address: optional string or null`

        - `user_agent: optional string or null`

      - `FederatedActor object`

        An external identity asserted by a trusted provider — a cloud-provider
        gateway or a customer-registered federation issuer — acting without an
        Anthropic-provisioned account or service account.

        - `type: optional "federated_actor"`

          default: federated_actor

        - `provider: Aws or Azure or Gcp or Oidc`

          - `Aws object`

            Asserting party: the AWS account the organization is bound to.

            - `type: optional "aws"`

              default: aws

            - `account_id: string`

            - `signed_principal: string`

              The AWS-signed ARN of the IAM principal that requested the token.

          - `Azure object`

            Asserting party: the Azure subscription the organization is bound to.

            - `type: optional "azure"`

              default: azure

            - `subscription_id: string`

          - `Gcp object`

            Asserting party: the GCP project the organization is bound to.

            - `type: optional "gcp"`

              default: gcp

            - `project_number: string`

          - `Oidc object`

            Asserting party: a customer-registered OIDC federation issuer.

            - `type: optional "oidc"`

              default: oidc

            - `issuer: optional string or null`

              The federation issuer's URL. Null when the presented credential failed verification.

        - `ip_address: optional string or null`

        - `subject: optional string or null`

          The provider's verified identifier for the caller; its form depends on the provider.

        - `user_agent: optional string or null`

      - `AttestedDeviceActor object`

        An attested mobile device authenticated via Apple App Attest.

        - `type: optional "attested_device_actor"`

          default: attested_device_actor

        - `external_client_id: string`

        - `kid_hash: string`

        - `ip_address: optional string or null`

        - `user_agent: optional string or null`

    - `attached_organization_uuid: string`

      The UUID of the organization that was attached.

    - `parent_organization_id: string`

      The parent organization that the organization joined, e.g. "parent_org_01HX...".

    - `id: optional string`

      Unique identifier for the activity e.g. 'activity_abcd1234'

    - `created_at: optional string`

      When this activity occurred.

      format: date-time

    - `organization_id: optional string or null`

      Organization ID this activity is associated with

    - `organization_uuid: optional string or null`

      Organization UUID where the activity occurred. Null when the activity is not tied to an organization (for example, login and logout events or calls to the Compliance API).

  - `ParentOrganizationChildDetached object`

    An organization was detached from its parent organization.

    - `type: optional "parent_organization_child_detached"`

      default: parent_organization_child_detached

    - `actor: APIActor or UserActor or UnauthenticatedUserActor or 9 more`

      - `APIActor object`

        - `type: optional "api_actor"`

          default: api_actor

        - `api_key_id: string`

        - `ip_address: string`

        - `user_agent: string`

      - `UserActor object`

        - `type: optional "user_actor"`

          default: user_actor

        - `email_address: string`

          format: email

        - `ip_address: string`

        - `user_agent: string`

        - `user_id: string`

      - `UnauthenticatedUserActor object`

        - `type: optional "unauthenticated_user_actor"`

          default: unauthenticated_user_actor

        - `ip_address: string`

        - `user_agent: string`

        - `unauthenticated_email_address: optional string or null`

          format: email

      - `AnthropicActor object`

        - `type: optional "anthropic_actor"`

          default: anthropic_actor

        - `email_address: optional string or null`

          format: email

      - `SystemActor object`

        Automated background processing performed by Anthropic systems, acting
        without a user or customer credential.

        - `type: optional "system_actor"`

          default: system_actor

        - `service: optional string or null`

          Name of the automated process that performed the action, when known.

      - `AgentActor object`

        An agent acting under its own identity rather than a user's.

        - `type: optional "agent_actor"`

          default: agent_actor

        - `agent_id: string`

          The agent's ID, such as "cagt_01HX...".

      - `AdminAPIKeyActor object`

        - `type: optional "admin_api_key_actor"`

          default: admin_api_key_actor

        - `admin_api_key_id: string`

        - `ip_address: string`

        - `user_agent: string`

      - `ServiceAccountActor object`

        - `type: optional "service_account_actor"`

          default: service_account_actor

        - `ip_address: string`

        - `service_account_id: string`

        - `user_agent: string`

      - `ScimDirectorySyncActor object`

        - `type: optional "scim_directory_sync_actor"`

          default: scim_directory_sync_actor

        - `directory_id: string`

        - `workos_event_id: string`

        - `idp_connection_type: optional string or null`

      - `FederatedIdentityActor object`

        A federated external workload authenticated via a verified OIDC token.

        Carries the verified issuer, subject, and audience claims from the
        presented JWT.

        - `type: optional "federated_identity_actor"`

          default: federated_identity_actor

        - `issuer: string`

        - `subject: string`

        - `audience: optional array of string`

        - `ip_address: optional string or null`

        - `user_agent: optional string or null`

      - `FederatedActor object`

        An external identity asserted by a trusted provider — a cloud-provider
        gateway or a customer-registered federation issuer — acting without an
        Anthropic-provisioned account or service account.

        - `type: optional "federated_actor"`

          default: federated_actor

        - `provider: Aws or Azure or Gcp or Oidc`

          - `Aws object`

            Asserting party: the AWS account the organization is bound to.

            - `type: optional "aws"`

              default: aws

            - `account_id: string`

            - `signed_principal: string`

              The AWS-signed ARN of the IAM principal that requested the token.

          - `Azure object`

            Asserting party: the Azure subscription the organization is bound to.

            - `type: optional "azure"`

              default: azure

            - `subscription_id: string`

          - `Gcp object`

            Asserting party: the GCP project the organization is bound to.

            - `type: optional "gcp"`

              default: gcp

            - `project_number: string`

          - `Oidc object`

            Asserting party: a customer-registered OIDC federation issuer.

            - `type: optional "oidc"`

              default: oidc

            - `issuer: optional string or null`

              The federation issuer's URL. Null when the presented credential failed verification.

        - `ip_address: optional string or null`

        - `subject: optional string or null`

          The provider's verified identifier for the caller; its form depends on the provider.

        - `user_agent: optional string or null`

      - `AttestedDeviceActor object`

        An attested mobile device authenticated via Apple App Attest.

        - `type: optional "attested_device_actor"`

          default: attested_device_actor

        - `external_client_id: string`

        - `kid_hash: string`

        - `ip_address: optional string or null`

        - `user_agent: optional string or null`

    - `parent_organization_id: string`

      The parent organization that the organization left, e.g. "parent_org_01HX...".

    - `id: optional string`

      Unique identifier for the activity e.g. 'activity_abcd1234'

    - `created_at: optional string`

      When this activity occurred.

      format: date-time

    - `detached_organization_uuid: optional string or null`

      The UUID of the organization that was detached. Not set on events recorded before this field existed.

    - `organization_id: optional string or null`

      Organization ID this activity is associated with

    - `organization_uuid: optional string or null`

      Organization UUID where the activity occurred. Null when the activity is not tied to an organization (for example, login and logout events or calls to the Compliance API).

    - `detached_organization_id: string`

      **Deprecated**

      The organization that was detached, e.g. "org_01HX...". Deprecated: use detached_organization_uuid instead.

  - `ParentOrganizationMemberRemoved object`

    A parent-organization admin role was removed from a user.

    - `type: optional "parent_organization_member_removed"`

      default: parent_organization_member_removed

    - `actor: APIActor or UserActor or UnauthenticatedUserActor or 9 more`

      - `APIActor object`

        - `type: optional "api_actor"`

          default: api_actor

        - `api_key_id: string`

        - `ip_address: string`

        - `user_agent: string`

      - `UserActor object`

        - `type: optional "user_actor"`

          default: user_actor

        - `email_address: string`

          format: email

        - `ip_address: string`

        - `user_agent: string`

        - `user_id: string`

      - `UnauthenticatedUserActor object`

        - `type: optional "unauthenticated_user_actor"`

          default: unauthenticated_user_actor

        - `ip_address: string`

        - `user_agent: string`

        - `unauthenticated_email_address: optional string or null`

          format: email

      - `AnthropicActor object`

        - `type: optional "anthropic_actor"`

          default: anthropic_actor

        - `email_address: optional string or null`

          format: email

      - `SystemActor object`

        Automated background processing performed by Anthropic systems, acting
        without a user or customer credential.

        - `type: optional "system_actor"`

          default: system_actor

        - `service: optional string or null`

          Name of the automated process that performed the action, when known.

      - `AgentActor object`

        An agent acting under its own identity rather than a user's.

        - `type: optional "agent_actor"`

          default: agent_actor

        - `agent_id: string`

          The agent's ID, such as "cagt_01HX...".

      - `AdminAPIKeyActor object`

        - `type: optional "admin_api_key_actor"`

          default: admin_api_key_actor

        - `admin_api_key_id: string`

        - `ip_address: string`

        - `user_agent: string`

      - `ServiceAccountActor object`

        - `type: optional "service_account_actor"`

          default: service_account_actor

        - `ip_address: string`

        - `service_account_id: string`

        - `user_agent: string`

      - `ScimDirectorySyncActor object`

        - `type: optional "scim_directory_sync_actor"`

          default: scim_directory_sync_actor

        - `directory_id: string`

        - `workos_event_id: string`

        - `idp_connection_type: optional string or null`

      - `FederatedIdentityActor object`

        A federated external workload authenticated via a verified OIDC token.

        Carries the verified issuer, subject, and audience claims from the
        presented JWT.

        - `type: optional "federated_identity_actor"`

          default: federated_identity_actor

        - `issuer: string`

        - `subject: string`

        - `audience: optional array of string`

        - `ip_address: optional string or null`

        - `user_agent: optional string or null`

      - `FederatedActor object`

        An external identity asserted by a trusted provider — a cloud-provider
        gateway or a customer-registered federation issuer — acting without an
        Anthropic-provisioned account or service account.

        - `type: optional "federated_actor"`

          default: federated_actor

        - `provider: Aws or Azure or Gcp or Oidc`

          - `Aws object`

            Asserting party: the AWS account the organization is bound to.

            - `type: optional "aws"`

              default: aws

            - `account_id: string`

            - `signed_principal: string`

              The AWS-signed ARN of the IAM principal that requested the token.

          - `Azure object`

            Asserting party: the Azure subscription the organization is bound to.

            - `type: optional "azure"`

              default: azure

            - `subscription_id: string`

          - `Gcp object`

            Asserting party: the GCP project the organization is bound to.

            - `type: optional "gcp"`

              default: gcp

            - `project_number: string`

          - `Oidc object`

            Asserting party: a customer-registered OIDC federation issuer.

            - `type: optional "oidc"`

              default: oidc

            - `issuer: optional string or null`

              The federation issuer's URL. Null when the presented credential failed verification.

        - `ip_address: optional string or null`

        - `subject: optional string or null`

          The provider's verified identifier for the caller; its form depends on the provider.

        - `user_agent: optional string or null`

      - `AttestedDeviceActor object`

        An attested mobile device authenticated via Apple App Attest.

        - `type: optional "attested_device_actor"`

          default: attested_device_actor

        - `external_client_id: string`

        - `kid_hash: string`

        - `ip_address: optional string or null`

        - `user_agent: optional string or null`

    - `parent_organization_id: string`

      The parent organization whose admin roster was changed.

    - `role: string`

      The role the user held on the parent organization at the time of removal.

    - `user_id: string`

      The user whose parent-organization admin role was removed.

    - `id: optional string`

      Unique identifier for the activity e.g. 'activity_abcd1234'

    - `created_at: optional string`

      When this activity occurred.

      format: date-time

    - `organization_id: optional string or null`

      Organization ID this activity is associated with

    - `organization_uuid: optional string or null`

      Organization UUID where the activity occurred. Null when the activity is not tied to an organization (for example, login and logout events or calls to the Compliance API).

  - `ParentOrganizationMemberUpdated object`

    A parent-organization admin role was granted or changed for a user.

    - `type: optional "parent_organization_member_updated"`

      default: parent_organization_member_updated

    - `action: "added" or "role_changed" or "unspecified"`

      Whether the user was newly granted the role or had an existing role changed.

      - `"added"`

      - `"role_changed"`

      - `"unspecified"`

    - `actor: APIActor or UserActor or UnauthenticatedUserActor or 9 more`

      - `APIActor object`

        - `type: optional "api_actor"`

          default: api_actor

        - `api_key_id: string`

        - `ip_address: string`

        - `user_agent: string`

      - `UserActor object`

        - `type: optional "user_actor"`

          default: user_actor

        - `email_address: string`

          format: email

        - `ip_address: string`

        - `user_agent: string`

        - `user_id: string`

      - `UnauthenticatedUserActor object`

        - `type: optional "unauthenticated_user_actor"`

          default: unauthenticated_user_actor

        - `ip_address: string`

        - `user_agent: string`

        - `unauthenticated_email_address: optional string or null`

          format: email

      - `AnthropicActor object`

        - `type: optional "anthropic_actor"`

          default: anthropic_actor

        - `email_address: optional string or null`

          format: email

      - `SystemActor object`

        Automated background processing performed by Anthropic systems, acting
        without a user or customer credential.

        - `type: optional "system_actor"`

          default: system_actor

        - `service: optional string or null`

          Name of the automated process that performed the action, when known.

      - `AgentActor object`

        An agent acting under its own identity rather than a user's.

        - `type: optional "agent_actor"`

          default: agent_actor

        - `agent_id: string`

          The agent's ID, such as "cagt_01HX...".

      - `AdminAPIKeyActor object`

        - `type: optional "admin_api_key_actor"`

          default: admin_api_key_actor

        - `admin_api_key_id: string`

        - `ip_address: string`

        - `user_agent: string`

      - `ServiceAccountActor object`

        - `type: optional "service_account_actor"`

          default: service_account_actor

        - `ip_address: string`

        - `service_account_id: string`

        - `user_agent: string`

      - `ScimDirectorySyncActor object`

        - `type: optional "scim_directory_sync_actor"`

          default: scim_directory_sync_actor

        - `directory_id: string`

        - `workos_event_id: string`

        - `idp_connection_type: optional string or null`

      - `FederatedIdentityActor object`

        A federated external workload authenticated via a verified OIDC token.

        Carries the verified issuer, subject, and audience claims from the
        presented JWT.

        - `type: optional "federated_identity_actor"`

          default: federated_identity_actor

        - `issuer: string`

        - `subject: string`

        - `audience: optional array of string`

        - `ip_address: optional string or null`

        - `user_agent: optional string or null`

      - `FederatedActor object`

        An external identity asserted by a trusted provider — a cloud-provider
        gateway or a customer-registered federation issuer — acting without an
        Anthropic-provisioned account or service account.

        - `type: optional "federated_actor"`

          default: federated_actor

        - `provider: Aws or Azure or Gcp or Oidc`

          - `Aws object`

            Asserting party: the AWS account the organization is bound to.

            - `type: optional "aws"`

              default: aws

            - `account_id: string`

            - `signed_principal: string`

              The AWS-signed ARN of the IAM principal that requested the token.

          - `Azure object`

            Asserting party: the Azure subscription the organization is bound to.

            - `type: optional "azure"`

              default: azure

            - `subscription_id: string`

          - `Gcp object`

            Asserting party: the GCP project the organization is bound to.

            - `type: optional "gcp"`

              default: gcp

            - `project_number: string`

          - `Oidc object`

            Asserting party: a customer-registered OIDC federation issuer.

            - `type: optional "oidc"`

              default: oidc

            - `issuer: optional string or null`

              The federation issuer's URL. Null when the presented credential failed verification.

        - `ip_address: optional string or null`

        - `subject: optional string or null`

          The provider's verified identifier for the caller; its form depends on the provider.

        - `user_agent: optional string or null`

      - `AttestedDeviceActor object`

        An attested mobile device authenticated via Apple App Attest.

        - `type: optional "attested_device_actor"`

          default: attested_device_actor

        - `external_client_id: string`

        - `kid_hash: string`

        - `ip_address: optional string or null`

        - `user_agent: optional string or null`

    - `parent_organization_id: string`

      The parent organization whose admin roster was changed.

    - `role: string`

      The role the user now holds on the parent organization.

    - `user_id: string`

      The user whose parent-organization admin role was set.

    - `id: optional string`

      Unique identifier for the activity e.g. 'activity_abcd1234'

    - `created_at: optional string`

      When this activity occurred.

      format: date-time

    - `organization_id: optional string or null`

      Organization ID this activity is associated with

    - `organization_uuid: optional string or null`

      Organization UUID where the activity occurred. Null when the activity is not tied to an organization (for example, login and logout events or calls to the Compliance API).

  - `ParentOrganizationSettingsUpdated object`

    Parent organization settings were updated.

    - `type: optional "parent_organization_settings_updated"`

      default: parent_organization_settings_updated

    - `actor: APIActor or UserActor or UnauthenticatedUserActor or 9 more`

      - `APIActor object`

        - `type: optional "api_actor"`

          default: api_actor

        - `api_key_id: string`

        - `ip_address: string`

        - `user_agent: string`

      - `UserActor object`

        - `type: optional "user_actor"`

          default: user_actor

        - `email_address: string`

          format: email

        - `ip_address: string`

        - `user_agent: string`

        - `user_id: string`

      - `UnauthenticatedUserActor object`

        - `type: optional "unauthenticated_user_actor"`

          default: unauthenticated_user_actor

        - `ip_address: string`

        - `user_agent: string`

        - `unauthenticated_email_address: optional string or null`

          format: email

      - `AnthropicActor object`

        - `type: optional "anthropic_actor"`

          default: anthropic_actor

        - `email_address: optional string or null`

          format: email

      - `SystemActor object`

        Automated background processing performed by Anthropic systems, acting
        without a user or customer credential.

        - `type: optional "system_actor"`

          default: system_actor

        - `service: optional string or null`

          Name of the automated process that performed the action, when known.

      - `AgentActor object`

        An agent acting under its own identity rather than a user's.

        - `type: optional "agent_actor"`

          default: agent_actor

        - `agent_id: string`

          The agent's ID, such as "cagt_01HX...".

      - `AdminAPIKeyActor object`

        - `type: optional "admin_api_key_actor"`

          default: admin_api_key_actor

        - `admin_api_key_id: string`

        - `ip_address: string`

        - `user_agent: string`

      - `ServiceAccountActor object`

        - `type: optional "service_account_actor"`

          default: service_account_actor

        - `ip_address: string`

        - `service_account_id: string`

        - `user_agent: string`

      - `ScimDirectorySyncActor object`

        - `type: optional "scim_directory_sync_actor"`

          default: scim_directory_sync_actor

        - `directory_id: string`

        - `workos_event_id: string`

        - `idp_connection_type: optional string or null`

      - `FederatedIdentityActor object`

        A federated external workload authenticated via a verified OIDC token.

        Carries the verified issuer, subject, and audience claims from the
        presented JWT.

        - `type: optional "federated_identity_actor"`

          default: federated_identity_actor

        - `issuer: string`

        - `subject: string`

        - `audience: optional array of string`

        - `ip_address: optional string or null`

        - `user_agent: optional string or null`

      - `FederatedActor object`

        An external identity asserted by a trusted provider — a cloud-provider
        gateway or a customer-registered federation issuer — acting without an
        Anthropic-provisioned account or service account.

        - `type: optional "federated_actor"`

          default: federated_actor

        - `provider: Aws or Azure or Gcp or Oidc`

          - `Aws object`

            Asserting party: the AWS account the organization is bound to.

            - `type: optional "aws"`

              default: aws

            - `account_id: string`

            - `signed_principal: string`

              The AWS-signed ARN of the IAM principal that requested the token.

          - `Azure object`

            Asserting party: the Azure subscription the organization is bound to.

            - `type: optional "azure"`

              default: azure

            - `subscription_id: string`

          - `Gcp object`

            Asserting party: the GCP project the organization is bound to.

            - `type: optional "gcp"`

              default: gcp

            - `project_number: string`

          - `Oidc object`

            Asserting party: a customer-registered OIDC federation issuer.

            - `type: optional "oidc"`

              default: oidc

            - `issuer: optional string or null`

              The federation issuer's URL. Null when the presented credential failed verification.

        - `ip_address: optional string or null`

        - `subject: optional string or null`

          The provider's verified identifier for the caller; its form depends on the provider.

        - `user_agent: optional string or null`

      - `AttestedDeviceActor object`

        An attested mobile device authenticated via Apple App Attest.

        - `type: optional "attested_device_actor"`

          default: attested_device_actor

        - `external_client_id: string`

        - `kid_hash: string`

        - `ip_address: optional string or null`

        - `user_agent: optional string or null`

    - `parent_organization_id: string`

      The parent organization whose settings were updated.

    - `updates: array of Name or ClaudeForIntuneBrowserSSOEnabled or MicrosoftLoginDomains or ComplianceKeysDisabled`

      The setting changes applied in this update.

      - `Name object`

        The parent organization name setting was changed.

        - `type: optional "name"`

          default: name

        - `current_value: string`

          Setting value immediately after this change

        - `previous_value: string`

          Setting value immediately before this change

      - `ClaudeForIntuneBrowserSSOEnabled object`

        The parent organization setting that turns on browser single sign-on for Claude for Intune, for all of its organizations, was changed.

        - `type: optional "claude_for_intune_browser_sso_enabled"`

          default: claude_for_intune_browser_sso_enabled

        - `current_value: optional boolean or null`

          Whether the setting was on immediately after this change

        - `previous_value: optional boolean or null`

          Whether the setting was on immediately before this change

      - `MicrosoftLoginDomains object`

        The list of the parent organization's verified email domains for which Microsoft sign-in is enabled was changed.

        - `type: optional "microsoft_login_domains"`

          default: microsoft_login_domains

        - `current_value: optional array of string`

          The domains immediately after this change

        - `previous_value: optional array of string`

          The domains immediately before this change

      - `ComplianceKeysDisabled object`

        The parent organization setting that stops its owners and admins from creating API keys with compliance access was changed. Existing keys and the keys of its organizations aren't affected.

        - `type: optional "compliance_keys_disabled"`

          default: compliance_keys_disabled

        - `current_value: optional boolean or null`

          Whether the setting was on immediately after this change

        - `previous_value: optional boolean or null`

          Whether the setting was on immediately before this change

    - `id: optional string`

      Unique identifier for the activity e.g. 'activity_abcd1234'

    - `created_at: optional string`

      When this activity occurred.

      format: date-time

    - `organization_id: optional string or null`

      Organization ID this activity is associated with

    - `organization_uuid: optional string or null`

      Organization UUID where the activity occurred. Null when the activity is not tied to an organization (for example, login and logout events or calls to the Compliance API).

  - `PaymentMethodRemoved object`

    A saved payment method was removed from the organization.

    - `type: optional "payment_method_removed"`

      default: payment_method_removed

    - `actor: APIActor or UserActor or UnauthenticatedUserActor or 9 more`

      - `APIActor object`

        - `type: optional "api_actor"`

          default: api_actor

        - `api_key_id: string`

        - `ip_address: string`

        - `user_agent: string`

      - `UserActor object`

        - `type: optional "user_actor"`

          default: user_actor

        - `email_address: string`

          format: email

        - `ip_address: string`

        - `user_agent: string`

        - `user_id: string`

      - `UnauthenticatedUserActor object`

        - `type: optional "unauthenticated_user_actor"`

          default: unauthenticated_user_actor

        - `ip_address: string`

        - `user_agent: string`

        - `unauthenticated_email_address: optional string or null`

          format: email

      - `AnthropicActor object`

        - `type: optional "anthropic_actor"`

          default: anthropic_actor

        - `email_address: optional string or null`

          format: email

      - `SystemActor object`

        Automated background processing performed by Anthropic systems, acting
        without a user or customer credential.

        - `type: optional "system_actor"`

          default: system_actor

        - `service: optional string or null`

          Name of the automated process that performed the action, when known.

      - `AgentActor object`

        An agent acting under its own identity rather than a user's.

        - `type: optional "agent_actor"`

          default: agent_actor

        - `agent_id: string`

          The agent's ID, such as "cagt_01HX...".

      - `AdminAPIKeyActor object`

        - `type: optional "admin_api_key_actor"`

          default: admin_api_key_actor

        - `admin_api_key_id: string`

        - `ip_address: string`

        - `user_agent: string`

      - `ServiceAccountActor object`

        - `type: optional "service_account_actor"`

          default: service_account_actor

        - `ip_address: string`

        - `service_account_id: string`

        - `user_agent: string`

      - `ScimDirectorySyncActor object`

        - `type: optional "scim_directory_sync_actor"`

          default: scim_directory_sync_actor

        - `directory_id: string`

        - `workos_event_id: string`

        - `idp_connection_type: optional string or null`

      - `FederatedIdentityActor object`

        A federated external workload authenticated via a verified OIDC token.

        Carries the verified issuer, subject, and audience claims from the
        presented JWT.

        - `type: optional "federated_identity_actor"`

          default: federated_identity_actor

        - `issuer: string`

        - `subject: string`

        - `audience: optional array of string`

        - `ip_address: optional string or null`

        - `user_agent: optional string or null`

      - `FederatedActor object`

        An external identity asserted by a trusted provider — a cloud-provider
        gateway or a customer-registered federation issuer — acting without an
        Anthropic-provisioned account or service account.

        - `type: optional "federated_actor"`

          default: federated_actor

        - `provider: Aws or Azure or Gcp or Oidc`

          - `Aws object`

            Asserting party: the AWS account the organization is bound to.

            - `type: optional "aws"`

              default: aws

            - `account_id: string`

            - `signed_principal: string`

              The AWS-signed ARN of the IAM principal that requested the token.

          - `Azure object`

            Asserting party: the Azure subscription the organization is bound to.

            - `type: optional "azure"`

              default: azure

            - `subscription_id: string`

          - `Gcp object`

            Asserting party: the GCP project the organization is bound to.

            - `type: optional "gcp"`

              default: gcp

            - `project_number: string`

          - `Oidc object`

            Asserting party: a customer-registered OIDC federation issuer.

            - `type: optional "oidc"`

              default: oidc

            - `issuer: optional string or null`

              The federation issuer's URL. Null when the presented credential failed verification.

        - `ip_address: optional string or null`

        - `subject: optional string or null`

          The provider's verified identifier for the caller; its form depends on the provider.

        - `user_agent: optional string or null`

      - `AttestedDeviceActor object`

        An attested mobile device authenticated via Apple App Attest.

        - `type: optional "attested_device_actor"`

          default: attested_device_actor

        - `external_client_id: string`

        - `kid_hash: string`

        - `ip_address: optional string or null`

        - `user_agent: optional string or null`

    - `id: optional string`

      Unique identifier for the activity e.g. 'activity_abcd1234'

    - `created_at: optional string`

      When this activity occurred.

      format: date-time

    - `organization_id: optional string or null`

      Organization ID this activity is associated with

    - `organization_uuid: optional string or null`

      Organization UUID where the activity occurred. Null when the activity is not tied to an organization (for example, login and logout events or calls to the Compliance API).

  - `PaymentMethodUpdated object`

    The organization's default payment method was updated.

    - `type: optional "payment_method_updated"`

      default: payment_method_updated

    - `actor: APIActor or UserActor or UnauthenticatedUserActor or 9 more`

      - `APIActor object`

        - `type: optional "api_actor"`

          default: api_actor

        - `api_key_id: string`

        - `ip_address: string`

        - `user_agent: string`

      - `UserActor object`

        - `type: optional "user_actor"`

          default: user_actor

        - `email_address: string`

          format: email

        - `ip_address: string`

        - `user_agent: string`

        - `user_id: string`

      - `UnauthenticatedUserActor object`

        - `type: optional "unauthenticated_user_actor"`

          default: unauthenticated_user_actor

        - `ip_address: string`

        - `user_agent: string`

        - `unauthenticated_email_address: optional string or null`

          format: email

      - `AnthropicActor object`

        - `type: optional "anthropic_actor"`

          default: anthropic_actor

        - `email_address: optional string or null`

          format: email

      - `SystemActor object`

        Automated background processing performed by Anthropic systems, acting
        without a user or customer credential.

        - `type: optional "system_actor"`

          default: system_actor

        - `service: optional string or null`

          Name of the automated process that performed the action, when known.

      - `AgentActor object`

        An agent acting under its own identity rather than a user's.

        - `type: optional "agent_actor"`

          default: agent_actor

        - `agent_id: string`

          The agent's ID, such as "cagt_01HX...".

      - `AdminAPIKeyActor object`

        - `type: optional "admin_api_key_actor"`

          default: admin_api_key_actor

        - `admin_api_key_id: string`

        - `ip_address: string`

        - `user_agent: string`

      - `ServiceAccountActor object`

        - `type: optional "service_account_actor"`

          default: service_account_actor

        - `ip_address: string`

        - `service_account_id: string`

        - `user_agent: string`

      - `ScimDirectorySyncActor object`

        - `type: optional "scim_directory_sync_actor"`

          default: scim_directory_sync_actor

        - `directory_id: string`

        - `workos_event_id: string`

        - `idp_connection_type: optional string or null`

      - `FederatedIdentityActor object`

        A federated external workload authenticated via a verified OIDC token.

        Carries the verified issuer, subject, and audience claims from the
        presented JWT.

        - `type: optional "federated_identity_actor"`

          default: federated_identity_actor

        - `issuer: string`

        - `subject: string`

        - `audience: optional array of string`

        - `ip_address: optional string or null`

        - `user_agent: optional string or null`

      - `FederatedActor object`

        An external identity asserted by a trusted provider — a cloud-provider
        gateway or a customer-registered federation issuer — acting without an
        Anthropic-provisioned account or service account.

        - `type: optional "federated_actor"`

          default: federated_actor

        - `provider: Aws or Azure or Gcp or Oidc`

          - `Aws object`

            Asserting party: the AWS account the organization is bound to.

            - `type: optional "aws"`

              default: aws

            - `account_id: string`

            - `signed_principal: string`

              The AWS-signed ARN of the IAM principal that requested the token.

          - `Azure object`

            Asserting party: the Azure subscription the organization is bound to.

            - `type: optional "azure"`

              default: azure

            - `subscription_id: string`

          - `Gcp object`

            Asserting party: the GCP project the organization is bound to.

            - `type: optional "gcp"`

              default: gcp

            - `project_number: string`

          - `Oidc object`

            Asserting party: a customer-registered OIDC federation issuer.

            - `type: optional "oidc"`

              default: oidc

            - `issuer: optional string or null`

              The federation issuer's URL. Null when the presented credential failed verification.

        - `ip_address: optional string or null`

        - `subject: optional string or null`

          The provider's verified identifier for the caller; its form depends on the provider.

        - `user_agent: optional string or null`

      - `AttestedDeviceActor object`

        An attested mobile device authenticated via Apple App Attest.

        - `type: optional "attested_device_actor"`

          default: attested_device_actor

        - `external_client_id: string`

        - `kid_hash: string`

        - `ip_address: optional string or null`

        - `user_agent: optional string or null`

    - `id: optional string`

      Unique identifier for the activity e.g. 'activity_abcd1234'

    - `created_at: optional string`

      When this activity occurred.

      format: date-time

    - `organization_id: optional string or null`

      Organization ID this activity is associated with

    - `organization_uuid: optional string or null`

      Organization UUID where the activity occurred. Null when the activity is not tied to an organization (for example, login and logout events or calls to the Compliance API).

  - `PendingShareCreated object`

    A pending share of a project or skill was created for an email address that is not yet an organization member.

    - `type: optional "pending_share_created"`

      default: pending_share_created

    - `actor: APIActor or UserActor or UnauthenticatedUserActor or 9 more`

      - `APIActor object`

        - `type: optional "api_actor"`

          default: api_actor

        - `api_key_id: string`

        - `ip_address: string`

        - `user_agent: string`

      - `UserActor object`

        - `type: optional "user_actor"`

          default: user_actor

        - `email_address: string`

          format: email

        - `ip_address: string`

        - `user_agent: string`

        - `user_id: string`

      - `UnauthenticatedUserActor object`

        - `type: optional "unauthenticated_user_actor"`

          default: unauthenticated_user_actor

        - `ip_address: string`

        - `user_agent: string`

        - `unauthenticated_email_address: optional string or null`

          format: email

      - `AnthropicActor object`

        - `type: optional "anthropic_actor"`

          default: anthropic_actor

        - `email_address: optional string or null`

          format: email

      - `SystemActor object`

        Automated background processing performed by Anthropic systems, acting
        without a user or customer credential.

        - `type: optional "system_actor"`

          default: system_actor

        - `service: optional string or null`

          Name of the automated process that performed the action, when known.

      - `AgentActor object`

        An agent acting under its own identity rather than a user's.

        - `type: optional "agent_actor"`

          default: agent_actor

        - `agent_id: string`

          The agent's ID, such as "cagt_01HX...".

      - `AdminAPIKeyActor object`

        - `type: optional "admin_api_key_actor"`

          default: admin_api_key_actor

        - `admin_api_key_id: string`

        - `ip_address: string`

        - `user_agent: string`

      - `ServiceAccountActor object`

        - `type: optional "service_account_actor"`

          default: service_account_actor

        - `ip_address: string`

        - `service_account_id: string`

        - `user_agent: string`

      - `ScimDirectorySyncActor object`

        - `type: optional "scim_directory_sync_actor"`

          default: scim_directory_sync_actor

        - `directory_id: string`

        - `workos_event_id: string`

        - `idp_connection_type: optional string or null`

      - `FederatedIdentityActor object`

        A federated external workload authenticated via a verified OIDC token.

        Carries the verified issuer, subject, and audience claims from the
        presented JWT.

        - `type: optional "federated_identity_actor"`

          default: federated_identity_actor

        - `issuer: string`

        - `subject: string`

        - `audience: optional array of string`

        - `ip_address: optional string or null`

        - `user_agent: optional string or null`

      - `FederatedActor object`

        An external identity asserted by a trusted provider — a cloud-provider
        gateway or a customer-registered federation issuer — acting without an
        Anthropic-provisioned account or service account.

        - `type: optional "federated_actor"`

          default: federated_actor

        - `provider: Aws or Azure or Gcp or Oidc`

          - `Aws object`

            Asserting party: the AWS account the organization is bound to.

            - `type: optional "aws"`

              default: aws

            - `account_id: string`

            - `signed_principal: string`

              The AWS-signed ARN of the IAM principal that requested the token.

          - `Azure object`

            Asserting party: the Azure subscription the organization is bound to.

            - `type: optional "azure"`

              default: azure

            - `subscription_id: string`

          - `Gcp object`

            Asserting party: the GCP project the organization is bound to.

            - `type: optional "gcp"`

              default: gcp

            - `project_number: string`

          - `Oidc object`

            Asserting party: a customer-registered OIDC federation issuer.

            - `type: optional "oidc"`

              default: oidc

            - `issuer: optional string or null`

              The federation issuer's URL. Null when the presented credential failed verification.

        - `ip_address: optional string or null`

        - `subject: optional string or null`

          The provider's verified identifier for the caller; its form depends on the provider.

        - `user_agent: optional string or null`

      - `AttestedDeviceActor object`

        An attested mobile device authenticated via Apple App Attest.

        - `type: optional "attested_device_actor"`

          default: attested_device_actor

        - `external_client_id: string`

        - `kid_hash: string`

        - `ip_address: optional string or null`

        - `user_agent: optional string or null`

    - `invitee_email: string`

      Email address the share was created for.

    - `resource_id: string`

      Tagged ID of the resource being shared.

    - `resource_type: string`

      The type of resource being shared.

    - `role: string`

      The role that will be granted when the invitee joins the organization.

    - `id: optional string`

      Unique identifier for the activity e.g. 'activity_abcd1234'

    - `created_at: optional string`

      When this activity occurred.

      format: date-time

    - `organization_id: optional string or null`

      Organization ID this activity is associated with

    - `organization_uuid: optional string or null`

      Organization UUID where the activity occurred. Null when the activity is not tied to an organization (for example, login and logout events or calls to the Compliance API).

  - `PendingShareRevoked object`

    A pending share of a project or skill was revoked before the invitee joined the organization.

    - `type: optional "pending_share_revoked"`

      default: pending_share_revoked

    - `actor: APIActor or UserActor or UnauthenticatedUserActor or 9 more`

      - `APIActor object`

        - `type: optional "api_actor"`

          default: api_actor

        - `api_key_id: string`

        - `ip_address: string`

        - `user_agent: string`

      - `UserActor object`

        - `type: optional "user_actor"`

          default: user_actor

        - `email_address: string`

          format: email

        - `ip_address: string`

        - `user_agent: string`

        - `user_id: string`

      - `UnauthenticatedUserActor object`

        - `type: optional "unauthenticated_user_actor"`

          default: unauthenticated_user_actor

        - `ip_address: string`

        - `user_agent: string`

        - `unauthenticated_email_address: optional string or null`

          format: email

      - `AnthropicActor object`

        - `type: optional "anthropic_actor"`

          default: anthropic_actor

        - `email_address: optional string or null`

          format: email

      - `SystemActor object`

        Automated background processing performed by Anthropic systems, acting
        without a user or customer credential.

        - `type: optional "system_actor"`

          default: system_actor

        - `service: optional string or null`

          Name of the automated process that performed the action, when known.

      - `AgentActor object`

        An agent acting under its own identity rather than a user's.

        - `type: optional "agent_actor"`

          default: agent_actor

        - `agent_id: string`

          The agent's ID, such as "cagt_01HX...".

      - `AdminAPIKeyActor object`

        - `type: optional "admin_api_key_actor"`

          default: admin_api_key_actor

        - `admin_api_key_id: string`

        - `ip_address: string`

        - `user_agent: string`

      - `ServiceAccountActor object`

        - `type: optional "service_account_actor"`

          default: service_account_actor

        - `ip_address: string`

        - `service_account_id: string`

        - `user_agent: string`

      - `ScimDirectorySyncActor object`

        - `type: optional "scim_directory_sync_actor"`

          default: scim_directory_sync_actor

        - `directory_id: string`

        - `workos_event_id: string`

        - `idp_connection_type: optional string or null`

      - `FederatedIdentityActor object`

        A federated external workload authenticated via a verified OIDC token.

        Carries the verified issuer, subject, and audience claims from the
        presented JWT.

        - `type: optional "federated_identity_actor"`

          default: federated_identity_actor

        - `issuer: string`

        - `subject: string`

        - `audience: optional array of string`

        - `ip_address: optional string or null`

        - `user_agent: optional string or null`

      - `FederatedActor object`

        An external identity asserted by a trusted provider — a cloud-provider
        gateway or a customer-registered federation issuer — acting without an
        Anthropic-provisioned account or service account.

        - `type: optional "federated_actor"`

          default: federated_actor

        - `provider: Aws or Azure or Gcp or Oidc`

          - `Aws object`

            Asserting party: the AWS account the organization is bound to.

            - `type: optional "aws"`

              default: aws

            - `account_id: string`

            - `signed_principal: string`

              The AWS-signed ARN of the IAM principal that requested the token.

          - `Azure object`

            Asserting party: the Azure subscription the organization is bound to.

            - `type: optional "azure"`

              default: azure

            - `subscription_id: string`

          - `Gcp object`

            Asserting party: the GCP project the organization is bound to.

            - `type: optional "gcp"`

              default: gcp

            - `project_number: string`

          - `Oidc object`

            Asserting party: a customer-registered OIDC federation issuer.

            - `type: optional "oidc"`

              default: oidc

            - `issuer: optional string or null`

              The federation issuer's URL. Null when the presented credential failed verification.

        - `ip_address: optional string or null`

        - `subject: optional string or null`

          The provider's verified identifier for the caller; its form depends on the provider.

        - `user_agent: optional string or null`

      - `AttestedDeviceActor object`

        An attested mobile device authenticated via Apple App Attest.

        - `type: optional "attested_device_actor"`

          default: attested_device_actor

        - `external_client_id: string`

        - `kid_hash: string`

        - `ip_address: optional string or null`

        - `user_agent: optional string or null`

    - `invitee_email: string`

      Email address the share had been created for.

    - `resource_id: string`

      Tagged ID of the resource that was shared.

    - `resource_type: string`

      The type of resource that was shared.

    - `id: optional string`

      Unique identifier for the activity e.g. 'activity_abcd1234'

    - `created_at: optional string`

      When this activity occurred.

      format: date-time

    - `organization_id: optional string or null`

      Organization ID this activity is associated with

    - `organization_uuid: optional string or null`

      Organization UUID where the activity occurred. Null when the activity is not tied to an organization (for example, login and logout events or calls to the Compliance API).

  - `PhoneCodeSent object`

    User requested a phone verification code.

    - `type: optional "phone_code_sent"`

      default: phone_code_sent

    - `actor: APIActor or UserActor or UnauthenticatedUserActor or 9 more`

      - `APIActor object`

        - `type: optional "api_actor"`

          default: api_actor

        - `api_key_id: string`

        - `ip_address: string`

        - `user_agent: string`

      - `UserActor object`

        - `type: optional "user_actor"`

          default: user_actor

        - `email_address: string`

          format: email

        - `ip_address: string`

        - `user_agent: string`

        - `user_id: string`

      - `UnauthenticatedUserActor object`

        - `type: optional "unauthenticated_user_actor"`

          default: unauthenticated_user_actor

        - `ip_address: string`

        - `user_agent: string`

        - `unauthenticated_email_address: optional string or null`

          format: email

      - `AnthropicActor object`

        - `type: optional "anthropic_actor"`

          default: anthropic_actor

        - `email_address: optional string or null`

          format: email

      - `SystemActor object`

        Automated background processing performed by Anthropic systems, acting
        without a user or customer credential.

        - `type: optional "system_actor"`

          default: system_actor

        - `service: optional string or null`

          Name of the automated process that performed the action, when known.

      - `AgentActor object`

        An agent acting under its own identity rather than a user's.

        - `type: optional "agent_actor"`

          default: agent_actor

        - `agent_id: string`

          The agent's ID, such as "cagt_01HX...".

      - `AdminAPIKeyActor object`

        - `type: optional "admin_api_key_actor"`

          default: admin_api_key_actor

        - `admin_api_key_id: string`

        - `ip_address: string`

        - `user_agent: string`

      - `ServiceAccountActor object`

        - `type: optional "service_account_actor"`

          default: service_account_actor

        - `ip_address: string`

        - `service_account_id: string`

        - `user_agent: string`

      - `ScimDirectorySyncActor object`

        - `type: optional "scim_directory_sync_actor"`

          default: scim_directory_sync_actor

        - `directory_id: string`

        - `workos_event_id: string`

        - `idp_connection_type: optional string or null`

      - `FederatedIdentityActor object`

        A federated external workload authenticated via a verified OIDC token.

        Carries the verified issuer, subject, and audience claims from the
        presented JWT.

        - `type: optional "federated_identity_actor"`

          default: federated_identity_actor

        - `issuer: string`

        - `subject: string`

        - `audience: optional array of string`

        - `ip_address: optional string or null`

        - `user_agent: optional string or null`

      - `FederatedActor object`

        An external identity asserted by a trusted provider — a cloud-provider
        gateway or a customer-registered federation issuer — acting without an
        Anthropic-provisioned account or service account.

        - `type: optional "federated_actor"`

          default: federated_actor

        - `provider: Aws or Azure or Gcp or Oidc`

          - `Aws object`

            Asserting party: the AWS account the organization is bound to.

            - `type: optional "aws"`

              default: aws

            - `account_id: string`

            - `signed_principal: string`

              The AWS-signed ARN of the IAM principal that requested the token.

          - `Azure object`

            Asserting party: the Azure subscription the organization is bound to.

            - `type: optional "azure"`

              default: azure

            - `subscription_id: string`

          - `Gcp object`

            Asserting party: the GCP project the organization is bound to.

            - `type: optional "gcp"`

              default: gcp

            - `project_number: string`

          - `Oidc object`

            Asserting party: a customer-registered OIDC federation issuer.

            - `type: optional "oidc"`

              default: oidc

            - `issuer: optional string or null`

              The federation issuer's URL. Null when the presented credential failed verification.

        - `ip_address: optional string or null`

        - `subject: optional string or null`

          The provider's verified identifier for the caller; its form depends on the provider.

        - `user_agent: optional string or null`

      - `AttestedDeviceActor object`

        An attested mobile device authenticated via Apple App Attest.

        - `type: optional "attested_device_actor"`

          default: attested_device_actor

        - `external_client_id: string`

        - `kid_hash: string`

        - `ip_address: optional string or null`

        - `user_agent: optional string or null`

    - `id: optional string`

      Unique identifier for the activity e.g. 'activity_abcd1234'

    - `created_at: optional string`

      When this activity occurred.

      format: date-time

    - `organization_id: optional string or null`

      Organization ID this activity is associated with

    - `organization_uuid: optional string or null`

      Organization UUID where the activity occurred. Null when the activity is not tied to an organization (for example, login and logout events or calls to the Compliance API).

  - `PhoneCodeVerified object`

    User successfully verified their phone code.

    - `type: optional "phone_code_verified"`

      default: phone_code_verified

    - `actor: APIActor or UserActor or UnauthenticatedUserActor or 9 more`

      - `APIActor object`

        - `type: optional "api_actor"`

          default: api_actor

        - `api_key_id: string`

        - `ip_address: string`

        - `user_agent: string`

      - `UserActor object`

        - `type: optional "user_actor"`

          default: user_actor

        - `email_address: string`

          format: email

        - `ip_address: string`

        - `user_agent: string`

        - `user_id: string`

      - `UnauthenticatedUserActor object`

        - `type: optional "unauthenticated_user_actor"`

          default: unauthenticated_user_actor

        - `ip_address: string`

        - `user_agent: string`

        - `unauthenticated_email_address: optional string or null`

          format: email

      - `AnthropicActor object`

        - `type: optional "anthropic_actor"`

          default: anthropic_actor

        - `email_address: optional string or null`

          format: email

      - `SystemActor object`

        Automated background processing performed by Anthropic systems, acting
        without a user or customer credential.

        - `type: optional "system_actor"`

          default: system_actor

        - `service: optional string or null`

          Name of the automated process that performed the action, when known.

      - `AgentActor object`

        An agent acting under its own identity rather than a user's.

        - `type: optional "agent_actor"`

          default: agent_actor

        - `agent_id: string`

          The agent's ID, such as "cagt_01HX...".

      - `AdminAPIKeyActor object`

        - `type: optional "admin_api_key_actor"`

          default: admin_api_key_actor

        - `admin_api_key_id: string`

        - `ip_address: string`

        - `user_agent: string`

      - `ServiceAccountActor object`

        - `type: optional "service_account_actor"`

          default: service_account_actor

        - `ip_address: string`

        - `service_account_id: string`

        - `user_agent: string`

      - `ScimDirectorySyncActor object`

        - `type: optional "scim_directory_sync_actor"`

          default: scim_directory_sync_actor

        - `directory_id: string`

        - `workos_event_id: string`

        - `idp_connection_type: optional string or null`

      - `FederatedIdentityActor object`

        A federated external workload authenticated via a verified OIDC token.

        Carries the verified issuer, subject, and audience claims from the
        presented JWT.

        - `type: optional "federated_identity_actor"`

          default: federated_identity_actor

        - `issuer: string`

        - `subject: string`

        - `audience: optional array of string`

        - `ip_address: optional string or null`

        - `user_agent: optional string or null`

      - `FederatedActor object`

        An external identity asserted by a trusted provider — a cloud-provider
        gateway or a customer-registered federation issuer — acting without an
        Anthropic-provisioned account or service account.

        - `type: optional "federated_actor"`

          default: federated_actor

        - `provider: Aws or Azure or Gcp or Oidc`

          - `Aws object`

            Asserting party: the AWS account the organization is bound to.

            - `type: optional "aws"`

              default: aws

            - `account_id: string`

            - `signed_principal: string`

              The AWS-signed ARN of the IAM principal that requested the token.

          - `Azure object`

            Asserting party: the Azure subscription the organization is bound to.

            - `type: optional "azure"`

              default: azure

            - `subscription_id: string`

          - `Gcp object`

            Asserting party: the GCP project the organization is bound to.

            - `type: optional "gcp"`

              default: gcp

            - `project_number: string`

          - `Oidc object`

            Asserting party: a customer-registered OIDC federation issuer.

            - `type: optional "oidc"`

              default: oidc

            - `issuer: optional string or null`

              The federation issuer's URL. Null when the presented credential failed verification.

        - `ip_address: optional string or null`

        - `subject: optional string or null`

          The provider's verified identifier for the caller; its form depends on the provider.

        - `user_agent: optional string or null`

      - `AttestedDeviceActor object`

        An attested mobile device authenticated via Apple App Attest.

        - `type: optional "attested_device_actor"`

          default: attested_device_actor

        - `external_client_id: string`

        - `kid_hash: string`

        - `ip_address: optional string or null`

        - `user_agent: optional string or null`

    - `id: optional string`

      Unique identifier for the activity e.g. 'activity_abcd1234'

    - `created_at: optional string`

      When this activity occurred.

      format: date-time

    - `organization_id: optional string or null`

      Organization ID this activity is associated with

    - `organization_uuid: optional string or null`

      Organization UUID where the activity occurred. Null when the activity is not tied to an organization (for example, login and logout events or calls to the Compliance API).

  - `PlatformAgentArchived object`

    An agent was archived on the API platform.

    - `type: optional "platform_agent_archived"`

      default: platform_agent_archived

    - `actor: APIActor or UserActor or UnauthenticatedUserActor or 9 more`

      - `APIActor object`

        - `type: optional "api_actor"`

          default: api_actor

        - `api_key_id: string`

        - `ip_address: string`

        - `user_agent: string`

      - `UserActor object`

        - `type: optional "user_actor"`

          default: user_actor

        - `email_address: string`

          format: email

        - `ip_address: string`

        - `user_agent: string`

        - `user_id: string`

      - `UnauthenticatedUserActor object`

        - `type: optional "unauthenticated_user_actor"`

          default: unauthenticated_user_actor

        - `ip_address: string`

        - `user_agent: string`

        - `unauthenticated_email_address: optional string or null`

          format: email

      - `AnthropicActor object`

        - `type: optional "anthropic_actor"`

          default: anthropic_actor

        - `email_address: optional string or null`

          format: email

      - `SystemActor object`

        Automated background processing performed by Anthropic systems, acting
        without a user or customer credential.

        - `type: optional "system_actor"`

          default: system_actor

        - `service: optional string or null`

          Name of the automated process that performed the action, when known.

      - `AgentActor object`

        An agent acting under its own identity rather than a user's.

        - `type: optional "agent_actor"`

          default: agent_actor

        - `agent_id: string`

          The agent's ID, such as "cagt_01HX...".

      - `AdminAPIKeyActor object`

        - `type: optional "admin_api_key_actor"`

          default: admin_api_key_actor

        - `admin_api_key_id: string`

        - `ip_address: string`

        - `user_agent: string`

      - `ServiceAccountActor object`

        - `type: optional "service_account_actor"`

          default: service_account_actor

        - `ip_address: string`

        - `service_account_id: string`

        - `user_agent: string`

      - `ScimDirectorySyncActor object`

        - `type: optional "scim_directory_sync_actor"`

          default: scim_directory_sync_actor

        - `directory_id: string`

        - `workos_event_id: string`

        - `idp_connection_type: optional string or null`

      - `FederatedIdentityActor object`

        A federated external workload authenticated via a verified OIDC token.

        Carries the verified issuer, subject, and audience claims from the
        presented JWT.

        - `type: optional "federated_identity_actor"`

          default: federated_identity_actor

        - `issuer: string`

        - `subject: string`

        - `audience: optional array of string`

        - `ip_address: optional string or null`

        - `user_agent: optional string or null`

      - `FederatedActor object`

        An external identity asserted by a trusted provider — a cloud-provider
        gateway or a customer-registered federation issuer — acting without an
        Anthropic-provisioned account or service account.

        - `type: optional "federated_actor"`

          default: federated_actor

        - `provider: Aws or Azure or Gcp or Oidc`

          - `Aws object`

            Asserting party: the AWS account the organization is bound to.

            - `type: optional "aws"`

              default: aws

            - `account_id: string`

            - `signed_principal: string`

              The AWS-signed ARN of the IAM principal that requested the token.

          - `Azure object`

            Asserting party: the Azure subscription the organization is bound to.

            - `type: optional "azure"`

              default: azure

            - `subscription_id: string`

          - `Gcp object`

            Asserting party: the GCP project the organization is bound to.

            - `type: optional "gcp"`

              default: gcp

            - `project_number: string`

          - `Oidc object`

            Asserting party: a customer-registered OIDC federation issuer.

            - `type: optional "oidc"`

              default: oidc

            - `issuer: optional string or null`

              The federation issuer's URL. Null when the presented credential failed verification.

        - `ip_address: optional string or null`

        - `subject: optional string or null`

          The provider's verified identifier for the caller; its form depends on the provider.

        - `user_agent: optional string or null`

      - `AttestedDeviceActor object`

        An attested mobile device authenticated via Apple App Attest.

        - `type: optional "attested_device_actor"`

          default: attested_device_actor

        - `external_client_id: string`

        - `kid_hash: string`

        - `ip_address: optional string or null`

        - `user_agent: optional string or null`

    - `agent_id: string`

      The agent that was archived, e.g. "agent_01HX...".

    - `id: optional string`

      Unique identifier for the activity e.g. 'activity_abcd1234'

    - `created_at: optional string`

      When this activity occurred.

      format: date-time

    - `organization_id: optional string or null`

      Organization ID this activity is associated with

    - `organization_uuid: optional string or null`

      Organization UUID where the activity occurred. Null when the activity is not tied to an organization (for example, login and logout events or calls to the Compliance API).

    - `workspace_id: optional string or null`

      Tagged workspace ID, e.g. "wrkspc_01HX...". Optional because org-scoped credentials may not resolve a workspace at request time.

  - `PlatformAgentCreated object`

    An agent was created on the API platform.

    - `type: optional "platform_agent_created"`

      default: platform_agent_created

    - `actor: APIActor or UserActor or UnauthenticatedUserActor or 9 more`

      - `APIActor object`

        - `type: optional "api_actor"`

          default: api_actor

        - `api_key_id: string`

        - `ip_address: string`

        - `user_agent: string`

      - `UserActor object`

        - `type: optional "user_actor"`

          default: user_actor

        - `email_address: string`

          format: email

        - `ip_address: string`

        - `user_agent: string`

        - `user_id: string`

      - `UnauthenticatedUserActor object`

        - `type: optional "unauthenticated_user_actor"`

          default: unauthenticated_user_actor

        - `ip_address: string`

        - `user_agent: string`

        - `unauthenticated_email_address: optional string or null`

          format: email

      - `AnthropicActor object`

        - `type: optional "anthropic_actor"`

          default: anthropic_actor

        - `email_address: optional string or null`

          format: email

      - `SystemActor object`

        Automated background processing performed by Anthropic systems, acting
        without a user or customer credential.

        - `type: optional "system_actor"`

          default: system_actor

        - `service: optional string or null`

          Name of the automated process that performed the action, when known.

      - `AgentActor object`

        An agent acting under its own identity rather than a user's.

        - `type: optional "agent_actor"`

          default: agent_actor

        - `agent_id: string`

          The agent's ID, such as "cagt_01HX...".

      - `AdminAPIKeyActor object`

        - `type: optional "admin_api_key_actor"`

          default: admin_api_key_actor

        - `admin_api_key_id: string`

        - `ip_address: string`

        - `user_agent: string`

      - `ServiceAccountActor object`

        - `type: optional "service_account_actor"`

          default: service_account_actor

        - `ip_address: string`

        - `service_account_id: string`

        - `user_agent: string`

      - `ScimDirectorySyncActor object`

        - `type: optional "scim_directory_sync_actor"`

          default: scim_directory_sync_actor

        - `directory_id: string`

        - `workos_event_id: string`

        - `idp_connection_type: optional string or null`

      - `FederatedIdentityActor object`

        A federated external workload authenticated via a verified OIDC token.

        Carries the verified issuer, subject, and audience claims from the
        presented JWT.

        - `type: optional "federated_identity_actor"`

          default: federated_identity_actor

        - `issuer: string`

        - `subject: string`

        - `audience: optional array of string`

        - `ip_address: optional string or null`

        - `user_agent: optional string or null`

      - `FederatedActor object`

        An external identity asserted by a trusted provider — a cloud-provider
        gateway or a customer-registered federation issuer — acting without an
        Anthropic-provisioned account or service account.

        - `type: optional "federated_actor"`

          default: federated_actor

        - `provider: Aws or Azure or Gcp or Oidc`

          - `Aws object`

            Asserting party: the AWS account the organization is bound to.

            - `type: optional "aws"`

              default: aws

            - `account_id: string`

            - `signed_principal: string`

              The AWS-signed ARN of the IAM principal that requested the token.

          - `Azure object`

            Asserting party: the Azure subscription the organization is bound to.

            - `type: optional "azure"`

              default: azure

            - `subscription_id: string`

          - `Gcp object`

            Asserting party: the GCP project the organization is bound to.

            - `type: optional "gcp"`

              default: gcp

            - `project_number: string`

          - `Oidc object`

            Asserting party: a customer-registered OIDC federation issuer.

            - `type: optional "oidc"`

              default: oidc

            - `issuer: optional string or null`

              The federation issuer's URL. Null when the presented credential failed verification.

        - `ip_address: optional string or null`

        - `subject: optional string or null`

          The provider's verified identifier for the caller; its form depends on the provider.

        - `user_agent: optional string or null`

      - `AttestedDeviceActor object`

        An attested mobile device authenticated via Apple App Attest.

        - `type: optional "attested_device_actor"`

          default: attested_device_actor

        - `external_client_id: string`

        - `kid_hash: string`

        - `ip_address: optional string or null`

        - `user_agent: optional string or null`

    - `agent_id: string`

      The agent that was created, e.g. "agent_01HX...".

    - `id: optional string`

      Unique identifier for the activity e.g. 'activity_abcd1234'

    - `created_at: optional string`

      When this activity occurred.

      format: date-time

    - `organization_id: optional string or null`

      Organization ID this activity is associated with

    - `organization_uuid: optional string or null`

      Organization UUID where the activity occurred. Null when the activity is not tied to an organization (for example, login and logout events or calls to the Compliance API).

    - `workspace_id: optional string or null`

      Tagged workspace ID, e.g. "wrkspc_01HX...". Optional because org-scoped credentials may not resolve a workspace at request time.

  - `PlatformAgentDeleted object`

    An agent was deleted from the API platform.

    - `type: optional "platform_agent_deleted"`

      default: platform_agent_deleted

    - `actor: APIActor or UserActor or UnauthenticatedUserActor or 9 more`

      - `APIActor object`

        - `type: optional "api_actor"`

          default: api_actor

        - `api_key_id: string`

        - `ip_address: string`

        - `user_agent: string`

      - `UserActor object`

        - `type: optional "user_actor"`

          default: user_actor

        - `email_address: string`

          format: email

        - `ip_address: string`

        - `user_agent: string`

        - `user_id: string`

      - `UnauthenticatedUserActor object`

        - `type: optional "unauthenticated_user_actor"`

          default: unauthenticated_user_actor

        - `ip_address: string`

        - `user_agent: string`

        - `unauthenticated_email_address: optional string or null`

          format: email

      - `AnthropicActor object`

        - `type: optional "anthropic_actor"`

          default: anthropic_actor

        - `email_address: optional string or null`

          format: email

      - `SystemActor object`

        Automated background processing performed by Anthropic systems, acting
        without a user or customer credential.

        - `type: optional "system_actor"`

          default: system_actor

        - `service: optional string or null`

          Name of the automated process that performed the action, when known.

      - `AgentActor object`

        An agent acting under its own identity rather than a user's.

        - `type: optional "agent_actor"`

          default: agent_actor

        - `agent_id: string`

          The agent's ID, such as "cagt_01HX...".

      - `AdminAPIKeyActor object`

        - `type: optional "admin_api_key_actor"`

          default: admin_api_key_actor

        - `admin_api_key_id: string`

        - `ip_address: string`

        - `user_agent: string`

      - `ServiceAccountActor object`

        - `type: optional "service_account_actor"`

          default: service_account_actor

        - `ip_address: string`

        - `service_account_id: string`

        - `user_agent: string`

      - `ScimDirectorySyncActor object`

        - `type: optional "scim_directory_sync_actor"`

          default: scim_directory_sync_actor

        - `directory_id: string`

        - `workos_event_id: string`

        - `idp_connection_type: optional string or null`

      - `FederatedIdentityActor object`

        A federated external workload authenticated via a verified OIDC token.

        Carries the verified issuer, subject, and audience claims from the
        presented JWT.

        - `type: optional "federated_identity_actor"`

          default: federated_identity_actor

        - `issuer: string`

        - `subject: string`

        - `audience: optional array of string`

        - `ip_address: optional string or null`

        - `user_agent: optional string or null`

      - `FederatedActor object`

        An external identity asserted by a trusted provider — a cloud-provider
        gateway or a customer-registered federation issuer — acting without an
        Anthropic-provisioned account or service account.

        - `type: optional "federated_actor"`

          default: federated_actor

        - `provider: Aws or Azure or Gcp or Oidc`

          - `Aws object`

            Asserting party: the AWS account the organization is bound to.

            - `type: optional "aws"`

              default: aws

            - `account_id: string`

            - `signed_principal: string`

              The AWS-signed ARN of the IAM principal that requested the token.

          - `Azure object`

            Asserting party: the Azure subscription the organization is bound to.

            - `type: optional "azure"`

              default: azure

            - `subscription_id: string`

          - `Gcp object`

            Asserting party: the GCP project the organization is bound to.

            - `type: optional "gcp"`

              default: gcp

            - `project_number: string`

          - `Oidc object`

            Asserting party: a customer-registered OIDC federation issuer.

            - `type: optional "oidc"`

              default: oidc

            - `issuer: optional string or null`

              The federation issuer's URL. Null when the presented credential failed verification.

        - `ip_address: optional string or null`

        - `subject: optional string or null`

          The provider's verified identifier for the caller; its form depends on the provider.

        - `user_agent: optional string or null`

      - `AttestedDeviceActor object`

        An attested mobile device authenticated via Apple App Attest.

        - `type: optional "attested_device_actor"`

          default: attested_device_actor

        - `external_client_id: string`

        - `kid_hash: string`

        - `ip_address: optional string or null`

        - `user_agent: optional string or null`

    - `agent_id: string`

      The agent that was deleted, e.g. "agent_01HX...".

    - `id: optional string`

      Unique identifier for the activity e.g. 'activity_abcd1234'

    - `created_at: optional string`

      When this activity occurred.

      format: date-time

    - `organization_id: optional string or null`

      Organization ID this activity is associated with

    - `organization_uuid: optional string or null`

      Organization UUID where the activity occurred. Null when the activity is not tied to an organization (for example, login and logout events or calls to the Compliance API).

    - `workspace_id: optional string or null`

      Tagged workspace ID, e.g. "wrkspc_01HX...". Optional because org-scoped credentials may not resolve a workspace at request time.

  - `PlatformAgentDeploymentArchived object`

    An agent deployment was archived on the API platform.

    - `type: optional "platform_agent_deployment_archived"`

      default: platform_agent_deployment_archived

    - `actor: APIActor or UserActor or UnauthenticatedUserActor or 9 more`

      - `APIActor object`

        - `type: optional "api_actor"`

          default: api_actor

        - `api_key_id: string`

        - `ip_address: string`

        - `user_agent: string`

      - `UserActor object`

        - `type: optional "user_actor"`

          default: user_actor

        - `email_address: string`

          format: email

        - `ip_address: string`

        - `user_agent: string`

        - `user_id: string`

      - `UnauthenticatedUserActor object`

        - `type: optional "unauthenticated_user_actor"`

          default: unauthenticated_user_actor

        - `ip_address: string`

        - `user_agent: string`

        - `unauthenticated_email_address: optional string or null`

          format: email

      - `AnthropicActor object`

        - `type: optional "anthropic_actor"`

          default: anthropic_actor

        - `email_address: optional string or null`

          format: email

      - `SystemActor object`

        Automated background processing performed by Anthropic systems, acting
        without a user or customer credential.

        - `type: optional "system_actor"`

          default: system_actor

        - `service: optional string or null`

          Name of the automated process that performed the action, when known.

      - `AgentActor object`

        An agent acting under its own identity rather than a user's.

        - `type: optional "agent_actor"`

          default: agent_actor

        - `agent_id: string`

          The agent's ID, such as "cagt_01HX...".

      - `AdminAPIKeyActor object`

        - `type: optional "admin_api_key_actor"`

          default: admin_api_key_actor

        - `admin_api_key_id: string`

        - `ip_address: string`

        - `user_agent: string`

      - `ServiceAccountActor object`

        - `type: optional "service_account_actor"`

          default: service_account_actor

        - `ip_address: string`

        - `service_account_id: string`

        - `user_agent: string`

      - `ScimDirectorySyncActor object`

        - `type: optional "scim_directory_sync_actor"`

          default: scim_directory_sync_actor

        - `directory_id: string`

        - `workos_event_id: string`

        - `idp_connection_type: optional string or null`

      - `FederatedIdentityActor object`

        A federated external workload authenticated via a verified OIDC token.

        Carries the verified issuer, subject, and audience claims from the
        presented JWT.

        - `type: optional "federated_identity_actor"`

          default: federated_identity_actor

        - `issuer: string`

        - `subject: string`

        - `audience: optional array of string`

        - `ip_address: optional string or null`

        - `user_agent: optional string or null`

      - `FederatedActor object`

        An external identity asserted by a trusted provider — a cloud-provider
        gateway or a customer-registered federation issuer — acting without an
        Anthropic-provisioned account or service account.

        - `type: optional "federated_actor"`

          default: federated_actor

        - `provider: Aws or Azure or Gcp or Oidc`

          - `Aws object`

            Asserting party: the AWS account the organization is bound to.

            - `type: optional "aws"`

              default: aws

            - `account_id: string`

            - `signed_principal: string`

              The AWS-signed ARN of the IAM principal that requested the token.

          - `Azure object`

            Asserting party: the Azure subscription the organization is bound to.

            - `type: optional "azure"`

              default: azure

            - `subscription_id: string`

          - `Gcp object`

            Asserting party: the GCP project the organization is bound to.

            - `type: optional "gcp"`

              default: gcp

            - `project_number: string`

          - `Oidc object`

            Asserting party: a customer-registered OIDC federation issuer.

            - `type: optional "oidc"`

              default: oidc

            - `issuer: optional string or null`

              The federation issuer's URL. Null when the presented credential failed verification.

        - `ip_address: optional string or null`

        - `subject: optional string or null`

          The provider's verified identifier for the caller; its form depends on the provider.

        - `user_agent: optional string or null`

      - `AttestedDeviceActor object`

        An attested mobile device authenticated via Apple App Attest.

        - `type: optional "attested_device_actor"`

          default: attested_device_actor

        - `external_client_id: string`

        - `kid_hash: string`

        - `ip_address: optional string or null`

        - `user_agent: optional string or null`

    - `deployment_id: string`

      The agent deployment that was archived, e.g. "depl_01HX...".

    - `id: optional string`

      Unique identifier for the activity e.g. 'activity_abcd1234'

    - `created_at: optional string`

      When this activity occurred.

      format: date-time

    - `organization_id: optional string or null`

      Organization ID this activity is associated with

    - `organization_uuid: optional string or null`

      Organization UUID where the activity occurred. Null when the activity is not tied to an organization (for example, login and logout events or calls to the Compliance API).

    - `workspace_id: optional string or null`

      Tagged workspace ID, e.g. "wrkspc_01HX...". Optional because org-scoped credentials may not resolve a workspace at request time.

  - `PlatformAgentDeploymentCreated object`

    An agent deployment was created on the API platform.

    - `type: optional "platform_agent_deployment_created"`

      default: platform_agent_deployment_created

    - `actor: APIActor or UserActor or UnauthenticatedUserActor or 9 more`

      - `APIActor object`

        - `type: optional "api_actor"`

          default: api_actor

        - `api_key_id: string`

        - `ip_address: string`

        - `user_agent: string`

      - `UserActor object`

        - `type: optional "user_actor"`

          default: user_actor

        - `email_address: string`

          format: email

        - `ip_address: string`

        - `user_agent: string`

        - `user_id: string`

      - `UnauthenticatedUserActor object`

        - `type: optional "unauthenticated_user_actor"`

          default: unauthenticated_user_actor

        - `ip_address: string`

        - `user_agent: string`

        - `unauthenticated_email_address: optional string or null`

          format: email

      - `AnthropicActor object`

        - `type: optional "anthropic_actor"`

          default: anthropic_actor

        - `email_address: optional string or null`

          format: email

      - `SystemActor object`

        Automated background processing performed by Anthropic systems, acting
        without a user or customer credential.

        - `type: optional "system_actor"`

          default: system_actor

        - `service: optional string or null`

          Name of the automated process that performed the action, when known.

      - `AgentActor object`

        An agent acting under its own identity rather than a user's.

        - `type: optional "agent_actor"`

          default: agent_actor

        - `agent_id: string`

          The agent's ID, such as "cagt_01HX...".

      - `AdminAPIKeyActor object`

        - `type: optional "admin_api_key_actor"`

          default: admin_api_key_actor

        - `admin_api_key_id: string`

        - `ip_address: string`

        - `user_agent: string`

      - `ServiceAccountActor object`

        - `type: optional "service_account_actor"`

          default: service_account_actor

        - `ip_address: string`

        - `service_account_id: string`

        - `user_agent: string`

      - `ScimDirectorySyncActor object`

        - `type: optional "scim_directory_sync_actor"`

          default: scim_directory_sync_actor

        - `directory_id: string`

        - `workos_event_id: string`

        - `idp_connection_type: optional string or null`

      - `FederatedIdentityActor object`

        A federated external workload authenticated via a verified OIDC token.

        Carries the verified issuer, subject, and audience claims from the
        presented JWT.

        - `type: optional "federated_identity_actor"`

          default: federated_identity_actor

        - `issuer: string`

        - `subject: string`

        - `audience: optional array of string`

        - `ip_address: optional string or null`

        - `user_agent: optional string or null`

      - `FederatedActor object`

        An external identity asserted by a trusted provider — a cloud-provider
        gateway or a customer-registered federation issuer — acting without an
        Anthropic-provisioned account or service account.

        - `type: optional "federated_actor"`

          default: federated_actor

        - `provider: Aws or Azure or Gcp or Oidc`

          - `Aws object`

            Asserting party: the AWS account the organization is bound to.

            - `type: optional "aws"`

              default: aws

            - `account_id: string`

            - `signed_principal: string`

              The AWS-signed ARN of the IAM principal that requested the token.

          - `Azure object`

            Asserting party: the Azure subscription the organization is bound to.

            - `type: optional "azure"`

              default: azure

            - `subscription_id: string`

          - `Gcp object`

            Asserting party: the GCP project the organization is bound to.

            - `type: optional "gcp"`

              default: gcp

            - `project_number: string`

          - `Oidc object`

            Asserting party: a customer-registered OIDC federation issuer.

            - `type: optional "oidc"`

              default: oidc

            - `issuer: optional string or null`

              The federation issuer's URL. Null when the presented credential failed verification.

        - `ip_address: optional string or null`

        - `subject: optional string or null`

          The provider's verified identifier for the caller; its form depends on the provider.

        - `user_agent: optional string or null`

      - `AttestedDeviceActor object`

        An attested mobile device authenticated via Apple App Attest.

        - `type: optional "attested_device_actor"`

          default: attested_device_actor

        - `external_client_id: string`

        - `kid_hash: string`

        - `ip_address: optional string or null`

        - `user_agent: optional string or null`

    - `deployment_id: string`

      The agent deployment that was created, e.g. "depl_01HX...".

    - `id: optional string`

      Unique identifier for the activity e.g. 'activity_abcd1234'

    - `created_at: optional string`

      When this activity occurred.

      format: date-time

    - `organization_id: optional string or null`

      Organization ID this activity is associated with

    - `organization_uuid: optional string or null`

      Organization UUID where the activity occurred. Null when the activity is not tied to an organization (for example, login and logout events or calls to the Compliance API).

    - `workspace_id: optional string or null`

      Tagged workspace ID, e.g. "wrkspc_01HX...". Optional because org-scoped credentials may not resolve a workspace at request time.

  - `PlatformAgentDeploymentDeleted object`

    An agent deployment was deleted from the API platform.

    - `type: optional "platform_agent_deployment_deleted"`

      default: platform_agent_deployment_deleted

    - `actor: APIActor or UserActor or UnauthenticatedUserActor or 9 more`

      - `APIActor object`

        - `type: optional "api_actor"`

          default: api_actor

        - `api_key_id: string`

        - `ip_address: string`

        - `user_agent: string`

      - `UserActor object`

        - `type: optional "user_actor"`

          default: user_actor

        - `email_address: string`

          format: email

        - `ip_address: string`

        - `user_agent: string`

        - `user_id: string`

      - `UnauthenticatedUserActor object`

        - `type: optional "unauthenticated_user_actor"`

          default: unauthenticated_user_actor

        - `ip_address: string`

        - `user_agent: string`

        - `unauthenticated_email_address: optional string or null`

          format: email

      - `AnthropicActor object`

        - `type: optional "anthropic_actor"`

          default: anthropic_actor

        - `email_address: optional string or null`

          format: email

      - `SystemActor object`

        Automated background processing performed by Anthropic systems, acting
        without a user or customer credential.

        - `type: optional "system_actor"`

          default: system_actor

        - `service: optional string or null`

          Name of the automated process that performed the action, when known.

      - `AgentActor object`

        An agent acting under its own identity rather than a user's.

        - `type: optional "agent_actor"`

          default: agent_actor

        - `agent_id: string`

          The agent's ID, such as "cagt_01HX...".

      - `AdminAPIKeyActor object`

        - `type: optional "admin_api_key_actor"`

          default: admin_api_key_actor

        - `admin_api_key_id: string`

        - `ip_address: string`

        - `user_agent: string`

      - `ServiceAccountActor object`

        - `type: optional "service_account_actor"`

          default: service_account_actor

        - `ip_address: string`

        - `service_account_id: string`

        - `user_agent: string`

      - `ScimDirectorySyncActor object`

        - `type: optional "scim_directory_sync_actor"`

          default: scim_directory_sync_actor

        - `directory_id: string`

        - `workos_event_id: string`

        - `idp_connection_type: optional string or null`

      - `FederatedIdentityActor object`

        A federated external workload authenticated via a verified OIDC token.

        Carries the verified issuer, subject, and audience claims from the
        presented JWT.

        - `type: optional "federated_identity_actor"`

          default: federated_identity_actor

        - `issuer: string`

        - `subject: string`

        - `audience: optional array of string`

        - `ip_address: optional string or null`

        - `user_agent: optional string or null`

      - `FederatedActor object`

        An external identity asserted by a trusted provider — a cloud-provider
        gateway or a customer-registered federation issuer — acting without an
        Anthropic-provisioned account or service account.

        - `type: optional "federated_actor"`

          default: federated_actor

        - `provider: Aws or Azure or Gcp or Oidc`

          - `Aws object`

            Asserting party: the AWS account the organization is bound to.

            - `type: optional "aws"`

              default: aws

            - `account_id: string`

            - `signed_principal: string`

              The AWS-signed ARN of the IAM principal that requested the token.

          - `Azure object`

            Asserting party: the Azure subscription the organization is bound to.

            - `type: optional "azure"`

              default: azure

            - `subscription_id: string`

          - `Gcp object`

            Asserting party: the GCP project the organization is bound to.

            - `type: optional "gcp"`

              default: gcp

            - `project_number: string`

          - `Oidc object`

            Asserting party: a customer-registered OIDC federation issuer.

            - `type: optional "oidc"`

              default: oidc

            - `issuer: optional string or null`

              The federation issuer's URL. Null when the presented credential failed verification.

        - `ip_address: optional string or null`

        - `subject: optional string or null`

          The provider's verified identifier for the caller; its form depends on the provider.

        - `user_agent: optional string or null`

      - `AttestedDeviceActor object`

        An attested mobile device authenticated via Apple App Attest.

        - `type: optional "attested_device_actor"`

          default: attested_device_actor

        - `external_client_id: string`

        - `kid_hash: string`

        - `ip_address: optional string or null`

        - `user_agent: optional string or null`

    - `deployment_id: string`

      The agent deployment that was deleted, e.g. "depl_01HX...".

    - `id: optional string`

      Unique identifier for the activity e.g. 'activity_abcd1234'

    - `created_at: optional string`

      When this activity occurred.

      format: date-time

    - `organization_id: optional string or null`

      Organization ID this activity is associated with

    - `organization_uuid: optional string or null`

      Organization UUID where the activity occurred. Null when the activity is not tied to an organization (for example, login and logout events or calls to the Compliance API).

    - `workspace_id: optional string or null`

      Tagged workspace ID, e.g. "wrkspc_01HX...". Optional because org-scoped credentials may not resolve a workspace at request time.

  - `PlatformAgentDeploymentPaused object`

    An agent deployment was paused on the API platform.

    - `type: optional "platform_agent_deployment_paused"`

      default: platform_agent_deployment_paused

    - `actor: APIActor or UserActor or UnauthenticatedUserActor or 9 more`

      - `APIActor object`

        - `type: optional "api_actor"`

          default: api_actor

        - `api_key_id: string`

        - `ip_address: string`

        - `user_agent: string`

      - `UserActor object`

        - `type: optional "user_actor"`

          default: user_actor

        - `email_address: string`

          format: email

        - `ip_address: string`

        - `user_agent: string`

        - `user_id: string`

      - `UnauthenticatedUserActor object`

        - `type: optional "unauthenticated_user_actor"`

          default: unauthenticated_user_actor

        - `ip_address: string`

        - `user_agent: string`

        - `unauthenticated_email_address: optional string or null`

          format: email

      - `AnthropicActor object`

        - `type: optional "anthropic_actor"`

          default: anthropic_actor

        - `email_address: optional string or null`

          format: email

      - `SystemActor object`

        Automated background processing performed by Anthropic systems, acting
        without a user or customer credential.

        - `type: optional "system_actor"`

          default: system_actor

        - `service: optional string or null`

          Name of the automated process that performed the action, when known.

      - `AgentActor object`

        An agent acting under its own identity rather than a user's.

        - `type: optional "agent_actor"`

          default: agent_actor

        - `agent_id: string`

          The agent's ID, such as "cagt_01HX...".

      - `AdminAPIKeyActor object`

        - `type: optional "admin_api_key_actor"`

          default: admin_api_key_actor

        - `admin_api_key_id: string`

        - `ip_address: string`

        - `user_agent: string`

      - `ServiceAccountActor object`

        - `type: optional "service_account_actor"`

          default: service_account_actor

        - `ip_address: string`

        - `service_account_id: string`

        - `user_agent: string`

      - `ScimDirectorySyncActor object`

        - `type: optional "scim_directory_sync_actor"`

          default: scim_directory_sync_actor

        - `directory_id: string`

        - `workos_event_id: string`

        - `idp_connection_type: optional string or null`

      - `FederatedIdentityActor object`

        A federated external workload authenticated via a verified OIDC token.

        Carries the verified issuer, subject, and audience claims from the
        presented JWT.

        - `type: optional "federated_identity_actor"`

          default: federated_identity_actor

        - `issuer: string`

        - `subject: string`

        - `audience: optional array of string`

        - `ip_address: optional string or null`

        - `user_agent: optional string or null`

      - `FederatedActor object`

        An external identity asserted by a trusted provider — a cloud-provider
        gateway or a customer-registered federation issuer — acting without an
        Anthropic-provisioned account or service account.

        - `type: optional "federated_actor"`

          default: federated_actor

        - `provider: Aws or Azure or Gcp or Oidc`

          - `Aws object`

            Asserting party: the AWS account the organization is bound to.

            - `type: optional "aws"`

              default: aws

            - `account_id: string`

            - `signed_principal: string`

              The AWS-signed ARN of the IAM principal that requested the token.

          - `Azure object`

            Asserting party: the Azure subscription the organization is bound to.

            - `type: optional "azure"`

              default: azure

            - `subscription_id: string`

          - `Gcp object`

            Asserting party: the GCP project the organization is bound to.

            - `type: optional "gcp"`

              default: gcp

            - `project_number: string`

          - `Oidc object`

            Asserting party: a customer-registered OIDC federation issuer.

            - `type: optional "oidc"`

              default: oidc

            - `issuer: optional string or null`

              The federation issuer's URL. Null when the presented credential failed verification.

        - `ip_address: optional string or null`

        - `subject: optional string or null`

          The provider's verified identifier for the caller; its form depends on the provider.

        - `user_agent: optional string or null`

      - `AttestedDeviceActor object`

        An attested mobile device authenticated via Apple App Attest.

        - `type: optional "attested_device_actor"`

          default: attested_device_actor

        - `external_client_id: string`

        - `kid_hash: string`

        - `ip_address: optional string or null`

        - `user_agent: optional string or null`

    - `deployment_id: string`

      The agent deployment that was paused, e.g. "depl_01HX...".

    - `id: optional string`

      Unique identifier for the activity e.g. 'activity_abcd1234'

    - `created_at: optional string`

      When this activity occurred.

      format: date-time

    - `organization_id: optional string or null`

      Organization ID this activity is associated with

    - `organization_uuid: optional string or null`

      Organization UUID where the activity occurred. Null when the activity is not tied to an organization (for example, login and logout events or calls to the Compliance API).

    - `workspace_id: optional string or null`

      Tagged workspace ID, e.g. "wrkspc_01HX...". Optional because org-scoped credentials may not resolve a workspace at request time.

  - `PlatformAgentDeploymentRunTriggered object`

    An agent deployment was run on demand on the API platform.

    - `type: optional "platform_agent_deployment_run_triggered"`

      default: platform_agent_deployment_run_triggered

    - `actor: APIActor or UserActor or UnauthenticatedUserActor or 9 more`

      - `APIActor object`

        - `type: optional "api_actor"`

          default: api_actor

        - `api_key_id: string`

        - `ip_address: string`

        - `user_agent: string`

      - `UserActor object`

        - `type: optional "user_actor"`

          default: user_actor

        - `email_address: string`

          format: email

        - `ip_address: string`

        - `user_agent: string`

        - `user_id: string`

      - `UnauthenticatedUserActor object`

        - `type: optional "unauthenticated_user_actor"`

          default: unauthenticated_user_actor

        - `ip_address: string`

        - `user_agent: string`

        - `unauthenticated_email_address: optional string or null`

          format: email

      - `AnthropicActor object`

        - `type: optional "anthropic_actor"`

          default: anthropic_actor

        - `email_address: optional string or null`

          format: email

      - `SystemActor object`

        Automated background processing performed by Anthropic systems, acting
        without a user or customer credential.

        - `type: optional "system_actor"`

          default: system_actor

        - `service: optional string or null`

          Name of the automated process that performed the action, when known.

      - `AgentActor object`

        An agent acting under its own identity rather than a user's.

        - `type: optional "agent_actor"`

          default: agent_actor

        - `agent_id: string`

          The agent's ID, such as "cagt_01HX...".

      - `AdminAPIKeyActor object`

        - `type: optional "admin_api_key_actor"`

          default: admin_api_key_actor

        - `admin_api_key_id: string`

        - `ip_address: string`

        - `user_agent: string`

      - `ServiceAccountActor object`

        - `type: optional "service_account_actor"`

          default: service_account_actor

        - `ip_address: string`

        - `service_account_id: string`

        - `user_agent: string`

      - `ScimDirectorySyncActor object`

        - `type: optional "scim_directory_sync_actor"`

          default: scim_directory_sync_actor

        - `directory_id: string`

        - `workos_event_id: string`

        - `idp_connection_type: optional string or null`

      - `FederatedIdentityActor object`

        A federated external workload authenticated via a verified OIDC token.

        Carries the verified issuer, subject, and audience claims from the
        presented JWT.

        - `type: optional "federated_identity_actor"`

          default: federated_identity_actor

        - `issuer: string`

        - `subject: string`

        - `audience: optional array of string`

        - `ip_address: optional string or null`

        - `user_agent: optional string or null`

      - `FederatedActor object`

        An external identity asserted by a trusted provider — a cloud-provider
        gateway or a customer-registered federation issuer — acting without an
        Anthropic-provisioned account or service account.

        - `type: optional "federated_actor"`

          default: federated_actor

        - `provider: Aws or Azure or Gcp or Oidc`

          - `Aws object`

            Asserting party: the AWS account the organization is bound to.

            - `type: optional "aws"`

              default: aws

            - `account_id: string`

            - `signed_principal: string`

              The AWS-signed ARN of the IAM principal that requested the token.

          - `Azure object`

            Asserting party: the Azure subscription the organization is bound to.

            - `type: optional "azure"`

              default: azure

            - `subscription_id: string`

          - `Gcp object`

            Asserting party: the GCP project the organization is bound to.

            - `type: optional "gcp"`

              default: gcp

            - `project_number: string`

          - `Oidc object`

            Asserting party: a customer-registered OIDC federation issuer.

            - `type: optional "oidc"`

              default: oidc

            - `issuer: optional string or null`

              The federation issuer's URL. Null when the presented credential failed verification.

        - `ip_address: optional string or null`

        - `subject: optional string or null`

          The provider's verified identifier for the caller; its form depends on the provider.

        - `user_agent: optional string or null`

      - `AttestedDeviceActor object`

        An attested mobile device authenticated via Apple App Attest.

        - `type: optional "attested_device_actor"`

          default: attested_device_actor

        - `external_client_id: string`

        - `kid_hash: string`

        - `ip_address: optional string or null`

        - `user_agent: optional string or null`

    - `deployment_id: string`

      The agent deployment that was run, e.g. "depl_01HX...".

    - `id: optional string`

      Unique identifier for the activity e.g. 'activity_abcd1234'

    - `created_at: optional string`

      When this activity occurred.

      format: date-time

    - `organization_id: optional string or null`

      Organization ID this activity is associated with

    - `organization_uuid: optional string or null`

      Organization UUID where the activity occurred. Null when the activity is not tied to an organization (for example, login and logout events or calls to the Compliance API).

    - `workspace_id: optional string or null`

      Tagged workspace ID, e.g. "wrkspc_01HX...". Optional because org-scoped credentials may not resolve a workspace at request time.

  - `PlatformAgentDeploymentUnpaused object`

    An agent deployment was resumed on the API platform.

    - `type: optional "platform_agent_deployment_unpaused"`

      default: platform_agent_deployment_unpaused

    - `actor: APIActor or UserActor or UnauthenticatedUserActor or 9 more`

      - `APIActor object`

        - `type: optional "api_actor"`

          default: api_actor

        - `api_key_id: string`

        - `ip_address: string`

        - `user_agent: string`

      - `UserActor object`

        - `type: optional "user_actor"`

          default: user_actor

        - `email_address: string`

          format: email

        - `ip_address: string`

        - `user_agent: string`

        - `user_id: string`

      - `UnauthenticatedUserActor object`

        - `type: optional "unauthenticated_user_actor"`

          default: unauthenticated_user_actor

        - `ip_address: string`

        - `user_agent: string`

        - `unauthenticated_email_address: optional string or null`

          format: email

      - `AnthropicActor object`

        - `type: optional "anthropic_actor"`

          default: anthropic_actor

        - `email_address: optional string or null`

          format: email

      - `SystemActor object`

        Automated background processing performed by Anthropic systems, acting
        without a user or customer credential.

        - `type: optional "system_actor"`

          default: system_actor

        - `service: optional string or null`

          Name of the automated process that performed the action, when known.

      - `AgentActor object`

        An agent acting under its own identity rather than a user's.

        - `type: optional "agent_actor"`

          default: agent_actor

        - `agent_id: string`

          The agent's ID, such as "cagt_01HX...".

      - `AdminAPIKeyActor object`

        - `type: optional "admin_api_key_actor"`

          default: admin_api_key_actor

        - `admin_api_key_id: string`

        - `ip_address: string`

        - `user_agent: string`

      - `ServiceAccountActor object`

        - `type: optional "service_account_actor"`

          default: service_account_actor

        - `ip_address: string`

        - `service_account_id: string`

        - `user_agent: string`

      - `ScimDirectorySyncActor object`

        - `type: optional "scim_directory_sync_actor"`

          default: scim_directory_sync_actor

        - `directory_id: string`

        - `workos_event_id: string`

        - `idp_connection_type: optional string or null`

      - `FederatedIdentityActor object`

        A federated external workload authenticated via a verified OIDC token.

        Carries the verified issuer, subject, and audience claims from the
        presented JWT.

        - `type: optional "federated_identity_actor"`

          default: federated_identity_actor

        - `issuer: string`

        - `subject: string`

        - `audience: optional array of string`

        - `ip_address: optional string or null`

        - `user_agent: optional string or null`

      - `FederatedActor object`

        An external identity asserted by a trusted provider — a cloud-provider
        gateway or a customer-registered federation issuer — acting without an
        Anthropic-provisioned account or service account.

        - `type: optional "federated_actor"`

          default: federated_actor

        - `provider: Aws or Azure or Gcp or Oidc`

          - `Aws object`

            Asserting party: the AWS account the organization is bound to.

            - `type: optional "aws"`

              default: aws

            - `account_id: string`

            - `signed_principal: string`

              The AWS-signed ARN of the IAM principal that requested the token.

          - `Azure object`

            Asserting party: the Azure subscription the organization is bound to.

            - `type: optional "azure"`

              default: azure

            - `subscription_id: string`

          - `Gcp object`

            Asserting party: the GCP project the organization is bound to.

            - `type: optional "gcp"`

              default: gcp

            - `project_number: string`

          - `Oidc object`

            Asserting party: a customer-registered OIDC federation issuer.

            - `type: optional "oidc"`

              default: oidc

            - `issuer: optional string or null`

              The federation issuer's URL. Null when the presented credential failed verification.

        - `ip_address: optional string or null`

        - `subject: optional string or null`

          The provider's verified identifier for the caller; its form depends on the provider.

        - `user_agent: optional string or null`

      - `AttestedDeviceActor object`

        An attested mobile device authenticated via Apple App Attest.

        - `type: optional "attested_device_actor"`

          default: attested_device_actor

        - `external_client_id: string`

        - `kid_hash: string`

        - `ip_address: optional string or null`

        - `user_agent: optional string or null`

    - `deployment_id: string`

      The agent deployment that was resumed, e.g. "depl_01HX...".

    - `id: optional string`

      Unique identifier for the activity e.g. 'activity_abcd1234'

    - `created_at: optional string`

      When this activity occurred.

      format: date-time

    - `organization_id: optional string or null`

      Organization ID this activity is associated with

    - `organization_uuid: optional string or null`

      Organization UUID where the activity occurred. Null when the activity is not tied to an organization (for example, login and logout events or calls to the Compliance API).

    - `workspace_id: optional string or null`

      Tagged workspace ID, e.g. "wrkspc_01HX...". Optional because org-scoped credentials may not resolve a workspace at request time.

  - `PlatformAgentDeploymentUpdated object`

    An agent deployment was updated on the API platform.

    - `type: optional "platform_agent_deployment_updated"`

      default: platform_agent_deployment_updated

    - `actor: APIActor or UserActor or UnauthenticatedUserActor or 9 more`

      - `APIActor object`

        - `type: optional "api_actor"`

          default: api_actor

        - `api_key_id: string`

        - `ip_address: string`

        - `user_agent: string`

      - `UserActor object`

        - `type: optional "user_actor"`

          default: user_actor

        - `email_address: string`

          format: email

        - `ip_address: string`

        - `user_agent: string`

        - `user_id: string`

      - `UnauthenticatedUserActor object`

        - `type: optional "unauthenticated_user_actor"`

          default: unauthenticated_user_actor

        - `ip_address: string`

        - `user_agent: string`

        - `unauthenticated_email_address: optional string or null`

          format: email

      - `AnthropicActor object`

        - `type: optional "anthropic_actor"`

          default: anthropic_actor

        - `email_address: optional string or null`

          format: email

      - `SystemActor object`

        Automated background processing performed by Anthropic systems, acting
        without a user or customer credential.

        - `type: optional "system_actor"`

          default: system_actor

        - `service: optional string or null`

          Name of the automated process that performed the action, when known.

      - `AgentActor object`

        An agent acting under its own identity rather than a user's.

        - `type: optional "agent_actor"`

          default: agent_actor

        - `agent_id: string`

          The agent's ID, such as "cagt_01HX...".

      - `AdminAPIKeyActor object`

        - `type: optional "admin_api_key_actor"`

          default: admin_api_key_actor

        - `admin_api_key_id: string`

        - `ip_address: string`

        - `user_agent: string`

      - `ServiceAccountActor object`

        - `type: optional "service_account_actor"`

          default: service_account_actor

        - `ip_address: string`

        - `service_account_id: string`

        - `user_agent: string`

      - `ScimDirectorySyncActor object`

        - `type: optional "scim_directory_sync_actor"`

          default: scim_directory_sync_actor

        - `directory_id: string`

        - `workos_event_id: string`

        - `idp_connection_type: optional string or null`

      - `FederatedIdentityActor object`

        A federated external workload authenticated via a verified OIDC token.

        Carries the verified issuer, subject, and audience claims from the
        presented JWT.

        - `type: optional "federated_identity_actor"`

          default: federated_identity_actor

        - `issuer: string`

        - `subject: string`

        - `audience: optional array of string`

        - `ip_address: optional string or null`

        - `user_agent: optional string or null`

      - `FederatedActor object`

        An external identity asserted by a trusted provider — a cloud-provider
        gateway or a customer-registered federation issuer — acting without an
        Anthropic-provisioned account or service account.

        - `type: optional "federated_actor"`

          default: federated_actor

        - `provider: Aws or Azure or Gcp or Oidc`

          - `Aws object`

            Asserting party: the AWS account the organization is bound to.

            - `type: optional "aws"`

              default: aws

            - `account_id: string`

            - `signed_principal: string`

              The AWS-signed ARN of the IAM principal that requested the token.

          - `Azure object`

            Asserting party: the Azure subscription the organization is bound to.

            - `type: optional "azure"`

              default: azure

            - `subscription_id: string`

          - `Gcp object`

            Asserting party: the GCP project the organization is bound to.

            - `type: optional "gcp"`

              default: gcp

            - `project_number: string`

          - `Oidc object`

            Asserting party: a customer-registered OIDC federation issuer.

            - `type: optional "oidc"`

              default: oidc

            - `issuer: optional string or null`

              The federation issuer's URL. Null when the presented credential failed verification.

        - `ip_address: optional string or null`

        - `subject: optional string or null`

          The provider's verified identifier for the caller; its form depends on the provider.

        - `user_agent: optional string or null`

      - `AttestedDeviceActor object`

        An attested mobile device authenticated via Apple App Attest.

        - `type: optional "attested_device_actor"`

          default: attested_device_actor

        - `external_client_id: string`

        - `kid_hash: string`

        - `ip_address: optional string or null`

        - `user_agent: optional string or null`

    - `deployment_id: string`

      The agent deployment that was updated, e.g. "depl_01HX...".

    - `id: optional string`

      Unique identifier for the activity e.g. 'activity_abcd1234'

    - `created_at: optional string`

      When this activity occurred.

      format: date-time

    - `organization_id: optional string or null`

      Organization ID this activity is associated with

    - `organization_uuid: optional string or null`

      Organization UUID where the activity occurred. Null when the activity is not tied to an organization (for example, login and logout events or calls to the Compliance API).

    - `workspace_id: optional string or null`

      Tagged workspace ID, e.g. "wrkspc_01HX...". Optional because org-scoped credentials may not resolve a workspace at request time.

  - `PlatformAgentSessionArchived object`

    An agent session was archived on the API platform.

    - `type: optional "platform_agent_session_archived"`

      default: platform_agent_session_archived

    - `actor: APIActor or UserActor or UnauthenticatedUserActor or 9 more`

      - `APIActor object`

        - `type: optional "api_actor"`

          default: api_actor

        - `api_key_id: string`

        - `ip_address: string`

        - `user_agent: string`

      - `UserActor object`

        - `type: optional "user_actor"`

          default: user_actor

        - `email_address: string`

          format: email

        - `ip_address: string`

        - `user_agent: string`

        - `user_id: string`

      - `UnauthenticatedUserActor object`

        - `type: optional "unauthenticated_user_actor"`

          default: unauthenticated_user_actor

        - `ip_address: string`

        - `user_agent: string`

        - `unauthenticated_email_address: optional string or null`

          format: email

      - `AnthropicActor object`

        - `type: optional "anthropic_actor"`

          default: anthropic_actor

        - `email_address: optional string or null`

          format: email

      - `SystemActor object`

        Automated background processing performed by Anthropic systems, acting
        without a user or customer credential.

        - `type: optional "system_actor"`

          default: system_actor

        - `service: optional string or null`

          Name of the automated process that performed the action, when known.

      - `AgentActor object`

        An agent acting under its own identity rather than a user's.

        - `type: optional "agent_actor"`

          default: agent_actor

        - `agent_id: string`

          The agent's ID, such as "cagt_01HX...".

      - `AdminAPIKeyActor object`

        - `type: optional "admin_api_key_actor"`

          default: admin_api_key_actor

        - `admin_api_key_id: string`

        - `ip_address: string`

        - `user_agent: string`

      - `ServiceAccountActor object`

        - `type: optional "service_account_actor"`

          default: service_account_actor

        - `ip_address: string`

        - `service_account_id: string`

        - `user_agent: string`

      - `ScimDirectorySyncActor object`

        - `type: optional "scim_directory_sync_actor"`

          default: scim_directory_sync_actor

        - `directory_id: string`

        - `workos_event_id: string`

        - `idp_connection_type: optional string or null`

      - `FederatedIdentityActor object`

        A federated external workload authenticated via a verified OIDC token.

        Carries the verified issuer, subject, and audience claims from the
        presented JWT.

        - `type: optional "federated_identity_actor"`

          default: federated_identity_actor

        - `issuer: string`

        - `subject: string`

        - `audience: optional array of string`

        - `ip_address: optional string or null`

        - `user_agent: optional string or null`

      - `FederatedActor object`

        An external identity asserted by a trusted provider — a cloud-provider
        gateway or a customer-registered federation issuer — acting without an
        Anthropic-provisioned account or service account.

        - `type: optional "federated_actor"`

          default: federated_actor

        - `provider: Aws or Azure or Gcp or Oidc`

          - `Aws object`

            Asserting party: the AWS account the organization is bound to.

            - `type: optional "aws"`

              default: aws

            - `account_id: string`

            - `signed_principal: string`

              The AWS-signed ARN of the IAM principal that requested the token.

          - `Azure object`

            Asserting party: the Azure subscription the organization is bound to.

            - `type: optional "azure"`

              default: azure

            - `subscription_id: string`

          - `Gcp object`

            Asserting party: the GCP project the organization is bound to.

            - `type: optional "gcp"`

              default: gcp

            - `project_number: string`

          - `Oidc object`

            Asserting party: a customer-registered OIDC federation issuer.

            - `type: optional "oidc"`

              default: oidc

            - `issuer: optional string or null`

              The federation issuer's URL. Null when the presented credential failed verification.

        - `ip_address: optional string or null`

        - `subject: optional string or null`

          The provider's verified identifier for the caller; its form depends on the provider.

        - `user_agent: optional string or null`

      - `AttestedDeviceActor object`

        An attested mobile device authenticated via Apple App Attest.

        - `type: optional "attested_device_actor"`

          default: attested_device_actor

        - `external_client_id: string`

        - `kid_hash: string`

        - `ip_address: optional string or null`

        - `user_agent: optional string or null`

    - `session_id: string`

      The agent session that was archived, e.g. "session_01HX...".

    - `id: optional string`

      Unique identifier for the activity e.g. 'activity_abcd1234'

    - `created_at: optional string`

      When this activity occurred.

      format: date-time

    - `organization_id: optional string or null`

      Organization ID this activity is associated with

    - `organization_uuid: optional string or null`

      Organization UUID where the activity occurred. Null when the activity is not tied to an organization (for example, login and logout events or calls to the Compliance API).

    - `workspace_id: optional string or null`

      Tagged workspace ID, e.g. "wrkspc_01HX...". Optional because org-scoped credentials may not resolve a workspace at request time.

  - `PlatformAgentSessionCreated object`

    An agent session was created on the API platform.

    - `type: optional "platform_agent_session_created"`

      default: platform_agent_session_created

    - `actor: APIActor or UserActor or UnauthenticatedUserActor or 9 more`

      - `APIActor object`

        - `type: optional "api_actor"`

          default: api_actor

        - `api_key_id: string`

        - `ip_address: string`

        - `user_agent: string`

      - `UserActor object`

        - `type: optional "user_actor"`

          default: user_actor

        - `email_address: string`

          format: email

        - `ip_address: string`

        - `user_agent: string`

        - `user_id: string`

      - `UnauthenticatedUserActor object`

        - `type: optional "unauthenticated_user_actor"`

          default: unauthenticated_user_actor

        - `ip_address: string`

        - `user_agent: string`

        - `unauthenticated_email_address: optional string or null`

          format: email

      - `AnthropicActor object`

        - `type: optional "anthropic_actor"`

          default: anthropic_actor

        - `email_address: optional string or null`

          format: email

      - `SystemActor object`

        Automated background processing performed by Anthropic systems, acting
        without a user or customer credential.

        - `type: optional "system_actor"`

          default: system_actor

        - `service: optional string or null`

          Name of the automated process that performed the action, when known.

      - `AgentActor object`

        An agent acting under its own identity rather than a user's.

        - `type: optional "agent_actor"`

          default: agent_actor

        - `agent_id: string`

          The agent's ID, such as "cagt_01HX...".

      - `AdminAPIKeyActor object`

        - `type: optional "admin_api_key_actor"`

          default: admin_api_key_actor

        - `admin_api_key_id: string`

        - `ip_address: string`

        - `user_agent: string`

      - `ServiceAccountActor object`

        - `type: optional "service_account_actor"`

          default: service_account_actor

        - `ip_address: string`

        - `service_account_id: string`

        - `user_agent: string`

      - `ScimDirectorySyncActor object`

        - `type: optional "scim_directory_sync_actor"`

          default: scim_directory_sync_actor

        - `directory_id: string`

        - `workos_event_id: string`

        - `idp_connection_type: optional string or null`

      - `FederatedIdentityActor object`

        A federated external workload authenticated via a verified OIDC token.

        Carries the verified issuer, subject, and audience claims from the
        presented JWT.

        - `type: optional "federated_identity_actor"`

          default: federated_identity_actor

        - `issuer: string`

        - `subject: string`

        - `audience: optional array of string`

        - `ip_address: optional string or null`

        - `user_agent: optional string or null`

      - `FederatedActor object`

        An external identity asserted by a trusted provider — a cloud-provider
        gateway or a customer-registered federation issuer — acting without an
        Anthropic-provisioned account or service account.

        - `type: optional "federated_actor"`

          default: federated_actor

        - `provider: Aws or Azure or Gcp or Oidc`

          - `Aws object`

            Asserting party: the AWS account the organization is bound to.

            - `type: optional "aws"`

              default: aws

            - `account_id: string`

            - `signed_principal: string`

              The AWS-signed ARN of the IAM principal that requested the token.

          - `Azure object`

            Asserting party: the Azure subscription the organization is bound to.

            - `type: optional "azure"`

              default: azure

            - `subscription_id: string`

          - `Gcp object`

            Asserting party: the GCP project the organization is bound to.

            - `type: optional "gcp"`

              default: gcp

            - `project_number: string`

          - `Oidc object`

            Asserting party: a customer-registered OIDC federation issuer.

            - `type: optional "oidc"`

              default: oidc

            - `issuer: optional string or null`

              The federation issuer's URL. Null when the presented credential failed verification.

        - `ip_address: optional string or null`

        - `subject: optional string or null`

          The provider's verified identifier for the caller; its form depends on the provider.

        - `user_agent: optional string or null`

      - `AttestedDeviceActor object`

        An attested mobile device authenticated via Apple App Attest.

        - `type: optional "attested_device_actor"`

          default: attested_device_actor

        - `external_client_id: string`

        - `kid_hash: string`

        - `ip_address: optional string or null`

        - `user_agent: optional string or null`

    - `session_id: string`

      The agent session that was created, e.g. "session_01HX...".

    - `id: optional string`

      Unique identifier for the activity e.g. 'activity_abcd1234'

    - `created_at: optional string`

      When this activity occurred.

      format: date-time

    - `organization_id: optional string or null`

      Organization ID this activity is associated with

    - `organization_uuid: optional string or null`

      Organization UUID where the activity occurred. Null when the activity is not tied to an organization (for example, login and logout events or calls to the Compliance API).

    - `workspace_id: optional string or null`

      Tagged workspace ID, e.g. "wrkspc_01HX...". Optional because org-scoped credentials may not resolve a workspace at request time.

  - `PlatformAgentSessionDeleted object`

    An agent session was deleted from the API platform.

    - `type: optional "platform_agent_session_deleted"`

      default: platform_agent_session_deleted

    - `actor: APIActor or UserActor or UnauthenticatedUserActor or 9 more`

      - `APIActor object`

        - `type: optional "api_actor"`

          default: api_actor

        - `api_key_id: string`

        - `ip_address: string`

        - `user_agent: string`

      - `UserActor object`

        - `type: optional "user_actor"`

          default: user_actor

        - `email_address: string`

          format: email

        - `ip_address: string`

        - `user_agent: string`

        - `user_id: string`

      - `UnauthenticatedUserActor object`

        - `type: optional "unauthenticated_user_actor"`

          default: unauthenticated_user_actor

        - `ip_address: string`

        - `user_agent: string`

        - `unauthenticated_email_address: optional string or null`

          format: email

      - `AnthropicActor object`

        - `type: optional "anthropic_actor"`

          default: anthropic_actor

        - `email_address: optional string or null`

          format: email

      - `SystemActor object`

        Automated background processing performed by Anthropic systems, acting
        without a user or customer credential.

        - `type: optional "system_actor"`

          default: system_actor

        - `service: optional string or null`

          Name of the automated process that performed the action, when known.

      - `AgentActor object`

        An agent acting under its own identity rather than a user's.

        - `type: optional "agent_actor"`

          default: agent_actor

        - `agent_id: string`

          The agent's ID, such as "cagt_01HX...".

      - `AdminAPIKeyActor object`

        - `type: optional "admin_api_key_actor"`

          default: admin_api_key_actor

        - `admin_api_key_id: string`

        - `ip_address: string`

        - `user_agent: string`

      - `ServiceAccountActor object`

        - `type: optional "service_account_actor"`

          default: service_account_actor

        - `ip_address: string`

        - `service_account_id: string`

        - `user_agent: string`

      - `ScimDirectorySyncActor object`

        - `type: optional "scim_directory_sync_actor"`

          default: scim_directory_sync_actor

        - `directory_id: string`

        - `workos_event_id: string`

        - `idp_connection_type: optional string or null`

      - `FederatedIdentityActor object`

        A federated external workload authenticated via a verified OIDC token.

        Carries the verified issuer, subject, and audience claims from the
        presented JWT.

        - `type: optional "federated_identity_actor"`

          default: federated_identity_actor

        - `issuer: string`

        - `subject: string`

        - `audience: optional array of string`

        - `ip_address: optional string or null`

        - `user_agent: optional string or null`

      - `FederatedActor object`

        An external identity asserted by a trusted provider — a cloud-provider
        gateway or a customer-registered federation issuer — acting without an
        Anthropic-provisioned account or service account.

        - `type: optional "federated_actor"`

          default: federated_actor

        - `provider: Aws or Azure or Gcp or Oidc`

          - `Aws object`

            Asserting party: the AWS account the organization is bound to.

            - `type: optional "aws"`

              default: aws

            - `account_id: string`

            - `signed_principal: string`

              The AWS-signed ARN of the IAM principal that requested the token.

          - `Azure object`

            Asserting party: the Azure subscription the organization is bound to.

            - `type: optional "azure"`

              default: azure

            - `subscription_id: string`

          - `Gcp object`

            Asserting party: the GCP project the organization is bound to.

            - `type: optional "gcp"`

              default: gcp

            - `project_number: string`

          - `Oidc object`

            Asserting party: a customer-registered OIDC federation issuer.

            - `type: optional "oidc"`

              default: oidc

            - `issuer: optional string or null`

              The federation issuer's URL. Null when the presented credential failed verification.

        - `ip_address: optional string or null`

        - `subject: optional string or null`

          The provider's verified identifier for the caller; its form depends on the provider.

        - `user_agent: optional string or null`

      - `AttestedDeviceActor object`

        An attested mobile device authenticated via Apple App Attest.

        - `type: optional "attested_device_actor"`

          default: attested_device_actor

        - `external_client_id: string`

        - `kid_hash: string`

        - `ip_address: optional string or null`

        - `user_agent: optional string or null`

    - `session_id: string`

      The agent session that was deleted, e.g. "session_01HX...".

    - `id: optional string`

      Unique identifier for the activity e.g. 'activity_abcd1234'

    - `created_at: optional string`

      When this activity occurred.

      format: date-time

    - `organization_id: optional string or null`

      Organization ID this activity is associated with

    - `organization_uuid: optional string or null`

      Organization UUID where the activity occurred. Null when the activity is not tied to an organization (for example, login and logout events or calls to the Compliance API).

    - `workspace_id: optional string or null`

      Tagged workspace ID, e.g. "wrkspc_01HX...". Optional because org-scoped credentials may not resolve a workspace at request time.

  - `PlatformAgentSessionResourceAdded object`

    A resource was attached to an agent session.

    - `type: optional "platform_agent_session_resource_added"`

      default: platform_agent_session_resource_added

    - `actor: APIActor or UserActor or UnauthenticatedUserActor or 9 more`

      - `APIActor object`

        - `type: optional "api_actor"`

          default: api_actor

        - `api_key_id: string`

        - `ip_address: string`

        - `user_agent: string`

      - `UserActor object`

        - `type: optional "user_actor"`

          default: user_actor

        - `email_address: string`

          format: email

        - `ip_address: string`

        - `user_agent: string`

        - `user_id: string`

      - `UnauthenticatedUserActor object`

        - `type: optional "unauthenticated_user_actor"`

          default: unauthenticated_user_actor

        - `ip_address: string`

        - `user_agent: string`

        - `unauthenticated_email_address: optional string or null`

          format: email

      - `AnthropicActor object`

        - `type: optional "anthropic_actor"`

          default: anthropic_actor

        - `email_address: optional string or null`

          format: email

      - `SystemActor object`

        Automated background processing performed by Anthropic systems, acting
        without a user or customer credential.

        - `type: optional "system_actor"`

          default: system_actor

        - `service: optional string or null`

          Name of the automated process that performed the action, when known.

      - `AgentActor object`

        An agent acting under its own identity rather than a user's.

        - `type: optional "agent_actor"`

          default: agent_actor

        - `agent_id: string`

          The agent's ID, such as "cagt_01HX...".

      - `AdminAPIKeyActor object`

        - `type: optional "admin_api_key_actor"`

          default: admin_api_key_actor

        - `admin_api_key_id: string`

        - `ip_address: string`

        - `user_agent: string`

      - `ServiceAccountActor object`

        - `type: optional "service_account_actor"`

          default: service_account_actor

        - `ip_address: string`

        - `service_account_id: string`

        - `user_agent: string`

      - `ScimDirectorySyncActor object`

        - `type: optional "scim_directory_sync_actor"`

          default: scim_directory_sync_actor

        - `directory_id: string`

        - `workos_event_id: string`

        - `idp_connection_type: optional string or null`

      - `FederatedIdentityActor object`

        A federated external workload authenticated via a verified OIDC token.

        Carries the verified issuer, subject, and audience claims from the
        presented JWT.

        - `type: optional "federated_identity_actor"`

          default: federated_identity_actor

        - `issuer: string`

        - `subject: string`

        - `audience: optional array of string`

        - `ip_address: optional string or null`

        - `user_agent: optional string or null`

      - `FederatedActor object`

        An external identity asserted by a trusted provider — a cloud-provider
        gateway or a customer-registered federation issuer — acting without an
        Anthropic-provisioned account or service account.

        - `type: optional "federated_actor"`

          default: federated_actor

        - `provider: Aws or Azure or Gcp or Oidc`

          - `Aws object`

            Asserting party: the AWS account the organization is bound to.

            - `type: optional "aws"`

              default: aws

            - `account_id: string`

            - `signed_principal: string`

              The AWS-signed ARN of the IAM principal that requested the token.

          - `Azure object`

            Asserting party: the Azure subscription the organization is bound to.

            - `type: optional "azure"`

              default: azure

            - `subscription_id: string`

          - `Gcp object`

            Asserting party: the GCP project the organization is bound to.

            - `type: optional "gcp"`

              default: gcp

            - `project_number: string`

          - `Oidc object`

            Asserting party: a customer-registered OIDC federation issuer.

            - `type: optional "oidc"`

              default: oidc

            - `issuer: optional string or null`

              The federation issuer's URL. Null when the presented credential failed verification.

        - `ip_address: optional string or null`

        - `subject: optional string or null`

          The provider's verified identifier for the caller; its form depends on the provider.

        - `user_agent: optional string or null`

      - `AttestedDeviceActor object`

        An attested mobile device authenticated via Apple App Attest.

        - `type: optional "attested_device_actor"`

          default: attested_device_actor

        - `external_client_id: string`

        - `kid_hash: string`

        - `ip_address: optional string or null`

        - `user_agent: optional string or null`

    - `resource_id: string`

      The resource that was attached, e.g. "resource_01HX...".

    - `session_id: string`

      The agent session the resource was attached to, e.g. "session_01HX...".

    - `id: optional string`

      Unique identifier for the activity e.g. 'activity_abcd1234'

    - `created_at: optional string`

      When this activity occurred.

      format: date-time

    - `organization_id: optional string or null`

      Organization ID this activity is associated with

    - `organization_uuid: optional string or null`

      Organization UUID where the activity occurred. Null when the activity is not tied to an organization (for example, login and logout events or calls to the Compliance API).

    - `workspace_id: optional string or null`

      Tagged workspace ID, e.g. "wrkspc_01HX...". Optional because org-scoped credentials may not resolve a workspace at request time.

  - `PlatformAgentSessionResourceDeleted object`

    A resource attached to an agent session was removed.

    - `type: optional "platform_agent_session_resource_deleted"`

      default: platform_agent_session_resource_deleted

    - `actor: APIActor or UserActor or UnauthenticatedUserActor or 9 more`

      - `APIActor object`

        - `type: optional "api_actor"`

          default: api_actor

        - `api_key_id: string`

        - `ip_address: string`

        - `user_agent: string`

      - `UserActor object`

        - `type: optional "user_actor"`

          default: user_actor

        - `email_address: string`

          format: email

        - `ip_address: string`

        - `user_agent: string`

        - `user_id: string`

      - `UnauthenticatedUserActor object`

        - `type: optional "unauthenticated_user_actor"`

          default: unauthenticated_user_actor

        - `ip_address: string`

        - `user_agent: string`

        - `unauthenticated_email_address: optional string or null`

          format: email

      - `AnthropicActor object`

        - `type: optional "anthropic_actor"`

          default: anthropic_actor

        - `email_address: optional string or null`

          format: email

      - `SystemActor object`

        Automated background processing performed by Anthropic systems, acting
        without a user or customer credential.

        - `type: optional "system_actor"`

          default: system_actor

        - `service: optional string or null`

          Name of the automated process that performed the action, when known.

      - `AgentActor object`

        An agent acting under its own identity rather than a user's.

        - `type: optional "agent_actor"`

          default: agent_actor

        - `agent_id: string`

          The agent's ID, such as "cagt_01HX...".

      - `AdminAPIKeyActor object`

        - `type: optional "admin_api_key_actor"`

          default: admin_api_key_actor

        - `admin_api_key_id: string`

        - `ip_address: string`

        - `user_agent: string`

      - `ServiceAccountActor object`

        - `type: optional "service_account_actor"`

          default: service_account_actor

        - `ip_address: string`

        - `service_account_id: string`

        - `user_agent: string`

      - `ScimDirectorySyncActor object`

        - `type: optional "scim_directory_sync_actor"`

          default: scim_directory_sync_actor

        - `directory_id: string`

        - `workos_event_id: string`

        - `idp_connection_type: optional string or null`

      - `FederatedIdentityActor object`

        A federated external workload authenticated via a verified OIDC token.

        Carries the verified issuer, subject, and audience claims from the
        presented JWT.

        - `type: optional "federated_identity_actor"`

          default: federated_identity_actor

        - `issuer: string`

        - `subject: string`

        - `audience: optional array of string`

        - `ip_address: optional string or null`

        - `user_agent: optional string or null`

      - `FederatedActor object`

        An external identity asserted by a trusted provider — a cloud-provider
        gateway or a customer-registered federation issuer — acting without an
        Anthropic-provisioned account or service account.

        - `type: optional "federated_actor"`

          default: federated_actor

        - `provider: Aws or Azure or Gcp or Oidc`

          - `Aws object`

            Asserting party: the AWS account the organization is bound to.

            - `type: optional "aws"`

              default: aws

            - `account_id: string`

            - `signed_principal: string`

              The AWS-signed ARN of the IAM principal that requested the token.

          - `Azure object`

            Asserting party: the Azure subscription the organization is bound to.

            - `type: optional "azure"`

              default: azure

            - `subscription_id: string`

          - `Gcp object`

            Asserting party: the GCP project the organization is bound to.

            - `type: optional "gcp"`

              default: gcp

            - `project_number: string`

          - `Oidc object`

            Asserting party: a customer-registered OIDC federation issuer.

            - `type: optional "oidc"`

              default: oidc

            - `issuer: optional string or null`

              The federation issuer's URL. Null when the presented credential failed verification.

        - `ip_address: optional string or null`

        - `subject: optional string or null`

          The provider's verified identifier for the caller; its form depends on the provider.

        - `user_agent: optional string or null`

      - `AttestedDeviceActor object`

        An attested mobile device authenticated via Apple App Attest.

        - `type: optional "attested_device_actor"`

          default: attested_device_actor

        - `external_client_id: string`

        - `kid_hash: string`

        - `ip_address: optional string or null`

        - `user_agent: optional string or null`

    - `resource_id: string`

      The resource that was removed, e.g. "resource_01HX...".

    - `session_id: string`

      The agent session the resource belonged to, e.g. "session_01HX...".

    - `id: optional string`

      Unique identifier for the activity e.g. 'activity_abcd1234'

    - `created_at: optional string`

      When this activity occurred.

      format: date-time

    - `organization_id: optional string or null`

      Organization ID this activity is associated with

    - `organization_uuid: optional string or null`

      Organization UUID where the activity occurred. Null when the activity is not tied to an organization (for example, login and logout events or calls to the Compliance API).

    - `workspace_id: optional string or null`

      Tagged workspace ID, e.g. "wrkspc_01HX...". Optional because org-scoped credentials may not resolve a workspace at request time.

  - `PlatformAgentSessionResourceUpdated object`

    A resource attached to an agent session was updated.

    - `type: optional "platform_agent_session_resource_updated"`

      default: platform_agent_session_resource_updated

    - `actor: APIActor or UserActor or UnauthenticatedUserActor or 9 more`

      - `APIActor object`

        - `type: optional "api_actor"`

          default: api_actor

        - `api_key_id: string`

        - `ip_address: string`

        - `user_agent: string`

      - `UserActor object`

        - `type: optional "user_actor"`

          default: user_actor

        - `email_address: string`

          format: email

        - `ip_address: string`

        - `user_agent: string`

        - `user_id: string`

      - `UnauthenticatedUserActor object`

        - `type: optional "unauthenticated_user_actor"`

          default: unauthenticated_user_actor

        - `ip_address: string`

        - `user_agent: string`

        - `unauthenticated_email_address: optional string or null`

          format: email

      - `AnthropicActor object`

        - `type: optional "anthropic_actor"`

          default: anthropic_actor

        - `email_address: optional string or null`

          format: email

      - `SystemActor object`

        Automated background processing performed by Anthropic systems, acting
        without a user or customer credential.

        - `type: optional "system_actor"`

          default: system_actor

        - `service: optional string or null`

          Name of the automated process that performed the action, when known.

      - `AgentActor object`

        An agent acting under its own identity rather than a user's.

        - `type: optional "agent_actor"`

          default: agent_actor

        - `agent_id: string`

          The agent's ID, such as "cagt_01HX...".

      - `AdminAPIKeyActor object`

        - `type: optional "admin_api_key_actor"`

          default: admin_api_key_actor

        - `admin_api_key_id: string`

        - `ip_address: string`

        - `user_agent: string`

      - `ServiceAccountActor object`

        - `type: optional "service_account_actor"`

          default: service_account_actor

        - `ip_address: string`

        - `service_account_id: string`

        - `user_agent: string`

      - `ScimDirectorySyncActor object`

        - `type: optional "scim_directory_sync_actor"`

          default: scim_directory_sync_actor

        - `directory_id: string`

        - `workos_event_id: string`

        - `idp_connection_type: optional string or null`

      - `FederatedIdentityActor object`

        A federated external workload authenticated via a verified OIDC token.

        Carries the verified issuer, subject, and audience claims from the
        presented JWT.

        - `type: optional "federated_identity_actor"`

          default: federated_identity_actor

        - `issuer: string`

        - `subject: string`

        - `audience: optional array of string`

        - `ip_address: optional string or null`

        - `user_agent: optional string or null`

      - `FederatedActor object`

        An external identity asserted by a trusted provider — a cloud-provider
        gateway or a customer-registered federation issuer — acting without an
        Anthropic-provisioned account or service account.

        - `type: optional "federated_actor"`

          default: federated_actor

        - `provider: Aws or Azure or Gcp or Oidc`

          - `Aws object`

            Asserting party: the AWS account the organization is bound to.

            - `type: optional "aws"`

              default: aws

            - `account_id: string`

            - `signed_principal: string`

              The AWS-signed ARN of the IAM principal that requested the token.

          - `Azure object`

            Asserting party: the Azure subscription the organization is bound to.

            - `type: optional "azure"`

              default: azure

            - `subscription_id: string`

          - `Gcp object`

            Asserting party: the GCP project the organization is bound to.

            - `type: optional "gcp"`

              default: gcp

            - `project_number: string`

          - `Oidc object`

            Asserting party: a customer-registered OIDC federation issuer.

            - `type: optional "oidc"`

              default: oidc

            - `issuer: optional string or null`

              The federation issuer's URL. Null when the presented credential failed verification.

        - `ip_address: optional string or null`

        - `subject: optional string or null`

          The provider's verified identifier for the caller; its form depends on the provider.

        - `user_agent: optional string or null`

      - `AttestedDeviceActor object`

        An attested mobile device authenticated via Apple App Attest.

        - `type: optional "attested_device_actor"`

          default: attested_device_actor

        - `external_client_id: string`

        - `kid_hash: string`

        - `ip_address: optional string or null`

        - `user_agent: optional string or null`

    - `resource_id: string`

      The resource that was updated, e.g. "resource_01HX...".

    - `session_id: string`

      The agent session the resource belongs to, e.g. "session_01HX...".

    - `id: optional string`

      Unique identifier for the activity e.g. 'activity_abcd1234'

    - `created_at: optional string`

      When this activity occurred.

      format: date-time

    - `organization_id: optional string or null`

      Organization ID this activity is associated with

    - `organization_uuid: optional string or null`

      Organization UUID where the activity occurred. Null when the activity is not tied to an organization (for example, login and logout events or calls to the Compliance API).

    - `workspace_id: optional string or null`

      Tagged workspace ID, e.g. "wrkspc_01HX...". Optional because org-scoped credentials may not resolve a workspace at request time.

  - `PlatformAgentSessionThreadArchived object`

    A thread within an agent session was archived.

    - `type: optional "platform_agent_session_thread_archived"`

      default: platform_agent_session_thread_archived

    - `actor: APIActor or UserActor or UnauthenticatedUserActor or 9 more`

      - `APIActor object`

        - `type: optional "api_actor"`

          default: api_actor

        - `api_key_id: string`

        - `ip_address: string`

        - `user_agent: string`

      - `UserActor object`

        - `type: optional "user_actor"`

          default: user_actor

        - `email_address: string`

          format: email

        - `ip_address: string`

        - `user_agent: string`

        - `user_id: string`

      - `UnauthenticatedUserActor object`

        - `type: optional "unauthenticated_user_actor"`

          default: unauthenticated_user_actor

        - `ip_address: string`

        - `user_agent: string`

        - `unauthenticated_email_address: optional string or null`

          format: email

      - `AnthropicActor object`

        - `type: optional "anthropic_actor"`

          default: anthropic_actor

        - `email_address: optional string or null`

          format: email

      - `SystemActor object`

        Automated background processing performed by Anthropic systems, acting
        without a user or customer credential.

        - `type: optional "system_actor"`

          default: system_actor

        - `service: optional string or null`

          Name of the automated process that performed the action, when known.

      - `AgentActor object`

        An agent acting under its own identity rather than a user's.

        - `type: optional "agent_actor"`

          default: agent_actor

        - `agent_id: string`

          The agent's ID, such as "cagt_01HX...".

      - `AdminAPIKeyActor object`

        - `type: optional "admin_api_key_actor"`

          default: admin_api_key_actor

        - `admin_api_key_id: string`

        - `ip_address: string`

        - `user_agent: string`

      - `ServiceAccountActor object`

        - `type: optional "service_account_actor"`

          default: service_account_actor

        - `ip_address: string`

        - `service_account_id: string`

        - `user_agent: string`

      - `ScimDirectorySyncActor object`

        - `type: optional "scim_directory_sync_actor"`

          default: scim_directory_sync_actor

        - `directory_id: string`

        - `workos_event_id: string`

        - `idp_connection_type: optional string or null`

      - `FederatedIdentityActor object`

        A federated external workload authenticated via a verified OIDC token.

        Carries the verified issuer, subject, and audience claims from the
        presented JWT.

        - `type: optional "federated_identity_actor"`

          default: federated_identity_actor

        - `issuer: string`

        - `subject: string`

        - `audience: optional array of string`

        - `ip_address: optional string or null`

        - `user_agent: optional string or null`

      - `FederatedActor object`

        An external identity asserted by a trusted provider — a cloud-provider
        gateway or a customer-registered federation issuer — acting without an
        Anthropic-provisioned account or service account.

        - `type: optional "federated_actor"`

          default: federated_actor

        - `provider: Aws or Azure or Gcp or Oidc`

          - `Aws object`

            Asserting party: the AWS account the organization is bound to.

            - `type: optional "aws"`

              default: aws

            - `account_id: string`

            - `signed_principal: string`

              The AWS-signed ARN of the IAM principal that requested the token.

          - `Azure object`

            Asserting party: the Azure subscription the organization is bound to.

            - `type: optional "azure"`

              default: azure

            - `subscription_id: string`

          - `Gcp object`

            Asserting party: the GCP project the organization is bound to.

            - `type: optional "gcp"`

              default: gcp

            - `project_number: string`

          - `Oidc object`

            Asserting party: a customer-registered OIDC federation issuer.

            - `type: optional "oidc"`

              default: oidc

            - `issuer: optional string or null`

              The federation issuer's URL. Null when the presented credential failed verification.

        - `ip_address: optional string or null`

        - `subject: optional string or null`

          The provider's verified identifier for the caller; its form depends on the provider.

        - `user_agent: optional string or null`

      - `AttestedDeviceActor object`

        An attested mobile device authenticated via Apple App Attest.

        - `type: optional "attested_device_actor"`

          default: attested_device_actor

        - `external_client_id: string`

        - `kid_hash: string`

        - `ip_address: optional string or null`

        - `user_agent: optional string or null`

    - `session_id: string`

      The agent session the thread belongs to, e.g. "session_01HX...".

    - `thread_id: string`

      The thread that was archived, e.g. "thread_01HX...".

    - `id: optional string`

      Unique identifier for the activity e.g. 'activity_abcd1234'

    - `created_at: optional string`

      When this activity occurred.

      format: date-time

    - `organization_id: optional string or null`

      Organization ID this activity is associated with

    - `organization_uuid: optional string or null`

      Organization UUID where the activity occurred. Null when the activity is not tied to an organization (for example, login and logout events or calls to the Compliance API).

    - `workspace_id: optional string or null`

      Tagged workspace ID, e.g. "wrkspc_01HX...". Optional because org-scoped credentials may not resolve a workspace at request time.

  - `PlatformAgentSessionUpdated object`

    An agent session was updated on the API platform.

    - `type: optional "platform_agent_session_updated"`

      default: platform_agent_session_updated

    - `actor: APIActor or UserActor or UnauthenticatedUserActor or 9 more`

      - `APIActor object`

        - `type: optional "api_actor"`

          default: api_actor

        - `api_key_id: string`

        - `ip_address: string`

        - `user_agent: string`

      - `UserActor object`

        - `type: optional "user_actor"`

          default: user_actor

        - `email_address: string`

          format: email

        - `ip_address: string`

        - `user_agent: string`

        - `user_id: string`

      - `UnauthenticatedUserActor object`

        - `type: optional "unauthenticated_user_actor"`

          default: unauthenticated_user_actor

        - `ip_address: string`

        - `user_agent: string`

        - `unauthenticated_email_address: optional string or null`

          format: email

      - `AnthropicActor object`

        - `type: optional "anthropic_actor"`

          default: anthropic_actor

        - `email_address: optional string or null`

          format: email

      - `SystemActor object`

        Automated background processing performed by Anthropic systems, acting
        without a user or customer credential.

        - `type: optional "system_actor"`

          default: system_actor

        - `service: optional string or null`

          Name of the automated process that performed the action, when known.

      - `AgentActor object`

        An agent acting under its own identity rather than a user's.

        - `type: optional "agent_actor"`

          default: agent_actor

        - `agent_id: string`

          The agent's ID, such as "cagt_01HX...".

      - `AdminAPIKeyActor object`

        - `type: optional "admin_api_key_actor"`

          default: admin_api_key_actor

        - `admin_api_key_id: string`

        - `ip_address: string`

        - `user_agent: string`

      - `ServiceAccountActor object`

        - `type: optional "service_account_actor"`

          default: service_account_actor

        - `ip_address: string`

        - `service_account_id: string`

        - `user_agent: string`

      - `ScimDirectorySyncActor object`

        - `type: optional "scim_directory_sync_actor"`

          default: scim_directory_sync_actor

        - `directory_id: string`

        - `workos_event_id: string`

        - `idp_connection_type: optional string or null`

      - `FederatedIdentityActor object`

        A federated external workload authenticated via a verified OIDC token.

        Carries the verified issuer, subject, and audience claims from the
        presented JWT.

        - `type: optional "federated_identity_actor"`

          default: federated_identity_actor

        - `issuer: string`

        - `subject: string`

        - `audience: optional array of string`

        - `ip_address: optional string or null`

        - `user_agent: optional string or null`

      - `FederatedActor object`

        An external identity asserted by a trusted provider — a cloud-provider
        gateway or a customer-registered federation issuer — acting without an
        Anthropic-provisioned account or service account.

        - `type: optional "federated_actor"`

          default: federated_actor

        - `provider: Aws or Azure or Gcp or Oidc`

          - `Aws object`

            Asserting party: the AWS account the organization is bound to.

            - `type: optional "aws"`

              default: aws

            - `account_id: string`

            - `signed_principal: string`

              The AWS-signed ARN of the IAM principal that requested the token.

          - `Azure object`

            Asserting party: the Azure subscription the organization is bound to.

            - `type: optional "azure"`

              default: azure

            - `subscription_id: string`

          - `Gcp object`

            Asserting party: the GCP project the organization is bound to.

            - `type: optional "gcp"`

              default: gcp

            - `project_number: string`

          - `Oidc object`

            Asserting party: a customer-registered OIDC federation issuer.

            - `type: optional "oidc"`

              default: oidc

            - `issuer: optional string or null`

              The federation issuer's URL. Null when the presented credential failed verification.

        - `ip_address: optional string or null`

        - `subject: optional string or null`

          The provider's verified identifier for the caller; its form depends on the provider.

        - `user_agent: optional string or null`

      - `AttestedDeviceActor object`

        An attested mobile device authenticated via Apple App Attest.

        - `type: optional "attested_device_actor"`

          default: attested_device_actor

        - `external_client_id: string`

        - `kid_hash: string`

        - `ip_address: optional string or null`

        - `user_agent: optional string or null`

    - `session_id: string`

      The agent session that was updated, e.g. "session_01HX...".

    - `id: optional string`

      Unique identifier for the activity e.g. 'activity_abcd1234'

    - `created_at: optional string`

      When this activity occurred.

      format: date-time

    - `organization_id: optional string or null`

      Organization ID this activity is associated with

    - `organization_uuid: optional string or null`

      Organization UUID where the activity occurred. Null when the activity is not tied to an organization (for example, login and logout events or calls to the Compliance API).

    - `workspace_id: optional string or null`

      Tagged workspace ID, e.g. "wrkspc_01HX...". Optional because org-scoped credentials may not resolve a workspace at request time.

  - `PlatformAgentUpdated object`

    An agent was updated on the API platform.

    - `type: optional "platform_agent_updated"`

      default: platform_agent_updated

    - `actor: APIActor or UserActor or UnauthenticatedUserActor or 9 more`

      - `APIActor object`

        - `type: optional "api_actor"`

          default: api_actor

        - `api_key_id: string`

        - `ip_address: string`

        - `user_agent: string`

      - `UserActor object`

        - `type: optional "user_actor"`

          default: user_actor

        - `email_address: string`

          format: email

        - `ip_address: string`

        - `user_agent: string`

        - `user_id: string`

      - `UnauthenticatedUserActor object`

        - `type: optional "unauthenticated_user_actor"`

          default: unauthenticated_user_actor

        - `ip_address: string`

        - `user_agent: string`

        - `unauthenticated_email_address: optional string or null`

          format: email

      - `AnthropicActor object`

        - `type: optional "anthropic_actor"`

          default: anthropic_actor

        - `email_address: optional string or null`

          format: email

      - `SystemActor object`

        Automated background processing performed by Anthropic systems, acting
        without a user or customer credential.

        - `type: optional "system_actor"`

          default: system_actor

        - `service: optional string or null`

          Name of the automated process that performed the action, when known.

      - `AgentActor object`

        An agent acting under its own identity rather than a user's.

        - `type: optional "agent_actor"`

          default: agent_actor

        - `agent_id: string`

          The agent's ID, such as "cagt_01HX...".

      - `AdminAPIKeyActor object`

        - `type: optional "admin_api_key_actor"`

          default: admin_api_key_actor

        - `admin_api_key_id: string`

        - `ip_address: string`

        - `user_agent: string`

      - `ServiceAccountActor object`

        - `type: optional "service_account_actor"`

          default: service_account_actor

        - `ip_address: string`

        - `service_account_id: string`

        - `user_agent: string`

      - `ScimDirectorySyncActor object`

        - `type: optional "scim_directory_sync_actor"`

          default: scim_directory_sync_actor

        - `directory_id: string`

        - `workos_event_id: string`

        - `idp_connection_type: optional string or null`

      - `FederatedIdentityActor object`

        A federated external workload authenticated via a verified OIDC token.

        Carries the verified issuer, subject, and audience claims from the
        presented JWT.

        - `type: optional "federated_identity_actor"`

          default: federated_identity_actor

        - `issuer: string`

        - `subject: string`

        - `audience: optional array of string`

        - `ip_address: optional string or null`

        - `user_agent: optional string or null`

      - `FederatedActor object`

        An external identity asserted by a trusted provider — a cloud-provider
        gateway or a customer-registered federation issuer — acting without an
        Anthropic-provisioned account or service account.

        - `type: optional "federated_actor"`

          default: federated_actor

        - `provider: Aws or Azure or Gcp or Oidc`

          - `Aws object`

            Asserting party: the AWS account the organization is bound to.

            - `type: optional "aws"`

              default: aws

            - `account_id: string`

            - `signed_principal: string`

              The AWS-signed ARN of the IAM principal that requested the token.

          - `Azure object`

            Asserting party: the Azure subscription the organization is bound to.

            - `type: optional "azure"`

              default: azure

            - `subscription_id: string`

          - `Gcp object`

            Asserting party: the GCP project the organization is bound to.

            - `type: optional "gcp"`

              default: gcp

            - `project_number: string`

          - `Oidc object`

            Asserting party: a customer-registered OIDC federation issuer.

            - `type: optional "oidc"`

              default: oidc

            - `issuer: optional string or null`

              The federation issuer's URL. Null when the presented credential failed verification.

        - `ip_address: optional string or null`

        - `subject: optional string or null`

          The provider's verified identifier for the caller; its form depends on the provider.

        - `user_agent: optional string or null`

      - `AttestedDeviceActor object`

        An attested mobile device authenticated via Apple App Attest.

        - `type: optional "attested_device_actor"`

          default: attested_device_actor

        - `external_client_id: string`

        - `kid_hash: string`

        - `ip_address: optional string or null`

        - `user_agent: optional string or null`

    - `agent_id: string`

      The agent that was updated, e.g. "agent_01HX...".

    - `id: optional string`

      Unique identifier for the activity e.g. 'activity_abcd1234'

    - `created_at: optional string`

      When this activity occurred.

      format: date-time

    - `organization_id: optional string or null`

      Organization ID this activity is associated with

    - `organization_uuid: optional string or null`

      Organization UUID where the activity occurred. Null when the activity is not tied to an organization (for example, login and logout events or calls to the Compliance API).

    - `workspace_id: optional string or null`

      Tagged workspace ID, e.g. "wrkspc_01HX...". Optional because org-scoped credentials may not resolve a workspace at request time.

  - `PlatformAPIKeyCreated object`

    An API key was created.

    - `type: optional "platform_api_key_created"`

      default: platform_api_key_created

    - `actor: APIActor or UserActor or UnauthenticatedUserActor or 9 more`

      - `APIActor object`

        - `type: optional "api_actor"`

          default: api_actor

        - `api_key_id: string`

        - `ip_address: string`

        - `user_agent: string`

      - `UserActor object`

        - `type: optional "user_actor"`

          default: user_actor

        - `email_address: string`

          format: email

        - `ip_address: string`

        - `user_agent: string`

        - `user_id: string`

      - `UnauthenticatedUserActor object`

        - `type: optional "unauthenticated_user_actor"`

          default: unauthenticated_user_actor

        - `ip_address: string`

        - `user_agent: string`

        - `unauthenticated_email_address: optional string or null`

          format: email

      - `AnthropicActor object`

        - `type: optional "anthropic_actor"`

          default: anthropic_actor

        - `email_address: optional string or null`

          format: email

      - `SystemActor object`

        Automated background processing performed by Anthropic systems, acting
        without a user or customer credential.

        - `type: optional "system_actor"`

          default: system_actor

        - `service: optional string or null`

          Name of the automated process that performed the action, when known.

      - `AgentActor object`

        An agent acting under its own identity rather than a user's.

        - `type: optional "agent_actor"`

          default: agent_actor

        - `agent_id: string`

          The agent's ID, such as "cagt_01HX...".

      - `AdminAPIKeyActor object`

        - `type: optional "admin_api_key_actor"`

          default: admin_api_key_actor

        - `admin_api_key_id: string`

        - `ip_address: string`

        - `user_agent: string`

      - `ServiceAccountActor object`

        - `type: optional "service_account_actor"`

          default: service_account_actor

        - `ip_address: string`

        - `service_account_id: string`

        - `user_agent: string`

      - `ScimDirectorySyncActor object`

        - `type: optional "scim_directory_sync_actor"`

          default: scim_directory_sync_actor

        - `directory_id: string`

        - `workos_event_id: string`

        - `idp_connection_type: optional string or null`

      - `FederatedIdentityActor object`

        A federated external workload authenticated via a verified OIDC token.

        Carries the verified issuer, subject, and audience claims from the
        presented JWT.

        - `type: optional "federated_identity_actor"`

          default: federated_identity_actor

        - `issuer: string`

        - `subject: string`

        - `audience: optional array of string`

        - `ip_address: optional string or null`

        - `user_agent: optional string or null`

      - `FederatedActor object`

        An external identity asserted by a trusted provider — a cloud-provider
        gateway or a customer-registered federation issuer — acting without an
        Anthropic-provisioned account or service account.

        - `type: optional "federated_actor"`

          default: federated_actor

        - `provider: Aws or Azure or Gcp or Oidc`

          - `Aws object`

            Asserting party: the AWS account the organization is bound to.

            - `type: optional "aws"`

              default: aws

            - `account_id: string`

            - `signed_principal: string`

              The AWS-signed ARN of the IAM principal that requested the token.

          - `Azure object`

            Asserting party: the Azure subscription the organization is bound to.

            - `type: optional "azure"`

              default: azure

            - `subscription_id: string`

          - `Gcp object`

            Asserting party: the GCP project the organization is bound to.

            - `type: optional "gcp"`

              default: gcp

            - `project_number: string`

          - `Oidc object`

            Asserting party: a customer-registered OIDC federation issuer.

            - `type: optional "oidc"`

              default: oidc

            - `issuer: optional string or null`

              The federation issuer's URL. Null when the presented credential failed verification.

        - `ip_address: optional string or null`

        - `subject: optional string or null`

          The provider's verified identifier for the caller; its form depends on the provider.

        - `user_agent: optional string or null`

      - `AttestedDeviceActor object`

        An attested mobile device authenticated via Apple App Attest.

        - `type: optional "attested_device_actor"`

          default: attested_device_actor

        - `external_client_id: string`

        - `kid_hash: string`

        - `ip_address: optional string or null`

        - `user_agent: optional string or null`

    - `api_key_id: string`

      Tagged ID of the created API key

    - `id: optional string`

      Unique identifier for the activity e.g. 'activity_abcd1234'

    - `created_at: optional string`

      When this activity occurred.

      format: date-time

    - `organization_id: optional string or null`

      Organization ID this activity is associated with

    - `organization_uuid: optional string or null`

      Organization UUID where the activity occurred. Null when the activity is not tied to an organization (for example, login and logout events or calls to the Compliance API).

    - `principal_id: optional string or null`

      For an identity-linked API key, the tagged ID of the user (e.g. "user_01HX...") or service account (e.g. "svac_01HX...") the key acts as. Absent for keys not linked to an identity.

    - `principal_type: optional "service_account" or "unspecified" or "user" or null`

      For an identity-linked API key, the kind of identity the key acts as: "user" or "service_account". Absent for keys not linked to an identity.

      - `"service_account"`

      - `"unspecified"`

      - `"user"`

    - `scope: optional Organization or Workspace or null`

      Where the API key belongs: one workspace (`{"type": "workspace", "workspace_id": "wrkspc_..."}`, with the workspace's ID even when it is the organization's default workspace), or the whole organization (`{"type": "organization"}`) for an identity-linked API key that has no workspace. May be absent on activities recorded before this field was introduced.

      - `Organization object`

        The API key belongs to the whole organization and has no workspace.

        - `type: optional "organization"`

          default: organization

      - `Workspace object`

        The API key belongs to one workspace.

        - `type: optional "workspace"`

          default: workspace

        - `workspace_id: string`

          Tagged ID of the workspace the API key belongs to, including when that is the organization's default workspace.

  - `PlatformAPIKeyUpdated object`

    An API key was updated.

    - `type: optional "platform_api_key_updated"`

      default: platform_api_key_updated

    - `actor: APIActor or UserActor or UnauthenticatedUserActor or 9 more`

      - `APIActor object`

        - `type: optional "api_actor"`

          default: api_actor

        - `api_key_id: string`

        - `ip_address: string`

        - `user_agent: string`

      - `UserActor object`

        - `type: optional "user_actor"`

          default: user_actor

        - `email_address: string`

          format: email

        - `ip_address: string`

        - `user_agent: string`

        - `user_id: string`

      - `UnauthenticatedUserActor object`

        - `type: optional "unauthenticated_user_actor"`

          default: unauthenticated_user_actor

        - `ip_address: string`

        - `user_agent: string`

        - `unauthenticated_email_address: optional string or null`

          format: email

      - `AnthropicActor object`

        - `type: optional "anthropic_actor"`

          default: anthropic_actor

        - `email_address: optional string or null`

          format: email

      - `SystemActor object`

        Automated background processing performed by Anthropic systems, acting
        without a user or customer credential.

        - `type: optional "system_actor"`

          default: system_actor

        - `service: optional string or null`

          Name of the automated process that performed the action, when known.

      - `AgentActor object`

        An agent acting under its own identity rather than a user's.

        - `type: optional "agent_actor"`

          default: agent_actor

        - `agent_id: string`

          The agent's ID, such as "cagt_01HX...".

      - `AdminAPIKeyActor object`

        - `type: optional "admin_api_key_actor"`

          default: admin_api_key_actor

        - `admin_api_key_id: string`

        - `ip_address: string`

        - `user_agent: string`

      - `ServiceAccountActor object`

        - `type: optional "service_account_actor"`

          default: service_account_actor

        - `ip_address: string`

        - `service_account_id: string`

        - `user_agent: string`

      - `ScimDirectorySyncActor object`

        - `type: optional "scim_directory_sync_actor"`

          default: scim_directory_sync_actor

        - `directory_id: string`

        - `workos_event_id: string`

        - `idp_connection_type: optional string or null`

      - `FederatedIdentityActor object`

        A federated external workload authenticated via a verified OIDC token.

        Carries the verified issuer, subject, and audience claims from the
        presented JWT.

        - `type: optional "federated_identity_actor"`

          default: federated_identity_actor

        - `issuer: string`

        - `subject: string`

        - `audience: optional array of string`

        - `ip_address: optional string or null`

        - `user_agent: optional string or null`

      - `FederatedActor object`

        An external identity asserted by a trusted provider — a cloud-provider
        gateway or a customer-registered federation issuer — acting without an
        Anthropic-provisioned account or service account.

        - `type: optional "federated_actor"`

          default: federated_actor

        - `provider: Aws or Azure or Gcp or Oidc`

          - `Aws object`

            Asserting party: the AWS account the organization is bound to.

            - `type: optional "aws"`

              default: aws

            - `account_id: string`

            - `signed_principal: string`

              The AWS-signed ARN of the IAM principal that requested the token.

          - `Azure object`

            Asserting party: the Azure subscription the organization is bound to.

            - `type: optional "azure"`

              default: azure

            - `subscription_id: string`

          - `Gcp object`

            Asserting party: the GCP project the organization is bound to.

            - `type: optional "gcp"`

              default: gcp

            - `project_number: string`

          - `Oidc object`

            Asserting party: a customer-registered OIDC federation issuer.

            - `type: optional "oidc"`

              default: oidc

            - `issuer: optional string or null`

              The federation issuer's URL. Null when the presented credential failed verification.

        - `ip_address: optional string or null`

        - `subject: optional string or null`

          The provider's verified identifier for the caller; its form depends on the provider.

        - `user_agent: optional string or null`

      - `AttestedDeviceActor object`

        An attested mobile device authenticated via Apple App Attest.

        - `type: optional "attested_device_actor"`

          default: attested_device_actor

        - `external_client_id: string`

        - `kid_hash: string`

        - `ip_address: optional string or null`

        - `user_agent: optional string or null`

    - `api_key_id: string`

      Tagged ID of the updated API key

    - `id: optional string`

      Unique identifier for the activity e.g. 'activity_abcd1234'

    - `created_at: optional string`

      When this activity occurred.

      format: date-time

    - `organization_id: optional string or null`

      Organization ID this activity is associated with

    - `organization_uuid: optional string or null`

      Organization UUID where the activity occurred. Null when the activity is not tied to an organization (for example, login and logout events or calls to the Compliance API).

    - `updates: optional array of object`

      The field-level changes applied in this update

      - `type: "name" or "status" or "unspecified" or "workspace"`

        The API key field that changed

        - `"name"`

        - `"status"`

        - `"unspecified"`

        - `"workspace"`

      - `current_value: string`

        Field value immediately after this change

      - `previous_value: string`

        Field value immediately before this change

  - `PlatformAppAttestAuthentication object`

    An attested mobile device attempted to exchange an Apple App Attest assertion for Anthropic API credentials.

    - `type: optional "platform_app_attest_authentication"`

      default: platform_app_attest_authentication

    - `actor: APIActor or UserActor or UnauthenticatedUserActor or 9 more`

      - `APIActor object`

        - `type: optional "api_actor"`

          default: api_actor

        - `api_key_id: string`

        - `ip_address: string`

        - `user_agent: string`

      - `UserActor object`

        - `type: optional "user_actor"`

          default: user_actor

        - `email_address: string`

          format: email

        - `ip_address: string`

        - `user_agent: string`

        - `user_id: string`

      - `UnauthenticatedUserActor object`

        - `type: optional "unauthenticated_user_actor"`

          default: unauthenticated_user_actor

        - `ip_address: string`

        - `user_agent: string`

        - `unauthenticated_email_address: optional string or null`

          format: email

      - `AnthropicActor object`

        - `type: optional "anthropic_actor"`

          default: anthropic_actor

        - `email_address: optional string or null`

          format: email

      - `SystemActor object`

        Automated background processing performed by Anthropic systems, acting
        without a user or customer credential.

        - `type: optional "system_actor"`

          default: system_actor

        - `service: optional string or null`

          Name of the automated process that performed the action, when known.

      - `AgentActor object`

        An agent acting under its own identity rather than a user's.

        - `type: optional "agent_actor"`

          default: agent_actor

        - `agent_id: string`

          The agent's ID, such as "cagt_01HX...".

      - `AdminAPIKeyActor object`

        - `type: optional "admin_api_key_actor"`

          default: admin_api_key_actor

        - `admin_api_key_id: string`

        - `ip_address: string`

        - `user_agent: string`

      - `ServiceAccountActor object`

        - `type: optional "service_account_actor"`

          default: service_account_actor

        - `ip_address: string`

        - `service_account_id: string`

        - `user_agent: string`

      - `ScimDirectorySyncActor object`

        - `type: optional "scim_directory_sync_actor"`

          default: scim_directory_sync_actor

        - `directory_id: string`

        - `workos_event_id: string`

        - `idp_connection_type: optional string or null`

      - `FederatedIdentityActor object`

        A federated external workload authenticated via a verified OIDC token.

        Carries the verified issuer, subject, and audience claims from the
        presented JWT.

        - `type: optional "federated_identity_actor"`

          default: federated_identity_actor

        - `issuer: string`

        - `subject: string`

        - `audience: optional array of string`

        - `ip_address: optional string or null`

        - `user_agent: optional string or null`

      - `FederatedActor object`

        An external identity asserted by a trusted provider — a cloud-provider
        gateway or a customer-registered federation issuer — acting without an
        Anthropic-provisioned account or service account.

        - `type: optional "federated_actor"`

          default: federated_actor

        - `provider: Aws or Azure or Gcp or Oidc`

          - `Aws object`

            Asserting party: the AWS account the organization is bound to.

            - `type: optional "aws"`

              default: aws

            - `account_id: string`

            - `signed_principal: string`

              The AWS-signed ARN of the IAM principal that requested the token.

          - `Azure object`

            Asserting party: the Azure subscription the organization is bound to.

            - `type: optional "azure"`

              default: azure

            - `subscription_id: string`

          - `Gcp object`

            Asserting party: the GCP project the organization is bound to.

            - `type: optional "gcp"`

              default: gcp

            - `project_number: string`

          - `Oidc object`

            Asserting party: a customer-registered OIDC federation issuer.

            - `type: optional "oidc"`

              default: oidc

            - `issuer: optional string or null`

              The federation issuer's URL. Null when the presented credential failed verification.

        - `ip_address: optional string or null`

        - `subject: optional string or null`

          The provider's verified identifier for the caller; its form depends on the provider.

        - `user_agent: optional string or null`

      - `AttestedDeviceActor object`

        An attested mobile device authenticated via Apple App Attest.

        - `type: optional "attested_device_actor"`

          default: attested_device_actor

        - `external_client_id: string`

        - `kid_hash: string`

        - `ip_address: optional string or null`

        - `user_agent: optional string or null`

    - `id: optional string`

      Unique identifier for the activity e.g. 'activity_abcd1234'

    - `created_at: optional string`

      When this activity occurred.

      format: date-time

    - `event_data: optional object or null`

      Details of the authentication attempt.

      - `external_client_id: optional string or null`

        The registered external client the device presented, e.g. "clid_01HXZ4J2N8K5P7R9T3V6W1Y4M0".

      - `kid_hash: optional string or null`

        A truncated hash of the device's attested key identifier.

      - `workspace_id: optional string or null`

        The tagged ID of the workspace the minted token is bound to.

    - `organization_id: optional string or null`

      Organization ID this activity is associated with

    - `organization_uuid: optional string or null`

      Organization UUID where the activity occurred. Null when the activity is not tied to an organization (for example, login and logout events or calls to the Compliance API).

    - `request_id: optional string or null`

      The Anthropic API request identifier for correlation.

    - `status: optional object or null`

      The outcome of the token exchange.

      - `outcome: string`

        Whether the token exchange succeeded or was denied.

      - `reason: optional string or null`

        A short reason code when the exchange did not succeed.

  - `PlatformBillingUpgradedToPrepaid object`

    The organization's API billing was upgraded to the prepaid plan.

    - `type: optional "platform_billing_upgraded_to_prepaid"`

      default: platform_billing_upgraded_to_prepaid

    - `actor: APIActor or UserActor or UnauthenticatedUserActor or 9 more`

      - `APIActor object`

        - `type: optional "api_actor"`

          default: api_actor

        - `api_key_id: string`

        - `ip_address: string`

        - `user_agent: string`

      - `UserActor object`

        - `type: optional "user_actor"`

          default: user_actor

        - `email_address: string`

          format: email

        - `ip_address: string`

        - `user_agent: string`

        - `user_id: string`

      - `UnauthenticatedUserActor object`

        - `type: optional "unauthenticated_user_actor"`

          default: unauthenticated_user_actor

        - `ip_address: string`

        - `user_agent: string`

        - `unauthenticated_email_address: optional string or null`

          format: email

      - `AnthropicActor object`

        - `type: optional "anthropic_actor"`

          default: anthropic_actor

        - `email_address: optional string or null`

          format: email

      - `SystemActor object`

        Automated background processing performed by Anthropic systems, acting
        without a user or customer credential.

        - `type: optional "system_actor"`

          default: system_actor

        - `service: optional string or null`

          Name of the automated process that performed the action, when known.

      - `AgentActor object`

        An agent acting under its own identity rather than a user's.

        - `type: optional "agent_actor"`

          default: agent_actor

        - `agent_id: string`

          The agent's ID, such as "cagt_01HX...".

      - `AdminAPIKeyActor object`

        - `type: optional "admin_api_key_actor"`

          default: admin_api_key_actor

        - `admin_api_key_id: string`

        - `ip_address: string`

        - `user_agent: string`

      - `ServiceAccountActor object`

        - `type: optional "service_account_actor"`

          default: service_account_actor

        - `ip_address: string`

        - `service_account_id: string`

        - `user_agent: string`

      - `ScimDirectorySyncActor object`

        - `type: optional "scim_directory_sync_actor"`

          default: scim_directory_sync_actor

        - `directory_id: string`

        - `workos_event_id: string`

        - `idp_connection_type: optional string or null`

      - `FederatedIdentityActor object`

        A federated external workload authenticated via a verified OIDC token.

        Carries the verified issuer, subject, and audience claims from the
        presented JWT.

        - `type: optional "federated_identity_actor"`

          default: federated_identity_actor

        - `issuer: string`

        - `subject: string`

        - `audience: optional array of string`

        - `ip_address: optional string or null`

        - `user_agent: optional string or null`

      - `FederatedActor object`

        An external identity asserted by a trusted provider — a cloud-provider
        gateway or a customer-registered federation issuer — acting without an
        Anthropic-provisioned account or service account.

        - `type: optional "federated_actor"`

          default: federated_actor

        - `provider: Aws or Azure or Gcp or Oidc`

          - `Aws object`

            Asserting party: the AWS account the organization is bound to.

            - `type: optional "aws"`

              default: aws

            - `account_id: string`

            - `signed_principal: string`

              The AWS-signed ARN of the IAM principal that requested the token.

          - `Azure object`

            Asserting party: the Azure subscription the organization is bound to.

            - `type: optional "azure"`

              default: azure

            - `subscription_id: string`

          - `Gcp object`

            Asserting party: the GCP project the organization is bound to.

            - `type: optional "gcp"`

              default: gcp

            - `project_number: string`

          - `Oidc object`

            Asserting party: a customer-registered OIDC federation issuer.

            - `type: optional "oidc"`

              default: oidc

            - `issuer: optional string or null`

              The federation issuer's URL. Null when the presented credential failed verification.

        - `ip_address: optional string or null`

        - `subject: optional string or null`

          The provider's verified identifier for the caller; its form depends on the provider.

        - `user_agent: optional string or null`

      - `AttestedDeviceActor object`

        An attested mobile device authenticated via Apple App Attest.

        - `type: optional "attested_device_actor"`

          default: attested_device_actor

        - `external_client_id: string`

        - `kid_hash: string`

        - `ip_address: optional string or null`

        - `user_agent: optional string or null`

    - `previous_billing_type: string`

      The organization's billing type before this upgrade, for example "api_evaluation".

    - `id: optional string`

      Unique identifier for the activity e.g. 'activity_abcd1234'

    - `created_at: optional string`

      When this activity occurred.

      format: date-time

    - `organization_id: optional string or null`

      Organization ID this activity is associated with

    - `organization_uuid: optional string or null`

      Organization UUID where the activity occurred. Null when the activity is not tied to an organization (for example, login and logout events or calls to the Compliance API).

  - `PlatformClearanceWorkspaceGrantRequestCleared object`

    A workspace's clearance grant request was removed.

    - `type: optional "platform_clearance_workspace_grant_request_cleared"`

      default: platform_clearance_workspace_grant_request_cleared

    - `actor: APIActor or UserActor or UnauthenticatedUserActor or 9 more`

      - `APIActor object`

        - `type: optional "api_actor"`

          default: api_actor

        - `api_key_id: string`

        - `ip_address: string`

        - `user_agent: string`

      - `UserActor object`

        - `type: optional "user_actor"`

          default: user_actor

        - `email_address: string`

          format: email

        - `ip_address: string`

        - `user_agent: string`

        - `user_id: string`

      - `UnauthenticatedUserActor object`

        - `type: optional "unauthenticated_user_actor"`

          default: unauthenticated_user_actor

        - `ip_address: string`

        - `user_agent: string`

        - `unauthenticated_email_address: optional string or null`

          format: email

      - `AnthropicActor object`

        - `type: optional "anthropic_actor"`

          default: anthropic_actor

        - `email_address: optional string or null`

          format: email

      - `SystemActor object`

        Automated background processing performed by Anthropic systems, acting
        without a user or customer credential.

        - `type: optional "system_actor"`

          default: system_actor

        - `service: optional string or null`

          Name of the automated process that performed the action, when known.

      - `AgentActor object`

        An agent acting under its own identity rather than a user's.

        - `type: optional "agent_actor"`

          default: agent_actor

        - `agent_id: string`

          The agent's ID, such as "cagt_01HX...".

      - `AdminAPIKeyActor object`

        - `type: optional "admin_api_key_actor"`

          default: admin_api_key_actor

        - `admin_api_key_id: string`

        - `ip_address: string`

        - `user_agent: string`

      - `ServiceAccountActor object`

        - `type: optional "service_account_actor"`

          default: service_account_actor

        - `ip_address: string`

        - `service_account_id: string`

        - `user_agent: string`

      - `ScimDirectorySyncActor object`

        - `type: optional "scim_directory_sync_actor"`

          default: scim_directory_sync_actor

        - `directory_id: string`

        - `workos_event_id: string`

        - `idp_connection_type: optional string or null`

      - `FederatedIdentityActor object`

        A federated external workload authenticated via a verified OIDC token.

        Carries the verified issuer, subject, and audience claims from the
        presented JWT.

        - `type: optional "federated_identity_actor"`

          default: federated_identity_actor

        - `issuer: string`

        - `subject: string`

        - `audience: optional array of string`

        - `ip_address: optional string or null`

        - `user_agent: optional string or null`

      - `FederatedActor object`

        An external identity asserted by a trusted provider — a cloud-provider
        gateway or a customer-registered federation issuer — acting without an
        Anthropic-provisioned account or service account.

        - `type: optional "federated_actor"`

          default: federated_actor

        - `provider: Aws or Azure or Gcp or Oidc`

          - `Aws object`

            Asserting party: the AWS account the organization is bound to.

            - `type: optional "aws"`

              default: aws

            - `account_id: string`

            - `signed_principal: string`

              The AWS-signed ARN of the IAM principal that requested the token.

          - `Azure object`

            Asserting party: the Azure subscription the organization is bound to.

            - `type: optional "azure"`

              default: azure

            - `subscription_id: string`

          - `Gcp object`

            Asserting party: the GCP project the organization is bound to.

            - `type: optional "gcp"`

              default: gcp

            - `project_number: string`

          - `Oidc object`

            Asserting party: a customer-registered OIDC federation issuer.

            - `type: optional "oidc"`

              default: oidc

            - `issuer: optional string or null`

              The federation issuer's URL. Null when the presented credential failed verification.

        - `ip_address: optional string or null`

        - `subject: optional string or null`

          The provider's verified identifier for the caller; its form depends on the provider.

        - `user_agent: optional string or null`

      - `AttestedDeviceActor object`

        An attested mobile device authenticated via Apple App Attest.

        - `type: optional "attested_device_actor"`

          default: attested_device_actor

        - `external_client_id: string`

        - `kid_hash: string`

        - `ip_address: optional string or null`

        - `user_agent: optional string or null`

    - `grant_type: string`

      The clearance grant type

    - `workspace_id: string`

      Tagged ID of the workspace

    - `id: optional string`

      Unique identifier for the activity e.g. 'activity_abcd1234'

    - `created_at: optional string`

      When this activity occurred.

      format: date-time

    - `organization_id: optional string or null`

      Organization ID this activity is associated with

    - `organization_uuid: optional string or null`

      Organization UUID where the activity occurred. Null when the activity is not tied to an organization (for example, login and logout events or calls to the Compliance API).

  - `PlatformClearanceWorkspaceGrantRequestSet object`

    A workspace's clearance grant request was created or updated.

    - `type: optional "platform_clearance_workspace_grant_request_set"`

      default: platform_clearance_workspace_grant_request_set

    - `actor: APIActor or UserActor or UnauthenticatedUserActor or 9 more`

      - `APIActor object`

        - `type: optional "api_actor"`

          default: api_actor

        - `api_key_id: string`

        - `ip_address: string`

        - `user_agent: string`

      - `UserActor object`

        - `type: optional "user_actor"`

          default: user_actor

        - `email_address: string`

          format: email

        - `ip_address: string`

        - `user_agent: string`

        - `user_id: string`

      - `UnauthenticatedUserActor object`

        - `type: optional "unauthenticated_user_actor"`

          default: unauthenticated_user_actor

        - `ip_address: string`

        - `user_agent: string`

        - `unauthenticated_email_address: optional string or null`

          format: email

      - `AnthropicActor object`

        - `type: optional "anthropic_actor"`

          default: anthropic_actor

        - `email_address: optional string or null`

          format: email

      - `SystemActor object`

        Automated background processing performed by Anthropic systems, acting
        without a user or customer credential.

        - `type: optional "system_actor"`

          default: system_actor

        - `service: optional string or null`

          Name of the automated process that performed the action, when known.

      - `AgentActor object`

        An agent acting under its own identity rather than a user's.

        - `type: optional "agent_actor"`

          default: agent_actor

        - `agent_id: string`

          The agent's ID, such as "cagt_01HX...".

      - `AdminAPIKeyActor object`

        - `type: optional "admin_api_key_actor"`

          default: admin_api_key_actor

        - `admin_api_key_id: string`

        - `ip_address: string`

        - `user_agent: string`

      - `ServiceAccountActor object`

        - `type: optional "service_account_actor"`

          default: service_account_actor

        - `ip_address: string`

        - `service_account_id: string`

        - `user_agent: string`

      - `ScimDirectorySyncActor object`

        - `type: optional "scim_directory_sync_actor"`

          default: scim_directory_sync_actor

        - `directory_id: string`

        - `workos_event_id: string`

        - `idp_connection_type: optional string or null`

      - `FederatedIdentityActor object`

        A federated external workload authenticated via a verified OIDC token.

        Carries the verified issuer, subject, and audience claims from the
        presented JWT.

        - `type: optional "federated_identity_actor"`

          default: federated_identity_actor

        - `issuer: string`

        - `subject: string`

        - `audience: optional array of string`

        - `ip_address: optional string or null`

        - `user_agent: optional string or null`

      - `FederatedActor object`

        An external identity asserted by a trusted provider — a cloud-provider
        gateway or a customer-registered federation issuer — acting without an
        Anthropic-provisioned account or service account.

        - `type: optional "federated_actor"`

          default: federated_actor

        - `provider: Aws or Azure or Gcp or Oidc`

          - `Aws object`

            Asserting party: the AWS account the organization is bound to.

            - `type: optional "aws"`

              default: aws

            - `account_id: string`

            - `signed_principal: string`

              The AWS-signed ARN of the IAM principal that requested the token.

          - `Azure object`

            Asserting party: the Azure subscription the organization is bound to.

            - `type: optional "azure"`

              default: azure

            - `subscription_id: string`

          - `Gcp object`

            Asserting party: the GCP project the organization is bound to.

            - `type: optional "gcp"`

              default: gcp

            - `project_number: string`

          - `Oidc object`

            Asserting party: a customer-registered OIDC federation issuer.

            - `type: optional "oidc"`

              default: oidc

            - `issuer: optional string or null`

              The federation issuer's URL. Null when the presented credential failed verification.

        - `ip_address: optional string or null`

        - `subject: optional string or null`

          The provider's verified identifier for the caller; its form depends on the provider.

        - `user_agent: optional string or null`

      - `AttestedDeviceActor object`

        An attested mobile device authenticated via Apple App Attest.

        - `type: optional "attested_device_actor"`

          default: attested_device_actor

        - `external_client_id: string`

        - `kid_hash: string`

        - `ip_address: optional string or null`

        - `user_agent: optional string or null`

    - `grant_type: string`

      The clearance grant type

    - `opt_decision: "opt_in" or "opt_out" or "unspecified"`

      Whether the workspace is opted in or out of the grant

      - `"opt_in"`

      - `"opt_out"`

      - `"unspecified"`

    - `workspace_id: string`

      Tagged ID of the workspace

    - `id: optional string`

      Unique identifier for the activity e.g. 'activity_abcd1234'

    - `created_at: optional string`

      When this activity occurred.

      format: date-time

    - `organization_id: optional string or null`

      Organization ID this activity is associated with

    - `organization_uuid: optional string or null`

      Organization UUID where the activity occurred. Null when the activity is not tied to an organization (for example, login and logout events or calls to the Compliance API).

  - `PlatformClearanceWorkspaceProgramRequestCleared object`

    A workspace's clearance program assignment was removed.

    - `type: optional "platform_clearance_workspace_program_request_cleared"`

      default: platform_clearance_workspace_program_request_cleared

    - `actor: APIActor or UserActor or UnauthenticatedUserActor or 9 more`

      - `APIActor object`

        - `type: optional "api_actor"`

          default: api_actor

        - `api_key_id: string`

        - `ip_address: string`

        - `user_agent: string`

      - `UserActor object`

        - `type: optional "user_actor"`

          default: user_actor

        - `email_address: string`

          format: email

        - `ip_address: string`

        - `user_agent: string`

        - `user_id: string`

      - `UnauthenticatedUserActor object`

        - `type: optional "unauthenticated_user_actor"`

          default: unauthenticated_user_actor

        - `ip_address: string`

        - `user_agent: string`

        - `unauthenticated_email_address: optional string or null`

          format: email

      - `AnthropicActor object`

        - `type: optional "anthropic_actor"`

          default: anthropic_actor

        - `email_address: optional string or null`

          format: email

      - `SystemActor object`

        Automated background processing performed by Anthropic systems, acting
        without a user or customer credential.

        - `type: optional "system_actor"`

          default: system_actor

        - `service: optional string or null`

          Name of the automated process that performed the action, when known.

      - `AgentActor object`

        An agent acting under its own identity rather than a user's.

        - `type: optional "agent_actor"`

          default: agent_actor

        - `agent_id: string`

          The agent's ID, such as "cagt_01HX...".

      - `AdminAPIKeyActor object`

        - `type: optional "admin_api_key_actor"`

          default: admin_api_key_actor

        - `admin_api_key_id: string`

        - `ip_address: string`

        - `user_agent: string`

      - `ServiceAccountActor object`

        - `type: optional "service_account_actor"`

          default: service_account_actor

        - `ip_address: string`

        - `service_account_id: string`

        - `user_agent: string`

      - `ScimDirectorySyncActor object`

        - `type: optional "scim_directory_sync_actor"`

          default: scim_directory_sync_actor

        - `directory_id: string`

        - `workos_event_id: string`

        - `idp_connection_type: optional string or null`

      - `FederatedIdentityActor object`

        A federated external workload authenticated via a verified OIDC token.

        Carries the verified issuer, subject, and audience claims from the
        presented JWT.

        - `type: optional "federated_identity_actor"`

          default: federated_identity_actor

        - `issuer: string`

        - `subject: string`

        - `audience: optional array of string`

        - `ip_address: optional string or null`

        - `user_agent: optional string or null`

      - `FederatedActor object`

        An external identity asserted by a trusted provider — a cloud-provider
        gateway or a customer-registered federation issuer — acting without an
        Anthropic-provisioned account or service account.

        - `type: optional "federated_actor"`

          default: federated_actor

        - `provider: Aws or Azure or Gcp or Oidc`

          - `Aws object`

            Asserting party: the AWS account the organization is bound to.

            - `type: optional "aws"`

              default: aws

            - `account_id: string`

            - `signed_principal: string`

              The AWS-signed ARN of the IAM principal that requested the token.

          - `Azure object`

            Asserting party: the Azure subscription the organization is bound to.

            - `type: optional "azure"`

              default: azure

            - `subscription_id: string`

          - `Gcp object`

            Asserting party: the GCP project the organization is bound to.

            - `type: optional "gcp"`

              default: gcp

            - `project_number: string`

          - `Oidc object`

            Asserting party: a customer-registered OIDC federation issuer.

            - `type: optional "oidc"`

              default: oidc

            - `issuer: optional string or null`

              The federation issuer's URL. Null when the presented credential failed verification.

        - `ip_address: optional string or null`

        - `subject: optional string or null`

          The provider's verified identifier for the caller; its form depends on the provider.

        - `user_agent: optional string or null`

      - `AttestedDeviceActor object`

        An attested mobile device authenticated via Apple App Attest.

        - `type: optional "attested_device_actor"`

          default: attested_device_actor

        - `external_client_id: string`

        - `kid_hash: string`

        - `ip_address: optional string or null`

        - `user_agent: optional string or null`

    - `program_slug: string`

      The clearance program's identifier

    - `workspace_id: string`

      Tagged ID of the workspace

    - `id: optional string`

      Unique identifier for the activity e.g. 'activity_abcd1234'

    - `created_at: optional string`

      When this activity occurred.

      format: date-time

    - `organization_id: optional string or null`

      Organization ID this activity is associated with

    - `organization_uuid: optional string or null`

      Organization UUID where the activity occurred. Null when the activity is not tied to an organization (for example, login and logout events or calls to the Compliance API).

  - `PlatformClearanceWorkspaceProgramRequestSet object`

    A workspace's clearance program assignment was created or updated.

    - `type: optional "platform_clearance_workspace_program_request_set"`

      default: platform_clearance_workspace_program_request_set

    - `actor: APIActor or UserActor or UnauthenticatedUserActor or 9 more`

      - `APIActor object`

        - `type: optional "api_actor"`

          default: api_actor

        - `api_key_id: string`

        - `ip_address: string`

        - `user_agent: string`

      - `UserActor object`

        - `type: optional "user_actor"`

          default: user_actor

        - `email_address: string`

          format: email

        - `ip_address: string`

        - `user_agent: string`

        - `user_id: string`

      - `UnauthenticatedUserActor object`

        - `type: optional "unauthenticated_user_actor"`

          default: unauthenticated_user_actor

        - `ip_address: string`

        - `user_agent: string`

        - `unauthenticated_email_address: optional string or null`

          format: email

      - `AnthropicActor object`

        - `type: optional "anthropic_actor"`

          default: anthropic_actor

        - `email_address: optional string or null`

          format: email

      - `SystemActor object`

        Automated background processing performed by Anthropic systems, acting
        without a user or customer credential.

        - `type: optional "system_actor"`

          default: system_actor

        - `service: optional string or null`

          Name of the automated process that performed the action, when known.

      - `AgentActor object`

        An agent acting under its own identity rather than a user's.

        - `type: optional "agent_actor"`

          default: agent_actor

        - `agent_id: string`

          The agent's ID, such as "cagt_01HX...".

      - `AdminAPIKeyActor object`

        - `type: optional "admin_api_key_actor"`

          default: admin_api_key_actor

        - `admin_api_key_id: string`

        - `ip_address: string`

        - `user_agent: string`

      - `ServiceAccountActor object`

        - `type: optional "service_account_actor"`

          default: service_account_actor

        - `ip_address: string`

        - `service_account_id: string`

        - `user_agent: string`

      - `ScimDirectorySyncActor object`

        - `type: optional "scim_directory_sync_actor"`

          default: scim_directory_sync_actor

        - `directory_id: string`

        - `workos_event_id: string`

        - `idp_connection_type: optional string or null`

      - `FederatedIdentityActor object`

        A federated external workload authenticated via a verified OIDC token.

        Carries the verified issuer, subject, and audience claims from the
        presented JWT.

        - `type: optional "federated_identity_actor"`

          default: federated_identity_actor

        - `issuer: string`

        - `subject: string`

        - `audience: optional array of string`

        - `ip_address: optional string or null`

        - `user_agent: optional string or null`

      - `FederatedActor object`

        An external identity asserted by a trusted provider — a cloud-provider
        gateway or a customer-registered federation issuer — acting without an
        Anthropic-provisioned account or service account.

        - `type: optional "federated_actor"`

          default: federated_actor

        - `provider: Aws or Azure or Gcp or Oidc`

          - `Aws object`

            Asserting party: the AWS account the organization is bound to.

            - `type: optional "aws"`

              default: aws

            - `account_id: string`

            - `signed_principal: string`

              The AWS-signed ARN of the IAM principal that requested the token.

          - `Azure object`

            Asserting party: the Azure subscription the organization is bound to.

            - `type: optional "azure"`

              default: azure

            - `subscription_id: string`

          - `Gcp object`

            Asserting party: the GCP project the organization is bound to.

            - `type: optional "gcp"`

              default: gcp

            - `project_number: string`

          - `Oidc object`

            Asserting party: a customer-registered OIDC federation issuer.

            - `type: optional "oidc"`

              default: oidc

            - `issuer: optional string or null`

              The federation issuer's URL. Null when the presented credential failed verification.

        - `ip_address: optional string or null`

        - `subject: optional string or null`

          The provider's verified identifier for the caller; its form depends on the provider.

        - `user_agent: optional string or null`

      - `AttestedDeviceActor object`

        An attested mobile device authenticated via Apple App Attest.

        - `type: optional "attested_device_actor"`

          default: attested_device_actor

        - `external_client_id: string`

        - `kid_hash: string`

        - `ip_address: optional string or null`

        - `user_agent: optional string or null`

    - `opt_decision: "opt_in" or "opt_out" or "unspecified"`

      Whether the workspace is opted in or out of the program

      - `"opt_in"`

      - `"opt_out"`

      - `"unspecified"`

    - `program_slug: string`

      The clearance program's identifier

    - `workspace_id: string`

      Tagged ID of the workspace

    - `id: optional string`

      Unique identifier for the activity e.g. 'activity_abcd1234'

    - `created_at: optional string`

      When this activity occurred.

      format: date-time

    - `organization_id: optional string or null`

      Organization ID this activity is associated with

    - `organization_uuid: optional string or null`

      Organization UUID where the activity occurred. Null when the activity is not tied to an organization (for example, login and logout events or calls to the Compliance API).

  - `PlatformCostReportViewed object`

    The cost report was viewed.

    - `type: optional "platform_cost_report_viewed"`

      default: platform_cost_report_viewed

    - `actor: APIActor or UserActor or UnauthenticatedUserActor or 9 more`

      - `APIActor object`

        - `type: optional "api_actor"`

          default: api_actor

        - `api_key_id: string`

        - `ip_address: string`

        - `user_agent: string`

      - `UserActor object`

        - `type: optional "user_actor"`

          default: user_actor

        - `email_address: string`

          format: email

        - `ip_address: string`

        - `user_agent: string`

        - `user_id: string`

      - `UnauthenticatedUserActor object`

        - `type: optional "unauthenticated_user_actor"`

          default: unauthenticated_user_actor

        - `ip_address: string`

        - `user_agent: string`

        - `unauthenticated_email_address: optional string or null`

          format: email

      - `AnthropicActor object`

        - `type: optional "anthropic_actor"`

          default: anthropic_actor

        - `email_address: optional string or null`

          format: email

      - `SystemActor object`

        Automated background processing performed by Anthropic systems, acting
        without a user or customer credential.

        - `type: optional "system_actor"`

          default: system_actor

        - `service: optional string or null`

          Name of the automated process that performed the action, when known.

      - `AgentActor object`

        An agent acting under its own identity rather than a user's.

        - `type: optional "agent_actor"`

          default: agent_actor

        - `agent_id: string`

          The agent's ID, such as "cagt_01HX...".

      - `AdminAPIKeyActor object`

        - `type: optional "admin_api_key_actor"`

          default: admin_api_key_actor

        - `admin_api_key_id: string`

        - `ip_address: string`

        - `user_agent: string`

      - `ServiceAccountActor object`

        - `type: optional "service_account_actor"`

          default: service_account_actor

        - `ip_address: string`

        - `service_account_id: string`

        - `user_agent: string`

      - `ScimDirectorySyncActor object`

        - `type: optional "scim_directory_sync_actor"`

          default: scim_directory_sync_actor

        - `directory_id: string`

        - `workos_event_id: string`

        - `idp_connection_type: optional string or null`

      - `FederatedIdentityActor object`

        A federated external workload authenticated via a verified OIDC token.

        Carries the verified issuer, subject, and audience claims from the
        presented JWT.

        - `type: optional "federated_identity_actor"`

          default: federated_identity_actor

        - `issuer: string`

        - `subject: string`

        - `audience: optional array of string`

        - `ip_address: optional string or null`

        - `user_agent: optional string or null`

      - `FederatedActor object`

        An external identity asserted by a trusted provider — a cloud-provider
        gateway or a customer-registered federation issuer — acting without an
        Anthropic-provisioned account or service account.

        - `type: optional "federated_actor"`

          default: federated_actor

        - `provider: Aws or Azure or Gcp or Oidc`

          - `Aws object`

            Asserting party: the AWS account the organization is bound to.

            - `type: optional "aws"`

              default: aws

            - `account_id: string`

            - `signed_principal: string`

              The AWS-signed ARN of the IAM principal that requested the token.

          - `Azure object`

            Asserting party: the Azure subscription the organization is bound to.

            - `type: optional "azure"`

              default: azure

            - `subscription_id: string`

          - `Gcp object`

            Asserting party: the GCP project the organization is bound to.

            - `type: optional "gcp"`

              default: gcp

            - `project_number: string`

          - `Oidc object`

            Asserting party: a customer-registered OIDC federation issuer.

            - `type: optional "oidc"`

              default: oidc

            - `issuer: optional string or null`

              The federation issuer's URL. Null when the presented credential failed verification.

        - `ip_address: optional string or null`

        - `subject: optional string or null`

          The provider's verified identifier for the caller; its form depends on the provider.

        - `user_agent: optional string or null`

      - `AttestedDeviceActor object`

        An attested mobile device authenticated via Apple App Attest.

        - `type: optional "attested_device_actor"`

          default: attested_device_actor

        - `external_client_id: string`

        - `kid_hash: string`

        - `ip_address: optional string or null`

        - `user_agent: optional string or null`

    - `id: optional string`

      Unique identifier for the activity e.g. 'activity_abcd1234'

    - `created_at: optional string`

      When this activity occurred.

      format: date-time

    - `organization_id: optional string or null`

      Organization ID this activity is associated with

    - `organization_uuid: optional string or null`

      Organization UUID where the activity occurred. Null when the activity is not tied to an organization (for example, login and logout events or calls to the Compliance API).

  - `PlatformDreamArchived object`

    A Dream (asynchronous memory-consolidation job) was archived.

    - `type: optional "platform_dream_archived"`

      default: platform_dream_archived

    - `actor: APIActor or UserActor or UnauthenticatedUserActor or 9 more`

      - `APIActor object`

        - `type: optional "api_actor"`

          default: api_actor

        - `api_key_id: string`

        - `ip_address: string`

        - `user_agent: string`

      - `UserActor object`

        - `type: optional "user_actor"`

          default: user_actor

        - `email_address: string`

          format: email

        - `ip_address: string`

        - `user_agent: string`

        - `user_id: string`

      - `UnauthenticatedUserActor object`

        - `type: optional "unauthenticated_user_actor"`

          default: unauthenticated_user_actor

        - `ip_address: string`

        - `user_agent: string`

        - `unauthenticated_email_address: optional string or null`

          format: email

      - `AnthropicActor object`

        - `type: optional "anthropic_actor"`

          default: anthropic_actor

        - `email_address: optional string or null`

          format: email

      - `SystemActor object`

        Automated background processing performed by Anthropic systems, acting
        without a user or customer credential.

        - `type: optional "system_actor"`

          default: system_actor

        - `service: optional string or null`

          Name of the automated process that performed the action, when known.

      - `AgentActor object`

        An agent acting under its own identity rather than a user's.

        - `type: optional "agent_actor"`

          default: agent_actor

        - `agent_id: string`

          The agent's ID, such as "cagt_01HX...".

      - `AdminAPIKeyActor object`

        - `type: optional "admin_api_key_actor"`

          default: admin_api_key_actor

        - `admin_api_key_id: string`

        - `ip_address: string`

        - `user_agent: string`

      - `ServiceAccountActor object`

        - `type: optional "service_account_actor"`

          default: service_account_actor

        - `ip_address: string`

        - `service_account_id: string`

        - `user_agent: string`

      - `ScimDirectorySyncActor object`

        - `type: optional "scim_directory_sync_actor"`

          default: scim_directory_sync_actor

        - `directory_id: string`

        - `workos_event_id: string`

        - `idp_connection_type: optional string or null`

      - `FederatedIdentityActor object`

        A federated external workload authenticated via a verified OIDC token.

        Carries the verified issuer, subject, and audience claims from the
        presented JWT.

        - `type: optional "federated_identity_actor"`

          default: federated_identity_actor

        - `issuer: string`

        - `subject: string`

        - `audience: optional array of string`

        - `ip_address: optional string or null`

        - `user_agent: optional string or null`

      - `FederatedActor object`

        An external identity asserted by a trusted provider — a cloud-provider
        gateway or a customer-registered federation issuer — acting without an
        Anthropic-provisioned account or service account.

        - `type: optional "federated_actor"`

          default: federated_actor

        - `provider: Aws or Azure or Gcp or Oidc`

          - `Aws object`

            Asserting party: the AWS account the organization is bound to.

            - `type: optional "aws"`

              default: aws

            - `account_id: string`

            - `signed_principal: string`

              The AWS-signed ARN of the IAM principal that requested the token.

          - `Azure object`

            Asserting party: the Azure subscription the organization is bound to.

            - `type: optional "azure"`

              default: azure

            - `subscription_id: string`

          - `Gcp object`

            Asserting party: the GCP project the organization is bound to.

            - `type: optional "gcp"`

              default: gcp

            - `project_number: string`

          - `Oidc object`

            Asserting party: a customer-registered OIDC federation issuer.

            - `type: optional "oidc"`

              default: oidc

            - `issuer: optional string or null`

              The federation issuer's URL. Null when the presented credential failed verification.

        - `ip_address: optional string or null`

        - `subject: optional string or null`

          The provider's verified identifier for the caller; its form depends on the provider.

        - `user_agent: optional string or null`

      - `AttestedDeviceActor object`

        An attested mobile device authenticated via Apple App Attest.

        - `type: optional "attested_device_actor"`

          default: attested_device_actor

        - `external_client_id: string`

        - `kid_hash: string`

        - `ip_address: optional string or null`

        - `user_agent: optional string or null`

    - `dream_id: string`

      Tagged dream ID, e.g. "drm_01HX...".

    - `id: optional string`

      Unique identifier for the activity e.g. 'activity_abcd1234'

    - `created_at: optional string`

      When this activity occurred.

      format: date-time

    - `organization_id: optional string or null`

      Organization ID this activity is associated with

    - `organization_uuid: optional string or null`

      Organization UUID where the activity occurred. Null when the activity is not tied to an organization (for example, login and logout events or calls to the Compliance API).

    - `workspace_id: optional string or null`

      Tagged ID of the workspace the dream belongs to, e.g. "wrkspc_01HX...". For organization-scoped credentials this is the organization's default workspace.

  - `PlatformDreamCancelled object`

    A Dream (asynchronous memory-consolidation job) was cancelled before it completed.

    - `type: optional "platform_dream_cancelled"`

      default: platform_dream_cancelled

    - `actor: APIActor or UserActor or UnauthenticatedUserActor or 9 more`

      - `APIActor object`

        - `type: optional "api_actor"`

          default: api_actor

        - `api_key_id: string`

        - `ip_address: string`

        - `user_agent: string`

      - `UserActor object`

        - `type: optional "user_actor"`

          default: user_actor

        - `email_address: string`

          format: email

        - `ip_address: string`

        - `user_agent: string`

        - `user_id: string`

      - `UnauthenticatedUserActor object`

        - `type: optional "unauthenticated_user_actor"`

          default: unauthenticated_user_actor

        - `ip_address: string`

        - `user_agent: string`

        - `unauthenticated_email_address: optional string or null`

          format: email

      - `AnthropicActor object`

        - `type: optional "anthropic_actor"`

          default: anthropic_actor

        - `email_address: optional string or null`

          format: email

      - `SystemActor object`

        Automated background processing performed by Anthropic systems, acting
        without a user or customer credential.

        - `type: optional "system_actor"`

          default: system_actor

        - `service: optional string or null`

          Name of the automated process that performed the action, when known.

      - `AgentActor object`

        An agent acting under its own identity rather than a user's.

        - `type: optional "agent_actor"`

          default: agent_actor

        - `agent_id: string`

          The agent's ID, such as "cagt_01HX...".

      - `AdminAPIKeyActor object`

        - `type: optional "admin_api_key_actor"`

          default: admin_api_key_actor

        - `admin_api_key_id: string`

        - `ip_address: string`

        - `user_agent: string`

      - `ServiceAccountActor object`

        - `type: optional "service_account_actor"`

          default: service_account_actor

        - `ip_address: string`

        - `service_account_id: string`

        - `user_agent: string`

      - `ScimDirectorySyncActor object`

        - `type: optional "scim_directory_sync_actor"`

          default: scim_directory_sync_actor

        - `directory_id: string`

        - `workos_event_id: string`

        - `idp_connection_type: optional string or null`

      - `FederatedIdentityActor object`

        A federated external workload authenticated via a verified OIDC token.

        Carries the verified issuer, subject, and audience claims from the
        presented JWT.

        - `type: optional "federated_identity_actor"`

          default: federated_identity_actor

        - `issuer: string`

        - `subject: string`

        - `audience: optional array of string`

        - `ip_address: optional string or null`

        - `user_agent: optional string or null`

      - `FederatedActor object`

        An external identity asserted by a trusted provider — a cloud-provider
        gateway or a customer-registered federation issuer — acting without an
        Anthropic-provisioned account or service account.

        - `type: optional "federated_actor"`

          default: federated_actor

        - `provider: Aws or Azure or Gcp or Oidc`

          - `Aws object`

            Asserting party: the AWS account the organization is bound to.

            - `type: optional "aws"`

              default: aws

            - `account_id: string`

            - `signed_principal: string`

              The AWS-signed ARN of the IAM principal that requested the token.

          - `Azure object`

            Asserting party: the Azure subscription the organization is bound to.

            - `type: optional "azure"`

              default: azure

            - `subscription_id: string`

          - `Gcp object`

            Asserting party: the GCP project the organization is bound to.

            - `type: optional "gcp"`

              default: gcp

            - `project_number: string`

          - `Oidc object`

            Asserting party: a customer-registered OIDC federation issuer.

            - `type: optional "oidc"`

              default: oidc

            - `issuer: optional string or null`

              The federation issuer's URL. Null when the presented credential failed verification.

        - `ip_address: optional string or null`

        - `subject: optional string or null`

          The provider's verified identifier for the caller; its form depends on the provider.

        - `user_agent: optional string or null`

      - `AttestedDeviceActor object`

        An attested mobile device authenticated via Apple App Attest.

        - `type: optional "attested_device_actor"`

          default: attested_device_actor

        - `external_client_id: string`

        - `kid_hash: string`

        - `ip_address: optional string or null`

        - `user_agent: optional string or null`

    - `dream_id: string`

      Tagged dream ID, e.g. "drm_01HX...".

    - `id: optional string`

      Unique identifier for the activity e.g. 'activity_abcd1234'

    - `created_at: optional string`

      When this activity occurred.

      format: date-time

    - `organization_id: optional string or null`

      Organization ID this activity is associated with

    - `organization_uuid: optional string or null`

      Organization UUID where the activity occurred. Null when the activity is not tied to an organization (for example, login and logout events or calls to the Compliance API).

    - `workspace_id: optional string or null`

      Tagged ID of the workspace the dream belongs to, e.g. "wrkspc_01HX...". For organization-scoped credentials this is the organization's default workspace.

  - `PlatformDreamCreated object`

    A Dream (asynchronous memory-consolidation job) was created.

    - `type: optional "platform_dream_created"`

      default: platform_dream_created

    - `actor: APIActor or UserActor or UnauthenticatedUserActor or 9 more`

      - `APIActor object`

        - `type: optional "api_actor"`

          default: api_actor

        - `api_key_id: string`

        - `ip_address: string`

        - `user_agent: string`

      - `UserActor object`

        - `type: optional "user_actor"`

          default: user_actor

        - `email_address: string`

          format: email

        - `ip_address: string`

        - `user_agent: string`

        - `user_id: string`

      - `UnauthenticatedUserActor object`

        - `type: optional "unauthenticated_user_actor"`

          default: unauthenticated_user_actor

        - `ip_address: string`

        - `user_agent: string`

        - `unauthenticated_email_address: optional string or null`

          format: email

      - `AnthropicActor object`

        - `type: optional "anthropic_actor"`

          default: anthropic_actor

        - `email_address: optional string or null`

          format: email

      - `SystemActor object`

        Automated background processing performed by Anthropic systems, acting
        without a user or customer credential.

        - `type: optional "system_actor"`

          default: system_actor

        - `service: optional string or null`

          Name of the automated process that performed the action, when known.

      - `AgentActor object`

        An agent acting under its own identity rather than a user's.

        - `type: optional "agent_actor"`

          default: agent_actor

        - `agent_id: string`

          The agent's ID, such as "cagt_01HX...".

      - `AdminAPIKeyActor object`

        - `type: optional "admin_api_key_actor"`

          default: admin_api_key_actor

        - `admin_api_key_id: string`

        - `ip_address: string`

        - `user_agent: string`

      - `ServiceAccountActor object`

        - `type: optional "service_account_actor"`

          default: service_account_actor

        - `ip_address: string`

        - `service_account_id: string`

        - `user_agent: string`

      - `ScimDirectorySyncActor object`

        - `type: optional "scim_directory_sync_actor"`

          default: scim_directory_sync_actor

        - `directory_id: string`

        - `workos_event_id: string`

        - `idp_connection_type: optional string or null`

      - `FederatedIdentityActor object`

        A federated external workload authenticated via a verified OIDC token.

        Carries the verified issuer, subject, and audience claims from the
        presented JWT.

        - `type: optional "federated_identity_actor"`

          default: federated_identity_actor

        - `issuer: string`

        - `subject: string`

        - `audience: optional array of string`

        - `ip_address: optional string or null`

        - `user_agent: optional string or null`

      - `FederatedActor object`

        An external identity asserted by a trusted provider — a cloud-provider
        gateway or a customer-registered federation issuer — acting without an
        Anthropic-provisioned account or service account.

        - `type: optional "federated_actor"`

          default: federated_actor

        - `provider: Aws or Azure or Gcp or Oidc`

          - `Aws object`

            Asserting party: the AWS account the organization is bound to.

            - `type: optional "aws"`

              default: aws

            - `account_id: string`

            - `signed_principal: string`

              The AWS-signed ARN of the IAM principal that requested the token.

          - `Azure object`

            Asserting party: the Azure subscription the organization is bound to.

            - `type: optional "azure"`

              default: azure

            - `subscription_id: string`

          - `Gcp object`

            Asserting party: the GCP project the organization is bound to.

            - `type: optional "gcp"`

              default: gcp

            - `project_number: string`

          - `Oidc object`

            Asserting party: a customer-registered OIDC federation issuer.

            - `type: optional "oidc"`

              default: oidc

            - `issuer: optional string or null`

              The federation issuer's URL. Null when the presented credential failed verification.

        - `ip_address: optional string or null`

        - `subject: optional string or null`

          The provider's verified identifier for the caller; its form depends on the provider.

        - `user_agent: optional string or null`

      - `AttestedDeviceActor object`

        An attested mobile device authenticated via Apple App Attest.

        - `type: optional "attested_device_actor"`

          default: attested_device_actor

        - `external_client_id: string`

        - `kid_hash: string`

        - `ip_address: optional string or null`

        - `user_agent: optional string or null`

    - `dream_id: string`

      Tagged dream ID, e.g. "drm_01HX...".

    - `id: optional string`

      Unique identifier for the activity e.g. 'activity_abcd1234'

    - `created_at: optional string`

      When this activity occurred.

      format: date-time

    - `organization_id: optional string or null`

      Organization ID this activity is associated with

    - `organization_uuid: optional string or null`

      Organization UUID where the activity occurred. Null when the activity is not tied to an organization (for example, login and logout events or calls to the Compliance API).

    - `workspace_id: optional string or null`

      Tagged ID of the workspace the dream belongs to, e.g. "wrkspc_01HX...". For organization-scoped credentials this is the organization's default workspace.

  - `PlatformFederatedAuthentication object`

    A federated workload identity attempted to exchange an OIDC token for Anthropic API credentials, or an OAuth app attempted to authenticate with a token from its identity provider.

    - `type: optional "platform_federated_authentication"`

      default: platform_federated_authentication

    - `actor: APIActor or UserActor or UnauthenticatedUserActor or 9 more`

      - `APIActor object`

        - `type: optional "api_actor"`

          default: api_actor

        - `api_key_id: string`

        - `ip_address: string`

        - `user_agent: string`

      - `UserActor object`

        - `type: optional "user_actor"`

          default: user_actor

        - `email_address: string`

          format: email

        - `ip_address: string`

        - `user_agent: string`

        - `user_id: string`

      - `UnauthenticatedUserActor object`

        - `type: optional "unauthenticated_user_actor"`

          default: unauthenticated_user_actor

        - `ip_address: string`

        - `user_agent: string`

        - `unauthenticated_email_address: optional string or null`

          format: email

      - `AnthropicActor object`

        - `type: optional "anthropic_actor"`

          default: anthropic_actor

        - `email_address: optional string or null`

          format: email

      - `SystemActor object`

        Automated background processing performed by Anthropic systems, acting
        without a user or customer credential.

        - `type: optional "system_actor"`

          default: system_actor

        - `service: optional string or null`

          Name of the automated process that performed the action, when known.

      - `AgentActor object`

        An agent acting under its own identity rather than a user's.

        - `type: optional "agent_actor"`

          default: agent_actor

        - `agent_id: string`

          The agent's ID, such as "cagt_01HX...".

      - `AdminAPIKeyActor object`

        - `type: optional "admin_api_key_actor"`

          default: admin_api_key_actor

        - `admin_api_key_id: string`

        - `ip_address: string`

        - `user_agent: string`

      - `ServiceAccountActor object`

        - `type: optional "service_account_actor"`

          default: service_account_actor

        - `ip_address: string`

        - `service_account_id: string`

        - `user_agent: string`

      - `ScimDirectorySyncActor object`

        - `type: optional "scim_directory_sync_actor"`

          default: scim_directory_sync_actor

        - `directory_id: string`

        - `workos_event_id: string`

        - `idp_connection_type: optional string or null`

      - `FederatedIdentityActor object`

        A federated external workload authenticated via a verified OIDC token.

        Carries the verified issuer, subject, and audience claims from the
        presented JWT.

        - `type: optional "federated_identity_actor"`

          default: federated_identity_actor

        - `issuer: string`

        - `subject: string`

        - `audience: optional array of string`

        - `ip_address: optional string or null`

        - `user_agent: optional string or null`

      - `FederatedActor object`

        An external identity asserted by a trusted provider — a cloud-provider
        gateway or a customer-registered federation issuer — acting without an
        Anthropic-provisioned account or service account.

        - `type: optional "federated_actor"`

          default: federated_actor

        - `provider: Aws or Azure or Gcp or Oidc`

          - `Aws object`

            Asserting party: the AWS account the organization is bound to.

            - `type: optional "aws"`

              default: aws

            - `account_id: string`

            - `signed_principal: string`

              The AWS-signed ARN of the IAM principal that requested the token.

          - `Azure object`

            Asserting party: the Azure subscription the organization is bound to.

            - `type: optional "azure"`

              default: azure

            - `subscription_id: string`

          - `Gcp object`

            Asserting party: the GCP project the organization is bound to.

            - `type: optional "gcp"`

              default: gcp

            - `project_number: string`

          - `Oidc object`

            Asserting party: a customer-registered OIDC federation issuer.

            - `type: optional "oidc"`

              default: oidc

            - `issuer: optional string or null`

              The federation issuer's URL. Null when the presented credential failed verification.

        - `ip_address: optional string or null`

        - `subject: optional string or null`

          The provider's verified identifier for the caller; its form depends on the provider.

        - `user_agent: optional string or null`

      - `AttestedDeviceActor object`

        An attested mobile device authenticated via Apple App Attest.

        - `type: optional "attested_device_actor"`

          default: attested_device_actor

        - `external_client_id: string`

        - `kid_hash: string`

        - `ip_address: optional string or null`

        - `user_agent: optional string or null`

    - `id: optional string`

      Unique identifier for the activity e.g. 'activity_abcd1234'

    - `created_at: optional string`

      When this activity occurred.

      format: date-time

    - `event_data: optional object or null`

      Details of the authentication attempt.

      - `federation_rule_id: optional string or null`

        The federation rule that matched the request, e.g. "fdrl_01HXZ4J2N8K5P7R9T3V6W1Y4M0".

      - `issuer_id: optional string or null`

        The registered identity issuer for the request, e.g. "fdis_01HXZ4H5M3K8P1R7T9V2W6Y4N0".

      - `oauth_app_id: optional string or null`

        The OAuth app the caller requested to authenticate as, e.g. "clid_01HXZ4...". Absent when the caller was not authenticating as an OAuth app.

      - `oidc_token: optional object or null`

        Details of the presented OIDC token.

        - `claims: optional map[unknown] or null`

          The verified claims from the presented OIDC token.

        - `jti: optional string or null`

          The presented token's unique identifier (its `jti` claim).

      - `requested_service_account_id: optional string or null`

        The service account the caller requested to authenticate as, e.g. "svac_01HXZ4...".

    - `organization_id: optional string or null`

      Organization ID this activity is associated with

    - `organization_uuid: optional string or null`

      Organization UUID where the activity occurred. Null when the activity is not tied to an organization (for example, login and logout events or calls to the Compliance API).

    - `request_id: optional string or null`

      The Anthropic API request identifier for correlation, e.g. "req_01HXZ4K7M9P2QR5T8V6W3Y1N0B".

    - `resources: optional array of object`

      The resources involved in the exchange.

      - `type: string`

        The kind of resource involved in the exchange.

      - `id: string`

        The identifier of the resource involved in the exchange.

    - `status: optional object or null`

      The outcome of the token exchange.

      - `outcome: string`

        Whether the token exchange succeeded or was denied. For an OAuth app's attempt, "success" means that the app authenticated, not that credentials were issued.

      - `detail: optional string or null`

        A human-readable explanation when the exchange did not succeed. May contain values copied verbatim from the presented token's header (e.g. kid, alg) and error text; treat as caller-supplied free text.

      - `reason: optional string or null`

        A short reason code when the exchange did not succeed.

  - `PlatformFederationIssuerArchived object`

    An OIDC federation issuer was archived.

    - `type: optional "platform_federation_issuer_archived"`

      default: platform_federation_issuer_archived

    - `actor: APIActor or UserActor or UnauthenticatedUserActor or 9 more`

      - `APIActor object`

        - `type: optional "api_actor"`

          default: api_actor

        - `api_key_id: string`

        - `ip_address: string`

        - `user_agent: string`

      - `UserActor object`

        - `type: optional "user_actor"`

          default: user_actor

        - `email_address: string`

          format: email

        - `ip_address: string`

        - `user_agent: string`

        - `user_id: string`

      - `UnauthenticatedUserActor object`

        - `type: optional "unauthenticated_user_actor"`

          default: unauthenticated_user_actor

        - `ip_address: string`

        - `user_agent: string`

        - `unauthenticated_email_address: optional string or null`

          format: email

      - `AnthropicActor object`

        - `type: optional "anthropic_actor"`

          default: anthropic_actor

        - `email_address: optional string or null`

          format: email

      - `SystemActor object`

        Automated background processing performed by Anthropic systems, acting
        without a user or customer credential.

        - `type: optional "system_actor"`

          default: system_actor

        - `service: optional string or null`

          Name of the automated process that performed the action, when known.

      - `AgentActor object`

        An agent acting under its own identity rather than a user's.

        - `type: optional "agent_actor"`

          default: agent_actor

        - `agent_id: string`

          The agent's ID, such as "cagt_01HX...".

      - `AdminAPIKeyActor object`

        - `type: optional "admin_api_key_actor"`

          default: admin_api_key_actor

        - `admin_api_key_id: string`

        - `ip_address: string`

        - `user_agent: string`

      - `ServiceAccountActor object`

        - `type: optional "service_account_actor"`

          default: service_account_actor

        - `ip_address: string`

        - `service_account_id: string`

        - `user_agent: string`

      - `ScimDirectorySyncActor object`

        - `type: optional "scim_directory_sync_actor"`

          default: scim_directory_sync_actor

        - `directory_id: string`

        - `workos_event_id: string`

        - `idp_connection_type: optional string or null`

      - `FederatedIdentityActor object`

        A federated external workload authenticated via a verified OIDC token.

        Carries the verified issuer, subject, and audience claims from the
        presented JWT.

        - `type: optional "federated_identity_actor"`

          default: federated_identity_actor

        - `issuer: string`

        - `subject: string`

        - `audience: optional array of string`

        - `ip_address: optional string or null`

        - `user_agent: optional string or null`

      - `FederatedActor object`

        An external identity asserted by a trusted provider — a cloud-provider
        gateway or a customer-registered federation issuer — acting without an
        Anthropic-provisioned account or service account.

        - `type: optional "federated_actor"`

          default: federated_actor

        - `provider: Aws or Azure or Gcp or Oidc`

          - `Aws object`

            Asserting party: the AWS account the organization is bound to.

            - `type: optional "aws"`

              default: aws

            - `account_id: string`

            - `signed_principal: string`

              The AWS-signed ARN of the IAM principal that requested the token.

          - `Azure object`

            Asserting party: the Azure subscription the organization is bound to.

            - `type: optional "azure"`

              default: azure

            - `subscription_id: string`

          - `Gcp object`

            Asserting party: the GCP project the organization is bound to.

            - `type: optional "gcp"`

              default: gcp

            - `project_number: string`

          - `Oidc object`

            Asserting party: a customer-registered OIDC federation issuer.

            - `type: optional "oidc"`

              default: oidc

            - `issuer: optional string or null`

              The federation issuer's URL. Null when the presented credential failed verification.

        - `ip_address: optional string or null`

        - `subject: optional string or null`

          The provider's verified identifier for the caller; its form depends on the provider.

        - `user_agent: optional string or null`

      - `AttestedDeviceActor object`

        An attested mobile device authenticated via Apple App Attest.

        - `type: optional "attested_device_actor"`

          default: attested_device_actor

        - `external_client_id: string`

        - `kid_hash: string`

        - `ip_address: optional string or null`

        - `user_agent: optional string or null`

    - `federation_issuer_id: string`

      Tagged ID of the archived issuer

    - `id: optional string`

      Unique identifier for the activity e.g. 'activity_abcd1234'

    - `created_at: optional string`

      When this activity occurred.

      format: date-time

    - `organization_id: optional string or null`

      Organization ID this activity is associated with

    - `organization_uuid: optional string or null`

      Organization UUID where the activity occurred. Null when the activity is not tied to an organization (for example, login and logout events or calls to the Compliance API).

  - `PlatformFederationIssuerCreated object`

    An OIDC federation issuer was created, registering an external identity provider that federation rules can trust for workload authentication.

    - `type: optional "platform_federation_issuer_created"`

      default: platform_federation_issuer_created

    - `actor: APIActor or UserActor or UnauthenticatedUserActor or 9 more`

      - `APIActor object`

        - `type: optional "api_actor"`

          default: api_actor

        - `api_key_id: string`

        - `ip_address: string`

        - `user_agent: string`

      - `UserActor object`

        - `type: optional "user_actor"`

          default: user_actor

        - `email_address: string`

          format: email

        - `ip_address: string`

        - `user_agent: string`

        - `user_id: string`

      - `UnauthenticatedUserActor object`

        - `type: optional "unauthenticated_user_actor"`

          default: unauthenticated_user_actor

        - `ip_address: string`

        - `user_agent: string`

        - `unauthenticated_email_address: optional string or null`

          format: email

      - `AnthropicActor object`

        - `type: optional "anthropic_actor"`

          default: anthropic_actor

        - `email_address: optional string or null`

          format: email

      - `SystemActor object`

        Automated background processing performed by Anthropic systems, acting
        without a user or customer credential.

        - `type: optional "system_actor"`

          default: system_actor

        - `service: optional string or null`

          Name of the automated process that performed the action, when known.

      - `AgentActor object`

        An agent acting under its own identity rather than a user's.

        - `type: optional "agent_actor"`

          default: agent_actor

        - `agent_id: string`

          The agent's ID, such as "cagt_01HX...".

      - `AdminAPIKeyActor object`

        - `type: optional "admin_api_key_actor"`

          default: admin_api_key_actor

        - `admin_api_key_id: string`

        - `ip_address: string`

        - `user_agent: string`

      - `ServiceAccountActor object`

        - `type: optional "service_account_actor"`

          default: service_account_actor

        - `ip_address: string`

        - `service_account_id: string`

        - `user_agent: string`

      - `ScimDirectorySyncActor object`

        - `type: optional "scim_directory_sync_actor"`

          default: scim_directory_sync_actor

        - `directory_id: string`

        - `workos_event_id: string`

        - `idp_connection_type: optional string or null`

      - `FederatedIdentityActor object`

        A federated external workload authenticated via a verified OIDC token.

        Carries the verified issuer, subject, and audience claims from the
        presented JWT.

        - `type: optional "federated_identity_actor"`

          default: federated_identity_actor

        - `issuer: string`

        - `subject: string`

        - `audience: optional array of string`

        - `ip_address: optional string or null`

        - `user_agent: optional string or null`

      - `FederatedActor object`

        An external identity asserted by a trusted provider — a cloud-provider
        gateway or a customer-registered federation issuer — acting without an
        Anthropic-provisioned account or service account.

        - `type: optional "federated_actor"`

          default: federated_actor

        - `provider: Aws or Azure or Gcp or Oidc`

          - `Aws object`

            Asserting party: the AWS account the organization is bound to.

            - `type: optional "aws"`

              default: aws

            - `account_id: string`

            - `signed_principal: string`

              The AWS-signed ARN of the IAM principal that requested the token.

          - `Azure object`

            Asserting party: the Azure subscription the organization is bound to.

            - `type: optional "azure"`

              default: azure

            - `subscription_id: string`

          - `Gcp object`

            Asserting party: the GCP project the organization is bound to.

            - `type: optional "gcp"`

              default: gcp

            - `project_number: string`

          - `Oidc object`

            Asserting party: a customer-registered OIDC federation issuer.

            - `type: optional "oidc"`

              default: oidc

            - `issuer: optional string or null`

              The federation issuer's URL. Null when the presented credential failed verification.

        - `ip_address: optional string or null`

        - `subject: optional string or null`

          The provider's verified identifier for the caller; its form depends on the provider.

        - `user_agent: optional string or null`

      - `AttestedDeviceActor object`

        An attested mobile device authenticated via Apple App Attest.

        - `type: optional "attested_device_actor"`

          default: attested_device_actor

        - `external_client_id: string`

        - `kid_hash: string`

        - `ip_address: optional string or null`

        - `user_agent: optional string or null`

    - `federation_issuer_id: string`

      Tagged ID of the created issuer, e.g. "fdis_..."

    - `issuer_url: string`

      URL of the external OIDC identity provider that was registered

    - `jwks_source: string`

      How the issuer's token-signing keys are obtained — typically "discovery" (the issuer's OIDC discovery document), "explicit_url" (a fixed JWKS URL), or "inline" (keys supplied directly at registration). An unrecognized source is recorded verbatim.

    - `id: optional string`

      Unique identifier for the activity e.g. 'activity_abcd1234'

    - `created_at: optional string`

      When this activity occurred.

      format: date-time

    - `discovery_base: optional string or null`

      Base URL for the OIDC discovery document, if a custom base was registered. Only present when jwks_source is "discovery".

    - `jwks_url: optional string or null`

      The fixed URL where the issuer publishes its token-signing keys. Only present when jwks_source is "explicit_url".

    - `organization_id: optional string or null`

      Organization ID this activity is associated with

    - `organization_uuid: optional string or null`

      Organization UUID where the activity occurred. Null when the activity is not tied to an organization (for example, login and logout events or calls to the Compliance API).

  - `PlatformFederationIssuerUpdated object`

    An OIDC federation issuer was updated.

    - `type: optional "platform_federation_issuer_updated"`

      default: platform_federation_issuer_updated

    - `actor: APIActor or UserActor or UnauthenticatedUserActor or 9 more`

      - `APIActor object`

        - `type: optional "api_actor"`

          default: api_actor

        - `api_key_id: string`

        - `ip_address: string`

        - `user_agent: string`

      - `UserActor object`

        - `type: optional "user_actor"`

          default: user_actor

        - `email_address: string`

          format: email

        - `ip_address: string`

        - `user_agent: string`

        - `user_id: string`

      - `UnauthenticatedUserActor object`

        - `type: optional "unauthenticated_user_actor"`

          default: unauthenticated_user_actor

        - `ip_address: string`

        - `user_agent: string`

        - `unauthenticated_email_address: optional string or null`

          format: email

      - `AnthropicActor object`

        - `type: optional "anthropic_actor"`

          default: anthropic_actor

        - `email_address: optional string or null`

          format: email

      - `SystemActor object`

        Automated background processing performed by Anthropic systems, acting
        without a user or customer credential.

        - `type: optional "system_actor"`

          default: system_actor

        - `service: optional string or null`

          Name of the automated process that performed the action, when known.

      - `AgentActor object`

        An agent acting under its own identity rather than a user's.

        - `type: optional "agent_actor"`

          default: agent_actor

        - `agent_id: string`

          The agent's ID, such as "cagt_01HX...".

      - `AdminAPIKeyActor object`

        - `type: optional "admin_api_key_actor"`

          default: admin_api_key_actor

        - `admin_api_key_id: string`

        - `ip_address: string`

        - `user_agent: string`

      - `ServiceAccountActor object`

        - `type: optional "service_account_actor"`

          default: service_account_actor

        - `ip_address: string`

        - `service_account_id: string`

        - `user_agent: string`

      - `ScimDirectorySyncActor object`

        - `type: optional "scim_directory_sync_actor"`

          default: scim_directory_sync_actor

        - `directory_id: string`

        - `workos_event_id: string`

        - `idp_connection_type: optional string or null`

      - `FederatedIdentityActor object`

        A federated external workload authenticated via a verified OIDC token.

        Carries the verified issuer, subject, and audience claims from the
        presented JWT.

        - `type: optional "federated_identity_actor"`

          default: federated_identity_actor

        - `issuer: string`

        - `subject: string`

        - `audience: optional array of string`

        - `ip_address: optional string or null`

        - `user_agent: optional string or null`

      - `FederatedActor object`

        An external identity asserted by a trusted provider — a cloud-provider
        gateway or a customer-registered federation issuer — acting without an
        Anthropic-provisioned account or service account.

        - `type: optional "federated_actor"`

          default: federated_actor

        - `provider: Aws or Azure or Gcp or Oidc`

          - `Aws object`

            Asserting party: the AWS account the organization is bound to.

            - `type: optional "aws"`

              default: aws

            - `account_id: string`

            - `signed_principal: string`

              The AWS-signed ARN of the IAM principal that requested the token.

          - `Azure object`

            Asserting party: the Azure subscription the organization is bound to.

            - `type: optional "azure"`

              default: azure

            - `subscription_id: string`

          - `Gcp object`

            Asserting party: the GCP project the organization is bound to.

            - `type: optional "gcp"`

              default: gcp

            - `project_number: string`

          - `Oidc object`

            Asserting party: a customer-registered OIDC federation issuer.

            - `type: optional "oidc"`

              default: oidc

            - `issuer: optional string or null`

              The federation issuer's URL. Null when the presented credential failed verification.

        - `ip_address: optional string or null`

        - `subject: optional string or null`

          The provider's verified identifier for the caller; its form depends on the provider.

        - `user_agent: optional string or null`

      - `AttestedDeviceActor object`

        An attested mobile device authenticated via Apple App Attest.

        - `type: optional "attested_device_actor"`

          default: attested_device_actor

        - `external_client_id: string`

        - `kid_hash: string`

        - `ip_address: optional string or null`

        - `user_agent: optional string or null`

    - `federation_issuer_id: string`

      Tagged ID of the updated issuer

    - `id: optional string`

      Unique identifier for the activity e.g. 'activity_abcd1234'

    - `created_at: optional string`

      When this activity occurred.

      format: date-time

    - `organization_id: optional string or null`

      Organization ID this activity is associated with

    - `organization_uuid: optional string or null`

      Organization UUID where the activity occurred. Null when the activity is not tied to an organization (for example, login and logout events or calls to the Compliance API).

    - `updates: optional array of object`

      The field-level changes applied in this update

      - `type: "ca_cert_pem_sha256" or "check_jti" or "discovery_base" or 8 more`

        The OIDC federation issuer field that changed

        - `"ca_cert_pem_sha256"`

        - `"check_jti"`

        - `"discovery_base"`

        - `"issuer_url"`

        - `"jwks_keys_sha256"`

        - `"jwks_polling_disabled_at"`

        - `"jwks_source"`

        - `"jwks_url"`

        - `"max_jwt_lifetime_seconds"`

        - `"name"`

        - `"unspecified"`

      - `current_value: string`

        Field value immediately after this change

      - `previous_value: string`

        Field value immediately before this change

  - `PlatformFederationRuleArchived object`

    An OIDC federation rule was archived.

    - `type: optional "platform_federation_rule_archived"`

      default: platform_federation_rule_archived

    - `actor: APIActor or UserActor or UnauthenticatedUserActor or 9 more`

      - `APIActor object`

        - `type: optional "api_actor"`

          default: api_actor

        - `api_key_id: string`

        - `ip_address: string`

        - `user_agent: string`

      - `UserActor object`

        - `type: optional "user_actor"`

          default: user_actor

        - `email_address: string`

          format: email

        - `ip_address: string`

        - `user_agent: string`

        - `user_id: string`

      - `UnauthenticatedUserActor object`

        - `type: optional "unauthenticated_user_actor"`

          default: unauthenticated_user_actor

        - `ip_address: string`

        - `user_agent: string`

        - `unauthenticated_email_address: optional string or null`

          format: email

      - `AnthropicActor object`

        - `type: optional "anthropic_actor"`

          default: anthropic_actor

        - `email_address: optional string or null`

          format: email

      - `SystemActor object`

        Automated background processing performed by Anthropic systems, acting
        without a user or customer credential.

        - `type: optional "system_actor"`

          default: system_actor

        - `service: optional string or null`

          Name of the automated process that performed the action, when known.

      - `AgentActor object`

        An agent acting under its own identity rather than a user's.

        - `type: optional "agent_actor"`

          default: agent_actor

        - `agent_id: string`

          The agent's ID, such as "cagt_01HX...".

      - `AdminAPIKeyActor object`

        - `type: optional "admin_api_key_actor"`

          default: admin_api_key_actor

        - `admin_api_key_id: string`

        - `ip_address: string`

        - `user_agent: string`

      - `ServiceAccountActor object`

        - `type: optional "service_account_actor"`

          default: service_account_actor

        - `ip_address: string`

        - `service_account_id: string`

        - `user_agent: string`

      - `ScimDirectorySyncActor object`

        - `type: optional "scim_directory_sync_actor"`

          default: scim_directory_sync_actor

        - `directory_id: string`

        - `workos_event_id: string`

        - `idp_connection_type: optional string or null`

      - `FederatedIdentityActor object`

        A federated external workload authenticated via a verified OIDC token.

        Carries the verified issuer, subject, and audience claims from the
        presented JWT.

        - `type: optional "federated_identity_actor"`

          default: federated_identity_actor

        - `issuer: string`

        - `subject: string`

        - `audience: optional array of string`

        - `ip_address: optional string or null`

        - `user_agent: optional string or null`

      - `FederatedActor object`

        An external identity asserted by a trusted provider — a cloud-provider
        gateway or a customer-registered federation issuer — acting without an
        Anthropic-provisioned account or service account.

        - `type: optional "federated_actor"`

          default: federated_actor

        - `provider: Aws or Azure or Gcp or Oidc`

          - `Aws object`

            Asserting party: the AWS account the organization is bound to.

            - `type: optional "aws"`

              default: aws

            - `account_id: string`

            - `signed_principal: string`

              The AWS-signed ARN of the IAM principal that requested the token.

          - `Azure object`

            Asserting party: the Azure subscription the organization is bound to.

            - `type: optional "azure"`

              default: azure

            - `subscription_id: string`

          - `Gcp object`

            Asserting party: the GCP project the organization is bound to.

            - `type: optional "gcp"`

              default: gcp

            - `project_number: string`

          - `Oidc object`

            Asserting party: a customer-registered OIDC federation issuer.

            - `type: optional "oidc"`

              default: oidc

            - `issuer: optional string or null`

              The federation issuer's URL. Null when the presented credential failed verification.

        - `ip_address: optional string or null`

        - `subject: optional string or null`

          The provider's verified identifier for the caller; its form depends on the provider.

        - `user_agent: optional string or null`

      - `AttestedDeviceActor object`

        An attested mobile device authenticated via Apple App Attest.

        - `type: optional "attested_device_actor"`

          default: attested_device_actor

        - `external_client_id: string`

        - `kid_hash: string`

        - `ip_address: optional string or null`

        - `user_agent: optional string or null`

    - `federation_rule_id: string`

      Tagged ID of the archived rule

    - `id: optional string`

      Unique identifier for the activity e.g. 'activity_abcd1234'

    - `created_at: optional string`

      When this activity occurred.

      format: date-time

    - `organization_id: optional string or null`

      Organization ID this activity is associated with

    - `organization_uuid: optional string or null`

      Organization UUID where the activity occurred. Null when the activity is not tied to an organization (for example, login and logout events or calls to the Compliance API).

  - `PlatformFederationRuleCreated object`

    An OIDC federation rule was created, allowing tokens from a federation issuer to authenticate as a service account, a user or an OAuth app. Rules may additionally match on token claims or a condition expression, which are not included in this event.

    - `type: optional "platform_federation_rule_created"`

      default: platform_federation_rule_created

    - `actor: APIActor or UserActor or UnauthenticatedUserActor or 9 more`

      - `APIActor object`

        - `type: optional "api_actor"`

          default: api_actor

        - `api_key_id: string`

        - `ip_address: string`

        - `user_agent: string`

      - `UserActor object`

        - `type: optional "user_actor"`

          default: user_actor

        - `email_address: string`

          format: email

        - `ip_address: string`

        - `user_agent: string`

        - `user_id: string`

      - `UnauthenticatedUserActor object`

        - `type: optional "unauthenticated_user_actor"`

          default: unauthenticated_user_actor

        - `ip_address: string`

        - `user_agent: string`

        - `unauthenticated_email_address: optional string or null`

          format: email

      - `AnthropicActor object`

        - `type: optional "anthropic_actor"`

          default: anthropic_actor

        - `email_address: optional string or null`

          format: email

      - `SystemActor object`

        Automated background processing performed by Anthropic systems, acting
        without a user or customer credential.

        - `type: optional "system_actor"`

          default: system_actor

        - `service: optional string or null`

          Name of the automated process that performed the action, when known.

      - `AgentActor object`

        An agent acting under its own identity rather than a user's.

        - `type: optional "agent_actor"`

          default: agent_actor

        - `agent_id: string`

          The agent's ID, such as "cagt_01HX...".

      - `AdminAPIKeyActor object`

        - `type: optional "admin_api_key_actor"`

          default: admin_api_key_actor

        - `admin_api_key_id: string`

        - `ip_address: string`

        - `user_agent: string`

      - `ServiceAccountActor object`

        - `type: optional "service_account_actor"`

          default: service_account_actor

        - `ip_address: string`

        - `service_account_id: string`

        - `user_agent: string`

      - `ScimDirectorySyncActor object`

        - `type: optional "scim_directory_sync_actor"`

          default: scim_directory_sync_actor

        - `directory_id: string`

        - `workos_event_id: string`

        - `idp_connection_type: optional string or null`

      - `FederatedIdentityActor object`

        A federated external workload authenticated via a verified OIDC token.

        Carries the verified issuer, subject, and audience claims from the
        presented JWT.

        - `type: optional "federated_identity_actor"`

          default: federated_identity_actor

        - `issuer: string`

        - `subject: string`

        - `audience: optional array of string`

        - `ip_address: optional string or null`

        - `user_agent: optional string or null`

      - `FederatedActor object`

        An external identity asserted by a trusted provider — a cloud-provider
        gateway or a customer-registered federation issuer — acting without an
        Anthropic-provisioned account or service account.

        - `type: optional "federated_actor"`

          default: federated_actor

        - `provider: Aws or Azure or Gcp or Oidc`

          - `Aws object`

            Asserting party: the AWS account the organization is bound to.

            - `type: optional "aws"`

              default: aws

            - `account_id: string`

            - `signed_principal: string`

              The AWS-signed ARN of the IAM principal that requested the token.

          - `Azure object`

            Asserting party: the Azure subscription the organization is bound to.

            - `type: optional "azure"`

              default: azure

            - `subscription_id: string`

          - `Gcp object`

            Asserting party: the GCP project the organization is bound to.

            - `type: optional "gcp"`

              default: gcp

            - `project_number: string`

          - `Oidc object`

            Asserting party: a customer-registered OIDC federation issuer.

            - `type: optional "oidc"`

              default: oidc

            - `issuer: optional string or null`

              The federation issuer's URL. Null when the presented credential failed verification.

        - `ip_address: optional string or null`

        - `subject: optional string or null`

          The provider's verified identifier for the caller; its form depends on the provider.

        - `user_agent: optional string or null`

      - `AttestedDeviceActor object`

        An attested mobile device authenticated via Apple App Attest.

        - `type: optional "attested_device_actor"`

          default: attested_device_actor

        - `external_client_id: string`

        - `kid_hash: string`

        - `ip_address: optional string or null`

        - `user_agent: optional string or null`

    - `applies_to_all_workspaces: boolean`

      Whether the rule applies to all workspaces in the organization.

    - `federation_issuer_id: string`

      Tagged ID of the federation issuer the rule trusts

    - `federation_rule_id: string`

      Tagged ID of the created rule, e.g. "fdrl_..."

    - `oauth_scope: string`

      Space-separated OAuth scopes that tokens minted through the rule carry, e.g. "workspace:inference" or "org:admin". Empty when target_type is "oauth_app": such a rule issues no tokens.

    - `target_type: string`

      What the rule authenticates as — typically "service_account", "user" or "oauth_app". An unrecognized kind is recorded verbatim.

    - `id: optional string`

      Unique identifier for the activity e.g. 'activity_abcd1234'

    - `created_at: optional string`

      When this activity occurred.

      format: date-time

    - `match_audience: optional string or null`

      Token audience the rule matches, if one was set.

    - `match_subject_prefix: optional string or null`

      Matcher for the token's `sub` claim, if one was set: exact match unless the value ends with `*`, which makes it a prefix match. An empty value matches any subject. Example: "repo:acme/*".

    - `oauth_app_id: optional string or null`

      Tagged ID of the OAuth app the rule targets, e.g. "clid_...". Only present when target_type is "oauth_app".

    - `organization_id: optional string or null`

      Organization ID this activity is associated with

    - `organization_uuid: optional string or null`

      Organization UUID where the activity occurred. Null when the activity is not tied to an organization (for example, login and logout events or calls to the Compliance API).

    - `target_id: optional string or null`

      Tagged ID of the service account the rule authenticates as, e.g. "svac_...". Absent when target_type is "user": user rules identify the target by token-claim lookup rather than a fixed ID. Also absent when target_type is "oauth_app": oauth_app_id names the app.

    - `target_lookup_attr: optional string or null`

      Name of the rule attribute whose value resolves the target user. Only present when target_type is "user".

    - `workspace_id: optional string or null`

      Tagged ID of the workspace the rule references, if one was set. May be set alongside applies_to_all_workspaces, which takes precedence: the rule then covers every workspace in the organization.

  - `PlatformFederationRuleUpdated object`

    An OIDC federation rule was updated.

    - `type: optional "platform_federation_rule_updated"`

      default: platform_federation_rule_updated

    - `actor: APIActor or UserActor or UnauthenticatedUserActor or 9 more`

      - `APIActor object`

        - `type: optional "api_actor"`

          default: api_actor

        - `api_key_id: string`

        - `ip_address: string`

        - `user_agent: string`

      - `UserActor object`

        - `type: optional "user_actor"`

          default: user_actor

        - `email_address: string`

          format: email

        - `ip_address: string`

        - `user_agent: string`

        - `user_id: string`

      - `UnauthenticatedUserActor object`

        - `type: optional "unauthenticated_user_actor"`

          default: unauthenticated_user_actor

        - `ip_address: string`

        - `user_agent: string`

        - `unauthenticated_email_address: optional string or null`

          format: email

      - `AnthropicActor object`

        - `type: optional "anthropic_actor"`

          default: anthropic_actor

        - `email_address: optional string or null`

          format: email

      - `SystemActor object`

        Automated background processing performed by Anthropic systems, acting
        without a user or customer credential.

        - `type: optional "system_actor"`

          default: system_actor

        - `service: optional string or null`

          Name of the automated process that performed the action, when known.

      - `AgentActor object`

        An agent acting under its own identity rather than a user's.

        - `type: optional "agent_actor"`

          default: agent_actor

        - `agent_id: string`

          The agent's ID, such as "cagt_01HX...".

      - `AdminAPIKeyActor object`

        - `type: optional "admin_api_key_actor"`

          default: admin_api_key_actor

        - `admin_api_key_id: string`

        - `ip_address: string`

        - `user_agent: string`

      - `ServiceAccountActor object`

        - `type: optional "service_account_actor"`

          default: service_account_actor

        - `ip_address: string`

        - `service_account_id: string`

        - `user_agent: string`

      - `ScimDirectorySyncActor object`

        - `type: optional "scim_directory_sync_actor"`

          default: scim_directory_sync_actor

        - `directory_id: string`

        - `workos_event_id: string`

        - `idp_connection_type: optional string or null`

      - `FederatedIdentityActor object`

        A federated external workload authenticated via a verified OIDC token.

        Carries the verified issuer, subject, and audience claims from the
        presented JWT.

        - `type: optional "federated_identity_actor"`

          default: federated_identity_actor

        - `issuer: string`

        - `subject: string`

        - `audience: optional array of string`

        - `ip_address: optional string or null`

        - `user_agent: optional string or null`

      - `FederatedActor object`

        An external identity asserted by a trusted provider — a cloud-provider
        gateway or a customer-registered federation issuer — acting without an
        Anthropic-provisioned account or service account.

        - `type: optional "federated_actor"`

          default: federated_actor

        - `provider: Aws or Azure or Gcp or Oidc`

          - `Aws object`

            Asserting party: the AWS account the organization is bound to.

            - `type: optional "aws"`

              default: aws

            - `account_id: string`

            - `signed_principal: string`

              The AWS-signed ARN of the IAM principal that requested the token.

          - `Azure object`

            Asserting party: the Azure subscription the organization is bound to.

            - `type: optional "azure"`

              default: azure

            - `subscription_id: string`

          - `Gcp object`

            Asserting party: the GCP project the organization is bound to.

            - `type: optional "gcp"`

              default: gcp

            - `project_number: string`

          - `Oidc object`

            Asserting party: a customer-registered OIDC federation issuer.

            - `type: optional "oidc"`

              default: oidc

            - `issuer: optional string or null`

              The federation issuer's URL. Null when the presented credential failed verification.

        - `ip_address: optional string or null`

        - `subject: optional string or null`

          The provider's verified identifier for the caller; its form depends on the provider.

        - `user_agent: optional string or null`

      - `AttestedDeviceActor object`

        An attested mobile device authenticated via Apple App Attest.

        - `type: optional "attested_device_actor"`

          default: attested_device_actor

        - `external_client_id: string`

        - `kid_hash: string`

        - `ip_address: optional string or null`

        - `user_agent: optional string or null`

    - `federation_rule_id: string`

      Tagged ID of the updated rule

    - `id: optional string`

      Unique identifier for the activity e.g. 'activity_abcd1234'

    - `created_at: optional string`

      When this activity occurred.

      format: date-time

    - `organization_id: optional string or null`

      Organization ID this activity is associated with

    - `organization_uuid: optional string or null`

      Organization UUID where the activity occurred. Null when the activity is not tied to an organization (for example, login and logout events or calls to the Compliance API).

    - `updates: optional array of object`

      The field-level changes applied in this update

      - `type: "applies_to_all_workspaces" or "attributes" or "description" or 12 more`

        The OIDC federation rule field that changed

        - `"applies_to_all_workspaces"`

        - `"attributes"`

        - `"description"`

        - `"match_audience"`

        - `"match_claims"`

        - `"match_condition"`

        - `"match_subject_prefix"`

        - `"name"`

        - `"oauth_scope"`

        - `"target_id"`

        - `"target_lookup_attr"`

        - `"target_type"`

        - `"token_lifetime_seconds"`

        - `"unspecified"`

        - `"workspace_id"`

      - `current_value: string`

        Field value immediately after this change

      - `previous_value: string`

        Field value immediately before this change

  - `PlatformFederationRuleWorkspaceAdded object`

    A federation rule was enabled for a workspace.

    - `type: optional "platform_federation_rule_workspace_added"`

      default: platform_federation_rule_workspace_added

    - `actor: APIActor or UserActor or UnauthenticatedUserActor or 9 more`

      - `APIActor object`

        - `type: optional "api_actor"`

          default: api_actor

        - `api_key_id: string`

        - `ip_address: string`

        - `user_agent: string`

      - `UserActor object`

        - `type: optional "user_actor"`

          default: user_actor

        - `email_address: string`

          format: email

        - `ip_address: string`

        - `user_agent: string`

        - `user_id: string`

      - `UnauthenticatedUserActor object`

        - `type: optional "unauthenticated_user_actor"`

          default: unauthenticated_user_actor

        - `ip_address: string`

        - `user_agent: string`

        - `unauthenticated_email_address: optional string or null`

          format: email

      - `AnthropicActor object`

        - `type: optional "anthropic_actor"`

          default: anthropic_actor

        - `email_address: optional string or null`

          format: email

      - `SystemActor object`

        Automated background processing performed by Anthropic systems, acting
        without a user or customer credential.

        - `type: optional "system_actor"`

          default: system_actor

        - `service: optional string or null`

          Name of the automated process that performed the action, when known.

      - `AgentActor object`

        An agent acting under its own identity rather than a user's.

        - `type: optional "agent_actor"`

          default: agent_actor

        - `agent_id: string`

          The agent's ID, such as "cagt_01HX...".

      - `AdminAPIKeyActor object`

        - `type: optional "admin_api_key_actor"`

          default: admin_api_key_actor

        - `admin_api_key_id: string`

        - `ip_address: string`

        - `user_agent: string`

      - `ServiceAccountActor object`

        - `type: optional "service_account_actor"`

          default: service_account_actor

        - `ip_address: string`

        - `service_account_id: string`

        - `user_agent: string`

      - `ScimDirectorySyncActor object`

        - `type: optional "scim_directory_sync_actor"`

          default: scim_directory_sync_actor

        - `directory_id: string`

        - `workos_event_id: string`

        - `idp_connection_type: optional string or null`

      - `FederatedIdentityActor object`

        A federated external workload authenticated via a verified OIDC token.

        Carries the verified issuer, subject, and audience claims from the
        presented JWT.

        - `type: optional "federated_identity_actor"`

          default: federated_identity_actor

        - `issuer: string`

        - `subject: string`

        - `audience: optional array of string`

        - `ip_address: optional string or null`

        - `user_agent: optional string or null`

      - `FederatedActor object`

        An external identity asserted by a trusted provider — a cloud-provider
        gateway or a customer-registered federation issuer — acting without an
        Anthropic-provisioned account or service account.

        - `type: optional "federated_actor"`

          default: federated_actor

        - `provider: Aws or Azure or Gcp or Oidc`

          - `Aws object`

            Asserting party: the AWS account the organization is bound to.

            - `type: optional "aws"`

              default: aws

            - `account_id: string`

            - `signed_principal: string`

              The AWS-signed ARN of the IAM principal that requested the token.

          - `Azure object`

            Asserting party: the Azure subscription the organization is bound to.

            - `type: optional "azure"`

              default: azure

            - `subscription_id: string`

          - `Gcp object`

            Asserting party: the GCP project the organization is bound to.

            - `type: optional "gcp"`

              default: gcp

            - `project_number: string`

          - `Oidc object`

            Asserting party: a customer-registered OIDC federation issuer.

            - `type: optional "oidc"`

              default: oidc

            - `issuer: optional string or null`

              The federation issuer's URL. Null when the presented credential failed verification.

        - `ip_address: optional string or null`

        - `subject: optional string or null`

          The provider's verified identifier for the caller; its form depends on the provider.

        - `user_agent: optional string or null`

      - `AttestedDeviceActor object`

        An attested mobile device authenticated via Apple App Attest.

        - `type: optional "attested_device_actor"`

          default: attested_device_actor

        - `external_client_id: string`

        - `kid_hash: string`

        - `ip_address: optional string or null`

        - `user_agent: optional string or null`

    - `federation_rule_id: string`

      Tagged ID of the federation rule

    - `workspace_id: string`

      Tagged ID of the workspace the rule was enabled for

    - `id: optional string`

      Unique identifier for the activity e.g. 'activity_abcd1234'

    - `created_at: optional string`

      When this activity occurred.

      format: date-time

    - `organization_id: optional string or null`

      Organization ID this activity is associated with

    - `organization_uuid: optional string or null`

      Organization UUID where the activity occurred. Null when the activity is not tied to an organization (for example, login and logout events or calls to the Compliance API).

  - `PlatformFederationRuleWorkspaceRemoved object`

    A federation rule was disabled for a workspace.

    - `type: optional "platform_federation_rule_workspace_removed"`

      default: platform_federation_rule_workspace_removed

    - `actor: APIActor or UserActor or UnauthenticatedUserActor or 9 more`

      - `APIActor object`

        - `type: optional "api_actor"`

          default: api_actor

        - `api_key_id: string`

        - `ip_address: string`

        - `user_agent: string`

      - `UserActor object`

        - `type: optional "user_actor"`

          default: user_actor

        - `email_address: string`

          format: email

        - `ip_address: string`

        - `user_agent: string`

        - `user_id: string`

      - `UnauthenticatedUserActor object`

        - `type: optional "unauthenticated_user_actor"`

          default: unauthenticated_user_actor

        - `ip_address: string`

        - `user_agent: string`

        - `unauthenticated_email_address: optional string or null`

          format: email

      - `AnthropicActor object`

        - `type: optional "anthropic_actor"`

          default: anthropic_actor

        - `email_address: optional string or null`

          format: email

      - `SystemActor object`

        Automated background processing performed by Anthropic systems, acting
        without a user or customer credential.

        - `type: optional "system_actor"`

          default: system_actor

        - `service: optional string or null`

          Name of the automated process that performed the action, when known.

      - `AgentActor object`

        An agent acting under its own identity rather than a user's.

        - `type: optional "agent_actor"`

          default: agent_actor

        - `agent_id: string`

          The agent's ID, such as "cagt_01HX...".

      - `AdminAPIKeyActor object`

        - `type: optional "admin_api_key_actor"`

          default: admin_api_key_actor

        - `admin_api_key_id: string`

        - `ip_address: string`

        - `user_agent: string`

      - `ServiceAccountActor object`

        - `type: optional "service_account_actor"`

          default: service_account_actor

        - `ip_address: string`

        - `service_account_id: string`

        - `user_agent: string`

      - `ScimDirectorySyncActor object`

        - `type: optional "scim_directory_sync_actor"`

          default: scim_directory_sync_actor

        - `directory_id: string`

        - `workos_event_id: string`

        - `idp_connection_type: optional string or null`

      - `FederatedIdentityActor object`

        A federated external workload authenticated via a verified OIDC token.

        Carries the verified issuer, subject, and audience claims from the
        presented JWT.

        - `type: optional "federated_identity_actor"`

          default: federated_identity_actor

        - `issuer: string`

        - `subject: string`

        - `audience: optional array of string`

        - `ip_address: optional string or null`

        - `user_agent: optional string or null`

      - `FederatedActor object`

        An external identity asserted by a trusted provider — a cloud-provider
        gateway or a customer-registered federation issuer — acting without an
        Anthropic-provisioned account or service account.

        - `type: optional "federated_actor"`

          default: federated_actor

        - `provider: Aws or Azure or Gcp or Oidc`

          - `Aws object`

            Asserting party: the AWS account the organization is bound to.

            - `type: optional "aws"`

              default: aws

            - `account_id: string`

            - `signed_principal: string`

              The AWS-signed ARN of the IAM principal that requested the token.

          - `Azure object`

            Asserting party: the Azure subscription the organization is bound to.

            - `type: optional "azure"`

              default: azure

            - `subscription_id: string`

          - `Gcp object`

            Asserting party: the GCP project the organization is bound to.

            - `type: optional "gcp"`

              default: gcp

            - `project_number: string`

          - `Oidc object`

            Asserting party: a customer-registered OIDC federation issuer.

            - `type: optional "oidc"`

              default: oidc

            - `issuer: optional string or null`

              The federation issuer's URL. Null when the presented credential failed verification.

        - `ip_address: optional string or null`

        - `subject: optional string or null`

          The provider's verified identifier for the caller; its form depends on the provider.

        - `user_agent: optional string or null`

      - `AttestedDeviceActor object`

        An attested mobile device authenticated via Apple App Attest.

        - `type: optional "attested_device_actor"`

          default: attested_device_actor

        - `external_client_id: string`

        - `kid_hash: string`

        - `ip_address: optional string or null`

        - `user_agent: optional string or null`

    - `federation_rule_id: string`

      Tagged ID of the federation rule

    - `workspace_id: string`

      Tagged ID of the workspace the rule was disabled for

    - `id: optional string`

      Unique identifier for the activity e.g. 'activity_abcd1234'

    - `created_at: optional string`

      When this activity occurred.

      format: date-time

    - `organization_id: optional string or null`

      Organization ID this activity is associated with

    - `organization_uuid: optional string or null`

      Organization UUID where the activity occurred. Null when the activity is not tied to an organization (for example, login and logout events or calls to the Compliance API).

  - `PlatformFileContentDownloaded object`

    Activity logged when file content is downloaded via GET /v1/files/{file_id}/content.

    - `type: optional "platform_file_content_downloaded"`

      default: platform_file_content_downloaded

    - `actor: APIActor or UserActor or UnauthenticatedUserActor or 9 more`

      - `APIActor object`

        - `type: optional "api_actor"`

          default: api_actor

        - `api_key_id: string`

        - `ip_address: string`

        - `user_agent: string`

      - `UserActor object`

        - `type: optional "user_actor"`

          default: user_actor

        - `email_address: string`

          format: email

        - `ip_address: string`

        - `user_agent: string`

        - `user_id: string`

      - `UnauthenticatedUserActor object`

        - `type: optional "unauthenticated_user_actor"`

          default: unauthenticated_user_actor

        - `ip_address: string`

        - `user_agent: string`

        - `unauthenticated_email_address: optional string or null`

          format: email

      - `AnthropicActor object`

        - `type: optional "anthropic_actor"`

          default: anthropic_actor

        - `email_address: optional string or null`

          format: email

      - `SystemActor object`

        Automated background processing performed by Anthropic systems, acting
        without a user or customer credential.

        - `type: optional "system_actor"`

          default: system_actor

        - `service: optional string or null`

          Name of the automated process that performed the action, when known.

      - `AgentActor object`

        An agent acting under its own identity rather than a user's.

        - `type: optional "agent_actor"`

          default: agent_actor

        - `agent_id: string`

          The agent's ID, such as "cagt_01HX...".

      - `AdminAPIKeyActor object`

        - `type: optional "admin_api_key_actor"`

          default: admin_api_key_actor

        - `admin_api_key_id: string`

        - `ip_address: string`

        - `user_agent: string`

      - `ServiceAccountActor object`

        - `type: optional "service_account_actor"`

          default: service_account_actor

        - `ip_address: string`

        - `service_account_id: string`

        - `user_agent: string`

      - `ScimDirectorySyncActor object`

        - `type: optional "scim_directory_sync_actor"`

          default: scim_directory_sync_actor

        - `directory_id: string`

        - `workos_event_id: string`

        - `idp_connection_type: optional string or null`

      - `FederatedIdentityActor object`

        A federated external workload authenticated via a verified OIDC token.

        Carries the verified issuer, subject, and audience claims from the
        presented JWT.

        - `type: optional "federated_identity_actor"`

          default: federated_identity_actor

        - `issuer: string`

        - `subject: string`

        - `audience: optional array of string`

        - `ip_address: optional string or null`

        - `user_agent: optional string or null`

      - `FederatedActor object`

        An external identity asserted by a trusted provider — a cloud-provider
        gateway or a customer-registered federation issuer — acting without an
        Anthropic-provisioned account or service account.

        - `type: optional "federated_actor"`

          default: federated_actor

        - `provider: Aws or Azure or Gcp or Oidc`

          - `Aws object`

            Asserting party: the AWS account the organization is bound to.

            - `type: optional "aws"`

              default: aws

            - `account_id: string`

            - `signed_principal: string`

              The AWS-signed ARN of the IAM principal that requested the token.

          - `Azure object`

            Asserting party: the Azure subscription the organization is bound to.

            - `type: optional "azure"`

              default: azure

            - `subscription_id: string`

          - `Gcp object`

            Asserting party: the GCP project the organization is bound to.

            - `type: optional "gcp"`

              default: gcp

            - `project_number: string`

          - `Oidc object`

            Asserting party: a customer-registered OIDC federation issuer.

            - `type: optional "oidc"`

              default: oidc

            - `issuer: optional string or null`

              The federation issuer's URL. Null when the presented credential failed verification.

        - `ip_address: optional string or null`

        - `subject: optional string or null`

          The provider's verified identifier for the caller; its form depends on the provider.

        - `user_agent: optional string or null`

      - `AttestedDeviceActor object`

        An attested mobile device authenticated via Apple App Attest.

        - `type: optional "attested_device_actor"`

          default: attested_device_actor

        - `external_client_id: string`

        - `kid_hash: string`

        - `ip_address: optional string or null`

        - `user_agent: optional string or null`

    - `file_id: string`

      The tagged ID of the downloaded file

    - `id: optional string`

      Unique identifier for the activity e.g. 'activity_abcd1234'

    - `created_at: optional string`

      When this activity occurred.

      format: date-time

    - `organization_id: optional string or null`

      Organization ID this activity is associated with

    - `organization_uuid: optional string or null`

      Organization UUID where the activity occurred. Null when the activity is not tied to an organization (for example, login and logout events or calls to the Compliance API).

  - `PlatformFileDeleted object`

    Activity logged when a file is deleted via DELETE /v1/files/{file_id}.

    - `type: optional "platform_file_deleted"`

      default: platform_file_deleted

    - `actor: APIActor or UserActor or UnauthenticatedUserActor or 9 more`

      - `APIActor object`

        - `type: optional "api_actor"`

          default: api_actor

        - `api_key_id: string`

        - `ip_address: string`

        - `user_agent: string`

      - `UserActor object`

        - `type: optional "user_actor"`

          default: user_actor

        - `email_address: string`

          format: email

        - `ip_address: string`

        - `user_agent: string`

        - `user_id: string`

      - `UnauthenticatedUserActor object`

        - `type: optional "unauthenticated_user_actor"`

          default: unauthenticated_user_actor

        - `ip_address: string`

        - `user_agent: string`

        - `unauthenticated_email_address: optional string or null`

          format: email

      - `AnthropicActor object`

        - `type: optional "anthropic_actor"`

          default: anthropic_actor

        - `email_address: optional string or null`

          format: email

      - `SystemActor object`

        Automated background processing performed by Anthropic systems, acting
        without a user or customer credential.

        - `type: optional "system_actor"`

          default: system_actor

        - `service: optional string or null`

          Name of the automated process that performed the action, when known.

      - `AgentActor object`

        An agent acting under its own identity rather than a user's.

        - `type: optional "agent_actor"`

          default: agent_actor

        - `agent_id: string`

          The agent's ID, such as "cagt_01HX...".

      - `AdminAPIKeyActor object`

        - `type: optional "admin_api_key_actor"`

          default: admin_api_key_actor

        - `admin_api_key_id: string`

        - `ip_address: string`

        - `user_agent: string`

      - `ServiceAccountActor object`

        - `type: optional "service_account_actor"`

          default: service_account_actor

        - `ip_address: string`

        - `service_account_id: string`

        - `user_agent: string`

      - `ScimDirectorySyncActor object`

        - `type: optional "scim_directory_sync_actor"`

          default: scim_directory_sync_actor

        - `directory_id: string`

        - `workos_event_id: string`

        - `idp_connection_type: optional string or null`

      - `FederatedIdentityActor object`

        A federated external workload authenticated via a verified OIDC token.

        Carries the verified issuer, subject, and audience claims from the
        presented JWT.

        - `type: optional "federated_identity_actor"`

          default: federated_identity_actor

        - `issuer: string`

        - `subject: string`

        - `audience: optional array of string`

        - `ip_address: optional string or null`

        - `user_agent: optional string or null`

      - `FederatedActor object`

        An external identity asserted by a trusted provider — a cloud-provider
        gateway or a customer-registered federation issuer — acting without an
        Anthropic-provisioned account or service account.

        - `type: optional "federated_actor"`

          default: federated_actor

        - `provider: Aws or Azure or Gcp or Oidc`

          - `Aws object`

            Asserting party: the AWS account the organization is bound to.

            - `type: optional "aws"`

              default: aws

            - `account_id: string`

            - `signed_principal: string`

              The AWS-signed ARN of the IAM principal that requested the token.

          - `Azure object`

            Asserting party: the Azure subscription the organization is bound to.

            - `type: optional "azure"`

              default: azure

            - `subscription_id: string`

          - `Gcp object`

            Asserting party: the GCP project the organization is bound to.

            - `type: optional "gcp"`

              default: gcp

            - `project_number: string`

          - `Oidc object`

            Asserting party: a customer-registered OIDC federation issuer.

            - `type: optional "oidc"`

              default: oidc

            - `issuer: optional string or null`

              The federation issuer's URL. Null when the presented credential failed verification.

        - `ip_address: optional string or null`

        - `subject: optional string or null`

          The provider's verified identifier for the caller; its form depends on the provider.

        - `user_agent: optional string or null`

      - `AttestedDeviceActor object`

        An attested mobile device authenticated via Apple App Attest.

        - `type: optional "attested_device_actor"`

          default: attested_device_actor

        - `external_client_id: string`

        - `kid_hash: string`

        - `ip_address: optional string or null`

        - `user_agent: optional string or null`

    - `file_id: string`

      The tagged ID of the deleted file

    - `id: optional string`

      Unique identifier for the activity e.g. 'activity_abcd1234'

    - `created_at: optional string`

      When this activity occurred.

      format: date-time

    - `organization_id: optional string or null`

      Organization ID this activity is associated with

    - `organization_uuid: optional string or null`

      Organization UUID where the activity occurred. Null when the activity is not tied to an organization (for example, login and logout events or calls to the Compliance API).

  - `PlatformFileUploaded object`

    Activity logged when a file is uploaded via POST /v1/files.

    - `type: optional "platform_file_uploaded"`

      default: platform_file_uploaded

    - `actor: APIActor or UserActor or UnauthenticatedUserActor or 9 more`

      - `APIActor object`

        - `type: optional "api_actor"`

          default: api_actor

        - `api_key_id: string`

        - `ip_address: string`

        - `user_agent: string`

      - `UserActor object`

        - `type: optional "user_actor"`

          default: user_actor

        - `email_address: string`

          format: email

        - `ip_address: string`

        - `user_agent: string`

        - `user_id: string`

      - `UnauthenticatedUserActor object`

        - `type: optional "unauthenticated_user_actor"`

          default: unauthenticated_user_actor

        - `ip_address: string`

        - `user_agent: string`

        - `unauthenticated_email_address: optional string or null`

          format: email

      - `AnthropicActor object`

        - `type: optional "anthropic_actor"`

          default: anthropic_actor

        - `email_address: optional string or null`

          format: email

      - `SystemActor object`

        Automated background processing performed by Anthropic systems, acting
        without a user or customer credential.

        - `type: optional "system_actor"`

          default: system_actor

        - `service: optional string or null`

          Name of the automated process that performed the action, when known.

      - `AgentActor object`

        An agent acting under its own identity rather than a user's.

        - `type: optional "agent_actor"`

          default: agent_actor

        - `agent_id: string`

          The agent's ID, such as "cagt_01HX...".

      - `AdminAPIKeyActor object`

        - `type: optional "admin_api_key_actor"`

          default: admin_api_key_actor

        - `admin_api_key_id: string`

        - `ip_address: string`

        - `user_agent: string`

      - `ServiceAccountActor object`

        - `type: optional "service_account_actor"`

          default: service_account_actor

        - `ip_address: string`

        - `service_account_id: string`

        - `user_agent: string`

      - `ScimDirectorySyncActor object`

        - `type: optional "scim_directory_sync_actor"`

          default: scim_directory_sync_actor

        - `directory_id: string`

        - `workos_event_id: string`

        - `idp_connection_type: optional string or null`

      - `FederatedIdentityActor object`

        A federated external workload authenticated via a verified OIDC token.

        Carries the verified issuer, subject, and audience claims from the
        presented JWT.

        - `type: optional "federated_identity_actor"`

          default: federated_identity_actor

        - `issuer: string`

        - `subject: string`

        - `audience: optional array of string`

        - `ip_address: optional string or null`

        - `user_agent: optional string or null`

      - `FederatedActor object`

        An external identity asserted by a trusted provider — a cloud-provider
        gateway or a customer-registered federation issuer — acting without an
        Anthropic-provisioned account or service account.

        - `type: optional "federated_actor"`

          default: federated_actor

        - `provider: Aws or Azure or Gcp or Oidc`

          - `Aws object`

            Asserting party: the AWS account the organization is bound to.

            - `type: optional "aws"`

              default: aws

            - `account_id: string`

            - `signed_principal: string`

              The AWS-signed ARN of the IAM principal that requested the token.

          - `Azure object`

            Asserting party: the Azure subscription the organization is bound to.

            - `type: optional "azure"`

              default: azure

            - `subscription_id: string`

          - `Gcp object`

            Asserting party: the GCP project the organization is bound to.

            - `type: optional "gcp"`

              default: gcp

            - `project_number: string`

          - `Oidc object`

            Asserting party: a customer-registered OIDC federation issuer.

            - `type: optional "oidc"`

              default: oidc

            - `issuer: optional string or null`

              The federation issuer's URL. Null when the presented credential failed verification.

        - `ip_address: optional string or null`

        - `subject: optional string or null`

          The provider's verified identifier for the caller; its form depends on the provider.

        - `user_agent: optional string or null`

      - `AttestedDeviceActor object`

        An attested mobile device authenticated via Apple App Attest.

        - `type: optional "attested_device_actor"`

          default: attested_device_actor

        - `external_client_id: string`

        - `kid_hash: string`

        - `ip_address: optional string or null`

        - `user_agent: optional string or null`

    - `file_id: string`

      The tagged ID of the uploaded file

    - `id: optional string`

      Unique identifier for the activity e.g. 'activity_abcd1234'

    - `created_at: optional string`

      When this activity occurred.

      format: date-time

    - `organization_id: optional string or null`

      Organization ID this activity is associated with

    - `organization_uuid: optional string or null`

      Organization UUID where the activity occurred. Null when the activity is not tied to an organization (for example, login and logout events or calls to the Compliance API).

    - `session_id: optional string or null`

      The tagged session ID (agent-api only)

  - `PlatformGoogleManagedProjectDataControlsUpdated object`

    The Google-managed data controls of a Google Cloud project were updated.

    - `type: optional "platform_google_managed_project_data_controls_updated"`

      default: platform_google_managed_project_data_controls_updated

    - `actor: APIActor or UserActor or UnauthenticatedUserActor or 9 more`

      - `APIActor object`

        - `type: optional "api_actor"`

          default: api_actor

        - `api_key_id: string`

        - `ip_address: string`

        - `user_agent: string`

      - `UserActor object`

        - `type: optional "user_actor"`

          default: user_actor

        - `email_address: string`

          format: email

        - `ip_address: string`

        - `user_agent: string`

        - `user_id: string`

      - `UnauthenticatedUserActor object`

        - `type: optional "unauthenticated_user_actor"`

          default: unauthenticated_user_actor

        - `ip_address: string`

        - `user_agent: string`

        - `unauthenticated_email_address: optional string or null`

          format: email

      - `AnthropicActor object`

        - `type: optional "anthropic_actor"`

          default: anthropic_actor

        - `email_address: optional string or null`

          format: email

      - `SystemActor object`

        Automated background processing performed by Anthropic systems, acting
        without a user or customer credential.

        - `type: optional "system_actor"`

          default: system_actor

        - `service: optional string or null`

          Name of the automated process that performed the action, when known.

      - `AgentActor object`

        An agent acting under its own identity rather than a user's.

        - `type: optional "agent_actor"`

          default: agent_actor

        - `agent_id: string`

          The agent's ID, such as "cagt_01HX...".

      - `AdminAPIKeyActor object`

        - `type: optional "admin_api_key_actor"`

          default: admin_api_key_actor

        - `admin_api_key_id: string`

        - `ip_address: string`

        - `user_agent: string`

      - `ServiceAccountActor object`

        - `type: optional "service_account_actor"`

          default: service_account_actor

        - `ip_address: string`

        - `service_account_id: string`

        - `user_agent: string`

      - `ScimDirectorySyncActor object`

        - `type: optional "scim_directory_sync_actor"`

          default: scim_directory_sync_actor

        - `directory_id: string`

        - `workos_event_id: string`

        - `idp_connection_type: optional string or null`

      - `FederatedIdentityActor object`

        A federated external workload authenticated via a verified OIDC token.

        Carries the verified issuer, subject, and audience claims from the
        presented JWT.

        - `type: optional "federated_identity_actor"`

          default: federated_identity_actor

        - `issuer: string`

        - `subject: string`

        - `audience: optional array of string`

        - `ip_address: optional string or null`

        - `user_agent: optional string or null`

      - `FederatedActor object`

        An external identity asserted by a trusted provider — a cloud-provider
        gateway or a customer-registered federation issuer — acting without an
        Anthropic-provisioned account or service account.

        - `type: optional "federated_actor"`

          default: federated_actor

        - `provider: Aws or Azure or Gcp or Oidc`

          - `Aws object`

            Asserting party: the AWS account the organization is bound to.

            - `type: optional "aws"`

              default: aws

            - `account_id: string`

            - `signed_principal: string`

              The AWS-signed ARN of the IAM principal that requested the token.

          - `Azure object`

            Asserting party: the Azure subscription the organization is bound to.

            - `type: optional "azure"`

              default: azure

            - `subscription_id: string`

          - `Gcp object`

            Asserting party: the GCP project the organization is bound to.

            - `type: optional "gcp"`

              default: gcp

            - `project_number: string`

          - `Oidc object`

            Asserting party: a customer-registered OIDC federation issuer.

            - `type: optional "oidc"`

              default: oidc

            - `issuer: optional string or null`

              The federation issuer's URL. Null when the presented credential failed verification.

        - `ip_address: optional string or null`

        - `subject: optional string or null`

          The provider's verified identifier for the caller; its form depends on the provider.

        - `user_agent: optional string or null`

      - `AttestedDeviceActor object`

        An attested mobile device authenticated via Apple App Attest.

        - `type: optional "attested_device_actor"`

          default: attested_device_actor

        - `external_client_id: string`

        - `kid_hash: string`

        - `ip_address: optional string or null`

        - `user_agent: optional string or null`

    - `gcp_project_number: string`

      Number of the Google Cloud project whose data controls were updated

    - `id: optional string`

      Unique identifier for the activity e.g. 'activity_abcd1234'

    - `created_at: optional string`

      When this activity occurred.

      format: date-time

    - `organization_id: optional string or null`

      Organization ID this activity is associated with

    - `organization_uuid: optional string or null`

      Organization UUID where the activity occurred. Null when the activity is not tied to an organization (for example, login and logout events or calls to the Compliance API).

    - `updates: optional array of object`

      The changes applied in this update

      - `type: "cmek_external_key_id" or "storage_bucket" or "unspecified"`

        The setting that changed

        - `"cmek_external_key_id"`

          The customer-managed encryption key configured for the region changed. `previous_value` and `current_value` are the IDs of the old and new External Keys.

        - `"storage_bucket"`

          The Cloud Storage bucket configured for the region changed. `previous_value` and `current_value` are the numbers of the Google Cloud projects that hold the old and new buckets, and are equal when both buckets are in one project.

        - `"unspecified"`

          Not used. No activity is recorded with this value.

      - `region: string`

        Region code the setting applies to, for example `us`

      - `current_value: optional string or null`

        Setting value immediately after this change; absent when the region has no value

      - `previous_value: optional string or null`

        Setting value immediately before this change; absent when the region had no value

  - `PlatformMemoryCreated object`

    An agent memory document was created.

    - `type: optional "platform_memory_created"`

      default: platform_memory_created

    - `actor: APIActor or UserActor or UnauthenticatedUserActor or 9 more`

      - `APIActor object`

        - `type: optional "api_actor"`

          default: api_actor

        - `api_key_id: string`

        - `ip_address: string`

        - `user_agent: string`

      - `UserActor object`

        - `type: optional "user_actor"`

          default: user_actor

        - `email_address: string`

          format: email

        - `ip_address: string`

        - `user_agent: string`

        - `user_id: string`

      - `UnauthenticatedUserActor object`

        - `type: optional "unauthenticated_user_actor"`

          default: unauthenticated_user_actor

        - `ip_address: string`

        - `user_agent: string`

        - `unauthenticated_email_address: optional string or null`

          format: email

      - `AnthropicActor object`

        - `type: optional "anthropic_actor"`

          default: anthropic_actor

        - `email_address: optional string or null`

          format: email

      - `SystemActor object`

        Automated background processing performed by Anthropic systems, acting
        without a user or customer credential.

        - `type: optional "system_actor"`

          default: system_actor

        - `service: optional string or null`

          Name of the automated process that performed the action, when known.

      - `AgentActor object`

        An agent acting under its own identity rather than a user's.

        - `type: optional "agent_actor"`

          default: agent_actor

        - `agent_id: string`

          The agent's ID, such as "cagt_01HX...".

      - `AdminAPIKeyActor object`

        - `type: optional "admin_api_key_actor"`

          default: admin_api_key_actor

        - `admin_api_key_id: string`

        - `ip_address: string`

        - `user_agent: string`

      - `ServiceAccountActor object`

        - `type: optional "service_account_actor"`

          default: service_account_actor

        - `ip_address: string`

        - `service_account_id: string`

        - `user_agent: string`

      - `ScimDirectorySyncActor object`

        - `type: optional "scim_directory_sync_actor"`

          default: scim_directory_sync_actor

        - `directory_id: string`

        - `workos_event_id: string`

        - `idp_connection_type: optional string or null`

      - `FederatedIdentityActor object`

        A federated external workload authenticated via a verified OIDC token.

        Carries the verified issuer, subject, and audience claims from the
        presented JWT.

        - `type: optional "federated_identity_actor"`

          default: federated_identity_actor

        - `issuer: string`

        - `subject: string`

        - `audience: optional array of string`

        - `ip_address: optional string or null`

        - `user_agent: optional string or null`

      - `FederatedActor object`

        An external identity asserted by a trusted provider — a cloud-provider
        gateway or a customer-registered federation issuer — acting without an
        Anthropic-provisioned account or service account.

        - `type: optional "federated_actor"`

          default: federated_actor

        - `provider: Aws or Azure or Gcp or Oidc`

          - `Aws object`

            Asserting party: the AWS account the organization is bound to.

            - `type: optional "aws"`

              default: aws

            - `account_id: string`

            - `signed_principal: string`

              The AWS-signed ARN of the IAM principal that requested the token.

          - `Azure object`

            Asserting party: the Azure subscription the organization is bound to.

            - `type: optional "azure"`

              default: azure

            - `subscription_id: string`

          - `Gcp object`

            Asserting party: the GCP project the organization is bound to.

            - `type: optional "gcp"`

              default: gcp

            - `project_number: string`

          - `Oidc object`

            Asserting party: a customer-registered OIDC federation issuer.

            - `type: optional "oidc"`

              default: oidc

            - `issuer: optional string or null`

              The federation issuer's URL. Null when the presented credential failed verification.

        - `ip_address: optional string or null`

        - `subject: optional string or null`

          The provider's verified identifier for the caller; its form depends on the provider.

        - `user_agent: optional string or null`

      - `AttestedDeviceActor object`

        An attested mobile device authenticated via Apple App Attest.

        - `type: optional "attested_device_actor"`

          default: attested_device_actor

        - `external_client_id: string`

        - `kid_hash: string`

        - `ip_address: optional string or null`

        - `user_agent: optional string or null`

    - `memory_id: string`

      Tagged memory ID, e.g. "mem_01HX...".

    - `memory_store_id: string`

      Tagged ID of the memory store the memory belongs to, e.g. "memstore_01HX...".

    - `id: optional string`

      Unique identifier for the activity e.g. 'activity_abcd1234'

    - `created_at: optional string`

      When this activity occurred.

      format: date-time

    - `memory_version_id: optional string or null`

      Tagged ID of the memory version produced by this change, e.g. "memver_01HX...". Links this event to the version history.

    - `organization_id: optional string or null`

      Organization ID this activity is associated with

    - `organization_uuid: optional string or null`

      Organization UUID where the activity occurred. Null when the activity is not tied to an organization (for example, login and logout events or calls to the Compliance API).

    - `workspace_id: optional string or null`

      Tagged ID of the workspace the request was scoped to, e.g. "wrkspc_01HX...". For organization-scoped credentials this is the organization's default workspace. May differ from the workspace the store was created in when the store is account-scoped.

  - `PlatformMemoryDeleted object`

    An agent memory document was deleted.

    - `type: optional "platform_memory_deleted"`

      default: platform_memory_deleted

    - `actor: APIActor or UserActor or UnauthenticatedUserActor or 9 more`

      - `APIActor object`

        - `type: optional "api_actor"`

          default: api_actor

        - `api_key_id: string`

        - `ip_address: string`

        - `user_agent: string`

      - `UserActor object`

        - `type: optional "user_actor"`

          default: user_actor

        - `email_address: string`

          format: email

        - `ip_address: string`

        - `user_agent: string`

        - `user_id: string`

      - `UnauthenticatedUserActor object`

        - `type: optional "unauthenticated_user_actor"`

          default: unauthenticated_user_actor

        - `ip_address: string`

        - `user_agent: string`

        - `unauthenticated_email_address: optional string or null`

          format: email

      - `AnthropicActor object`

        - `type: optional "anthropic_actor"`

          default: anthropic_actor

        - `email_address: optional string or null`

          format: email

      - `SystemActor object`

        Automated background processing performed by Anthropic systems, acting
        without a user or customer credential.

        - `type: optional "system_actor"`

          default: system_actor

        - `service: optional string or null`

          Name of the automated process that performed the action, when known.

      - `AgentActor object`

        An agent acting under its own identity rather than a user's.

        - `type: optional "agent_actor"`

          default: agent_actor

        - `agent_id: string`

          The agent's ID, such as "cagt_01HX...".

      - `AdminAPIKeyActor object`

        - `type: optional "admin_api_key_actor"`

          default: admin_api_key_actor

        - `admin_api_key_id: string`

        - `ip_address: string`

        - `user_agent: string`

      - `ServiceAccountActor object`

        - `type: optional "service_account_actor"`

          default: service_account_actor

        - `ip_address: string`

        - `service_account_id: string`

        - `user_agent: string`

      - `ScimDirectorySyncActor object`

        - `type: optional "scim_directory_sync_actor"`

          default: scim_directory_sync_actor

        - `directory_id: string`

        - `workos_event_id: string`

        - `idp_connection_type: optional string or null`

      - `FederatedIdentityActor object`

        A federated external workload authenticated via a verified OIDC token.

        Carries the verified issuer, subject, and audience claims from the
        presented JWT.

        - `type: optional "federated_identity_actor"`

          default: federated_identity_actor

        - `issuer: string`

        - `subject: string`

        - `audience: optional array of string`

        - `ip_address: optional string or null`

        - `user_agent: optional string or null`

      - `FederatedActor object`

        An external identity asserted by a trusted provider — a cloud-provider
        gateway or a customer-registered federation issuer — acting without an
        Anthropic-provisioned account or service account.

        - `type: optional "federated_actor"`

          default: federated_actor

        - `provider: Aws or Azure or Gcp or Oidc`

          - `Aws object`

            Asserting party: the AWS account the organization is bound to.

            - `type: optional "aws"`

              default: aws

            - `account_id: string`

            - `signed_principal: string`

              The AWS-signed ARN of the IAM principal that requested the token.

          - `Azure object`

            Asserting party: the Azure subscription the organization is bound to.

            - `type: optional "azure"`

              default: azure

            - `subscription_id: string`

          - `Gcp object`

            Asserting party: the GCP project the organization is bound to.

            - `type: optional "gcp"`

              default: gcp

            - `project_number: string`

          - `Oidc object`

            Asserting party: a customer-registered OIDC federation issuer.

            - `type: optional "oidc"`

              default: oidc

            - `issuer: optional string or null`

              The federation issuer's URL. Null when the presented credential failed verification.

        - `ip_address: optional string or null`

        - `subject: optional string or null`

          The provider's verified identifier for the caller; its form depends on the provider.

        - `user_agent: optional string or null`

      - `AttestedDeviceActor object`

        An attested mobile device authenticated via Apple App Attest.

        - `type: optional "attested_device_actor"`

          default: attested_device_actor

        - `external_client_id: string`

        - `kid_hash: string`

        - `ip_address: optional string or null`

        - `user_agent: optional string or null`

    - `memory_id: string`

      Tagged memory ID, e.g. "mem_01HX...".

    - `memory_store_id: string`

      Tagged ID of the memory store the memory belongs to, e.g. "memstore_01HX...".

    - `id: optional string`

      Unique identifier for the activity e.g. 'activity_abcd1234'

    - `created_at: optional string`

      When this activity occurred.

      format: date-time

    - `memory_version_id: optional string or null`

      Tagged ID of the memory version produced by this change — the deletion tombstone, e.g. "memver_01HX...". Links this event to the version history.

    - `organization_id: optional string or null`

      Organization ID this activity is associated with

    - `organization_uuid: optional string or null`

      Organization UUID where the activity occurred. Null when the activity is not tied to an organization (for example, login and logout events or calls to the Compliance API).

    - `workspace_id: optional string or null`

      Tagged ID of the workspace the request was scoped to, e.g. "wrkspc_01HX...". For organization-scoped credentials this is the organization's default workspace. May differ from the workspace the store was created in when the store is account-scoped.

  - `PlatformMemoryStoreArchived object`

    An agent memory store was archived. Archived stores reject new memory writes and cannot be attached to new sessions; deletion and redaction remain permitted for privacy scrubbing.

    - `type: optional "platform_memory_store_archived"`

      default: platform_memory_store_archived

    - `actor: APIActor or UserActor or UnauthenticatedUserActor or 9 more`

      - `APIActor object`

        - `type: optional "api_actor"`

          default: api_actor

        - `api_key_id: string`

        - `ip_address: string`

        - `user_agent: string`

      - `UserActor object`

        - `type: optional "user_actor"`

          default: user_actor

        - `email_address: string`

          format: email

        - `ip_address: string`

        - `user_agent: string`

        - `user_id: string`

      - `UnauthenticatedUserActor object`

        - `type: optional "unauthenticated_user_actor"`

          default: unauthenticated_user_actor

        - `ip_address: string`

        - `user_agent: string`

        - `unauthenticated_email_address: optional string or null`

          format: email

      - `AnthropicActor object`

        - `type: optional "anthropic_actor"`

          default: anthropic_actor

        - `email_address: optional string or null`

          format: email

      - `SystemActor object`

        Automated background processing performed by Anthropic systems, acting
        without a user or customer credential.

        - `type: optional "system_actor"`

          default: system_actor

        - `service: optional string or null`

          Name of the automated process that performed the action, when known.

      - `AgentActor object`

        An agent acting under its own identity rather than a user's.

        - `type: optional "agent_actor"`

          default: agent_actor

        - `agent_id: string`

          The agent's ID, such as "cagt_01HX...".

      - `AdminAPIKeyActor object`

        - `type: optional "admin_api_key_actor"`

          default: admin_api_key_actor

        - `admin_api_key_id: string`

        - `ip_address: string`

        - `user_agent: string`

      - `ServiceAccountActor object`

        - `type: optional "service_account_actor"`

          default: service_account_actor

        - `ip_address: string`

        - `service_account_id: string`

        - `user_agent: string`

      - `ScimDirectorySyncActor object`

        - `type: optional "scim_directory_sync_actor"`

          default: scim_directory_sync_actor

        - `directory_id: string`

        - `workos_event_id: string`

        - `idp_connection_type: optional string or null`

      - `FederatedIdentityActor object`

        A federated external workload authenticated via a verified OIDC token.

        Carries the verified issuer, subject, and audience claims from the
        presented JWT.

        - `type: optional "federated_identity_actor"`

          default: federated_identity_actor

        - `issuer: string`

        - `subject: string`

        - `audience: optional array of string`

        - `ip_address: optional string or null`

        - `user_agent: optional string or null`

      - `FederatedActor object`

        An external identity asserted by a trusted provider — a cloud-provider
        gateway or a customer-registered federation issuer — acting without an
        Anthropic-provisioned account or service account.

        - `type: optional "federated_actor"`

          default: federated_actor

        - `provider: Aws or Azure or Gcp or Oidc`

          - `Aws object`

            Asserting party: the AWS account the organization is bound to.

            - `type: optional "aws"`

              default: aws

            - `account_id: string`

            - `signed_principal: string`

              The AWS-signed ARN of the IAM principal that requested the token.

          - `Azure object`

            Asserting party: the Azure subscription the organization is bound to.

            - `type: optional "azure"`

              default: azure

            - `subscription_id: string`

          - `Gcp object`

            Asserting party: the GCP project the organization is bound to.

            - `type: optional "gcp"`

              default: gcp

            - `project_number: string`

          - `Oidc object`

            Asserting party: a customer-registered OIDC federation issuer.

            - `type: optional "oidc"`

              default: oidc

            - `issuer: optional string or null`

              The federation issuer's URL. Null when the presented credential failed verification.

        - `ip_address: optional string or null`

        - `subject: optional string or null`

          The provider's verified identifier for the caller; its form depends on the provider.

        - `user_agent: optional string or null`

      - `AttestedDeviceActor object`

        An attested mobile device authenticated via Apple App Attest.

        - `type: optional "attested_device_actor"`

          default: attested_device_actor

        - `external_client_id: string`

        - `kid_hash: string`

        - `ip_address: optional string or null`

        - `user_agent: optional string or null`

    - `memory_store_id: string`

      Tagged memory store ID, e.g. "memstore_01HX...".

    - `id: optional string`

      Unique identifier for the activity e.g. 'activity_abcd1234'

    - `created_at: optional string`

      When this activity occurred.

      format: date-time

    - `organization_id: optional string or null`

      Organization ID this activity is associated with

    - `organization_uuid: optional string or null`

      Organization UUID where the activity occurred. Null when the activity is not tied to an organization (for example, login and logout events or calls to the Compliance API).

    - `workspace_id: optional string or null`

      Tagged ID of the workspace the request was scoped to, e.g. "wrkspc_01HX...". For organization-scoped credentials this is the organization's default workspace. May differ from the workspace the store was created in when the store is account-scoped.

  - `PlatformMemoryStoreCreated object`

    An agent memory store was created.

    - `type: optional "platform_memory_store_created"`

      default: platform_memory_store_created

    - `actor: APIActor or UserActor or UnauthenticatedUserActor or 9 more`

      - `APIActor object`

        - `type: optional "api_actor"`

          default: api_actor

        - `api_key_id: string`

        - `ip_address: string`

        - `user_agent: string`

      - `UserActor object`

        - `type: optional "user_actor"`

          default: user_actor

        - `email_address: string`

          format: email

        - `ip_address: string`

        - `user_agent: string`

        - `user_id: string`

      - `UnauthenticatedUserActor object`

        - `type: optional "unauthenticated_user_actor"`

          default: unauthenticated_user_actor

        - `ip_address: string`

        - `user_agent: string`

        - `unauthenticated_email_address: optional string or null`

          format: email

      - `AnthropicActor object`

        - `type: optional "anthropic_actor"`

          default: anthropic_actor

        - `email_address: optional string or null`

          format: email

      - `SystemActor object`

        Automated background processing performed by Anthropic systems, acting
        without a user or customer credential.

        - `type: optional "system_actor"`

          default: system_actor

        - `service: optional string or null`

          Name of the automated process that performed the action, when known.

      - `AgentActor object`

        An agent acting under its own identity rather than a user's.

        - `type: optional "agent_actor"`

          default: agent_actor

        - `agent_id: string`

          The agent's ID, such as "cagt_01HX...".

      - `AdminAPIKeyActor object`

        - `type: optional "admin_api_key_actor"`

          default: admin_api_key_actor

        - `admin_api_key_id: string`

        - `ip_address: string`

        - `user_agent: string`

      - `ServiceAccountActor object`

        - `type: optional "service_account_actor"`

          default: service_account_actor

        - `ip_address: string`

        - `service_account_id: string`

        - `user_agent: string`

      - `ScimDirectorySyncActor object`

        - `type: optional "scim_directory_sync_actor"`

          default: scim_directory_sync_actor

        - `directory_id: string`

        - `workos_event_id: string`

        - `idp_connection_type: optional string or null`

      - `FederatedIdentityActor object`

        A federated external workload authenticated via a verified OIDC token.

        Carries the verified issuer, subject, and audience claims from the
        presented JWT.

        - `type: optional "federated_identity_actor"`

          default: federated_identity_actor

        - `issuer: string`

        - `subject: string`

        - `audience: optional array of string`

        - `ip_address: optional string or null`

        - `user_agent: optional string or null`

      - `FederatedActor object`

        An external identity asserted by a trusted provider — a cloud-provider
        gateway or a customer-registered federation issuer — acting without an
        Anthropic-provisioned account or service account.

        - `type: optional "federated_actor"`

          default: federated_actor

        - `provider: Aws or Azure or Gcp or Oidc`

          - `Aws object`

            Asserting party: the AWS account the organization is bound to.

            - `type: optional "aws"`

              default: aws

            - `account_id: string`

            - `signed_principal: string`

              The AWS-signed ARN of the IAM principal that requested the token.

          - `Azure object`

            Asserting party: the Azure subscription the organization is bound to.

            - `type: optional "azure"`

              default: azure

            - `subscription_id: string`

          - `Gcp object`

            Asserting party: the GCP project the organization is bound to.

            - `type: optional "gcp"`

              default: gcp

            - `project_number: string`

          - `Oidc object`

            Asserting party: a customer-registered OIDC federation issuer.

            - `type: optional "oidc"`

              default: oidc

            - `issuer: optional string or null`

              The federation issuer's URL. Null when the presented credential failed verification.

        - `ip_address: optional string or null`

        - `subject: optional string or null`

          The provider's verified identifier for the caller; its form depends on the provider.

        - `user_agent: optional string or null`

      - `AttestedDeviceActor object`

        An attested mobile device authenticated via Apple App Attest.

        - `type: optional "attested_device_actor"`

          default: attested_device_actor

        - `external_client_id: string`

        - `kid_hash: string`

        - `ip_address: optional string or null`

        - `user_agent: optional string or null`

    - `memory_store_id: string`

      Tagged memory store ID, e.g. "memstore_01HX...".

    - `id: optional string`

      Unique identifier for the activity e.g. 'activity_abcd1234'

    - `created_at: optional string`

      When this activity occurred.

      format: date-time

    - `organization_id: optional string or null`

      Organization ID this activity is associated with

    - `organization_uuid: optional string or null`

      Organization UUID where the activity occurred. Null when the activity is not tied to an organization (for example, login and logout events or calls to the Compliance API).

    - `workspace_id: optional string or null`

      Tagged ID of the workspace the request was scoped to, e.g. "wrkspc_01HX...". For organization-scoped credentials this is the organization's default workspace. May differ from the workspace the store was created in when the store is account-scoped.

  - `PlatformMemoryStoreDeleted object`

    An agent memory store was deleted. Memory content removal may complete asynchronously for very large stores.

    - `type: optional "platform_memory_store_deleted"`

      default: platform_memory_store_deleted

    - `actor: APIActor or UserActor or UnauthenticatedUserActor or 9 more`

      - `APIActor object`

        - `type: optional "api_actor"`

          default: api_actor

        - `api_key_id: string`

        - `ip_address: string`

        - `user_agent: string`

      - `UserActor object`

        - `type: optional "user_actor"`

          default: user_actor

        - `email_address: string`

          format: email

        - `ip_address: string`

        - `user_agent: string`

        - `user_id: string`

      - `UnauthenticatedUserActor object`

        - `type: optional "unauthenticated_user_actor"`

          default: unauthenticated_user_actor

        - `ip_address: string`

        - `user_agent: string`

        - `unauthenticated_email_address: optional string or null`

          format: email

      - `AnthropicActor object`

        - `type: optional "anthropic_actor"`

          default: anthropic_actor

        - `email_address: optional string or null`

          format: email

      - `SystemActor object`

        Automated background processing performed by Anthropic systems, acting
        without a user or customer credential.

        - `type: optional "system_actor"`

          default: system_actor

        - `service: optional string or null`

          Name of the automated process that performed the action, when known.

      - `AgentActor object`

        An agent acting under its own identity rather than a user's.

        - `type: optional "agent_actor"`

          default: agent_actor

        - `agent_id: string`

          The agent's ID, such as "cagt_01HX...".

      - `AdminAPIKeyActor object`

        - `type: optional "admin_api_key_actor"`

          default: admin_api_key_actor

        - `admin_api_key_id: string`

        - `ip_address: string`

        - `user_agent: string`

      - `ServiceAccountActor object`

        - `type: optional "service_account_actor"`

          default: service_account_actor

        - `ip_address: string`

        - `service_account_id: string`

        - `user_agent: string`

      - `ScimDirectorySyncActor object`

        - `type: optional "scim_directory_sync_actor"`

          default: scim_directory_sync_actor

        - `directory_id: string`

        - `workos_event_id: string`

        - `idp_connection_type: optional string or null`

      - `FederatedIdentityActor object`

        A federated external workload authenticated via a verified OIDC token.

        Carries the verified issuer, subject, and audience claims from the
        presented JWT.

        - `type: optional "federated_identity_actor"`

          default: federated_identity_actor

        - `issuer: string`

        - `subject: string`

        - `audience: optional array of string`

        - `ip_address: optional string or null`

        - `user_agent: optional string or null`

      - `FederatedActor object`

        An external identity asserted by a trusted provider — a cloud-provider
        gateway or a customer-registered federation issuer — acting without an
        Anthropic-provisioned account or service account.

        - `type: optional "federated_actor"`

          default: federated_actor

        - `provider: Aws or Azure or Gcp or Oidc`

          - `Aws object`

            Asserting party: the AWS account the organization is bound to.

            - `type: optional "aws"`

              default: aws

            - `account_id: string`

            - `signed_principal: string`

              The AWS-signed ARN of the IAM principal that requested the token.

          - `Azure object`

            Asserting party: the Azure subscription the organization is bound to.

            - `type: optional "azure"`

              default: azure

            - `subscription_id: string`

          - `Gcp object`

            Asserting party: the GCP project the organization is bound to.

            - `type: optional "gcp"`

              default: gcp

            - `project_number: string`

          - `Oidc object`

            Asserting party: a customer-registered OIDC federation issuer.

            - `type: optional "oidc"`

              default: oidc

            - `issuer: optional string or null`

              The federation issuer's URL. Null when the presented credential failed verification.

        - `ip_address: optional string or null`

        - `subject: optional string or null`

          The provider's verified identifier for the caller; its form depends on the provider.

        - `user_agent: optional string or null`

      - `AttestedDeviceActor object`

        An attested mobile device authenticated via Apple App Attest.

        - `type: optional "attested_device_actor"`

          default: attested_device_actor

        - `external_client_id: string`

        - `kid_hash: string`

        - `ip_address: optional string or null`

        - `user_agent: optional string or null`

    - `memory_store_id: string`

      Tagged memory store ID, e.g. "memstore_01HX...".

    - `id: optional string`

      Unique identifier for the activity e.g. 'activity_abcd1234'

    - `created_at: optional string`

      When this activity occurred.

      format: date-time

    - `organization_id: optional string or null`

      Organization ID this activity is associated with

    - `organization_uuid: optional string or null`

      Organization UUID where the activity occurred. Null when the activity is not tied to an organization (for example, login and logout events or calls to the Compliance API).

    - `workspace_id: optional string or null`

      Tagged ID of the workspace the request was scoped to, e.g. "wrkspc_01HX...". For organization-scoped credentials this is the organization's default workspace. May differ from the workspace the store was created in when the store is account-scoped.

  - `PlatformMemoryStoreUpdated object`

    An agent memory store's name, description, or metadata was updated.

    - `type: optional "platform_memory_store_updated"`

      default: platform_memory_store_updated

    - `actor: APIActor or UserActor or UnauthenticatedUserActor or 9 more`

      - `APIActor object`

        - `type: optional "api_actor"`

          default: api_actor

        - `api_key_id: string`

        - `ip_address: string`

        - `user_agent: string`

      - `UserActor object`

        - `type: optional "user_actor"`

          default: user_actor

        - `email_address: string`

          format: email

        - `ip_address: string`

        - `user_agent: string`

        - `user_id: string`

      - `UnauthenticatedUserActor object`

        - `type: optional "unauthenticated_user_actor"`

          default: unauthenticated_user_actor

        - `ip_address: string`

        - `user_agent: string`

        - `unauthenticated_email_address: optional string or null`

          format: email

      - `AnthropicActor object`

        - `type: optional "anthropic_actor"`

          default: anthropic_actor

        - `email_address: optional string or null`

          format: email

      - `SystemActor object`

        Automated background processing performed by Anthropic systems, acting
        without a user or customer credential.

        - `type: optional "system_actor"`

          default: system_actor

        - `service: optional string or null`

          Name of the automated process that performed the action, when known.

      - `AgentActor object`

        An agent acting under its own identity rather than a user's.

        - `type: optional "agent_actor"`

          default: agent_actor

        - `agent_id: string`

          The agent's ID, such as "cagt_01HX...".

      - `AdminAPIKeyActor object`

        - `type: optional "admin_api_key_actor"`

          default: admin_api_key_actor

        - `admin_api_key_id: string`

        - `ip_address: string`

        - `user_agent: string`

      - `ServiceAccountActor object`

        - `type: optional "service_account_actor"`

          default: service_account_actor

        - `ip_address: string`

        - `service_account_id: string`

        - `user_agent: string`

      - `ScimDirectorySyncActor object`

        - `type: optional "scim_directory_sync_actor"`

          default: scim_directory_sync_actor

        - `directory_id: string`

        - `workos_event_id: string`

        - `idp_connection_type: optional string or null`

      - `FederatedIdentityActor object`

        A federated external workload authenticated via a verified OIDC token.

        Carries the verified issuer, subject, and audience claims from the
        presented JWT.

        - `type: optional "federated_identity_actor"`

          default: federated_identity_actor

        - `issuer: string`

        - `subject: string`

        - `audience: optional array of string`

        - `ip_address: optional string or null`

        - `user_agent: optional string or null`

      - `FederatedActor object`

        An external identity asserted by a trusted provider — a cloud-provider
        gateway or a customer-registered federation issuer — acting without an
        Anthropic-provisioned account or service account.

        - `type: optional "federated_actor"`

          default: federated_actor

        - `provider: Aws or Azure or Gcp or Oidc`

          - `Aws object`

            Asserting party: the AWS account the organization is bound to.

            - `type: optional "aws"`

              default: aws

            - `account_id: string`

            - `signed_principal: string`

              The AWS-signed ARN of the IAM principal that requested the token.

          - `Azure object`

            Asserting party: the Azure subscription the organization is bound to.

            - `type: optional "azure"`

              default: azure

            - `subscription_id: string`

          - `Gcp object`

            Asserting party: the GCP project the organization is bound to.

            - `type: optional "gcp"`

              default: gcp

            - `project_number: string`

          - `Oidc object`

            Asserting party: a customer-registered OIDC federation issuer.

            - `type: optional "oidc"`

              default: oidc

            - `issuer: optional string or null`

              The federation issuer's URL. Null when the presented credential failed verification.

        - `ip_address: optional string or null`

        - `subject: optional string or null`

          The provider's verified identifier for the caller; its form depends on the provider.

        - `user_agent: optional string or null`

      - `AttestedDeviceActor object`

        An attested mobile device authenticated via Apple App Attest.

        - `type: optional "attested_device_actor"`

          default: attested_device_actor

        - `external_client_id: string`

        - `kid_hash: string`

        - `ip_address: optional string or null`

        - `user_agent: optional string or null`

    - `memory_store_id: string`

      Tagged memory store ID, e.g. "memstore_01HX...".

    - `id: optional string`

      Unique identifier for the activity e.g. 'activity_abcd1234'

    - `created_at: optional string`

      When this activity occurred.

      format: date-time

    - `organization_id: optional string or null`

      Organization ID this activity is associated with

    - `organization_uuid: optional string or null`

      Organization UUID where the activity occurred. Null when the activity is not tied to an organization (for example, login and logout events or calls to the Compliance API).

    - `workspace_id: optional string or null`

      Tagged ID of the workspace the request was scoped to, e.g. "wrkspc_01HX...". For organization-scoped credentials this is the organization's default workspace. May differ from the workspace the store was created in when the store is account-scoped.

  - `PlatformMemoryUpdated object`

    An agent memory document's content or path was updated.

    - `type: optional "platform_memory_updated"`

      default: platform_memory_updated

    - `actor: APIActor or UserActor or UnauthenticatedUserActor or 9 more`

      - `APIActor object`

        - `type: optional "api_actor"`

          default: api_actor

        - `api_key_id: string`

        - `ip_address: string`

        - `user_agent: string`

      - `UserActor object`

        - `type: optional "user_actor"`

          default: user_actor

        - `email_address: string`

          format: email

        - `ip_address: string`

        - `user_agent: string`

        - `user_id: string`

      - `UnauthenticatedUserActor object`

        - `type: optional "unauthenticated_user_actor"`

          default: unauthenticated_user_actor

        - `ip_address: string`

        - `user_agent: string`

        - `unauthenticated_email_address: optional string or null`

          format: email

      - `AnthropicActor object`

        - `type: optional "anthropic_actor"`

          default: anthropic_actor

        - `email_address: optional string or null`

          format: email

      - `SystemActor object`

        Automated background processing performed by Anthropic systems, acting
        without a user or customer credential.

        - `type: optional "system_actor"`

          default: system_actor

        - `service: optional string or null`

          Name of the automated process that performed the action, when known.

      - `AgentActor object`

        An agent acting under its own identity rather than a user's.

        - `type: optional "agent_actor"`

          default: agent_actor

        - `agent_id: string`

          The agent's ID, such as "cagt_01HX...".

      - `AdminAPIKeyActor object`

        - `type: optional "admin_api_key_actor"`

          default: admin_api_key_actor

        - `admin_api_key_id: string`

        - `ip_address: string`

        - `user_agent: string`

      - `ServiceAccountActor object`

        - `type: optional "service_account_actor"`

          default: service_account_actor

        - `ip_address: string`

        - `service_account_id: string`

        - `user_agent: string`

      - `ScimDirectorySyncActor object`

        - `type: optional "scim_directory_sync_actor"`

          default: scim_directory_sync_actor

        - `directory_id: string`

        - `workos_event_id: string`

        - `idp_connection_type: optional string or null`

      - `FederatedIdentityActor object`

        A federated external workload authenticated via a verified OIDC token.

        Carries the verified issuer, subject, and audience claims from the
        presented JWT.

        - `type: optional "federated_identity_actor"`

          default: federated_identity_actor

        - `issuer: string`

        - `subject: string`

        - `audience: optional array of string`

        - `ip_address: optional string or null`

        - `user_agent: optional string or null`

      - `FederatedActor object`

        An external identity asserted by a trusted provider — a cloud-provider
        gateway or a customer-registered federation issuer — acting without an
        Anthropic-provisioned account or service account.

        - `type: optional "federated_actor"`

          default: federated_actor

        - `provider: Aws or Azure or Gcp or Oidc`

          - `Aws object`

            Asserting party: the AWS account the organization is bound to.

            - `type: optional "aws"`

              default: aws

            - `account_id: string`

            - `signed_principal: string`

              The AWS-signed ARN of the IAM principal that requested the token.

          - `Azure object`

            Asserting party: the Azure subscription the organization is bound to.

            - `type: optional "azure"`

              default: azure

            - `subscription_id: string`

          - `Gcp object`

            Asserting party: the GCP project the organization is bound to.

            - `type: optional "gcp"`

              default: gcp

            - `project_number: string`

          - `Oidc object`

            Asserting party: a customer-registered OIDC federation issuer.

            - `type: optional "oidc"`

              default: oidc

            - `issuer: optional string or null`

              The federation issuer's URL. Null when the presented credential failed verification.

        - `ip_address: optional string or null`

        - `subject: optional string or null`

          The provider's verified identifier for the caller; its form depends on the provider.

        - `user_agent: optional string or null`

      - `AttestedDeviceActor object`

        An attested mobile device authenticated via Apple App Attest.

        - `type: optional "attested_device_actor"`

          default: attested_device_actor

        - `external_client_id: string`

        - `kid_hash: string`

        - `ip_address: optional string or null`

        - `user_agent: optional string or null`

    - `memory_id: string`

      Tagged memory ID, e.g. "mem_01HX...".

    - `memory_store_id: string`

      Tagged ID of the memory store the memory belongs to, e.g. "memstore_01HX...".

    - `id: optional string`

      Unique identifier for the activity e.g. 'activity_abcd1234'

    - `created_at: optional string`

      When this activity occurred.

      format: date-time

    - `memory_version_id: optional string or null`

      Tagged ID of the memory version produced by this change, e.g. "memver_01HX...". Links this event to the version history.

    - `organization_id: optional string or null`

      Organization ID this activity is associated with

    - `organization_uuid: optional string or null`

      Organization UUID where the activity occurred. Null when the activity is not tied to an organization (for example, login and logout events or calls to the Compliance API).

    - `workspace_id: optional string or null`

      Tagged ID of the workspace the request was scoped to, e.g. "wrkspc_01HX...". For organization-scoped credentials this is the organization's default workspace. May differ from the workspace the store was created in when the store is account-scoped.

  - `PlatformMemoryVersionRedacted object`

    A historical version of an agent memory document was redacted. Redaction scrubs the stored content of a specific version while preserving the version's existence in the history.

    - `type: optional "platform_memory_version_redacted"`

      default: platform_memory_version_redacted

    - `actor: APIActor or UserActor or UnauthenticatedUserActor or 9 more`

      - `APIActor object`

        - `type: optional "api_actor"`

          default: api_actor

        - `api_key_id: string`

        - `ip_address: string`

        - `user_agent: string`

      - `UserActor object`

        - `type: optional "user_actor"`

          default: user_actor

        - `email_address: string`

          format: email

        - `ip_address: string`

        - `user_agent: string`

        - `user_id: string`

      - `UnauthenticatedUserActor object`

        - `type: optional "unauthenticated_user_actor"`

          default: unauthenticated_user_actor

        - `ip_address: string`

        - `user_agent: string`

        - `unauthenticated_email_address: optional string or null`

          format: email

      - `AnthropicActor object`

        - `type: optional "anthropic_actor"`

          default: anthropic_actor

        - `email_address: optional string or null`

          format: email

      - `SystemActor object`

        Automated background processing performed by Anthropic systems, acting
        without a user or customer credential.

        - `type: optional "system_actor"`

          default: system_actor

        - `service: optional string or null`

          Name of the automated process that performed the action, when known.

      - `AgentActor object`

        An agent acting under its own identity rather than a user's.

        - `type: optional "agent_actor"`

          default: agent_actor

        - `agent_id: string`

          The agent's ID, such as "cagt_01HX...".

      - `AdminAPIKeyActor object`

        - `type: optional "admin_api_key_actor"`

          default: admin_api_key_actor

        - `admin_api_key_id: string`

        - `ip_address: string`

        - `user_agent: string`

      - `ServiceAccountActor object`

        - `type: optional "service_account_actor"`

          default: service_account_actor

        - `ip_address: string`

        - `service_account_id: string`

        - `user_agent: string`

      - `ScimDirectorySyncActor object`

        - `type: optional "scim_directory_sync_actor"`

          default: scim_directory_sync_actor

        - `directory_id: string`

        - `workos_event_id: string`

        - `idp_connection_type: optional string or null`

      - `FederatedIdentityActor object`

        A federated external workload authenticated via a verified OIDC token.

        Carries the verified issuer, subject, and audience claims from the
        presented JWT.

        - `type: optional "federated_identity_actor"`

          default: federated_identity_actor

        - `issuer: string`

        - `subject: string`

        - `audience: optional array of string`

        - `ip_address: optional string or null`

        - `user_agent: optional string or null`

      - `FederatedActor object`

        An external identity asserted by a trusted provider — a cloud-provider
        gateway or a customer-registered federation issuer — acting without an
        Anthropic-provisioned account or service account.

        - `type: optional "federated_actor"`

          default: federated_actor

        - `provider: Aws or Azure or Gcp or Oidc`

          - `Aws object`

            Asserting party: the AWS account the organization is bound to.

            - `type: optional "aws"`

              default: aws

            - `account_id: string`

            - `signed_principal: string`

              The AWS-signed ARN of the IAM principal that requested the token.

          - `Azure object`

            Asserting party: the Azure subscription the organization is bound to.

            - `type: optional "azure"`

              default: azure

            - `subscription_id: string`

          - `Gcp object`

            Asserting party: the GCP project the organization is bound to.

            - `type: optional "gcp"`

              default: gcp

            - `project_number: string`

          - `Oidc object`

            Asserting party: a customer-registered OIDC federation issuer.

            - `type: optional "oidc"`

              default: oidc

            - `issuer: optional string or null`

              The federation issuer's URL. Null when the presented credential failed verification.

        - `ip_address: optional string or null`

        - `subject: optional string or null`

          The provider's verified identifier for the caller; its form depends on the provider.

        - `user_agent: optional string or null`

      - `AttestedDeviceActor object`

        An attested mobile device authenticated via Apple App Attest.

        - `type: optional "attested_device_actor"`

          default: attested_device_actor

        - `external_client_id: string`

        - `kid_hash: string`

        - `ip_address: optional string or null`

        - `user_agent: optional string or null`

    - `memory_id: string`

      Tagged ID of the memory the version belongs to, e.g. "mem_01HX...".

    - `memory_store_id: string`

      Tagged ID of the memory store the memory belongs to, e.g. "memstore_01HX...".

    - `memory_version_id: string`

      Tagged memory version ID, e.g. "memver_01HX...".

    - `id: optional string`

      Unique identifier for the activity e.g. 'activity_abcd1234'

    - `created_at: optional string`

      When this activity occurred.

      format: date-time

    - `organization_id: optional string or null`

      Organization ID this activity is associated with

    - `organization_uuid: optional string or null`

      Organization UUID where the activity occurred. Null when the activity is not tied to an organization (for example, login and logout events or calls to the Compliance API).

    - `workspace_id: optional string or null`

      Tagged ID of the workspace the request was scoped to, e.g. "wrkspc_01HX...". For organization-scoped credentials this is the organization's default workspace. May differ from the workspace the store was created in when the store is account-scoped.

  - `PlatformMessageBatchDeleted object`

    A Message Batch, with its results, was deleted via DELETE /v1/messages/batches/{message_batch_id}.

    - `type: optional "platform_message_batch_deleted"`

      default: platform_message_batch_deleted

    - `actor: APIActor or UserActor or UnauthenticatedUserActor or 9 more`

      - `APIActor object`

        - `type: optional "api_actor"`

          default: api_actor

        - `api_key_id: string`

        - `ip_address: string`

        - `user_agent: string`

      - `UserActor object`

        - `type: optional "user_actor"`

          default: user_actor

        - `email_address: string`

          format: email

        - `ip_address: string`

        - `user_agent: string`

        - `user_id: string`

      - `UnauthenticatedUserActor object`

        - `type: optional "unauthenticated_user_actor"`

          default: unauthenticated_user_actor

        - `ip_address: string`

        - `user_agent: string`

        - `unauthenticated_email_address: optional string or null`

          format: email

      - `AnthropicActor object`

        - `type: optional "anthropic_actor"`

          default: anthropic_actor

        - `email_address: optional string or null`

          format: email

      - `SystemActor object`

        Automated background processing performed by Anthropic systems, acting
        without a user or customer credential.

        - `type: optional "system_actor"`

          default: system_actor

        - `service: optional string or null`

          Name of the automated process that performed the action, when known.

      - `AgentActor object`

        An agent acting under its own identity rather than a user's.

        - `type: optional "agent_actor"`

          default: agent_actor

        - `agent_id: string`

          The agent's ID, such as "cagt_01HX...".

      - `AdminAPIKeyActor object`

        - `type: optional "admin_api_key_actor"`

          default: admin_api_key_actor

        - `admin_api_key_id: string`

        - `ip_address: string`

        - `user_agent: string`

      - `ServiceAccountActor object`

        - `type: optional "service_account_actor"`

          default: service_account_actor

        - `ip_address: string`

        - `service_account_id: string`

        - `user_agent: string`

      - `ScimDirectorySyncActor object`

        - `type: optional "scim_directory_sync_actor"`

          default: scim_directory_sync_actor

        - `directory_id: string`

        - `workos_event_id: string`

        - `idp_connection_type: optional string or null`

      - `FederatedIdentityActor object`

        A federated external workload authenticated via a verified OIDC token.

        Carries the verified issuer, subject, and audience claims from the
        presented JWT.

        - `type: optional "federated_identity_actor"`

          default: federated_identity_actor

        - `issuer: string`

        - `subject: string`

        - `audience: optional array of string`

        - `ip_address: optional string or null`

        - `user_agent: optional string or null`

      - `FederatedActor object`

        An external identity asserted by a trusted provider — a cloud-provider
        gateway or a customer-registered federation issuer — acting without an
        Anthropic-provisioned account or service account.

        - `type: optional "federated_actor"`

          default: federated_actor

        - `provider: Aws or Azure or Gcp or Oidc`

          - `Aws object`

            Asserting party: the AWS account the organization is bound to.

            - `type: optional "aws"`

              default: aws

            - `account_id: string`

            - `signed_principal: string`

              The AWS-signed ARN of the IAM principal that requested the token.

          - `Azure object`

            Asserting party: the Azure subscription the organization is bound to.

            - `type: optional "azure"`

              default: azure

            - `subscription_id: string`

          - `Gcp object`

            Asserting party: the GCP project the organization is bound to.

            - `type: optional "gcp"`

              default: gcp

            - `project_number: string`

          - `Oidc object`

            Asserting party: a customer-registered OIDC federation issuer.

            - `type: optional "oidc"`

              default: oidc

            - `issuer: optional string or null`

              The federation issuer's URL. Null when the presented credential failed verification.

        - `ip_address: optional string or null`

        - `subject: optional string or null`

          The provider's verified identifier for the caller; its form depends on the provider.

        - `user_agent: optional string or null`

      - `AttestedDeviceActor object`

        An attested mobile device authenticated via Apple App Attest.

        - `type: optional "attested_device_actor"`

          default: attested_device_actor

        - `external_client_id: string`

        - `kid_hash: string`

        - `ip_address: optional string or null`

        - `user_agent: optional string or null`

    - `message_batch_id: string`

      The ID of the deleted Message Batch, e.g. "msgbatch_01HX...".

    - `id: optional string`

      Unique identifier for the activity e.g. 'activity_abcd1234'

    - `created_at: optional string`

      When this activity occurred.

      format: date-time

    - `organization_id: optional string or null`

      Organization ID this activity is associated with

    - `organization_uuid: optional string or null`

      Organization UUID where the activity occurred. Null when the activity is not tied to an organization (for example, login and logout events or calls to the Compliance API).

  - `PlatformOAuthAppClientSecretCreated object`

    A client secret was created for an OAuth app, so the app can authenticate with it.

    - `type: optional "platform_oauth_app_client_secret_created"`

      default: platform_oauth_app_client_secret_created

    - `actor: APIActor or UserActor or UnauthenticatedUserActor or 9 more`

      - `APIActor object`

        - `type: optional "api_actor"`

          default: api_actor

        - `api_key_id: string`

        - `ip_address: string`

        - `user_agent: string`

      - `UserActor object`

        - `type: optional "user_actor"`

          default: user_actor

        - `email_address: string`

          format: email

        - `ip_address: string`

        - `user_agent: string`

        - `user_id: string`

      - `UnauthenticatedUserActor object`

        - `type: optional "unauthenticated_user_actor"`

          default: unauthenticated_user_actor

        - `ip_address: string`

        - `user_agent: string`

        - `unauthenticated_email_address: optional string or null`

          format: email

      - `AnthropicActor object`

        - `type: optional "anthropic_actor"`

          default: anthropic_actor

        - `email_address: optional string or null`

          format: email

      - `SystemActor object`

        Automated background processing performed by Anthropic systems, acting
        without a user or customer credential.

        - `type: optional "system_actor"`

          default: system_actor

        - `service: optional string or null`

          Name of the automated process that performed the action, when known.

      - `AgentActor object`

        An agent acting under its own identity rather than a user's.

        - `type: optional "agent_actor"`

          default: agent_actor

        - `agent_id: string`

          The agent's ID, such as "cagt_01HX...".

      - `AdminAPIKeyActor object`

        - `type: optional "admin_api_key_actor"`

          default: admin_api_key_actor

        - `admin_api_key_id: string`

        - `ip_address: string`

        - `user_agent: string`

      - `ServiceAccountActor object`

        - `type: optional "service_account_actor"`

          default: service_account_actor

        - `ip_address: string`

        - `service_account_id: string`

        - `user_agent: string`

      - `ScimDirectorySyncActor object`

        - `type: optional "scim_directory_sync_actor"`

          default: scim_directory_sync_actor

        - `directory_id: string`

        - `workos_event_id: string`

        - `idp_connection_type: optional string or null`

      - `FederatedIdentityActor object`

        A federated external workload authenticated via a verified OIDC token.

        Carries the verified issuer, subject, and audience claims from the
        presented JWT.

        - `type: optional "federated_identity_actor"`

          default: federated_identity_actor

        - `issuer: string`

        - `subject: string`

        - `audience: optional array of string`

        - `ip_address: optional string or null`

        - `user_agent: optional string or null`

      - `FederatedActor object`

        An external identity asserted by a trusted provider — a cloud-provider
        gateway or a customer-registered federation issuer — acting without an
        Anthropic-provisioned account or service account.

        - `type: optional "federated_actor"`

          default: federated_actor

        - `provider: Aws or Azure or Gcp or Oidc`

          - `Aws object`

            Asserting party: the AWS account the organization is bound to.

            - `type: optional "aws"`

              default: aws

            - `account_id: string`

            - `signed_principal: string`

              The AWS-signed ARN of the IAM principal that requested the token.

          - `Azure object`

            Asserting party: the Azure subscription the organization is bound to.

            - `type: optional "azure"`

              default: azure

            - `subscription_id: string`

          - `Gcp object`

            Asserting party: the GCP project the organization is bound to.

            - `type: optional "gcp"`

              default: gcp

            - `project_number: string`

          - `Oidc object`

            Asserting party: a customer-registered OIDC federation issuer.

            - `type: optional "oidc"`

              default: oidc

            - `issuer: optional string or null`

              The federation issuer's URL. Null when the presented credential failed verification.

        - `ip_address: optional string or null`

        - `subject: optional string or null`

          The provider's verified identifier for the caller; its form depends on the provider.

        - `user_agent: optional string or null`

      - `AttestedDeviceActor object`

        An attested mobile device authenticated via Apple App Attest.

        - `type: optional "attested_device_actor"`

          default: attested_device_actor

        - `external_client_id: string`

        - `kid_hash: string`

        - `ip_address: optional string or null`

        - `user_agent: optional string or null`

    - `oauth_app_id: string`

      Tagged ID of the OAuth app the secret belongs to

    - `oauth_client_secret_id: string`

      Tagged ID of the new client secret. It identifies the secret and is not the secret.

    - `id: optional string`

      Unique identifier for the activity e.g. 'activity_abcd1234'

    - `created_at: optional string`

      When this activity occurred.

      format: date-time

    - `organization_id: optional string or null`

      Organization ID this activity is associated with

    - `organization_uuid: optional string or null`

      Organization UUID where the activity occurred. Null when the activity is not tied to an organization (for example, login and logout events or calls to the Compliance API).

  - `PlatformOAuthAppClientSecretRevoked object`

    A client secret of an OAuth app was revoked, so the app can no longer authenticate with it.

    - `type: optional "platform_oauth_app_client_secret_revoked"`

      default: platform_oauth_app_client_secret_revoked

    - `actor: APIActor or UserActor or UnauthenticatedUserActor or 9 more`

      - `APIActor object`

        - `type: optional "api_actor"`

          default: api_actor

        - `api_key_id: string`

        - `ip_address: string`

        - `user_agent: string`

      - `UserActor object`

        - `type: optional "user_actor"`

          default: user_actor

        - `email_address: string`

          format: email

        - `ip_address: string`

        - `user_agent: string`

        - `user_id: string`

      - `UnauthenticatedUserActor object`

        - `type: optional "unauthenticated_user_actor"`

          default: unauthenticated_user_actor

        - `ip_address: string`

        - `user_agent: string`

        - `unauthenticated_email_address: optional string or null`

          format: email

      - `AnthropicActor object`

        - `type: optional "anthropic_actor"`

          default: anthropic_actor

        - `email_address: optional string or null`

          format: email

      - `SystemActor object`

        Automated background processing performed by Anthropic systems, acting
        without a user or customer credential.

        - `type: optional "system_actor"`

          default: system_actor

        - `service: optional string or null`

          Name of the automated process that performed the action, when known.

      - `AgentActor object`

        An agent acting under its own identity rather than a user's.

        - `type: optional "agent_actor"`

          default: agent_actor

        - `agent_id: string`

          The agent's ID, such as "cagt_01HX...".

      - `AdminAPIKeyActor object`

        - `type: optional "admin_api_key_actor"`

          default: admin_api_key_actor

        - `admin_api_key_id: string`

        - `ip_address: string`

        - `user_agent: string`

      - `ServiceAccountActor object`

        - `type: optional "service_account_actor"`

          default: service_account_actor

        - `ip_address: string`

        - `service_account_id: string`

        - `user_agent: string`

      - `ScimDirectorySyncActor object`

        - `type: optional "scim_directory_sync_actor"`

          default: scim_directory_sync_actor

        - `directory_id: string`

        - `workos_event_id: string`

        - `idp_connection_type: optional string or null`

      - `FederatedIdentityActor object`

        A federated external workload authenticated via a verified OIDC token.

        Carries the verified issuer, subject, and audience claims from the
        presented JWT.

        - `type: optional "federated_identity_actor"`

          default: federated_identity_actor

        - `issuer: string`

        - `subject: string`

        - `audience: optional array of string`

        - `ip_address: optional string or null`

        - `user_agent: optional string or null`

      - `FederatedActor object`

        An external identity asserted by a trusted provider — a cloud-provider
        gateway or a customer-registered federation issuer — acting without an
        Anthropic-provisioned account or service account.

        - `type: optional "federated_actor"`

          default: federated_actor

        - `provider: Aws or Azure or Gcp or Oidc`

          - `Aws object`

            Asserting party: the AWS account the organization is bound to.

            - `type: optional "aws"`

              default: aws

            - `account_id: string`

            - `signed_principal: string`

              The AWS-signed ARN of the IAM principal that requested the token.

          - `Azure object`

            Asserting party: the Azure subscription the organization is bound to.

            - `type: optional "azure"`

              default: azure

            - `subscription_id: string`

          - `Gcp object`

            Asserting party: the GCP project the organization is bound to.

            - `type: optional "gcp"`

              default: gcp

            - `project_number: string`

          - `Oidc object`

            Asserting party: a customer-registered OIDC federation issuer.

            - `type: optional "oidc"`

              default: oidc

            - `issuer: optional string or null`

              The federation issuer's URL. Null when the presented credential failed verification.

        - `ip_address: optional string or null`

        - `subject: optional string or null`

          The provider's verified identifier for the caller; its form depends on the provider.

        - `user_agent: optional string or null`

      - `AttestedDeviceActor object`

        An attested mobile device authenticated via Apple App Attest.

        - `type: optional "attested_device_actor"`

          default: attested_device_actor

        - `external_client_id: string`

        - `kid_hash: string`

        - `ip_address: optional string or null`

        - `user_agent: optional string or null`

    - `oauth_app_id: string`

      Tagged ID of the OAuth app the secret belonged to

    - `oauth_client_secret_id: string`

      Tagged ID of the revoked client secret. It identifies the secret and is not the secret.

    - `id: optional string`

      Unique identifier for the activity e.g. 'activity_abcd1234'

    - `created_at: optional string`

      When this activity occurred.

      format: date-time

    - `organization_id: optional string or null`

      Organization ID this activity is associated with

    - `organization_uuid: optional string or null`

      Organization UUID where the activity occurred. Null when the activity is not tied to an organization (for example, login and logout events or calls to the Compliance API).

  - `PlatformOAuthAppCreated object`

    An OAuth app was created.

    - `type: optional "platform_oauth_app_created"`

      default: platform_oauth_app_created

    - `actor: APIActor or UserActor or UnauthenticatedUserActor or 9 more`

      - `APIActor object`

        - `type: optional "api_actor"`

          default: api_actor

        - `api_key_id: string`

        - `ip_address: string`

        - `user_agent: string`

      - `UserActor object`

        - `type: optional "user_actor"`

          default: user_actor

        - `email_address: string`

          format: email

        - `ip_address: string`

        - `user_agent: string`

        - `user_id: string`

      - `UnauthenticatedUserActor object`

        - `type: optional "unauthenticated_user_actor"`

          default: unauthenticated_user_actor

        - `ip_address: string`

        - `user_agent: string`

        - `unauthenticated_email_address: optional string or null`

          format: email

      - `AnthropicActor object`

        - `type: optional "anthropic_actor"`

          default: anthropic_actor

        - `email_address: optional string or null`

          format: email

      - `SystemActor object`

        Automated background processing performed by Anthropic systems, acting
        without a user or customer credential.

        - `type: optional "system_actor"`

          default: system_actor

        - `service: optional string or null`

          Name of the automated process that performed the action, when known.

      - `AgentActor object`

        An agent acting under its own identity rather than a user's.

        - `type: optional "agent_actor"`

          default: agent_actor

        - `agent_id: string`

          The agent's ID, such as "cagt_01HX...".

      - `AdminAPIKeyActor object`

        - `type: optional "admin_api_key_actor"`

          default: admin_api_key_actor

        - `admin_api_key_id: string`

        - `ip_address: string`

        - `user_agent: string`

      - `ServiceAccountActor object`

        - `type: optional "service_account_actor"`

          default: service_account_actor

        - `ip_address: string`

        - `service_account_id: string`

        - `user_agent: string`

      - `ScimDirectorySyncActor object`

        - `type: optional "scim_directory_sync_actor"`

          default: scim_directory_sync_actor

        - `directory_id: string`

        - `workos_event_id: string`

        - `idp_connection_type: optional string or null`

      - `FederatedIdentityActor object`

        A federated external workload authenticated via a verified OIDC token.

        Carries the verified issuer, subject, and audience claims from the
        presented JWT.

        - `type: optional "federated_identity_actor"`

          default: federated_identity_actor

        - `issuer: string`

        - `subject: string`

        - `audience: optional array of string`

        - `ip_address: optional string or null`

        - `user_agent: optional string or null`

      - `FederatedActor object`

        An external identity asserted by a trusted provider — a cloud-provider
        gateway or a customer-registered federation issuer — acting without an
        Anthropic-provisioned account or service account.

        - `type: optional "federated_actor"`

          default: federated_actor

        - `provider: Aws or Azure or Gcp or Oidc`

          - `Aws object`

            Asserting party: the AWS account the organization is bound to.

            - `type: optional "aws"`

              default: aws

            - `account_id: string`

            - `signed_principal: string`

              The AWS-signed ARN of the IAM principal that requested the token.

          - `Azure object`

            Asserting party: the Azure subscription the organization is bound to.

            - `type: optional "azure"`

              default: azure

            - `subscription_id: string`

          - `Gcp object`

            Asserting party: the GCP project the organization is bound to.

            - `type: optional "gcp"`

              default: gcp

            - `project_number: string`

          - `Oidc object`

            Asserting party: a customer-registered OIDC federation issuer.

            - `type: optional "oidc"`

              default: oidc

            - `issuer: optional string or null`

              The federation issuer's URL. Null when the presented credential failed verification.

        - `ip_address: optional string or null`

        - `subject: optional string or null`

          The provider's verified identifier for the caller; its form depends on the provider.

        - `user_agent: optional string or null`

      - `AttestedDeviceActor object`

        An attested mobile device authenticated via Apple App Attest.

        - `type: optional "attested_device_actor"`

          default: attested_device_actor

        - `external_client_id: string`

        - `kid_hash: string`

        - `ip_address: optional string or null`

        - `user_agent: optional string or null`

    - `oauth_app_id: string`

      Tagged ID of the created app

    - `id: optional string`

      Unique identifier for the activity e.g. 'activity_abcd1234'

    - `created_at: optional string`

      When this activity occurred.

      format: date-time

    - `operator_service_account_id: optional string or null`

      Tagged ID of the app's operator service account, which the app's back end authenticates as when it calls the Claude API. Null or absent if none was set when the app was created, and for an app that uses Apple App Attest.

    - `organization_id: optional string or null`

      Organization ID this activity is associated with

    - `organization_uuid: optional string or null`

      Organization UUID where the activity occurred. Null when the activity is not tied to an organization (for example, login and logout events or calls to the Compliance API).

    - `redirect_uris: optional array of string`

      URIs that users may be sent back to after they authorize the app. Empty for an app that uses Apple App Attest.

    - `workspace_id: optional string or null`

      Tagged ID of the workspace the app is scoped to. Null or absent if the app is not scoped to a workspace.

  - `PlatformOAuthAppRevoked object`

    An OAuth app was revoked.

    - `type: optional "platform_oauth_app_revoked"`

      default: platform_oauth_app_revoked

    - `actor: APIActor or UserActor or UnauthenticatedUserActor or 9 more`

      - `APIActor object`

        - `type: optional "api_actor"`

          default: api_actor

        - `api_key_id: string`

        - `ip_address: string`

        - `user_agent: string`

      - `UserActor object`

        - `type: optional "user_actor"`

          default: user_actor

        - `email_address: string`

          format: email

        - `ip_address: string`

        - `user_agent: string`

        - `user_id: string`

      - `UnauthenticatedUserActor object`

        - `type: optional "unauthenticated_user_actor"`

          default: unauthenticated_user_actor

        - `ip_address: string`

        - `user_agent: string`

        - `unauthenticated_email_address: optional string or null`

          format: email

      - `AnthropicActor object`

        - `type: optional "anthropic_actor"`

          default: anthropic_actor

        - `email_address: optional string or null`

          format: email

      - `SystemActor object`

        Automated background processing performed by Anthropic systems, acting
        without a user or customer credential.

        - `type: optional "system_actor"`

          default: system_actor

        - `service: optional string or null`

          Name of the automated process that performed the action, when known.

      - `AgentActor object`

        An agent acting under its own identity rather than a user's.

        - `type: optional "agent_actor"`

          default: agent_actor

        - `agent_id: string`

          The agent's ID, such as "cagt_01HX...".

      - `AdminAPIKeyActor object`

        - `type: optional "admin_api_key_actor"`

          default: admin_api_key_actor

        - `admin_api_key_id: string`

        - `ip_address: string`

        - `user_agent: string`

      - `ServiceAccountActor object`

        - `type: optional "service_account_actor"`

          default: service_account_actor

        - `ip_address: string`

        - `service_account_id: string`

        - `user_agent: string`

      - `ScimDirectorySyncActor object`

        - `type: optional "scim_directory_sync_actor"`

          default: scim_directory_sync_actor

        - `directory_id: string`

        - `workos_event_id: string`

        - `idp_connection_type: optional string or null`

      - `FederatedIdentityActor object`

        A federated external workload authenticated via a verified OIDC token.

        Carries the verified issuer, subject, and audience claims from the
        presented JWT.

        - `type: optional "federated_identity_actor"`

          default: federated_identity_actor

        - `issuer: string`

        - `subject: string`

        - `audience: optional array of string`

        - `ip_address: optional string or null`

        - `user_agent: optional string or null`

      - `FederatedActor object`

        An external identity asserted by a trusted provider — a cloud-provider
        gateway or a customer-registered federation issuer — acting without an
        Anthropic-provisioned account or service account.

        - `type: optional "federated_actor"`

          default: federated_actor

        - `provider: Aws or Azure or Gcp or Oidc`

          - `Aws object`

            Asserting party: the AWS account the organization is bound to.

            - `type: optional "aws"`

              default: aws

            - `account_id: string`

            - `signed_principal: string`

              The AWS-signed ARN of the IAM principal that requested the token.

          - `Azure object`

            Asserting party: the Azure subscription the organization is bound to.

            - `type: optional "azure"`

              default: azure

            - `subscription_id: string`

          - `Gcp object`

            Asserting party: the GCP project the organization is bound to.

            - `type: optional "gcp"`

              default: gcp

            - `project_number: string`

          - `Oidc object`

            Asserting party: a customer-registered OIDC federation issuer.

            - `type: optional "oidc"`

              default: oidc

            - `issuer: optional string or null`

              The federation issuer's URL. Null when the presented credential failed verification.

        - `ip_address: optional string or null`

        - `subject: optional string or null`

          The provider's verified identifier for the caller; its form depends on the provider.

        - `user_agent: optional string or null`

      - `AttestedDeviceActor object`

        An attested mobile device authenticated via Apple App Attest.

        - `type: optional "attested_device_actor"`

          default: attested_device_actor

        - `external_client_id: string`

        - `kid_hash: string`

        - `ip_address: optional string or null`

        - `user_agent: optional string or null`

    - `oauth_app_id: string`

      Tagged ID of the revoked app

    - `id: optional string`

      Unique identifier for the activity e.g. 'activity_abcd1234'

    - `created_at: optional string`

      When this activity occurred.

      format: date-time

    - `organization_id: optional string or null`

      Organization ID this activity is associated with

    - `organization_uuid: optional string or null`

      Organization UUID where the activity occurred. Null when the activity is not tied to an organization (for example, login and logout events or calls to the Compliance API).

  - `PlatformOAuthAppUpdated object`

    An OAuth app was updated.

    - `type: optional "platform_oauth_app_updated"`

      default: platform_oauth_app_updated

    - `actor: APIActor or UserActor or UnauthenticatedUserActor or 9 more`

      - `APIActor object`

        - `type: optional "api_actor"`

          default: api_actor

        - `api_key_id: string`

        - `ip_address: string`

        - `user_agent: string`

      - `UserActor object`

        - `type: optional "user_actor"`

          default: user_actor

        - `email_address: string`

          format: email

        - `ip_address: string`

        - `user_agent: string`

        - `user_id: string`

      - `UnauthenticatedUserActor object`

        - `type: optional "unauthenticated_user_actor"`

          default: unauthenticated_user_actor

        - `ip_address: string`

        - `user_agent: string`

        - `unauthenticated_email_address: optional string or null`

          format: email

      - `AnthropicActor object`

        - `type: optional "anthropic_actor"`

          default: anthropic_actor

        - `email_address: optional string or null`

          format: email

      - `SystemActor object`

        Automated background processing performed by Anthropic systems, acting
        without a user or customer credential.

        - `type: optional "system_actor"`

          default: system_actor

        - `service: optional string or null`

          Name of the automated process that performed the action, when known.

      - `AgentActor object`

        An agent acting under its own identity rather than a user's.

        - `type: optional "agent_actor"`

          default: agent_actor

        - `agent_id: string`

          The agent's ID, such as "cagt_01HX...".

      - `AdminAPIKeyActor object`

        - `type: optional "admin_api_key_actor"`

          default: admin_api_key_actor

        - `admin_api_key_id: string`

        - `ip_address: string`

        - `user_agent: string`

      - `ServiceAccountActor object`

        - `type: optional "service_account_actor"`

          default: service_account_actor

        - `ip_address: string`

        - `service_account_id: string`

        - `user_agent: string`

      - `ScimDirectorySyncActor object`

        - `type: optional "scim_directory_sync_actor"`

          default: scim_directory_sync_actor

        - `directory_id: string`

        - `workos_event_id: string`

        - `idp_connection_type: optional string or null`

      - `FederatedIdentityActor object`

        A federated external workload authenticated via a verified OIDC token.

        Carries the verified issuer, subject, and audience claims from the
        presented JWT.

        - `type: optional "federated_identity_actor"`

          default: federated_identity_actor

        - `issuer: string`

        - `subject: string`

        - `audience: optional array of string`

        - `ip_address: optional string or null`

        - `user_agent: optional string or null`

      - `FederatedActor object`

        An external identity asserted by a trusted provider — a cloud-provider
        gateway or a customer-registered federation issuer — acting without an
        Anthropic-provisioned account or service account.

        - `type: optional "federated_actor"`

          default: federated_actor

        - `provider: Aws or Azure or Gcp or Oidc`

          - `Aws object`

            Asserting party: the AWS account the organization is bound to.

            - `type: optional "aws"`

              default: aws

            - `account_id: string`

            - `signed_principal: string`

              The AWS-signed ARN of the IAM principal that requested the token.

          - `Azure object`

            Asserting party: the Azure subscription the organization is bound to.

            - `type: optional "azure"`

              default: azure

            - `subscription_id: string`

          - `Gcp object`

            Asserting party: the GCP project the organization is bound to.

            - `type: optional "gcp"`

              default: gcp

            - `project_number: string`

          - `Oidc object`

            Asserting party: a customer-registered OIDC federation issuer.

            - `type: optional "oidc"`

              default: oidc

            - `issuer: optional string or null`

              The federation issuer's URL. Null when the presented credential failed verification.

        - `ip_address: optional string or null`

        - `subject: optional string or null`

          The provider's verified identifier for the caller; its form depends on the provider.

        - `user_agent: optional string or null`

      - `AttestedDeviceActor object`

        An attested mobile device authenticated via Apple App Attest.

        - `type: optional "attested_device_actor"`

          default: attested_device_actor

        - `external_client_id: string`

        - `kid_hash: string`

        - `ip_address: optional string or null`

        - `user_agent: optional string or null`

    - `oauth_app_id: string`

      Tagged ID of the updated app

    - `id: optional string`

      Unique identifier for the activity e.g. 'activity_abcd1234'

    - `created_at: optional string`

      When this activity occurred.

      format: date-time

    - `organization_id: optional string or null`

      Organization ID this activity is associated with

    - `organization_uuid: optional string or null`

      Organization UUID where the activity occurred. Null when the activity is not tied to an organization (for example, login and logout events or calls to the Compliance API).

    - `updates: optional array of object`

      The field-level changes applied in this update

      - `type: "apple_ios_attestation_environment" or "apple_ios_bundles" or "client_federation_rule_id" or 11 more`

        The OAuth app field that changed

        - `"apple_ios_attestation_environment"`

        - `"apple_ios_bundles"`

        - `"client_federation_rule_id"`

        - `"display_name"`

        - `"homepage_uri"`

        - `"logo_image_sha256"`

        - `"logo_uri"`

        - `"name"`

        - `"redirect_uris"`

        - `"scopes"`

        - `"status"`

        - `"unspecified"`

        - `"user_restrictions"`

        - `"verification_status"`

      - `current_value: string`

        Field value immediately after this change

      - `previous_value: string`

        Field value immediately before this change

  - `PlatformOAuthConnectionGranted object`

    A member of the organization approved an OAuth app's request to connect, creating a new OAuth connection.

    - `type: optional "platform_oauth_connection_granted"`

      default: platform_oauth_connection_granted

    - `actor: APIActor or UserActor or UnauthenticatedUserActor or 9 more`

      - `APIActor object`

        - `type: optional "api_actor"`

          default: api_actor

        - `api_key_id: string`

        - `ip_address: string`

        - `user_agent: string`

      - `UserActor object`

        - `type: optional "user_actor"`

          default: user_actor

        - `email_address: string`

          format: email

        - `ip_address: string`

        - `user_agent: string`

        - `user_id: string`

      - `UnauthenticatedUserActor object`

        - `type: optional "unauthenticated_user_actor"`

          default: unauthenticated_user_actor

        - `ip_address: string`

        - `user_agent: string`

        - `unauthenticated_email_address: optional string or null`

          format: email

      - `AnthropicActor object`

        - `type: optional "anthropic_actor"`

          default: anthropic_actor

        - `email_address: optional string or null`

          format: email

      - `SystemActor object`

        Automated background processing performed by Anthropic systems, acting
        without a user or customer credential.

        - `type: optional "system_actor"`

          default: system_actor

        - `service: optional string or null`

          Name of the automated process that performed the action, when known.

      - `AgentActor object`

        An agent acting under its own identity rather than a user's.

        - `type: optional "agent_actor"`

          default: agent_actor

        - `agent_id: string`

          The agent's ID, such as "cagt_01HX...".

      - `AdminAPIKeyActor object`

        - `type: optional "admin_api_key_actor"`

          default: admin_api_key_actor

        - `admin_api_key_id: string`

        - `ip_address: string`

        - `user_agent: string`

      - `ServiceAccountActor object`

        - `type: optional "service_account_actor"`

          default: service_account_actor

        - `ip_address: string`

        - `service_account_id: string`

        - `user_agent: string`

      - `ScimDirectorySyncActor object`

        - `type: optional "scim_directory_sync_actor"`

          default: scim_directory_sync_actor

        - `directory_id: string`

        - `workos_event_id: string`

        - `idp_connection_type: optional string or null`

      - `FederatedIdentityActor object`

        A federated external workload authenticated via a verified OIDC token.

        Carries the verified issuer, subject, and audience claims from the
        presented JWT.

        - `type: optional "federated_identity_actor"`

          default: federated_identity_actor

        - `issuer: string`

        - `subject: string`

        - `audience: optional array of string`

        - `ip_address: optional string or null`

        - `user_agent: optional string or null`

      - `FederatedActor object`

        An external identity asserted by a trusted provider — a cloud-provider
        gateway or a customer-registered federation issuer — acting without an
        Anthropic-provisioned account or service account.

        - `type: optional "federated_actor"`

          default: federated_actor

        - `provider: Aws or Azure or Gcp or Oidc`

          - `Aws object`

            Asserting party: the AWS account the organization is bound to.

            - `type: optional "aws"`

              default: aws

            - `account_id: string`

            - `signed_principal: string`

              The AWS-signed ARN of the IAM principal that requested the token.

          - `Azure object`

            Asserting party: the Azure subscription the organization is bound to.

            - `type: optional "azure"`

              default: azure

            - `subscription_id: string`

          - `Gcp object`

            Asserting party: the GCP project the organization is bound to.

            - `type: optional "gcp"`

              default: gcp

            - `project_number: string`

          - `Oidc object`

            Asserting party: a customer-registered OIDC federation issuer.

            - `type: optional "oidc"`

              default: oidc

            - `issuer: optional string or null`

              The federation issuer's URL. Null when the presented credential failed verification.

        - `ip_address: optional string or null`

        - `subject: optional string or null`

          The provider's verified identifier for the caller; its form depends on the provider.

        - `user_agent: optional string or null`

      - `AttestedDeviceActor object`

        An attested mobile device authenticated via Apple App Attest.

        - `type: optional "attested_device_actor"`

          default: attested_device_actor

        - `external_client_id: string`

        - `kid_hash: string`

        - `ip_address: optional string or null`

        - `user_agent: optional string or null`

    - `oauth_client_id: string`

      OAuth client ID of the app the connection was granted to: either a tagged ID (clid_…), which may belong to an app another organization registered, or an untagged UUID

    - `oauth_connection_id: string`

      Tagged ID of the granted OAuth connection

    - `id: optional string`

      Unique identifier for the activity e.g. 'activity_abcd1234'

    - `created_at: optional string`

      When this activity occurred.

      format: date-time

    - `organization_id: optional string or null`

      Organization ID this activity is associated with

    - `organization_uuid: optional string or null`

      Organization UUID where the activity occurred. Null when the activity is not tied to an organization (for example, login and logout events or calls to the Compliance API).

  - `PlatformOAuthConnectionRevoked object`

    An OAuth connection, the consent given to an OAuth app, was revoked, so the app can no longer get new tokens through it. Not every revocation is recorded. One by the app, or by the organization that registered the app, is recorded, if at all, only in that organization.

    - `type: optional "platform_oauth_connection_revoked"`

      default: platform_oauth_connection_revoked

    - `actor: APIActor or UserActor or UnauthenticatedUserActor or 9 more`

      - `APIActor object`

        - `type: optional "api_actor"`

          default: api_actor

        - `api_key_id: string`

        - `ip_address: string`

        - `user_agent: string`

      - `UserActor object`

        - `type: optional "user_actor"`

          default: user_actor

        - `email_address: string`

          format: email

        - `ip_address: string`

        - `user_agent: string`

        - `user_id: string`

      - `UnauthenticatedUserActor object`

        - `type: optional "unauthenticated_user_actor"`

          default: unauthenticated_user_actor

        - `ip_address: string`

        - `user_agent: string`

        - `unauthenticated_email_address: optional string or null`

          format: email

      - `AnthropicActor object`

        - `type: optional "anthropic_actor"`

          default: anthropic_actor

        - `email_address: optional string or null`

          format: email

      - `SystemActor object`

        Automated background processing performed by Anthropic systems, acting
        without a user or customer credential.

        - `type: optional "system_actor"`

          default: system_actor

        - `service: optional string or null`

          Name of the automated process that performed the action, when known.

      - `AgentActor object`

        An agent acting under its own identity rather than a user's.

        - `type: optional "agent_actor"`

          default: agent_actor

        - `agent_id: string`

          The agent's ID, such as "cagt_01HX...".

      - `AdminAPIKeyActor object`

        - `type: optional "admin_api_key_actor"`

          default: admin_api_key_actor

        - `admin_api_key_id: string`

        - `ip_address: string`

        - `user_agent: string`

      - `ServiceAccountActor object`

        - `type: optional "service_account_actor"`

          default: service_account_actor

        - `ip_address: string`

        - `service_account_id: string`

        - `user_agent: string`

      - `ScimDirectorySyncActor object`

        - `type: optional "scim_directory_sync_actor"`

          default: scim_directory_sync_actor

        - `directory_id: string`

        - `workos_event_id: string`

        - `idp_connection_type: optional string or null`

      - `FederatedIdentityActor object`

        A federated external workload authenticated via a verified OIDC token.

        Carries the verified issuer, subject, and audience claims from the
        presented JWT.

        - `type: optional "federated_identity_actor"`

          default: federated_identity_actor

        - `issuer: string`

        - `subject: string`

        - `audience: optional array of string`

        - `ip_address: optional string or null`

        - `user_agent: optional string or null`

      - `FederatedActor object`

        An external identity asserted by a trusted provider — a cloud-provider
        gateway or a customer-registered federation issuer — acting without an
        Anthropic-provisioned account or service account.

        - `type: optional "federated_actor"`

          default: federated_actor

        - `provider: Aws or Azure or Gcp or Oidc`

          - `Aws object`

            Asserting party: the AWS account the organization is bound to.

            - `type: optional "aws"`

              default: aws

            - `account_id: string`

            - `signed_principal: string`

              The AWS-signed ARN of the IAM principal that requested the token.

          - `Azure object`

            Asserting party: the Azure subscription the organization is bound to.

            - `type: optional "azure"`

              default: azure

            - `subscription_id: string`

          - `Gcp object`

            Asserting party: the GCP project the organization is bound to.

            - `type: optional "gcp"`

              default: gcp

            - `project_number: string`

          - `Oidc object`

            Asserting party: a customer-registered OIDC federation issuer.

            - `type: optional "oidc"`

              default: oidc

            - `issuer: optional string or null`

              The federation issuer's URL. Null when the presented credential failed verification.

        - `ip_address: optional string or null`

        - `subject: optional string or null`

          The provider's verified identifier for the caller; its form depends on the provider.

        - `user_agent: optional string or null`

      - `AttestedDeviceActor object`

        An attested mobile device authenticated via Apple App Attest.

        - `type: optional "attested_device_actor"`

          default: attested_device_actor

        - `external_client_id: string`

        - `kid_hash: string`

        - `ip_address: optional string or null`

        - `user_agent: optional string or null`

    - `oauth_client_id: string`

      OAuth client ID of the app the connection was granted to: either a tagged ID (clid_…), which may belong to an app another organization registered, or an untagged UUID

    - `oauth_connection_id: string`

      Tagged ID of the revoked OAuth connection

    - `id: optional string`

      Unique identifier for the activity e.g. 'activity_abcd1234'

    - `created_at: optional string`

      When this activity occurred.

      format: date-time

    - `organization_id: optional string or null`

      Organization ID this activity is associated with

    - `organization_uuid: optional string or null`

      Organization UUID where the activity occurred. Null when the activity is not tied to an organization (for example, login and logout events or calls to the Compliance API).

    - `reason: optional "refresh_token_reused" or "superseded" or "unspecified" or null`

      Why the connection was revoked. `superseded`: a member's newer approval of the same app ended this connection; the record's actor is that member. `refresh_token_reused`: a refresh token issued through this connection was presented after it had already been replaced or revoked; the actor is a system actor, because no person acted. Absent when a person revoked the connection directly (the actor says who), when the app itself revoked it, when a system actor revoked it for a reason not listed here, and on older records. Values may be added over time; treat an unrecognized value as another reason. `unspecified` is never recorded.

      - `"refresh_token_reused"`

      - `"superseded"`

      - `"unspecified"`

  - `PlatformOrganizationCreated object`

    An owner of the organization created a Claude Console organization under the same parent organization.

    - `type: optional "platform_organization_created"`

      default: platform_organization_created

    - `actor: APIActor or UserActor or UnauthenticatedUserActor or 9 more`

      - `APIActor object`

        - `type: optional "api_actor"`

          default: api_actor

        - `api_key_id: string`

        - `ip_address: string`

        - `user_agent: string`

      - `UserActor object`

        - `type: optional "user_actor"`

          default: user_actor

        - `email_address: string`

          format: email

        - `ip_address: string`

        - `user_agent: string`

        - `user_id: string`

      - `UnauthenticatedUserActor object`

        - `type: optional "unauthenticated_user_actor"`

          default: unauthenticated_user_actor

        - `ip_address: string`

        - `user_agent: string`

        - `unauthenticated_email_address: optional string or null`

          format: email

      - `AnthropicActor object`

        - `type: optional "anthropic_actor"`

          default: anthropic_actor

        - `email_address: optional string or null`

          format: email

      - `SystemActor object`

        Automated background processing performed by Anthropic systems, acting
        without a user or customer credential.

        - `type: optional "system_actor"`

          default: system_actor

        - `service: optional string or null`

          Name of the automated process that performed the action, when known.

      - `AgentActor object`

        An agent acting under its own identity rather than a user's.

        - `type: optional "agent_actor"`

          default: agent_actor

        - `agent_id: string`

          The agent's ID, such as "cagt_01HX...".

      - `AdminAPIKeyActor object`

        - `type: optional "admin_api_key_actor"`

          default: admin_api_key_actor

        - `admin_api_key_id: string`

        - `ip_address: string`

        - `user_agent: string`

      - `ServiceAccountActor object`

        - `type: optional "service_account_actor"`

          default: service_account_actor

        - `ip_address: string`

        - `service_account_id: string`

        - `user_agent: string`

      - `ScimDirectorySyncActor object`

        - `type: optional "scim_directory_sync_actor"`

          default: scim_directory_sync_actor

        - `directory_id: string`

        - `workos_event_id: string`

        - `idp_connection_type: optional string or null`

      - `FederatedIdentityActor object`

        A federated external workload authenticated via a verified OIDC token.

        Carries the verified issuer, subject, and audience claims from the
        presented JWT.

        - `type: optional "federated_identity_actor"`

          default: federated_identity_actor

        - `issuer: string`

        - `subject: string`

        - `audience: optional array of string`

        - `ip_address: optional string or null`

        - `user_agent: optional string or null`

      - `FederatedActor object`

        An external identity asserted by a trusted provider — a cloud-provider
        gateway or a customer-registered federation issuer — acting without an
        Anthropic-provisioned account or service account.

        - `type: optional "federated_actor"`

          default: federated_actor

        - `provider: Aws or Azure or Gcp or Oidc`

          - `Aws object`

            Asserting party: the AWS account the organization is bound to.

            - `type: optional "aws"`

              default: aws

            - `account_id: string`

            - `signed_principal: string`

              The AWS-signed ARN of the IAM principal that requested the token.

          - `Azure object`

            Asserting party: the Azure subscription the organization is bound to.

            - `type: optional "azure"`

              default: azure

            - `subscription_id: string`

          - `Gcp object`

            Asserting party: the GCP project the organization is bound to.

            - `type: optional "gcp"`

              default: gcp

            - `project_number: string`

          - `Oidc object`

            Asserting party: a customer-registered OIDC federation issuer.

            - `type: optional "oidc"`

              default: oidc

            - `issuer: optional string or null`

              The federation issuer's URL. Null when the presented credential failed verification.

        - `ip_address: optional string or null`

        - `subject: optional string or null`

          The provider's verified identifier for the caller; its form depends on the provider.

        - `user_agent: optional string or null`

      - `AttestedDeviceActor object`

        An attested mobile device authenticated via Apple App Attest.

        - `type: optional "attested_device_actor"`

          default: attested_device_actor

        - `external_client_id: string`

        - `kid_hash: string`

        - `ip_address: optional string or null`

        - `user_agent: optional string or null`

    - `admin_email: string`

      The email address of the new organization's initial administrator.

    - `parent_organization_id: string`

      The parent organization both organizations belong to, e.g. "parent_org_01HX...".

    - `id: optional string`

      Unique identifier for the activity e.g. 'activity_abcd1234'

    - `created_at: optional string`

      When this activity occurred.

      format: date-time

    - `created_organization_uuid: optional string or null`

      The UUID of the Claude Console organization that was created. Not set on events recorded before this field existed.

    - `organization_id: optional string or null`

      Organization ID this activity is associated with

    - `organization_uuid: optional string or null`

      Organization UUID where the activity occurred. Null when the activity is not tied to an organization (for example, login and logout events or calls to the Compliance API).

    - `created_organization_id: string`

      **Deprecated**

      The Claude Console organization that was created, e.g. "org_01HX...". Deprecated: use created_organization_uuid instead.

  - `PlatformPluginDirectorySubmissionCreated object`

    A plugin directory submission was created on the API platform. A plugin directory submission is a request to list a plugin in the public plugin directory.

    - `type: optional "platform_plugin_directory_submission_created"`

      default: platform_plugin_directory_submission_created

    - `actor: APIActor or UserActor or UnauthenticatedUserActor or 9 more`

      - `APIActor object`

        - `type: optional "api_actor"`

          default: api_actor

        - `api_key_id: string`

        - `ip_address: string`

        - `user_agent: string`

      - `UserActor object`

        - `type: optional "user_actor"`

          default: user_actor

        - `email_address: string`

          format: email

        - `ip_address: string`

        - `user_agent: string`

        - `user_id: string`

      - `UnauthenticatedUserActor object`

        - `type: optional "unauthenticated_user_actor"`

          default: unauthenticated_user_actor

        - `ip_address: string`

        - `user_agent: string`

        - `unauthenticated_email_address: optional string or null`

          format: email

      - `AnthropicActor object`

        - `type: optional "anthropic_actor"`

          default: anthropic_actor

        - `email_address: optional string or null`

          format: email

      - `SystemActor object`

        Automated background processing performed by Anthropic systems, acting
        without a user or customer credential.

        - `type: optional "system_actor"`

          default: system_actor

        - `service: optional string or null`

          Name of the automated process that performed the action, when known.

      - `AgentActor object`

        An agent acting under its own identity rather than a user's.

        - `type: optional "agent_actor"`

          default: agent_actor

        - `agent_id: string`

          The agent's ID, such as "cagt_01HX...".

      - `AdminAPIKeyActor object`

        - `type: optional "admin_api_key_actor"`

          default: admin_api_key_actor

        - `admin_api_key_id: string`

        - `ip_address: string`

        - `user_agent: string`

      - `ServiceAccountActor object`

        - `type: optional "service_account_actor"`

          default: service_account_actor

        - `ip_address: string`

        - `service_account_id: string`

        - `user_agent: string`

      - `ScimDirectorySyncActor object`

        - `type: optional "scim_directory_sync_actor"`

          default: scim_directory_sync_actor

        - `directory_id: string`

        - `workos_event_id: string`

        - `idp_connection_type: optional string or null`

      - `FederatedIdentityActor object`

        A federated external workload authenticated via a verified OIDC token.

        Carries the verified issuer, subject, and audience claims from the
        presented JWT.

        - `type: optional "federated_identity_actor"`

          default: federated_identity_actor

        - `issuer: string`

        - `subject: string`

        - `audience: optional array of string`

        - `ip_address: optional string or null`

        - `user_agent: optional string or null`

      - `FederatedActor object`

        An external identity asserted by a trusted provider — a cloud-provider
        gateway or a customer-registered federation issuer — acting without an
        Anthropic-provisioned account or service account.

        - `type: optional "federated_actor"`

          default: federated_actor

        - `provider: Aws or Azure or Gcp or Oidc`

          - `Aws object`

            Asserting party: the AWS account the organization is bound to.

            - `type: optional "aws"`

              default: aws

            - `account_id: string`

            - `signed_principal: string`

              The AWS-signed ARN of the IAM principal that requested the token.

          - `Azure object`

            Asserting party: the Azure subscription the organization is bound to.

            - `type: optional "azure"`

              default: azure

            - `subscription_id: string`

          - `Gcp object`

            Asserting party: the GCP project the organization is bound to.

            - `type: optional "gcp"`

              default: gcp

            - `project_number: string`

          - `Oidc object`

            Asserting party: a customer-registered OIDC federation issuer.

            - `type: optional "oidc"`

              default: oidc

            - `issuer: optional string or null`

              The federation issuer's URL. Null when the presented credential failed verification.

        - `ip_address: optional string or null`

        - `subject: optional string or null`

          The provider's verified identifier for the caller; its form depends on the provider.

        - `user_agent: optional string or null`

      - `AttestedDeviceActor object`

        An attested mobile device authenticated via Apple App Attest.

        - `type: optional "attested_device_actor"`

          default: attested_device_actor

        - `external_client_id: string`

        - `kid_hash: string`

        - `ip_address: optional string or null`

        - `user_agent: optional string or null`

    - `plugin_name: string`

      The name of the plugin being submitted.

    - `submission_id: string`

      The submission that was created, e.g. "psub_01HX...".

    - `id: optional string`

      Unique identifier for the activity e.g. 'activity_abcd1234'

    - `created_at: optional string`

      When this activity occurred.

      format: date-time

    - `organization_id: optional string or null`

      Organization ID this activity is associated with

    - `organization_uuid: optional string or null`

      Organization UUID where the activity occurred. Null when the activity is not tied to an organization (for example, login and logout events or calls to the Compliance API).

  - `PlatformPluginDirectorySubmissionDeleted object`

    A plugin directory submission was deleted on the API platform.

    - `type: optional "platform_plugin_directory_submission_deleted"`

      default: platform_plugin_directory_submission_deleted

    - `actor: APIActor or UserActor or UnauthenticatedUserActor or 9 more`

      - `APIActor object`

        - `type: optional "api_actor"`

          default: api_actor

        - `api_key_id: string`

        - `ip_address: string`

        - `user_agent: string`

      - `UserActor object`

        - `type: optional "user_actor"`

          default: user_actor

        - `email_address: string`

          format: email

        - `ip_address: string`

        - `user_agent: string`

        - `user_id: string`

      - `UnauthenticatedUserActor object`

        - `type: optional "unauthenticated_user_actor"`

          default: unauthenticated_user_actor

        - `ip_address: string`

        - `user_agent: string`

        - `unauthenticated_email_address: optional string or null`

          format: email

      - `AnthropicActor object`

        - `type: optional "anthropic_actor"`

          default: anthropic_actor

        - `email_address: optional string or null`

          format: email

      - `SystemActor object`

        Automated background processing performed by Anthropic systems, acting
        without a user or customer credential.

        - `type: optional "system_actor"`

          default: system_actor

        - `service: optional string or null`

          Name of the automated process that performed the action, when known.

      - `AgentActor object`

        An agent acting under its own identity rather than a user's.

        - `type: optional "agent_actor"`

          default: agent_actor

        - `agent_id: string`

          The agent's ID, such as "cagt_01HX...".

      - `AdminAPIKeyActor object`

        - `type: optional "admin_api_key_actor"`

          default: admin_api_key_actor

        - `admin_api_key_id: string`

        - `ip_address: string`

        - `user_agent: string`

      - `ServiceAccountActor object`

        - `type: optional "service_account_actor"`

          default: service_account_actor

        - `ip_address: string`

        - `service_account_id: string`

        - `user_agent: string`

      - `ScimDirectorySyncActor object`

        - `type: optional "scim_directory_sync_actor"`

          default: scim_directory_sync_actor

        - `directory_id: string`

        - `workos_event_id: string`

        - `idp_connection_type: optional string or null`

      - `FederatedIdentityActor object`

        A federated external workload authenticated via a verified OIDC token.

        Carries the verified issuer, subject, and audience claims from the
        presented JWT.

        - `type: optional "federated_identity_actor"`

          default: federated_identity_actor

        - `issuer: string`

        - `subject: string`

        - `audience: optional array of string`

        - `ip_address: optional string or null`

        - `user_agent: optional string or null`

      - `FederatedActor object`

        An external identity asserted by a trusted provider — a cloud-provider
        gateway or a customer-registered federation issuer — acting without an
        Anthropic-provisioned account or service account.

        - `type: optional "federated_actor"`

          default: federated_actor

        - `provider: Aws or Azure or Gcp or Oidc`

          - `Aws object`

            Asserting party: the AWS account the organization is bound to.

            - `type: optional "aws"`

              default: aws

            - `account_id: string`

            - `signed_principal: string`

              The AWS-signed ARN of the IAM principal that requested the token.

          - `Azure object`

            Asserting party: the Azure subscription the organization is bound to.

            - `type: optional "azure"`

              default: azure

            - `subscription_id: string`

          - `Gcp object`

            Asserting party: the GCP project the organization is bound to.

            - `type: optional "gcp"`

              default: gcp

            - `project_number: string`

          - `Oidc object`

            Asserting party: a customer-registered OIDC federation issuer.

            - `type: optional "oidc"`

              default: oidc

            - `issuer: optional string or null`

              The federation issuer's URL. Null when the presented credential failed verification.

        - `ip_address: optional string or null`

        - `subject: optional string or null`

          The provider's verified identifier for the caller; its form depends on the provider.

        - `user_agent: optional string or null`

      - `AttestedDeviceActor object`

        An attested mobile device authenticated via Apple App Attest.

        - `type: optional "attested_device_actor"`

          default: attested_device_actor

        - `external_client_id: string`

        - `kid_hash: string`

        - `ip_address: optional string or null`

        - `user_agent: optional string or null`

    - `submission_id: string`

      The submission that was deleted, e.g. "psub_01HX...".

    - `id: optional string`

      Unique identifier for the activity e.g. 'activity_abcd1234'

    - `created_at: optional string`

      When this activity occurred.

      format: date-time

    - `organization_id: optional string or null`

      Organization ID this activity is associated with

    - `organization_uuid: optional string or null`

      Organization UUID where the activity occurred. Null when the activity is not tied to an organization (for example, login and logout events or calls to the Compliance API).

  - `PlatformPluginDirectorySubmissionUpdated object`

    A plugin directory submission was updated on the API platform.

    - `type: optional "platform_plugin_directory_submission_updated"`

      default: platform_plugin_directory_submission_updated

    - `actor: APIActor or UserActor or UnauthenticatedUserActor or 9 more`

      - `APIActor object`

        - `type: optional "api_actor"`

          default: api_actor

        - `api_key_id: string`

        - `ip_address: string`

        - `user_agent: string`

      - `UserActor object`

        - `type: optional "user_actor"`

          default: user_actor

        - `email_address: string`

          format: email

        - `ip_address: string`

        - `user_agent: string`

        - `user_id: string`

      - `UnauthenticatedUserActor object`

        - `type: optional "unauthenticated_user_actor"`

          default: unauthenticated_user_actor

        - `ip_address: string`

        - `user_agent: string`

        - `unauthenticated_email_address: optional string or null`

          format: email

      - `AnthropicActor object`

        - `type: optional "anthropic_actor"`

          default: anthropic_actor

        - `email_address: optional string or null`

          format: email

      - `SystemActor object`

        Automated background processing performed by Anthropic systems, acting
        without a user or customer credential.

        - `type: optional "system_actor"`

          default: system_actor

        - `service: optional string or null`

          Name of the automated process that performed the action, when known.

      - `AgentActor object`

        An agent acting under its own identity rather than a user's.

        - `type: optional "agent_actor"`

          default: agent_actor

        - `agent_id: string`

          The agent's ID, such as "cagt_01HX...".

      - `AdminAPIKeyActor object`

        - `type: optional "admin_api_key_actor"`

          default: admin_api_key_actor

        - `admin_api_key_id: string`

        - `ip_address: string`

        - `user_agent: string`

      - `ServiceAccountActor object`

        - `type: optional "service_account_actor"`

          default: service_account_actor

        - `ip_address: string`

        - `service_account_id: string`

        - `user_agent: string`

      - `ScimDirectorySyncActor object`

        - `type: optional "scim_directory_sync_actor"`

          default: scim_directory_sync_actor

        - `directory_id: string`

        - `workos_event_id: string`

        - `idp_connection_type: optional string or null`

      - `FederatedIdentityActor object`

        A federated external workload authenticated via a verified OIDC token.

        Carries the verified issuer, subject, and audience claims from the
        presented JWT.

        - `type: optional "federated_identity_actor"`

          default: federated_identity_actor

        - `issuer: string`

        - `subject: string`

        - `audience: optional array of string`

        - `ip_address: optional string or null`

        - `user_agent: optional string or null`

      - `FederatedActor object`

        An external identity asserted by a trusted provider — a cloud-provider
        gateway or a customer-registered federation issuer — acting without an
        Anthropic-provisioned account or service account.

        - `type: optional "federated_actor"`

          default: federated_actor

        - `provider: Aws or Azure or Gcp or Oidc`

          - `Aws object`

            Asserting party: the AWS account the organization is bound to.

            - `type: optional "aws"`

              default: aws

            - `account_id: string`

            - `signed_principal: string`

              The AWS-signed ARN of the IAM principal that requested the token.

          - `Azure object`

            Asserting party: the Azure subscription the organization is bound to.

            - `type: optional "azure"`

              default: azure

            - `subscription_id: string`

          - `Gcp object`

            Asserting party: the GCP project the organization is bound to.

            - `type: optional "gcp"`

              default: gcp

            - `project_number: string`

          - `Oidc object`

            Asserting party: a customer-registered OIDC federation issuer.

            - `type: optional "oidc"`

              default: oidc

            - `issuer: optional string or null`

              The federation issuer's URL. Null when the presented credential failed verification.

        - `ip_address: optional string or null`

        - `subject: optional string or null`

          The provider's verified identifier for the caller; its form depends on the provider.

        - `user_agent: optional string or null`

      - `AttestedDeviceActor object`

        An attested mobile device authenticated via Apple App Attest.

        - `type: optional "attested_device_actor"`

          default: attested_device_actor

        - `external_client_id: string`

        - `kid_hash: string`

        - `ip_address: optional string or null`

        - `user_agent: optional string or null`

    - `status: string`

      The submission's status after the update.

    - `submission_id: string`

      The submission that was updated, e.g. "psub_01HX...".

    - `id: optional string`

      Unique identifier for the activity e.g. 'activity_abcd1234'

    - `created_at: optional string`

      When this activity occurred.

      format: date-time

    - `organization_id: optional string or null`

      Organization ID this activity is associated with

    - `organization_uuid: optional string or null`

      Organization UUID where the activity occurred. Null when the activity is not tied to an organization (for example, login and logout events or calls to the Compliance API).

  - `PlatformPrepaidCreditsPurchased object`

    Prepaid credits were purchased for the organization.

    - `type: optional "platform_prepaid_credits_purchased"`

      default: platform_prepaid_credits_purchased

    - `actor: APIActor or UserActor or UnauthenticatedUserActor or 9 more`

      - `APIActor object`

        - `type: optional "api_actor"`

          default: api_actor

        - `api_key_id: string`

        - `ip_address: string`

        - `user_agent: string`

      - `UserActor object`

        - `type: optional "user_actor"`

          default: user_actor

        - `email_address: string`

          format: email

        - `ip_address: string`

        - `user_agent: string`

        - `user_id: string`

      - `UnauthenticatedUserActor object`

        - `type: optional "unauthenticated_user_actor"`

          default: unauthenticated_user_actor

        - `ip_address: string`

        - `user_agent: string`

        - `unauthenticated_email_address: optional string or null`

          format: email

      - `AnthropicActor object`

        - `type: optional "anthropic_actor"`

          default: anthropic_actor

        - `email_address: optional string or null`

          format: email

      - `SystemActor object`

        Automated background processing performed by Anthropic systems, acting
        without a user or customer credential.

        - `type: optional "system_actor"`

          default: system_actor

        - `service: optional string or null`

          Name of the automated process that performed the action, when known.

      - `AgentActor object`

        An agent acting under its own identity rather than a user's.

        - `type: optional "agent_actor"`

          default: agent_actor

        - `agent_id: string`

          The agent's ID, such as "cagt_01HX...".

      - `AdminAPIKeyActor object`

        - `type: optional "admin_api_key_actor"`

          default: admin_api_key_actor

        - `admin_api_key_id: string`

        - `ip_address: string`

        - `user_agent: string`

      - `ServiceAccountActor object`

        - `type: optional "service_account_actor"`

          default: service_account_actor

        - `ip_address: string`

        - `service_account_id: string`

        - `user_agent: string`

      - `ScimDirectorySyncActor object`

        - `type: optional "scim_directory_sync_actor"`

          default: scim_directory_sync_actor

        - `directory_id: string`

        - `workos_event_id: string`

        - `idp_connection_type: optional string or null`

      - `FederatedIdentityActor object`

        A federated external workload authenticated via a verified OIDC token.

        Carries the verified issuer, subject, and audience claims from the
        presented JWT.

        - `type: optional "federated_identity_actor"`

          default: federated_identity_actor

        - `issuer: string`

        - `subject: string`

        - `audience: optional array of string`

        - `ip_address: optional string or null`

        - `user_agent: optional string or null`

      - `FederatedActor object`

        An external identity asserted by a trusted provider — a cloud-provider
        gateway or a customer-registered federation issuer — acting without an
        Anthropic-provisioned account or service account.

        - `type: optional "federated_actor"`

          default: federated_actor

        - `provider: Aws or Azure or Gcp or Oidc`

          - `Aws object`

            Asserting party: the AWS account the organization is bound to.

            - `type: optional "aws"`

              default: aws

            - `account_id: string`

            - `signed_principal: string`

              The AWS-signed ARN of the IAM principal that requested the token.

          - `Azure object`

            Asserting party: the Azure subscription the organization is bound to.

            - `type: optional "azure"`

              default: azure

            - `subscription_id: string`

          - `Gcp object`

            Asserting party: the GCP project the organization is bound to.

            - `type: optional "gcp"`

              default: gcp

            - `project_number: string`

          - `Oidc object`

            Asserting party: a customer-registered OIDC federation issuer.

            - `type: optional "oidc"`

              default: oidc

            - `issuer: optional string or null`

              The federation issuer's URL. Null when the presented credential failed verification.

        - `ip_address: optional string or null`

        - `subject: optional string or null`

          The provider's verified identifier for the caller; its form depends on the provider.

        - `user_agent: optional string or null`

      - `AttestedDeviceActor object`

        An attested mobile device authenticated via Apple App Attest.

        - `type: optional "attested_device_actor"`

          default: attested_device_actor

        - `external_client_id: string`

        - `kid_hash: string`

        - `ip_address: optional string or null`

        - `user_agent: optional string or null`

    - `amount_minor_units: number`

      The amount of credit granted by this purchase, in the smallest unit of `currency` (for example, cents when `currency` is "USD").

    - `currency: string`

      ISO 4217 currency code for the purchase, for example "USD".

    - `purchase_path: "api_credits" or "unspecified" or "usage_credits"`

      Which kind of credit was purchased: `api_credits` for API Console prepaid credits, or `usage_credits` for extra usage credits on a subscription plan.

      - `"api_credits"`

      - `"unspecified"`

      - `"usage_credits"`

    - `id: optional string`

      Unique identifier for the activity e.g. 'activity_abcd1234'

    - `bundle_id: optional string or null`

      The predefined credit bundle that was purchased, when the purchase was of a bundle rather than a custom amount.

    - `created_at: optional string`

      When this activity occurred.

      format: date-time

    - `organization_id: optional string or null`

      Organization ID this activity is associated with

    - `organization_uuid: optional string or null`

      Organization UUID where the activity occurred. Null when the activity is not tied to an organization (for example, login and logout events or calls to the Compliance API).

    - `purchase_id: optional string or null`

      The purchase that was paid, e.g. "cpur_01HX...".

  - `PlatformServiceAccountArchived object`

    A service account was archived.

    - `type: optional "platform_service_account_archived"`

      default: platform_service_account_archived

    - `actor: APIActor or UserActor or UnauthenticatedUserActor or 9 more`

      - `APIActor object`

        - `type: optional "api_actor"`

          default: api_actor

        - `api_key_id: string`

        - `ip_address: string`

        - `user_agent: string`

      - `UserActor object`

        - `type: optional "user_actor"`

          default: user_actor

        - `email_address: string`

          format: email

        - `ip_address: string`

        - `user_agent: string`

        - `user_id: string`

      - `UnauthenticatedUserActor object`

        - `type: optional "unauthenticated_user_actor"`

          default: unauthenticated_user_actor

        - `ip_address: string`

        - `user_agent: string`

        - `unauthenticated_email_address: optional string or null`

          format: email

      - `AnthropicActor object`

        - `type: optional "anthropic_actor"`

          default: anthropic_actor

        - `email_address: optional string or null`

          format: email

      - `SystemActor object`

        Automated background processing performed by Anthropic systems, acting
        without a user or customer credential.

        - `type: optional "system_actor"`

          default: system_actor

        - `service: optional string or null`

          Name of the automated process that performed the action, when known.

      - `AgentActor object`

        An agent acting under its own identity rather than a user's.

        - `type: optional "agent_actor"`

          default: agent_actor

        - `agent_id: string`

          The agent's ID, such as "cagt_01HX...".

      - `AdminAPIKeyActor object`

        - `type: optional "admin_api_key_actor"`

          default: admin_api_key_actor

        - `admin_api_key_id: string`

        - `ip_address: string`

        - `user_agent: string`

      - `ServiceAccountActor object`

        - `type: optional "service_account_actor"`

          default: service_account_actor

        - `ip_address: string`

        - `service_account_id: string`

        - `user_agent: string`

      - `ScimDirectorySyncActor object`

        - `type: optional "scim_directory_sync_actor"`

          default: scim_directory_sync_actor

        - `directory_id: string`

        - `workos_event_id: string`

        - `idp_connection_type: optional string or null`

      - `FederatedIdentityActor object`

        A federated external workload authenticated via a verified OIDC token.

        Carries the verified issuer, subject, and audience claims from the
        presented JWT.

        - `type: optional "federated_identity_actor"`

          default: federated_identity_actor

        - `issuer: string`

        - `subject: string`

        - `audience: optional array of string`

        - `ip_address: optional string or null`

        - `user_agent: optional string or null`

      - `FederatedActor object`

        An external identity asserted by a trusted provider — a cloud-provider
        gateway or a customer-registered federation issuer — acting without an
        Anthropic-provisioned account or service account.

        - `type: optional "federated_actor"`

          default: federated_actor

        - `provider: Aws or Azure or Gcp or Oidc`

          - `Aws object`

            Asserting party: the AWS account the organization is bound to.

            - `type: optional "aws"`

              default: aws

            - `account_id: string`

            - `signed_principal: string`

              The AWS-signed ARN of the IAM principal that requested the token.

          - `Azure object`

            Asserting party: the Azure subscription the organization is bound to.

            - `type: optional "azure"`

              default: azure

            - `subscription_id: string`

          - `Gcp object`

            Asserting party: the GCP project the organization is bound to.

            - `type: optional "gcp"`

              default: gcp

            - `project_number: string`

          - `Oidc object`

            Asserting party: a customer-registered OIDC federation issuer.

            - `type: optional "oidc"`

              default: oidc

            - `issuer: optional string or null`

              The federation issuer's URL. Null when the presented credential failed verification.

        - `ip_address: optional string or null`

        - `subject: optional string or null`

          The provider's verified identifier for the caller; its form depends on the provider.

        - `user_agent: optional string or null`

      - `AttestedDeviceActor object`

        An attested mobile device authenticated via Apple App Attest.

        - `type: optional "attested_device_actor"`

          default: attested_device_actor

        - `external_client_id: string`

        - `kid_hash: string`

        - `ip_address: optional string or null`

        - `user_agent: optional string or null`

    - `service_account_id: string`

      Tagged ID of the archived service account

    - `id: optional string`

      Unique identifier for the activity e.g. 'activity_abcd1234'

    - `created_at: optional string`

      When this activity occurred.

      format: date-time

    - `organization_id: optional string or null`

      Organization ID this activity is associated with

    - `organization_uuid: optional string or null`

      Organization UUID where the activity occurred. Null when the activity is not tied to an organization (for example, login and logout events or calls to the Compliance API).

  - `PlatformServiceAccountCreated object`

    A service account was created.

    - `type: optional "platform_service_account_created"`

      default: platform_service_account_created

    - `actor: APIActor or UserActor or UnauthenticatedUserActor or 9 more`

      - `APIActor object`

        - `type: optional "api_actor"`

          default: api_actor

        - `api_key_id: string`

        - `ip_address: string`

        - `user_agent: string`

      - `UserActor object`

        - `type: optional "user_actor"`

          default: user_actor

        - `email_address: string`

          format: email

        - `ip_address: string`

        - `user_agent: string`

        - `user_id: string`

      - `UnauthenticatedUserActor object`

        - `type: optional "unauthenticated_user_actor"`

          default: unauthenticated_user_actor

        - `ip_address: string`

        - `user_agent: string`

        - `unauthenticated_email_address: optional string or null`

          format: email

      - `AnthropicActor object`

        - `type: optional "anthropic_actor"`

          default: anthropic_actor

        - `email_address: optional string or null`

          format: email

      - `SystemActor object`

        Automated background processing performed by Anthropic systems, acting
        without a user or customer credential.

        - `type: optional "system_actor"`

          default: system_actor

        - `service: optional string or null`

          Name of the automated process that performed the action, when known.

      - `AgentActor object`

        An agent acting under its own identity rather than a user's.

        - `type: optional "agent_actor"`

          default: agent_actor

        - `agent_id: string`

          The agent's ID, such as "cagt_01HX...".

      - `AdminAPIKeyActor object`

        - `type: optional "admin_api_key_actor"`

          default: admin_api_key_actor

        - `admin_api_key_id: string`

        - `ip_address: string`

        - `user_agent: string`

      - `ServiceAccountActor object`

        - `type: optional "service_account_actor"`

          default: service_account_actor

        - `ip_address: string`

        - `service_account_id: string`

        - `user_agent: string`

      - `ScimDirectorySyncActor object`

        - `type: optional "scim_directory_sync_actor"`

          default: scim_directory_sync_actor

        - `directory_id: string`

        - `workos_event_id: string`

        - `idp_connection_type: optional string or null`

      - `FederatedIdentityActor object`

        A federated external workload authenticated via a verified OIDC token.

        Carries the verified issuer, subject, and audience claims from the
        presented JWT.

        - `type: optional "federated_identity_actor"`

          default: federated_identity_actor

        - `issuer: string`

        - `subject: string`

        - `audience: optional array of string`

        - `ip_address: optional string or null`

        - `user_agent: optional string or null`

      - `FederatedActor object`

        An external identity asserted by a trusted provider — a cloud-provider
        gateway or a customer-registered federation issuer — acting without an
        Anthropic-provisioned account or service account.

        - `type: optional "federated_actor"`

          default: federated_actor

        - `provider: Aws or Azure or Gcp or Oidc`

          - `Aws object`

            Asserting party: the AWS account the organization is bound to.

            - `type: optional "aws"`

              default: aws

            - `account_id: string`

            - `signed_principal: string`

              The AWS-signed ARN of the IAM principal that requested the token.

          - `Azure object`

            Asserting party: the Azure subscription the organization is bound to.

            - `type: optional "azure"`

              default: azure

            - `subscription_id: string`

          - `Gcp object`

            Asserting party: the GCP project the organization is bound to.

            - `type: optional "gcp"`

              default: gcp

            - `project_number: string`

          - `Oidc object`

            Asserting party: a customer-registered OIDC federation issuer.

            - `type: optional "oidc"`

              default: oidc

            - `issuer: optional string or null`

              The federation issuer's URL. Null when the presented credential failed verification.

        - `ip_address: optional string or null`

        - `subject: optional string or null`

          The provider's verified identifier for the caller; its form depends on the provider.

        - `user_agent: optional string or null`

      - `AttestedDeviceActor object`

        An attested mobile device authenticated via Apple App Attest.

        - `type: optional "attested_device_actor"`

          default: attested_device_actor

        - `external_client_id: string`

        - `kid_hash: string`

        - `ip_address: optional string or null`

        - `user_agent: optional string or null`

    - `organization_role: string`

      Organization role the service account was created with — typically "admin" or "developer". A role this service does not recognize is recorded verbatim.

    - `service_account_id: string`

      Tagged ID of the created service account, e.g. "svac_..."

    - `id: optional string`

      Unique identifier for the activity e.g. 'activity_abcd1234'

    - `created_at: optional string`

      When this activity occurred.

      format: date-time

    - `organization_id: optional string or null`

      Organization ID this activity is associated with

    - `organization_uuid: optional string or null`

      Organization UUID where the activity occurred. Null when the activity is not tied to an organization (for example, login and logout events or calls to the Compliance API).

  - `PlatformServiceAccountUpdated object`

    A service account was updated.

    - `type: optional "platform_service_account_updated"`

      default: platform_service_account_updated

    - `actor: APIActor or UserActor or UnauthenticatedUserActor or 9 more`

      - `APIActor object`

        - `type: optional "api_actor"`

          default: api_actor

        - `api_key_id: string`

        - `ip_address: string`

        - `user_agent: string`

      - `UserActor object`

        - `type: optional "user_actor"`

          default: user_actor

        - `email_address: string`

          format: email

        - `ip_address: string`

        - `user_agent: string`

        - `user_id: string`

      - `UnauthenticatedUserActor object`

        - `type: optional "unauthenticated_user_actor"`

          default: unauthenticated_user_actor

        - `ip_address: string`

        - `user_agent: string`

        - `unauthenticated_email_address: optional string or null`

          format: email

      - `AnthropicActor object`

        - `type: optional "anthropic_actor"`

          default: anthropic_actor

        - `email_address: optional string or null`

          format: email

      - `SystemActor object`

        Automated background processing performed by Anthropic systems, acting
        without a user or customer credential.

        - `type: optional "system_actor"`

          default: system_actor

        - `service: optional string or null`

          Name of the automated process that performed the action, when known.

      - `AgentActor object`

        An agent acting under its own identity rather than a user's.

        - `type: optional "agent_actor"`

          default: agent_actor

        - `agent_id: string`

          The agent's ID, such as "cagt_01HX...".

      - `AdminAPIKeyActor object`

        - `type: optional "admin_api_key_actor"`

          default: admin_api_key_actor

        - `admin_api_key_id: string`

        - `ip_address: string`

        - `user_agent: string`

      - `ServiceAccountActor object`

        - `type: optional "service_account_actor"`

          default: service_account_actor

        - `ip_address: string`

        - `service_account_id: string`

        - `user_agent: string`

      - `ScimDirectorySyncActor object`

        - `type: optional "scim_directory_sync_actor"`

          default: scim_directory_sync_actor

        - `directory_id: string`

        - `workos_event_id: string`

        - `idp_connection_type: optional string or null`

      - `FederatedIdentityActor object`

        A federated external workload authenticated via a verified OIDC token.

        Carries the verified issuer, subject, and audience claims from the
        presented JWT.

        - `type: optional "federated_identity_actor"`

          default: federated_identity_actor

        - `issuer: string`

        - `subject: string`

        - `audience: optional array of string`

        - `ip_address: optional string or null`

        - `user_agent: optional string or null`

      - `FederatedActor object`

        An external identity asserted by a trusted provider — a cloud-provider
        gateway or a customer-registered federation issuer — acting without an
        Anthropic-provisioned account or service account.

        - `type: optional "federated_actor"`

          default: federated_actor

        - `provider: Aws or Azure or Gcp or Oidc`

          - `Aws object`

            Asserting party: the AWS account the organization is bound to.

            - `type: optional "aws"`

              default: aws

            - `account_id: string`

            - `signed_principal: string`

              The AWS-signed ARN of the IAM principal that requested the token.

          - `Azure object`

            Asserting party: the Azure subscription the organization is bound to.

            - `type: optional "azure"`

              default: azure

            - `subscription_id: string`

          - `Gcp object`

            Asserting party: the GCP project the organization is bound to.

            - `type: optional "gcp"`

              default: gcp

            - `project_number: string`

          - `Oidc object`

            Asserting party: a customer-registered OIDC federation issuer.

            - `type: optional "oidc"`

              default: oidc

            - `issuer: optional string or null`

              The federation issuer's URL. Null when the presented credential failed verification.

        - `ip_address: optional string or null`

        - `subject: optional string or null`

          The provider's verified identifier for the caller; its form depends on the provider.

        - `user_agent: optional string or null`

      - `AttestedDeviceActor object`

        An attested mobile device authenticated via Apple App Attest.

        - `type: optional "attested_device_actor"`

          default: attested_device_actor

        - `external_client_id: string`

        - `kid_hash: string`

        - `ip_address: optional string or null`

        - `user_agent: optional string or null`

    - `service_account_id: string`

      Tagged ID of the updated service account

    - `id: optional string`

      Unique identifier for the activity e.g. 'activity_abcd1234'

    - `created_at: optional string`

      When this activity occurred.

      format: date-time

    - `organization_id: optional string or null`

      Organization ID this activity is associated with

    - `organization_uuid: optional string or null`

      Organization UUID where the activity occurred. Null when the activity is not tied to an organization (for example, login and logout events or calls to the Compliance API).

    - `updates: optional array of object`

      The field-level changes applied in this update

      - `type: "description" or "organization_role" or "unspecified"`

        The service account field that changed

        - `"description"`

        - `"organization_role"`

        - `"unspecified"`

      - `current_value: string`

        Field value immediately after this change

      - `previous_value: string`

        Field value immediately before this change

  - `PlatformServiceAccountWorkspaceMemberAdded object`

    A service account was added as a member of a workspace.

    - `type: optional "platform_service_account_workspace_member_added"`

      default: platform_service_account_workspace_member_added

    - `actor: APIActor or UserActor or UnauthenticatedUserActor or 9 more`

      - `APIActor object`

        - `type: optional "api_actor"`

          default: api_actor

        - `api_key_id: string`

        - `ip_address: string`

        - `user_agent: string`

      - `UserActor object`

        - `type: optional "user_actor"`

          default: user_actor

        - `email_address: string`

          format: email

        - `ip_address: string`

        - `user_agent: string`

        - `user_id: string`

      - `UnauthenticatedUserActor object`

        - `type: optional "unauthenticated_user_actor"`

          default: unauthenticated_user_actor

        - `ip_address: string`

        - `user_agent: string`

        - `unauthenticated_email_address: optional string or null`

          format: email

      - `AnthropicActor object`

        - `type: optional "anthropic_actor"`

          default: anthropic_actor

        - `email_address: optional string or null`

          format: email

      - `SystemActor object`

        Automated background processing performed by Anthropic systems, acting
        without a user or customer credential.

        - `type: optional "system_actor"`

          default: system_actor

        - `service: optional string or null`

          Name of the automated process that performed the action, when known.

      - `AgentActor object`

        An agent acting under its own identity rather than a user's.

        - `type: optional "agent_actor"`

          default: agent_actor

        - `agent_id: string`

          The agent's ID, such as "cagt_01HX...".

      - `AdminAPIKeyActor object`

        - `type: optional "admin_api_key_actor"`

          default: admin_api_key_actor

        - `admin_api_key_id: string`

        - `ip_address: string`

        - `user_agent: string`

      - `ServiceAccountActor object`

        - `type: optional "service_account_actor"`

          default: service_account_actor

        - `ip_address: string`

        - `service_account_id: string`

        - `user_agent: string`

      - `ScimDirectorySyncActor object`

        - `type: optional "scim_directory_sync_actor"`

          default: scim_directory_sync_actor

        - `directory_id: string`

        - `workos_event_id: string`

        - `idp_connection_type: optional string or null`

      - `FederatedIdentityActor object`

        A federated external workload authenticated via a verified OIDC token.

        Carries the verified issuer, subject, and audience claims from the
        presented JWT.

        - `type: optional "federated_identity_actor"`

          default: federated_identity_actor

        - `issuer: string`

        - `subject: string`

        - `audience: optional array of string`

        - `ip_address: optional string or null`

        - `user_agent: optional string or null`

      - `FederatedActor object`

        An external identity asserted by a trusted provider — a cloud-provider
        gateway or a customer-registered federation issuer — acting without an
        Anthropic-provisioned account or service account.

        - `type: optional "federated_actor"`

          default: federated_actor

        - `provider: Aws or Azure or Gcp or Oidc`

          - `Aws object`

            Asserting party: the AWS account the organization is bound to.

            - `type: optional "aws"`

              default: aws

            - `account_id: string`

            - `signed_principal: string`

              The AWS-signed ARN of the IAM principal that requested the token.

          - `Azure object`

            Asserting party: the Azure subscription the organization is bound to.

            - `type: optional "azure"`

              default: azure

            - `subscription_id: string`

          - `Gcp object`

            Asserting party: the GCP project the organization is bound to.

            - `type: optional "gcp"`

              default: gcp

            - `project_number: string`

          - `Oidc object`

            Asserting party: a customer-registered OIDC federation issuer.

            - `type: optional "oidc"`

              default: oidc

            - `issuer: optional string or null`

              The federation issuer's URL. Null when the presented credential failed verification.

        - `ip_address: optional string or null`

        - `subject: optional string or null`

          The provider's verified identifier for the caller; its form depends on the provider.

        - `user_agent: optional string or null`

      - `AttestedDeviceActor object`

        An attested mobile device authenticated via Apple App Attest.

        - `type: optional "attested_device_actor"`

          default: attested_device_actor

        - `external_client_id: string`

        - `kid_hash: string`

        - `ip_address: optional string or null`

        - `user_agent: optional string or null`

    - `service_account_id: string`

      Tagged ID of the service account

    - `workspace_id: string`

      Tagged ID of the workspace

    - `id: optional string`

      Unique identifier for the activity e.g. 'activity_abcd1234'

    - `created_at: optional string`

      When this activity occurred.

      format: date-time

    - `organization_id: optional string or null`

      Organization ID this activity is associated with

    - `organization_uuid: optional string or null`

      Organization UUID where the activity occurred. Null when the activity is not tied to an organization (for example, login and logout events or calls to the Compliance API).

    - `workspace_role: optional string or null`

      Role the service account was given in the workspace, for example workspace_developer.

  - `PlatformServiceAccountWorkspaceMemberRemoved object`

    A service account was removed from a workspace.

    - `type: optional "platform_service_account_workspace_member_removed"`

      default: platform_service_account_workspace_member_removed

    - `actor: APIActor or UserActor or UnauthenticatedUserActor or 9 more`

      - `APIActor object`

        - `type: optional "api_actor"`

          default: api_actor

        - `api_key_id: string`

        - `ip_address: string`

        - `user_agent: string`

      - `UserActor object`

        - `type: optional "user_actor"`

          default: user_actor

        - `email_address: string`

          format: email

        - `ip_address: string`

        - `user_agent: string`

        - `user_id: string`

      - `UnauthenticatedUserActor object`

        - `type: optional "unauthenticated_user_actor"`

          default: unauthenticated_user_actor

        - `ip_address: string`

        - `user_agent: string`

        - `unauthenticated_email_address: optional string or null`

          format: email

      - `AnthropicActor object`

        - `type: optional "anthropic_actor"`

          default: anthropic_actor

        - `email_address: optional string or null`

          format: email

      - `SystemActor object`

        Automated background processing performed by Anthropic systems, acting
        without a user or customer credential.

        - `type: optional "system_actor"`

          default: system_actor

        - `service: optional string or null`

          Name of the automated process that performed the action, when known.

      - `AgentActor object`

        An agent acting under its own identity rather than a user's.

        - `type: optional "agent_actor"`

          default: agent_actor

        - `agent_id: string`

          The agent's ID, such as "cagt_01HX...".

      - `AdminAPIKeyActor object`

        - `type: optional "admin_api_key_actor"`

          default: admin_api_key_actor

        - `admin_api_key_id: string`

        - `ip_address: string`

        - `user_agent: string`

      - `ServiceAccountActor object`

        - `type: optional "service_account_actor"`

          default: service_account_actor

        - `ip_address: string`

        - `service_account_id: string`

        - `user_agent: string`

      - `ScimDirectorySyncActor object`

        - `type: optional "scim_directory_sync_actor"`

          default: scim_directory_sync_actor

        - `directory_id: string`

        - `workos_event_id: string`

        - `idp_connection_type: optional string or null`

      - `FederatedIdentityActor object`

        A federated external workload authenticated via a verified OIDC token.

        Carries the verified issuer, subject, and audience claims from the
        presented JWT.

        - `type: optional "federated_identity_actor"`

          default: federated_identity_actor

        - `issuer: string`

        - `subject: string`

        - `audience: optional array of string`

        - `ip_address: optional string or null`

        - `user_agent: optional string or null`

      - `FederatedActor object`

        An external identity asserted by a trusted provider — a cloud-provider
        gateway or a customer-registered federation issuer — acting without an
        Anthropic-provisioned account or service account.

        - `type: optional "federated_actor"`

          default: federated_actor

        - `provider: Aws or Azure or Gcp or Oidc`

          - `Aws object`

            Asserting party: the AWS account the organization is bound to.

            - `type: optional "aws"`

              default: aws

            - `account_id: string`

            - `signed_principal: string`

              The AWS-signed ARN of the IAM principal that requested the token.

          - `Azure object`

            Asserting party: the Azure subscription the organization is bound to.

            - `type: optional "azure"`

              default: azure

            - `subscription_id: string`

          - `Gcp object`

            Asserting party: the GCP project the organization is bound to.

            - `type: optional "gcp"`

              default: gcp

            - `project_number: string`

          - `Oidc object`

            Asserting party: a customer-registered OIDC federation issuer.

            - `type: optional "oidc"`

              default: oidc

            - `issuer: optional string or null`

              The federation issuer's URL. Null when the presented credential failed verification.

        - `ip_address: optional string or null`

        - `subject: optional string or null`

          The provider's verified identifier for the caller; its form depends on the provider.

        - `user_agent: optional string or null`

      - `AttestedDeviceActor object`

        An attested mobile device authenticated via Apple App Attest.

        - `type: optional "attested_device_actor"`

          default: attested_device_actor

        - `external_client_id: string`

        - `kid_hash: string`

        - `ip_address: optional string or null`

        - `user_agent: optional string or null`

    - `service_account_id: string`

      Tagged ID of the service account

    - `workspace_id: string`

      Tagged ID of the workspace

    - `id: optional string`

      Unique identifier for the activity e.g. 'activity_abcd1234'

    - `created_at: optional string`

      When this activity occurred.

      format: date-time

    - `organization_id: optional string or null`

      Organization ID this activity is associated with

    - `organization_uuid: optional string or null`

      Organization UUID where the activity occurred. Null when the activity is not tied to an organization (for example, login and logout events or calls to the Compliance API).

  - `PlatformServiceAccountWorkspaceMemberUpdated object`

    A service account's workspace membership role was updated.

    - `type: optional "platform_service_account_workspace_member_updated"`

      default: platform_service_account_workspace_member_updated

    - `actor: APIActor or UserActor or UnauthenticatedUserActor or 9 more`

      - `APIActor object`

        - `type: optional "api_actor"`

          default: api_actor

        - `api_key_id: string`

        - `ip_address: string`

        - `user_agent: string`

      - `UserActor object`

        - `type: optional "user_actor"`

          default: user_actor

        - `email_address: string`

          format: email

        - `ip_address: string`

        - `user_agent: string`

        - `user_id: string`

      - `UnauthenticatedUserActor object`

        - `type: optional "unauthenticated_user_actor"`

          default: unauthenticated_user_actor

        - `ip_address: string`

        - `user_agent: string`

        - `unauthenticated_email_address: optional string or null`

          format: email

      - `AnthropicActor object`

        - `type: optional "anthropic_actor"`

          default: anthropic_actor

        - `email_address: optional string or null`

          format: email

      - `SystemActor object`

        Automated background processing performed by Anthropic systems, acting
        without a user or customer credential.

        - `type: optional "system_actor"`

          default: system_actor

        - `service: optional string or null`

          Name of the automated process that performed the action, when known.

      - `AgentActor object`

        An agent acting under its own identity rather than a user's.

        - `type: optional "agent_actor"`

          default: agent_actor

        - `agent_id: string`

          The agent's ID, such as "cagt_01HX...".

      - `AdminAPIKeyActor object`

        - `type: optional "admin_api_key_actor"`

          default: admin_api_key_actor

        - `admin_api_key_id: string`

        - `ip_address: string`

        - `user_agent: string`

      - `ServiceAccountActor object`

        - `type: optional "service_account_actor"`

          default: service_account_actor

        - `ip_address: string`

        - `service_account_id: string`

        - `user_agent: string`

      - `ScimDirectorySyncActor object`

        - `type: optional "scim_directory_sync_actor"`

          default: scim_directory_sync_actor

        - `directory_id: string`

        - `workos_event_id: string`

        - `idp_connection_type: optional string or null`

      - `FederatedIdentityActor object`

        A federated external workload authenticated via a verified OIDC token.

        Carries the verified issuer, subject, and audience claims from the
        presented JWT.

        - `type: optional "federated_identity_actor"`

          default: federated_identity_actor

        - `issuer: string`

        - `subject: string`

        - `audience: optional array of string`

        - `ip_address: optional string or null`

        - `user_agent: optional string or null`

      - `FederatedActor object`

        An external identity asserted by a trusted provider — a cloud-provider
        gateway or a customer-registered federation issuer — acting without an
        Anthropic-provisioned account or service account.

        - `type: optional "federated_actor"`

          default: federated_actor

        - `provider: Aws or Azure or Gcp or Oidc`

          - `Aws object`

            Asserting party: the AWS account the organization is bound to.

            - `type: optional "aws"`

              default: aws

            - `account_id: string`

            - `signed_principal: string`

              The AWS-signed ARN of the IAM principal that requested the token.

          - `Azure object`

            Asserting party: the Azure subscription the organization is bound to.

            - `type: optional "azure"`

              default: azure

            - `subscription_id: string`

          - `Gcp object`

            Asserting party: the GCP project the organization is bound to.

            - `type: optional "gcp"`

              default: gcp

            - `project_number: string`

          - `Oidc object`

            Asserting party: a customer-registered OIDC federation issuer.

            - `type: optional "oidc"`

              default: oidc

            - `issuer: optional string or null`

              The federation issuer's URL. Null when the presented credential failed verification.

        - `ip_address: optional string or null`

        - `subject: optional string or null`

          The provider's verified identifier for the caller; its form depends on the provider.

        - `user_agent: optional string or null`

      - `AttestedDeviceActor object`

        An attested mobile device authenticated via Apple App Attest.

        - `type: optional "attested_device_actor"`

          default: attested_device_actor

        - `external_client_id: string`

        - `kid_hash: string`

        - `ip_address: optional string or null`

        - `user_agent: optional string or null`

    - `service_account_id: string`

      Tagged ID of the service account

    - `workspace_id: string`

      Tagged ID of the workspace

    - `id: optional string`

      Unique identifier for the activity e.g. 'activity_abcd1234'

    - `created_at: optional string`

      When this activity occurred.

      format: date-time

    - `organization_id: optional string or null`

      Organization ID this activity is associated with

    - `organization_uuid: optional string or null`

      Organization UUID where the activity occurred. Null when the activity is not tied to an organization (for example, login and logout events or calls to the Compliance API).

    - `updates: optional array of object`

      The field-level changes applied in this update

      - `type: "unspecified" or "workspace_role"`

        The service account's workspace membership field that changed

        - `"unspecified"`

        - `"workspace_role"`

      - `current_value: string`

        Field value immediately after this change

      - `previous_value: string`

        Field value immediately before this change

  - `PlatformSigningKeyCreated object`

    Activity logged when a new request-signing key is registered for the org.

    - `type: optional "platform_signing_key_created"`

      default: platform_signing_key_created

    - `actor: APIActor or UserActor or UnauthenticatedUserActor or 9 more`

      - `APIActor object`

        - `type: optional "api_actor"`

          default: api_actor

        - `api_key_id: string`

        - `ip_address: string`

        - `user_agent: string`

      - `UserActor object`

        - `type: optional "user_actor"`

          default: user_actor

        - `email_address: string`

          format: email

        - `ip_address: string`

        - `user_agent: string`

        - `user_id: string`

      - `UnauthenticatedUserActor object`

        - `type: optional "unauthenticated_user_actor"`

          default: unauthenticated_user_actor

        - `ip_address: string`

        - `user_agent: string`

        - `unauthenticated_email_address: optional string or null`

          format: email

      - `AnthropicActor object`

        - `type: optional "anthropic_actor"`

          default: anthropic_actor

        - `email_address: optional string or null`

          format: email

      - `SystemActor object`

        Automated background processing performed by Anthropic systems, acting
        without a user or customer credential.

        - `type: optional "system_actor"`

          default: system_actor

        - `service: optional string or null`

          Name of the automated process that performed the action, when known.

      - `AgentActor object`

        An agent acting under its own identity rather than a user's.

        - `type: optional "agent_actor"`

          default: agent_actor

        - `agent_id: string`

          The agent's ID, such as "cagt_01HX...".

      - `AdminAPIKeyActor object`

        - `type: optional "admin_api_key_actor"`

          default: admin_api_key_actor

        - `admin_api_key_id: string`

        - `ip_address: string`

        - `user_agent: string`

      - `ServiceAccountActor object`

        - `type: optional "service_account_actor"`

          default: service_account_actor

        - `ip_address: string`

        - `service_account_id: string`

        - `user_agent: string`

      - `ScimDirectorySyncActor object`

        - `type: optional "scim_directory_sync_actor"`

          default: scim_directory_sync_actor

        - `directory_id: string`

        - `workos_event_id: string`

        - `idp_connection_type: optional string or null`

      - `FederatedIdentityActor object`

        A federated external workload authenticated via a verified OIDC token.

        Carries the verified issuer, subject, and audience claims from the
        presented JWT.

        - `type: optional "federated_identity_actor"`

          default: federated_identity_actor

        - `issuer: string`

        - `subject: string`

        - `audience: optional array of string`

        - `ip_address: optional string or null`

        - `user_agent: optional string or null`

      - `FederatedActor object`

        An external identity asserted by a trusted provider — a cloud-provider
        gateway or a customer-registered federation issuer — acting without an
        Anthropic-provisioned account or service account.

        - `type: optional "federated_actor"`

          default: federated_actor

        - `provider: Aws or Azure or Gcp or Oidc`

          - `Aws object`

            Asserting party: the AWS account the organization is bound to.

            - `type: optional "aws"`

              default: aws

            - `account_id: string`

            - `signed_principal: string`

              The AWS-signed ARN of the IAM principal that requested the token.

          - `Azure object`

            Asserting party: the Azure subscription the organization is bound to.

            - `type: optional "azure"`

              default: azure

            - `subscription_id: string`

          - `Gcp object`

            Asserting party: the GCP project the organization is bound to.

            - `type: optional "gcp"`

              default: gcp

            - `project_number: string`

          - `Oidc object`

            Asserting party: a customer-registered OIDC federation issuer.

            - `type: optional "oidc"`

              default: oidc

            - `issuer: optional string or null`

              The federation issuer's URL. Null when the presented credential failed verification.

        - `ip_address: optional string or null`

        - `subject: optional string or null`

          The provider's verified identifier for the caller; its form depends on the provider.

        - `user_agent: optional string or null`

      - `AttestedDeviceActor object`

        An attested mobile device authenticated via Apple App Attest.

        - `type: optional "attested_device_actor"`

          default: attested_device_actor

        - `external_client_id: string`

        - `kid_hash: string`

        - `ip_address: optional string or null`

        - `user_agent: optional string or null`

    - `algorithm: string`

      The signing algorithm (e.g. ecdsa-p256-sha256)

    - `key_backing_type: string`

      The backing type of the key (IN_MEMORY or CLOUD_KMS)

    - `signing_key_id: string`

      The tagged ID of the created signing key

    - `status: string`

      The initial status of the key (ACTIVE or PENDING)

    - `id: optional string`

      Unique identifier for the activity e.g. 'activity_abcd1234'

    - `created_at: optional string`

      When this activity occurred.

      format: date-time

    - `organization_id: optional string or null`

      Organization ID this activity is associated with

    - `organization_uuid: optional string or null`

      Organization UUID where the activity occurred. Null when the activity is not tied to an organization (for example, login and logout events or calls to the Compliance API).

  - `PlatformSigningKeyDeleted object`

    Activity logged when a signing key is permanently deleted.

    - `type: optional "platform_signing_key_deleted"`

      default: platform_signing_key_deleted

    - `actor: APIActor or UserActor or UnauthenticatedUserActor or 9 more`

      - `APIActor object`

        - `type: optional "api_actor"`

          default: api_actor

        - `api_key_id: string`

        - `ip_address: string`

        - `user_agent: string`

      - `UserActor object`

        - `type: optional "user_actor"`

          default: user_actor

        - `email_address: string`

          format: email

        - `ip_address: string`

        - `user_agent: string`

        - `user_id: string`

      - `UnauthenticatedUserActor object`

        - `type: optional "unauthenticated_user_actor"`

          default: unauthenticated_user_actor

        - `ip_address: string`

        - `user_agent: string`

        - `unauthenticated_email_address: optional string or null`

          format: email

      - `AnthropicActor object`

        - `type: optional "anthropic_actor"`

          default: anthropic_actor

        - `email_address: optional string or null`

          format: email

      - `SystemActor object`

        Automated background processing performed by Anthropic systems, acting
        without a user or customer credential.

        - `type: optional "system_actor"`

          default: system_actor

        - `service: optional string or null`

          Name of the automated process that performed the action, when known.

      - `AgentActor object`

        An agent acting under its own identity rather than a user's.

        - `type: optional "agent_actor"`

          default: agent_actor

        - `agent_id: string`

          The agent's ID, such as "cagt_01HX...".

      - `AdminAPIKeyActor object`

        - `type: optional "admin_api_key_actor"`

          default: admin_api_key_actor

        - `admin_api_key_id: string`

        - `ip_address: string`

        - `user_agent: string`

      - `ServiceAccountActor object`

        - `type: optional "service_account_actor"`

          default: service_account_actor

        - `ip_address: string`

        - `service_account_id: string`

        - `user_agent: string`

      - `ScimDirectorySyncActor object`

        - `type: optional "scim_directory_sync_actor"`

          default: scim_directory_sync_actor

        - `directory_id: string`

        - `workos_event_id: string`

        - `idp_connection_type: optional string or null`

      - `FederatedIdentityActor object`

        A federated external workload authenticated via a verified OIDC token.

        Carries the verified issuer, subject, and audience claims from the
        presented JWT.

        - `type: optional "federated_identity_actor"`

          default: federated_identity_actor

        - `issuer: string`

        - `subject: string`

        - `audience: optional array of string`

        - `ip_address: optional string or null`

        - `user_agent: optional string or null`

      - `FederatedActor object`

        An external identity asserted by a trusted provider — a cloud-provider
        gateway or a customer-registered federation issuer — acting without an
        Anthropic-provisioned account or service account.

        - `type: optional "federated_actor"`

          default: federated_actor

        - `provider: Aws or Azure or Gcp or Oidc`

          - `Aws object`

            Asserting party: the AWS account the organization is bound to.

            - `type: optional "aws"`

              default: aws

            - `account_id: string`

            - `signed_principal: string`

              The AWS-signed ARN of the IAM principal that requested the token.

          - `Azure object`

            Asserting party: the Azure subscription the organization is bound to.

            - `type: optional "azure"`

              default: azure

            - `subscription_id: string`

          - `Gcp object`

            Asserting party: the GCP project the organization is bound to.

            - `type: optional "gcp"`

              default: gcp

            - `project_number: string`

          - `Oidc object`

            Asserting party: a customer-registered OIDC federation issuer.

            - `type: optional "oidc"`

              default: oidc

            - `issuer: optional string or null`

              The federation issuer's URL. Null when the presented credential failed verification.

        - `ip_address: optional string or null`

        - `subject: optional string or null`

          The provider's verified identifier for the caller; its form depends on the provider.

        - `user_agent: optional string or null`

      - `AttestedDeviceActor object`

        An attested mobile device authenticated via Apple App Attest.

        - `type: optional "attested_device_actor"`

          default: attested_device_actor

        - `external_client_id: string`

        - `kid_hash: string`

        - `ip_address: optional string or null`

        - `user_agent: optional string or null`

    - `algorithm: string`

      The algorithm of the deleted key

    - `key_backing_type: string`

      The backing type of the deleted key (IN_MEMORY or CLOUD_KMS)

    - `key_name: string`

      The name of the deleted key

    - `signing_key_id: string`

      The tagged ID of the deleted signing key

    - `id: optional string`

      Unique identifier for the activity e.g. 'activity_abcd1234'

    - `created_at: optional string`

      When this activity occurred.

      format: date-time

    - `organization_id: optional string or null`

      Organization ID this activity is associated with

    - `organization_uuid: optional string or null`

      Organization UUID where the activity occurred. Null when the activity is not tied to an organization (for example, login and logout events or calls to the Compliance API).

  - `PlatformSigningKeyRotated object`

    Activity logged when an in-memory signing key is rotated.

    - `type: optional "platform_signing_key_rotated"`

      default: platform_signing_key_rotated

    - `actor: APIActor or UserActor or UnauthenticatedUserActor or 9 more`

      - `APIActor object`

        - `type: optional "api_actor"`

          default: api_actor

        - `api_key_id: string`

        - `ip_address: string`

        - `user_agent: string`

      - `UserActor object`

        - `type: optional "user_actor"`

          default: user_actor

        - `email_address: string`

          format: email

        - `ip_address: string`

        - `user_agent: string`

        - `user_id: string`

      - `UnauthenticatedUserActor object`

        - `type: optional "unauthenticated_user_actor"`

          default: unauthenticated_user_actor

        - `ip_address: string`

        - `user_agent: string`

        - `unauthenticated_email_address: optional string or null`

          format: email

      - `AnthropicActor object`

        - `type: optional "anthropic_actor"`

          default: anthropic_actor

        - `email_address: optional string or null`

          format: email

      - `SystemActor object`

        Automated background processing performed by Anthropic systems, acting
        without a user or customer credential.

        - `type: optional "system_actor"`

          default: system_actor

        - `service: optional string or null`

          Name of the automated process that performed the action, when known.

      - `AgentActor object`

        An agent acting under its own identity rather than a user's.

        - `type: optional "agent_actor"`

          default: agent_actor

        - `agent_id: string`

          The agent's ID, such as "cagt_01HX...".

      - `AdminAPIKeyActor object`

        - `type: optional "admin_api_key_actor"`

          default: admin_api_key_actor

        - `admin_api_key_id: string`

        - `ip_address: string`

        - `user_agent: string`

      - `ServiceAccountActor object`

        - `type: optional "service_account_actor"`

          default: service_account_actor

        - `ip_address: string`

        - `service_account_id: string`

        - `user_agent: string`

      - `ScimDirectorySyncActor object`

        - `type: optional "scim_directory_sync_actor"`

          default: scim_directory_sync_actor

        - `directory_id: string`

        - `workos_event_id: string`

        - `idp_connection_type: optional string or null`

      - `FederatedIdentityActor object`

        A federated external workload authenticated via a verified OIDC token.

        Carries the verified issuer, subject, and audience claims from the
        presented JWT.

        - `type: optional "federated_identity_actor"`

          default: federated_identity_actor

        - `issuer: string`

        - `subject: string`

        - `audience: optional array of string`

        - `ip_address: optional string or null`

        - `user_agent: optional string or null`

      - `FederatedActor object`

        An external identity asserted by a trusted provider — a cloud-provider
        gateway or a customer-registered federation issuer — acting without an
        Anthropic-provisioned account or service account.

        - `type: optional "federated_actor"`

          default: federated_actor

        - `provider: Aws or Azure or Gcp or Oidc`

          - `Aws object`

            Asserting party: the AWS account the organization is bound to.

            - `type: optional "aws"`

              default: aws

            - `account_id: string`

            - `signed_principal: string`

              The AWS-signed ARN of the IAM principal that requested the token.

          - `Azure object`

            Asserting party: the Azure subscription the organization is bound to.

            - `type: optional "azure"`

              default: azure

            - `subscription_id: string`

          - `Gcp object`

            Asserting party: the GCP project the organization is bound to.

            - `type: optional "gcp"`

              default: gcp

            - `project_number: string`

          - `Oidc object`

            Asserting party: a customer-registered OIDC federation issuer.

            - `type: optional "oidc"`

              default: oidc

            - `issuer: optional string or null`

              The federation issuer's URL. Null when the presented credential failed verification.

        - `ip_address: optional string or null`

        - `subject: optional string or null`

          The provider's verified identifier for the caller; its form depends on the provider.

        - `user_agent: optional string or null`

      - `AttestedDeviceActor object`

        An attested mobile device authenticated via Apple App Attest.

        - `type: optional "attested_device_actor"`

          default: attested_device_actor

        - `external_client_id: string`

        - `kid_hash: string`

        - `ip_address: optional string or null`

        - `user_agent: optional string or null`

    - `algorithm: string`

      The algorithm of the new key

    - `key_group_identifier: string`

      The key group identifier linking old and new keys

    - `new_signing_key_id: string`

      The tagged ID of the newly created key

    - `old_signing_key_id: string`

      The tagged ID of the expired old key

    - `id: optional string`

      Unique identifier for the activity e.g. 'activity_abcd1234'

    - `created_at: optional string`

      When this activity occurred.

      format: date-time

    - `organization_id: optional string or null`

      Organization ID this activity is associated with

    - `organization_uuid: optional string or null`

      Organization UUID where the activity occurred. Null when the activity is not tied to an organization (for example, login and logout events or calls to the Compliance API).

  - `PlatformSkillVersionContentDownloaded object`

    The content of a skill version was downloaded through the Skills API.

    - `type: optional "platform_skill_version_content_downloaded"`

      default: platform_skill_version_content_downloaded

    - `actor: APIActor or UserActor or UnauthenticatedUserActor or 9 more`

      - `APIActor object`

        - `type: optional "api_actor"`

          default: api_actor

        - `api_key_id: string`

        - `ip_address: string`

        - `user_agent: string`

      - `UserActor object`

        - `type: optional "user_actor"`

          default: user_actor

        - `email_address: string`

          format: email

        - `ip_address: string`

        - `user_agent: string`

        - `user_id: string`

      - `UnauthenticatedUserActor object`

        - `type: optional "unauthenticated_user_actor"`

          default: unauthenticated_user_actor

        - `ip_address: string`

        - `user_agent: string`

        - `unauthenticated_email_address: optional string or null`

          format: email

      - `AnthropicActor object`

        - `type: optional "anthropic_actor"`

          default: anthropic_actor

        - `email_address: optional string or null`

          format: email

      - `SystemActor object`

        Automated background processing performed by Anthropic systems, acting
        without a user or customer credential.

        - `type: optional "system_actor"`

          default: system_actor

        - `service: optional string or null`

          Name of the automated process that performed the action, when known.

      - `AgentActor object`

        An agent acting under its own identity rather than a user's.

        - `type: optional "agent_actor"`

          default: agent_actor

        - `agent_id: string`

          The agent's ID, such as "cagt_01HX...".

      - `AdminAPIKeyActor object`

        - `type: optional "admin_api_key_actor"`

          default: admin_api_key_actor

        - `admin_api_key_id: string`

        - `ip_address: string`

        - `user_agent: string`

      - `ServiceAccountActor object`

        - `type: optional "service_account_actor"`

          default: service_account_actor

        - `ip_address: string`

        - `service_account_id: string`

        - `user_agent: string`

      - `ScimDirectorySyncActor object`

        - `type: optional "scim_directory_sync_actor"`

          default: scim_directory_sync_actor

        - `directory_id: string`

        - `workos_event_id: string`

        - `idp_connection_type: optional string or null`

      - `FederatedIdentityActor object`

        A federated external workload authenticated via a verified OIDC token.

        Carries the verified issuer, subject, and audience claims from the
        presented JWT.

        - `type: optional "federated_identity_actor"`

          default: federated_identity_actor

        - `issuer: string`

        - `subject: string`

        - `audience: optional array of string`

        - `ip_address: optional string or null`

        - `user_agent: optional string or null`

      - `FederatedActor object`

        An external identity asserted by a trusted provider — a cloud-provider
        gateway or a customer-registered federation issuer — acting without an
        Anthropic-provisioned account or service account.

        - `type: optional "federated_actor"`

          default: federated_actor

        - `provider: Aws or Azure or Gcp or Oidc`

          - `Aws object`

            Asserting party: the AWS account the organization is bound to.

            - `type: optional "aws"`

              default: aws

            - `account_id: string`

            - `signed_principal: string`

              The AWS-signed ARN of the IAM principal that requested the token.

          - `Azure object`

            Asserting party: the Azure subscription the organization is bound to.

            - `type: optional "azure"`

              default: azure

            - `subscription_id: string`

          - `Gcp object`

            Asserting party: the GCP project the organization is bound to.

            - `type: optional "gcp"`

              default: gcp

            - `project_number: string`

          - `Oidc object`

            Asserting party: a customer-registered OIDC federation issuer.

            - `type: optional "oidc"`

              default: oidc

            - `issuer: optional string or null`

              The federation issuer's URL. Null when the presented credential failed verification.

        - `ip_address: optional string or null`

        - `subject: optional string or null`

          The provider's verified identifier for the caller; its form depends on the provider.

        - `user_agent: optional string or null`

      - `AttestedDeviceActor object`

        An attested mobile device authenticated via Apple App Attest.

        - `type: optional "attested_device_actor"`

          default: attested_device_actor

        - `external_client_id: string`

        - `kid_hash: string`

        - `ip_address: optional string or null`

        - `user_agent: optional string or null`

    - `skill_id: string`

      The tagged ID of the skill

    - `version: string`

      The version of the skill whose content was downloaded

    - `id: optional string`

      Unique identifier for the activity e.g. 'activity_abcd1234'

    - `created_at: optional string`

      When this activity occurred.

      format: date-time

    - `organization_id: optional string or null`

      Organization ID this activity is associated with

    - `organization_uuid: optional string or null`

      Organization UUID where the activity occurred. Null when the activity is not tied to an organization (for example, login and logout events or calls to the Compliance API).

  - `PlatformSkillVersionCreated object`

    Activity logged when a skill version is created via POST /v1/skills/{skill_id}/versions.

    - `type: optional "platform_skill_version_created"`

      default: platform_skill_version_created

    - `actor: APIActor or UserActor or UnauthenticatedUserActor or 9 more`

      - `APIActor object`

        - `type: optional "api_actor"`

          default: api_actor

        - `api_key_id: string`

        - `ip_address: string`

        - `user_agent: string`

      - `UserActor object`

        - `type: optional "user_actor"`

          default: user_actor

        - `email_address: string`

          format: email

        - `ip_address: string`

        - `user_agent: string`

        - `user_id: string`

      - `UnauthenticatedUserActor object`

        - `type: optional "unauthenticated_user_actor"`

          default: unauthenticated_user_actor

        - `ip_address: string`

        - `user_agent: string`

        - `unauthenticated_email_address: optional string or null`

          format: email

      - `AnthropicActor object`

        - `type: optional "anthropic_actor"`

          default: anthropic_actor

        - `email_address: optional string or null`

          format: email

      - `SystemActor object`

        Automated background processing performed by Anthropic systems, acting
        without a user or customer credential.

        - `type: optional "system_actor"`

          default: system_actor

        - `service: optional string or null`

          Name of the automated process that performed the action, when known.

      - `AgentActor object`

        An agent acting under its own identity rather than a user's.

        - `type: optional "agent_actor"`

          default: agent_actor

        - `agent_id: string`

          The agent's ID, such as "cagt_01HX...".

      - `AdminAPIKeyActor object`

        - `type: optional "admin_api_key_actor"`

          default: admin_api_key_actor

        - `admin_api_key_id: string`

        - `ip_address: string`

        - `user_agent: string`

      - `ServiceAccountActor object`

        - `type: optional "service_account_actor"`

          default: service_account_actor

        - `ip_address: string`

        - `service_account_id: string`

        - `user_agent: string`

      - `ScimDirectorySyncActor object`

        - `type: optional "scim_directory_sync_actor"`

          default: scim_directory_sync_actor

        - `directory_id: string`

        - `workos_event_id: string`

        - `idp_connection_type: optional string or null`

      - `FederatedIdentityActor object`

        A federated external workload authenticated via a verified OIDC token.

        Carries the verified issuer, subject, and audience claims from the
        presented JWT.

        - `type: optional "federated_identity_actor"`

          default: federated_identity_actor

        - `issuer: string`

        - `subject: string`

        - `audience: optional array of string`

        - `ip_address: optional string or null`

        - `user_agent: optional string or null`

      - `FederatedActor object`

        An external identity asserted by a trusted provider — a cloud-provider
        gateway or a customer-registered federation issuer — acting without an
        Anthropic-provisioned account or service account.

        - `type: optional "federated_actor"`

          default: federated_actor

        - `provider: Aws or Azure or Gcp or Oidc`

          - `Aws object`

            Asserting party: the AWS account the organization is bound to.

            - `type: optional "aws"`

              default: aws

            - `account_id: string`

            - `signed_principal: string`

              The AWS-signed ARN of the IAM principal that requested the token.

          - `Azure object`

            Asserting party: the Azure subscription the organization is bound to.

            - `type: optional "azure"`

              default: azure

            - `subscription_id: string`

          - `Gcp object`

            Asserting party: the GCP project the organization is bound to.

            - `type: optional "gcp"`

              default: gcp

            - `project_number: string`

          - `Oidc object`

            Asserting party: a customer-registered OIDC federation issuer.

            - `type: optional "oidc"`

              default: oidc

            - `issuer: optional string or null`

              The federation issuer's URL. Null when the presented credential failed verification.

        - `ip_address: optional string or null`

        - `subject: optional string or null`

          The provider's verified identifier for the caller; its form depends on the provider.

        - `user_agent: optional string or null`

      - `AttestedDeviceActor object`

        An attested mobile device authenticated via Apple App Attest.

        - `type: optional "attested_device_actor"`

          default: attested_device_actor

        - `external_client_id: string`

        - `kid_hash: string`

        - `ip_address: optional string or null`

        - `user_agent: optional string or null`

    - `skill_id: string`

      The tagged ID of the skill

    - `version: string`

      The version number of the created version

    - `id: optional string`

      Unique identifier for the activity e.g. 'activity_abcd1234'

    - `created_at: optional string`

      When this activity occurred.

      format: date-time

    - `organization_id: optional string or null`

      Organization ID this activity is associated with

    - `organization_uuid: optional string or null`

      Organization UUID where the activity occurred. Null when the activity is not tied to an organization (for example, login and logout events or calls to the Compliance API).

  - `PlatformSkillVersionDeleted object`

    Activity logged when a skill version is deleted via DELETE /v1/skills/{skill_id}/versions/{version}.

    - `type: optional "platform_skill_version_deleted"`

      default: platform_skill_version_deleted

    - `actor: APIActor or UserActor or UnauthenticatedUserActor or 9 more`

      - `APIActor object`

        - `type: optional "api_actor"`

          default: api_actor

        - `api_key_id: string`

        - `ip_address: string`

        - `user_agent: string`

      - `UserActor object`

        - `type: optional "user_actor"`

          default: user_actor

        - `email_address: string`

          format: email

        - `ip_address: string`

        - `user_agent: string`

        - `user_id: string`

      - `UnauthenticatedUserActor object`

        - `type: optional "unauthenticated_user_actor"`

          default: unauthenticated_user_actor

        - `ip_address: string`

        - `user_agent: string`

        - `unauthenticated_email_address: optional string or null`

          format: email

      - `AnthropicActor object`

        - `type: optional "anthropic_actor"`

          default: anthropic_actor

        - `email_address: optional string or null`

          format: email

      - `SystemActor object`

        Automated background processing performed by Anthropic systems, acting
        without a user or customer credential.

        - `type: optional "system_actor"`

          default: system_actor

        - `service: optional string or null`

          Name of the automated process that performed the action, when known.

      - `AgentActor object`

        An agent acting under its own identity rather than a user's.

        - `type: optional "agent_actor"`

          default: agent_actor

        - `agent_id: string`

          The agent's ID, such as "cagt_01HX...".

      - `AdminAPIKeyActor object`

        - `type: optional "admin_api_key_actor"`

          default: admin_api_key_actor

        - `admin_api_key_id: string`

        - `ip_address: string`

        - `user_agent: string`

      - `ServiceAccountActor object`

        - `type: optional "service_account_actor"`

          default: service_account_actor

        - `ip_address: string`

        - `service_account_id: string`

        - `user_agent: string`

      - `ScimDirectorySyncActor object`

        - `type: optional "scim_directory_sync_actor"`

          default: scim_directory_sync_actor

        - `directory_id: string`

        - `workos_event_id: string`

        - `idp_connection_type: optional string or null`

      - `FederatedIdentityActor object`

        A federated external workload authenticated via a verified OIDC token.

        Carries the verified issuer, subject, and audience claims from the
        presented JWT.

        - `type: optional "federated_identity_actor"`

          default: federated_identity_actor

        - `issuer: string`

        - `subject: string`

        - `audience: optional array of string`

        - `ip_address: optional string or null`

        - `user_agent: optional string or null`

      - `FederatedActor object`

        An external identity asserted by a trusted provider — a cloud-provider
        gateway or a customer-registered federation issuer — acting without an
        Anthropic-provisioned account or service account.

        - `type: optional "federated_actor"`

          default: federated_actor

        - `provider: Aws or Azure or Gcp or Oidc`

          - `Aws object`

            Asserting party: the AWS account the organization is bound to.

            - `type: optional "aws"`

              default: aws

            - `account_id: string`

            - `signed_principal: string`

              The AWS-signed ARN of the IAM principal that requested the token.

          - `Azure object`

            Asserting party: the Azure subscription the organization is bound to.

            - `type: optional "azure"`

              default: azure

            - `subscription_id: string`

          - `Gcp object`

            Asserting party: the GCP project the organization is bound to.

            - `type: optional "gcp"`

              default: gcp

            - `project_number: string`

          - `Oidc object`

            Asserting party: a customer-registered OIDC federation issuer.

            - `type: optional "oidc"`

              default: oidc

            - `issuer: optional string or null`

              The federation issuer's URL. Null when the presented credential failed verification.

        - `ip_address: optional string or null`

        - `subject: optional string or null`

          The provider's verified identifier for the caller; its form depends on the provider.

        - `user_agent: optional string or null`

      - `AttestedDeviceActor object`

        An attested mobile device authenticated via Apple App Attest.

        - `type: optional "attested_device_actor"`

          default: attested_device_actor

        - `external_client_id: string`

        - `kid_hash: string`

        - `ip_address: optional string or null`

        - `user_agent: optional string or null`

    - `skill_id: string`

      The tagged ID of the skill

    - `version: string`

      The version number of the deleted version

    - `id: optional string`

      Unique identifier for the activity e.g. 'activity_abcd1234'

    - `created_at: optional string`

      When this activity occurred.

      format: date-time

    - `organization_id: optional string or null`

      Organization ID this activity is associated with

    - `organization_uuid: optional string or null`

      Organization UUID where the activity occurred. Null when the activity is not tied to an organization (for example, login and logout events or calls to the Compliance API).

  - `PlatformSpendLimitAlertEmailsUpdated object`

    Spend limit alert email addresses and role targets were updated for an org.

    - `type: optional "platform_spend_limit_alert_emails_updated"`

      default: platform_spend_limit_alert_emails_updated

    - `actor: APIActor or UserActor or UnauthenticatedUserActor or 9 more`

      - `APIActor object`

        - `type: optional "api_actor"`

          default: api_actor

        - `api_key_id: string`

        - `ip_address: string`

        - `user_agent: string`

      - `UserActor object`

        - `type: optional "user_actor"`

          default: user_actor

        - `email_address: string`

          format: email

        - `ip_address: string`

        - `user_agent: string`

        - `user_id: string`

      - `UnauthenticatedUserActor object`

        - `type: optional "unauthenticated_user_actor"`

          default: unauthenticated_user_actor

        - `ip_address: string`

        - `user_agent: string`

        - `unauthenticated_email_address: optional string or null`

          format: email

      - `AnthropicActor object`

        - `type: optional "anthropic_actor"`

          default: anthropic_actor

        - `email_address: optional string or null`

          format: email

      - `SystemActor object`

        Automated background processing performed by Anthropic systems, acting
        without a user or customer credential.

        - `type: optional "system_actor"`

          default: system_actor

        - `service: optional string or null`

          Name of the automated process that performed the action, when known.

      - `AgentActor object`

        An agent acting under its own identity rather than a user's.

        - `type: optional "agent_actor"`

          default: agent_actor

        - `agent_id: string`

          The agent's ID, such as "cagt_01HX...".

      - `AdminAPIKeyActor object`

        - `type: optional "admin_api_key_actor"`

          default: admin_api_key_actor

        - `admin_api_key_id: string`

        - `ip_address: string`

        - `user_agent: string`

      - `ServiceAccountActor object`

        - `type: optional "service_account_actor"`

          default: service_account_actor

        - `ip_address: string`

        - `service_account_id: string`

        - `user_agent: string`

      - `ScimDirectorySyncActor object`

        - `type: optional "scim_directory_sync_actor"`

          default: scim_directory_sync_actor

        - `directory_id: string`

        - `workos_event_id: string`

        - `idp_connection_type: optional string or null`

      - `FederatedIdentityActor object`

        A federated external workload authenticated via a verified OIDC token.

        Carries the verified issuer, subject, and audience claims from the
        presented JWT.

        - `type: optional "federated_identity_actor"`

          default: federated_identity_actor

        - `issuer: string`

        - `subject: string`

        - `audience: optional array of string`

        - `ip_address: optional string or null`

        - `user_agent: optional string or null`

      - `FederatedActor object`

        An external identity asserted by a trusted provider — a cloud-provider
        gateway or a customer-registered federation issuer — acting without an
        Anthropic-provisioned account or service account.

        - `type: optional "federated_actor"`

          default: federated_actor

        - `provider: Aws or Azure or Gcp or Oidc`

          - `Aws object`

            Asserting party: the AWS account the organization is bound to.

            - `type: optional "aws"`

              default: aws

            - `account_id: string`

            - `signed_principal: string`

              The AWS-signed ARN of the IAM principal that requested the token.

          - `Azure object`

            Asserting party: the Azure subscription the organization is bound to.

            - `type: optional "azure"`

              default: azure

            - `subscription_id: string`

          - `Gcp object`

            Asserting party: the GCP project the organization is bound to.

            - `type: optional "gcp"`

              default: gcp

            - `project_number: string`

          - `Oidc object`

            Asserting party: a customer-registered OIDC federation issuer.

            - `type: optional "oidc"`

              default: oidc

            - `issuer: optional string or null`

              The federation issuer's URL. Null when the presented credential failed verification.

        - `ip_address: optional string or null`

        - `subject: optional string or null`

          The provider's verified identifier for the caller; its form depends on the provider.

        - `user_agent: optional string or null`

      - `AttestedDeviceActor object`

        An attested mobile device authenticated via Apple App Attest.

        - `type: optional "attested_device_actor"`

          default: attested_device_actor

        - `external_client_id: string`

        - `kid_hash: string`

        - `ip_address: optional string or null`

        - `user_agent: optional string or null`

    - `id: optional string`

      Unique identifier for the activity e.g. 'activity_abcd1234'

    - `alert_emails: optional array of string or null`

      Updated list of alert email addresses.

    - `alerted_roles: optional array of string or null`

      Updated list of alerted roles.

    - `created_at: optional string`

      When this activity occurred.

      format: date-time

    - `organization_id: optional string or null`

      Organization ID this activity is associated with

    - `organization_uuid: optional string or null`

      Organization UUID where the activity occurred. Null when the activity is not tied to an organization (for example, login and logout events or calls to the Compliance API).

  - `PlatformSpendLimitCreated object`

    An org-level fixed-dollar spend limit was created.

    - `type: optional "platform_spend_limit_created"`

      default: platform_spend_limit_created

    - `actor: APIActor or UserActor or UnauthenticatedUserActor or 9 more`

      - `APIActor object`

        - `type: optional "api_actor"`

          default: api_actor

        - `api_key_id: string`

        - `ip_address: string`

        - `user_agent: string`

      - `UserActor object`

        - `type: optional "user_actor"`

          default: user_actor

        - `email_address: string`

          format: email

        - `ip_address: string`

        - `user_agent: string`

        - `user_id: string`

      - `UnauthenticatedUserActor object`

        - `type: optional "unauthenticated_user_actor"`

          default: unauthenticated_user_actor

        - `ip_address: string`

        - `user_agent: string`

        - `unauthenticated_email_address: optional string or null`

          format: email

      - `AnthropicActor object`

        - `type: optional "anthropic_actor"`

          default: anthropic_actor

        - `email_address: optional string or null`

          format: email

      - `SystemActor object`

        Automated background processing performed by Anthropic systems, acting
        without a user or customer credential.

        - `type: optional "system_actor"`

          default: system_actor

        - `service: optional string or null`

          Name of the automated process that performed the action, when known.

      - `AgentActor object`

        An agent acting under its own identity rather than a user's.

        - `type: optional "agent_actor"`

          default: agent_actor

        - `agent_id: string`

          The agent's ID, such as "cagt_01HX...".

      - `AdminAPIKeyActor object`

        - `type: optional "admin_api_key_actor"`

          default: admin_api_key_actor

        - `admin_api_key_id: string`

        - `ip_address: string`

        - `user_agent: string`

      - `ServiceAccountActor object`

        - `type: optional "service_account_actor"`

          default: service_account_actor

        - `ip_address: string`

        - `service_account_id: string`

        - `user_agent: string`

      - `ScimDirectorySyncActor object`

        - `type: optional "scim_directory_sync_actor"`

          default: scim_directory_sync_actor

        - `directory_id: string`

        - `workos_event_id: string`

        - `idp_connection_type: optional string or null`

      - `FederatedIdentityActor object`

        A federated external workload authenticated via a verified OIDC token.

        Carries the verified issuer, subject, and audience claims from the
        presented JWT.

        - `type: optional "federated_identity_actor"`

          default: federated_identity_actor

        - `issuer: string`

        - `subject: string`

        - `audience: optional array of string`

        - `ip_address: optional string or null`

        - `user_agent: optional string or null`

      - `FederatedActor object`

        An external identity asserted by a trusted provider — a cloud-provider
        gateway or a customer-registered federation issuer — acting without an
        Anthropic-provisioned account or service account.

        - `type: optional "federated_actor"`

          default: federated_actor

        - `provider: Aws or Azure or Gcp or Oidc`

          - `Aws object`

            Asserting party: the AWS account the organization is bound to.

            - `type: optional "aws"`

              default: aws

            - `account_id: string`

            - `signed_principal: string`

              The AWS-signed ARN of the IAM principal that requested the token.

          - `Azure object`

            Asserting party: the Azure subscription the organization is bound to.

            - `type: optional "azure"`

              default: azure

            - `subscription_id: string`

          - `Gcp object`

            Asserting party: the GCP project the organization is bound to.

            - `type: optional "gcp"`

              default: gcp

            - `project_number: string`

          - `Oidc object`

            Asserting party: a customer-registered OIDC federation issuer.

            - `type: optional "oidc"`

              default: oidc

            - `issuer: optional string or null`

              The federation issuer's URL. Null when the presented credential failed verification.

        - `ip_address: optional string or null`

        - `subject: optional string or null`

          The provider's verified identifier for the caller; its form depends on the provider.

        - `user_agent: optional string or null`

      - `AttestedDeviceActor object`

        An attested mobile device authenticated via Apple App Attest.

        - `type: optional "attested_device_actor"`

          default: attested_device_actor

        - `external_client_id: string`

        - `kid_hash: string`

        - `ip_address: optional string or null`

        - `user_agent: optional string or null`

    - `id: optional string`

      Unique identifier for the activity e.g. 'activity_abcd1234'

    - `created_at: optional string`

      When this activity occurred.

      format: date-time

    - `limit_action: optional string or null`

      The action taken when the limit is reached (notify_only or notify_and_pause).

    - `limit_usd: optional number or null`

      The spend limit threshold in USD cents.

    - `organization_id: optional string or null`

      Organization ID this activity is associated with

    - `organization_uuid: optional string or null`

      Organization UUID where the activity occurred. Null when the activity is not tied to an organization (for example, login and logout events or calls to the Compliance API).

    - `request_source: optional "admin_api" or "console" or "unspecified" or null`

      Where the change was made: "console" (in the Claude Console) or "admin_api" (through the Admin API).

      - `"admin_api"`

      - `"console"`

      - `"unspecified"`

    - `tagged_spend_limit_id: optional string or null`

      Tagged ID of the spend limit (for example "spl_01..."), as the Admin API returns it.

  - `PlatformSpendLimitDeleted object`

    An org-level spend limit was removed.

    - `type: optional "platform_spend_limit_deleted"`

      default: platform_spend_limit_deleted

    - `actor: APIActor or UserActor or UnauthenticatedUserActor or 9 more`

      - `APIActor object`

        - `type: optional "api_actor"`

          default: api_actor

        - `api_key_id: string`

        - `ip_address: string`

        - `user_agent: string`

      - `UserActor object`

        - `type: optional "user_actor"`

          default: user_actor

        - `email_address: string`

          format: email

        - `ip_address: string`

        - `user_agent: string`

        - `user_id: string`

      - `UnauthenticatedUserActor object`

        - `type: optional "unauthenticated_user_actor"`

          default: unauthenticated_user_actor

        - `ip_address: string`

        - `user_agent: string`

        - `unauthenticated_email_address: optional string or null`

          format: email

      - `AnthropicActor object`

        - `type: optional "anthropic_actor"`

          default: anthropic_actor

        - `email_address: optional string or null`

          format: email

      - `SystemActor object`

        Automated background processing performed by Anthropic systems, acting
        without a user or customer credential.

        - `type: optional "system_actor"`

          default: system_actor

        - `service: optional string or null`

          Name of the automated process that performed the action, when known.

      - `AgentActor object`

        An agent acting under its own identity rather than a user's.

        - `type: optional "agent_actor"`

          default: agent_actor

        - `agent_id: string`

          The agent's ID, such as "cagt_01HX...".

      - `AdminAPIKeyActor object`

        - `type: optional "admin_api_key_actor"`

          default: admin_api_key_actor

        - `admin_api_key_id: string`

        - `ip_address: string`

        - `user_agent: string`

      - `ServiceAccountActor object`

        - `type: optional "service_account_actor"`

          default: service_account_actor

        - `ip_address: string`

        - `service_account_id: string`

        - `user_agent: string`

      - `ScimDirectorySyncActor object`

        - `type: optional "scim_directory_sync_actor"`

          default: scim_directory_sync_actor

        - `directory_id: string`

        - `workos_event_id: string`

        - `idp_connection_type: optional string or null`

      - `FederatedIdentityActor object`

        A federated external workload authenticated via a verified OIDC token.

        Carries the verified issuer, subject, and audience claims from the
        presented JWT.

        - `type: optional "federated_identity_actor"`

          default: federated_identity_actor

        - `issuer: string`

        - `subject: string`

        - `audience: optional array of string`

        - `ip_address: optional string or null`

        - `user_agent: optional string or null`

      - `FederatedActor object`

        An external identity asserted by a trusted provider — a cloud-provider
        gateway or a customer-registered federation issuer — acting without an
        Anthropic-provisioned account or service account.

        - `type: optional "federated_actor"`

          default: federated_actor

        - `provider: Aws or Azure or Gcp or Oidc`

          - `Aws object`

            Asserting party: the AWS account the organization is bound to.

            - `type: optional "aws"`

              default: aws

            - `account_id: string`

            - `signed_principal: string`

              The AWS-signed ARN of the IAM principal that requested the token.

          - `Azure object`

            Asserting party: the Azure subscription the organization is bound to.

            - `type: optional "azure"`

              default: azure

            - `subscription_id: string`

          - `Gcp object`

            Asserting party: the GCP project the organization is bound to.

            - `type: optional "gcp"`

              default: gcp

            - `project_number: string`

          - `Oidc object`

            Asserting party: a customer-registered OIDC federation issuer.

            - `type: optional "oidc"`

              default: oidc

            - `issuer: optional string or null`

              The federation issuer's URL. Null when the presented credential failed verification.

        - `ip_address: optional string or null`

        - `subject: optional string or null`

          The provider's verified identifier for the caller; its form depends on the provider.

        - `user_agent: optional string or null`

      - `AttestedDeviceActor object`

        An attested mobile device authenticated via Apple App Attest.

        - `type: optional "attested_device_actor"`

          default: attested_device_actor

        - `external_client_id: string`

        - `kid_hash: string`

        - `ip_address: optional string or null`

        - `user_agent: optional string or null`

    - `id: optional string`

      Unique identifier for the activity e.g. 'activity_abcd1234'

    - `created_at: optional string`

      When this activity occurred.

      format: date-time

    - `organization_id: optional string or null`

      Organization ID this activity is associated with

    - `organization_uuid: optional string or null`

      Organization UUID where the activity occurred. Null when the activity is not tied to an organization (for example, login and logout events or calls to the Compliance API).

    - `request_source: optional "admin_api" or "console" or "unspecified" or null`

      Where the change was made: "console" (in the Claude Console) or "admin_api" (through the Admin API).

      - `"admin_api"`

      - `"console"`

      - `"unspecified"`

    - `spend_limit_id: optional string or null`

      UUID of the deleted spend limit.

    - `tagged_spend_limit_id: optional string or null`

      Tagged ID of the spend limit (for example "spl_01..."), as the Admin API returns it.

  - `PlatformSpendLimitUpdated object`

    The amount of an org-level spend limit was changed, or the limit was snoozed or its snooze was removed.

    - `type: optional "platform_spend_limit_updated"`

      default: platform_spend_limit_updated

    - `actor: APIActor or UserActor or UnauthenticatedUserActor or 9 more`

      - `APIActor object`

        - `type: optional "api_actor"`

          default: api_actor

        - `api_key_id: string`

        - `ip_address: string`

        - `user_agent: string`

      - `UserActor object`

        - `type: optional "user_actor"`

          default: user_actor

        - `email_address: string`

          format: email

        - `ip_address: string`

        - `user_agent: string`

        - `user_id: string`

      - `UnauthenticatedUserActor object`

        - `type: optional "unauthenticated_user_actor"`

          default: unauthenticated_user_actor

        - `ip_address: string`

        - `user_agent: string`

        - `unauthenticated_email_address: optional string or null`

          format: email

      - `AnthropicActor object`

        - `type: optional "anthropic_actor"`

          default: anthropic_actor

        - `email_address: optional string or null`

          format: email

      - `SystemActor object`

        Automated background processing performed by Anthropic systems, acting
        without a user or customer credential.

        - `type: optional "system_actor"`

          default: system_actor

        - `service: optional string or null`

          Name of the automated process that performed the action, when known.

      - `AgentActor object`

        An agent acting under its own identity rather than a user's.

        - `type: optional "agent_actor"`

          default: agent_actor

        - `agent_id: string`

          The agent's ID, such as "cagt_01HX...".

      - `AdminAPIKeyActor object`

        - `type: optional "admin_api_key_actor"`

          default: admin_api_key_actor

        - `admin_api_key_id: string`

        - `ip_address: string`

        - `user_agent: string`

      - `ServiceAccountActor object`

        - `type: optional "service_account_actor"`

          default: service_account_actor

        - `ip_address: string`

        - `service_account_id: string`

        - `user_agent: string`

      - `ScimDirectorySyncActor object`

        - `type: optional "scim_directory_sync_actor"`

          default: scim_directory_sync_actor

        - `directory_id: string`

        - `workos_event_id: string`

        - `idp_connection_type: optional string or null`

      - `FederatedIdentityActor object`

        A federated external workload authenticated via a verified OIDC token.

        Carries the verified issuer, subject, and audience claims from the
        presented JWT.

        - `type: optional "federated_identity_actor"`

          default: federated_identity_actor

        - `issuer: string`

        - `subject: string`

        - `audience: optional array of string`

        - `ip_address: optional string or null`

        - `user_agent: optional string or null`

      - `FederatedActor object`

        An external identity asserted by a trusted provider — a cloud-provider
        gateway or a customer-registered federation issuer — acting without an
        Anthropic-provisioned account or service account.

        - `type: optional "federated_actor"`

          default: federated_actor

        - `provider: Aws or Azure or Gcp or Oidc`

          - `Aws object`

            Asserting party: the AWS account the organization is bound to.

            - `type: optional "aws"`

              default: aws

            - `account_id: string`

            - `signed_principal: string`

              The AWS-signed ARN of the IAM principal that requested the token.

          - `Azure object`

            Asserting party: the Azure subscription the organization is bound to.

            - `type: optional "azure"`

              default: azure

            - `subscription_id: string`

          - `Gcp object`

            Asserting party: the GCP project the organization is bound to.

            - `type: optional "gcp"`

              default: gcp

            - `project_number: string`

          - `Oidc object`

            Asserting party: a customer-registered OIDC federation issuer.

            - `type: optional "oidc"`

              default: oidc

            - `issuer: optional string or null`

              The federation issuer's URL. Null when the presented credential failed verification.

        - `ip_address: optional string or null`

        - `subject: optional string or null`

          The provider's verified identifier for the caller; its form depends on the provider.

        - `user_agent: optional string or null`

      - `AttestedDeviceActor object`

        An attested mobile device authenticated via Apple App Attest.

        - `type: optional "attested_device_actor"`

          default: attested_device_actor

        - `external_client_id: string`

        - `kid_hash: string`

        - `ip_address: optional string or null`

        - `user_agent: optional string or null`

    - `id: optional string`

      Unique identifier for the activity e.g. 'activity_abcd1234'

    - `created_at: optional string`

      When this activity occurred.

      format: date-time

    - `ignore: optional boolean or null`

      Whether the limit is being snoozed (ignored). Unset when the amount changed.

    - `limit_action: optional string or null`

      The action taken when the limit is reached (notify_only or notify_and_pause). Set only when the amount changed.

    - `limit_usd: optional number or null`

      The spend limit threshold in USD cents after the change. Set only when the amount changed.

    - `organization_id: optional string or null`

      Organization ID this activity is associated with

    - `organization_uuid: optional string or null`

      Organization UUID where the activity occurred. Null when the activity is not tied to an organization (for example, login and logout events or calls to the Compliance API).

    - `previous_limit_usd: optional number or null`

      The spend limit threshold in USD cents before the change. Set only when the amount changed.

    - `request_source: optional "admin_api" or "console" or "unspecified" or null`

      Where the change was made: "console" (in the Claude Console) or "admin_api" (through the Admin API).

      - `"admin_api"`

      - `"console"`

      - `"unspecified"`

    - `spend_limit_id: optional string or null`

      UUID of the spend limit.

    - `tagged_spend_limit_id: optional string or null`

      Tagged ID of the spend limit (for example "spl_01..."), as the Admin API returns it.

  - `PlatformTelemetryDestinationAutoDisabled object`

    A telemetry destination was disabled automatically after deliveries to it failed, so no telemetry is sent to it until an administrator enables it again.

    - `type: optional "platform_telemetry_destination_auto_disabled"`

      default: platform_telemetry_destination_auto_disabled

    - `actor: APIActor or UserActor or UnauthenticatedUserActor or 9 more`

      - `APIActor object`

        - `type: optional "api_actor"`

          default: api_actor

        - `api_key_id: string`

        - `ip_address: string`

        - `user_agent: string`

      - `UserActor object`

        - `type: optional "user_actor"`

          default: user_actor

        - `email_address: string`

          format: email

        - `ip_address: string`

        - `user_agent: string`

        - `user_id: string`

      - `UnauthenticatedUserActor object`

        - `type: optional "unauthenticated_user_actor"`

          default: unauthenticated_user_actor

        - `ip_address: string`

        - `user_agent: string`

        - `unauthenticated_email_address: optional string or null`

          format: email

      - `AnthropicActor object`

        - `type: optional "anthropic_actor"`

          default: anthropic_actor

        - `email_address: optional string or null`

          format: email

      - `SystemActor object`

        Automated background processing performed by Anthropic systems, acting
        without a user or customer credential.

        - `type: optional "system_actor"`

          default: system_actor

        - `service: optional string or null`

          Name of the automated process that performed the action, when known.

      - `AgentActor object`

        An agent acting under its own identity rather than a user's.

        - `type: optional "agent_actor"`

          default: agent_actor

        - `agent_id: string`

          The agent's ID, such as "cagt_01HX...".

      - `AdminAPIKeyActor object`

        - `type: optional "admin_api_key_actor"`

          default: admin_api_key_actor

        - `admin_api_key_id: string`

        - `ip_address: string`

        - `user_agent: string`

      - `ServiceAccountActor object`

        - `type: optional "service_account_actor"`

          default: service_account_actor

        - `ip_address: string`

        - `service_account_id: string`

        - `user_agent: string`

      - `ScimDirectorySyncActor object`

        - `type: optional "scim_directory_sync_actor"`

          default: scim_directory_sync_actor

        - `directory_id: string`

        - `workos_event_id: string`

        - `idp_connection_type: optional string or null`

      - `FederatedIdentityActor object`

        A federated external workload authenticated via a verified OIDC token.

        Carries the verified issuer, subject, and audience claims from the
        presented JWT.

        - `type: optional "federated_identity_actor"`

          default: federated_identity_actor

        - `issuer: string`

        - `subject: string`

        - `audience: optional array of string`

        - `ip_address: optional string or null`

        - `user_agent: optional string or null`

      - `FederatedActor object`

        An external identity asserted by a trusted provider — a cloud-provider
        gateway or a customer-registered federation issuer — acting without an
        Anthropic-provisioned account or service account.

        - `type: optional "federated_actor"`

          default: federated_actor

        - `provider: Aws or Azure or Gcp or Oidc`

          - `Aws object`

            Asserting party: the AWS account the organization is bound to.

            - `type: optional "aws"`

              default: aws

            - `account_id: string`

            - `signed_principal: string`

              The AWS-signed ARN of the IAM principal that requested the token.

          - `Azure object`

            Asserting party: the Azure subscription the organization is bound to.

            - `type: optional "azure"`

              default: azure

            - `subscription_id: string`

          - `Gcp object`

            Asserting party: the GCP project the organization is bound to.

            - `type: optional "gcp"`

              default: gcp

            - `project_number: string`

          - `Oidc object`

            Asserting party: a customer-registered OIDC federation issuer.

            - `type: optional "oidc"`

              default: oidc

            - `issuer: optional string or null`

              The federation issuer's URL. Null when the presented credential failed verification.

        - `ip_address: optional string or null`

        - `subject: optional string or null`

          The provider's verified identifier for the caller; its form depends on the provider.

        - `user_agent: optional string or null`

      - `AttestedDeviceActor object`

        An attested mobile device authenticated via Apple App Attest.

        - `type: optional "attested_device_actor"`

          default: attested_device_actor

        - `external_client_id: string`

        - `kid_hash: string`

        - `ip_address: optional string or null`

        - `user_agent: optional string or null`

    - `telemetry_destination_id: string`

      Tagged telemetry destination ID, e.g. "tdst_01HX...".

    - `trigger: "invalid_address" or "redirect" or "sustained_failure" or "unspecified"`

      Why the destination was disabled: deliveries failed for longer than Anthropic allows ("sustained_failure"), they failed that long and the hostname does not resolve to a public address ("invalid_address"), or the endpoint answered with an HTTP redirect ("redirect").

      - `"invalid_address"`

      - `"redirect"`

      - `"sustained_failure"`

      - `"unspecified"`

    - `id: optional string`

      Unique identifier for the activity e.g. 'activity_abcd1234'

    - `created_at: optional string`

      When this activity occurred.

      format: date-time

    - `organization_id: optional string or null`

      Organization ID this activity is associated with

    - `organization_uuid: optional string or null`

      Organization UUID where the activity occurred. Null when the activity is not tied to an organization (for example, login and logout events or calls to the Compliance API).

  - `PlatformTelemetryDestinationCreated object`

    A telemetry destination was registered for the organization.

    - `type: optional "platform_telemetry_destination_created"`

      default: platform_telemetry_destination_created

    - `actor: APIActor or UserActor or UnauthenticatedUserActor or 9 more`

      - `APIActor object`

        - `type: optional "api_actor"`

          default: api_actor

        - `api_key_id: string`

        - `ip_address: string`

        - `user_agent: string`

      - `UserActor object`

        - `type: optional "user_actor"`

          default: user_actor

        - `email_address: string`

          format: email

        - `ip_address: string`

        - `user_agent: string`

        - `user_id: string`

      - `UnauthenticatedUserActor object`

        - `type: optional "unauthenticated_user_actor"`

          default: unauthenticated_user_actor

        - `ip_address: string`

        - `user_agent: string`

        - `unauthenticated_email_address: optional string or null`

          format: email

      - `AnthropicActor object`

        - `type: optional "anthropic_actor"`

          default: anthropic_actor

        - `email_address: optional string or null`

          format: email

      - `SystemActor object`

        Automated background processing performed by Anthropic systems, acting
        without a user or customer credential.

        - `type: optional "system_actor"`

          default: system_actor

        - `service: optional string or null`

          Name of the automated process that performed the action, when known.

      - `AgentActor object`

        An agent acting under its own identity rather than a user's.

        - `type: optional "agent_actor"`

          default: agent_actor

        - `agent_id: string`

          The agent's ID, such as "cagt_01HX...".

      - `AdminAPIKeyActor object`

        - `type: optional "admin_api_key_actor"`

          default: admin_api_key_actor

        - `admin_api_key_id: string`

        - `ip_address: string`

        - `user_agent: string`

      - `ServiceAccountActor object`

        - `type: optional "service_account_actor"`

          default: service_account_actor

        - `ip_address: string`

        - `service_account_id: string`

        - `user_agent: string`

      - `ScimDirectorySyncActor object`

        - `type: optional "scim_directory_sync_actor"`

          default: scim_directory_sync_actor

        - `directory_id: string`

        - `workos_event_id: string`

        - `idp_connection_type: optional string or null`

      - `FederatedIdentityActor object`

        A federated external workload authenticated via a verified OIDC token.

        Carries the verified issuer, subject, and audience claims from the
        presented JWT.

        - `type: optional "federated_identity_actor"`

          default: federated_identity_actor

        - `issuer: string`

        - `subject: string`

        - `audience: optional array of string`

        - `ip_address: optional string or null`

        - `user_agent: optional string or null`

      - `FederatedActor object`

        An external identity asserted by a trusted provider — a cloud-provider
        gateway or a customer-registered federation issuer — acting without an
        Anthropic-provisioned account or service account.

        - `type: optional "federated_actor"`

          default: federated_actor

        - `provider: Aws or Azure or Gcp or Oidc`

          - `Aws object`

            Asserting party: the AWS account the organization is bound to.

            - `type: optional "aws"`

              default: aws

            - `account_id: string`

            - `signed_principal: string`

              The AWS-signed ARN of the IAM principal that requested the token.

          - `Azure object`

            Asserting party: the Azure subscription the organization is bound to.

            - `type: optional "azure"`

              default: azure

            - `subscription_id: string`

          - `Gcp object`

            Asserting party: the GCP project the organization is bound to.

            - `type: optional "gcp"`

              default: gcp

            - `project_number: string`

          - `Oidc object`

            Asserting party: a customer-registered OIDC federation issuer.

            - `type: optional "oidc"`

              default: oidc

            - `issuer: optional string or null`

              The federation issuer's URL. Null when the presented credential failed verification.

        - `ip_address: optional string or null`

        - `subject: optional string or null`

          The provider's verified identifier for the caller; its form depends on the provider.

        - `user_agent: optional string or null`

      - `AttestedDeviceActor object`

        An attested mobile device authenticated via Apple App Attest.

        - `type: optional "attested_device_actor"`

          default: attested_device_actor

        - `external_client_id: string`

        - `kid_hash: string`

        - `ip_address: optional string or null`

        - `user_agent: optional string or null`

    - `telemetry_destination_id: string`

      Tagged telemetry destination ID, e.g. "tdst_01HX...".

    - `id: optional string`

      Unique identifier for the activity e.g. 'activity_abcd1234'

    - `created_at: optional string`

      When this activity occurred.

      format: date-time

    - `endpoint_url: optional string or null`

      The scheme, host and port of the destination's endpoint URL, e.g. "https://collector.example.com", with no path. Older events can carry the whole URL as stored.

    - `organization_id: optional string or null`

      Organization ID this activity is associated with

    - `organization_uuid: optional string or null`

      Organization UUID where the activity occurred. Null when the activity is not tied to an organization (for example, login and logout events or calls to the Compliance API).

    - `traces: optional object or null`

      The destination's settings for traces.

      - `content_mode: string`

        What the exported spans contain: "metadata_only", or "content" when they also carry message and tool content.

      - `enabled: boolean`

        Whether the destination receives traces.

      - `endpoint_url: optional string or null`

        The scheme, host and port of the destination's separate traces URL, e.g. "https://collector.example.com", with no path. Older events can carry the whole URL as stored. Omitted when the destination has none; traces then go to the whole endpoint URL plus "/v1/traces".

      - `max_content_bytes: optional number or null`

        The most bytes of content that one exported span keeps; omitted when the destination sets no bound and only Anthropic's maximum applies.

    - `workspaces: optional object or null`

      Which workspaces the destination covers, as the API returns it: its type only, "all", "include" or "exclude". The workspaces put on its list by the same request are recorded as workspace_added activities.

      - `type: string`

        "all": every workspace of the organization; "include": the workspaces on the destination's list; "exclude": every workspace but those on its list.

  - `PlatformTelemetryDestinationDeleted object`

    A telemetry destination was deleted.

    - `type: optional "platform_telemetry_destination_deleted"`

      default: platform_telemetry_destination_deleted

    - `actor: APIActor or UserActor or UnauthenticatedUserActor or 9 more`

      - `APIActor object`

        - `type: optional "api_actor"`

          default: api_actor

        - `api_key_id: string`

        - `ip_address: string`

        - `user_agent: string`

      - `UserActor object`

        - `type: optional "user_actor"`

          default: user_actor

        - `email_address: string`

          format: email

        - `ip_address: string`

        - `user_agent: string`

        - `user_id: string`

      - `UnauthenticatedUserActor object`

        - `type: optional "unauthenticated_user_actor"`

          default: unauthenticated_user_actor

        - `ip_address: string`

        - `user_agent: string`

        - `unauthenticated_email_address: optional string or null`

          format: email

      - `AnthropicActor object`

        - `type: optional "anthropic_actor"`

          default: anthropic_actor

        - `email_address: optional string or null`

          format: email

      - `SystemActor object`

        Automated background processing performed by Anthropic systems, acting
        without a user or customer credential.

        - `type: optional "system_actor"`

          default: system_actor

        - `service: optional string or null`

          Name of the automated process that performed the action, when known.

      - `AgentActor object`

        An agent acting under its own identity rather than a user's.

        - `type: optional "agent_actor"`

          default: agent_actor

        - `agent_id: string`

          The agent's ID, such as "cagt_01HX...".

      - `AdminAPIKeyActor object`

        - `type: optional "admin_api_key_actor"`

          default: admin_api_key_actor

        - `admin_api_key_id: string`

        - `ip_address: string`

        - `user_agent: string`

      - `ServiceAccountActor object`

        - `type: optional "service_account_actor"`

          default: service_account_actor

        - `ip_address: string`

        - `service_account_id: string`

        - `user_agent: string`

      - `ScimDirectorySyncActor object`

        - `type: optional "scim_directory_sync_actor"`

          default: scim_directory_sync_actor

        - `directory_id: string`

        - `workos_event_id: string`

        - `idp_connection_type: optional string or null`

      - `FederatedIdentityActor object`

        A federated external workload authenticated via a verified OIDC token.

        Carries the verified issuer, subject, and audience claims from the
        presented JWT.

        - `type: optional "federated_identity_actor"`

          default: federated_identity_actor

        - `issuer: string`

        - `subject: string`

        - `audience: optional array of string`

        - `ip_address: optional string or null`

        - `user_agent: optional string or null`

      - `FederatedActor object`

        An external identity asserted by a trusted provider — a cloud-provider
        gateway or a customer-registered federation issuer — acting without an
        Anthropic-provisioned account or service account.

        - `type: optional "federated_actor"`

          default: federated_actor

        - `provider: Aws or Azure or Gcp or Oidc`

          - `Aws object`

            Asserting party: the AWS account the organization is bound to.

            - `type: optional "aws"`

              default: aws

            - `account_id: string`

            - `signed_principal: string`

              The AWS-signed ARN of the IAM principal that requested the token.

          - `Azure object`

            Asserting party: the Azure subscription the organization is bound to.

            - `type: optional "azure"`

              default: azure

            - `subscription_id: string`

          - `Gcp object`

            Asserting party: the GCP project the organization is bound to.

            - `type: optional "gcp"`

              default: gcp

            - `project_number: string`

          - `Oidc object`

            Asserting party: a customer-registered OIDC federation issuer.

            - `type: optional "oidc"`

              default: oidc

            - `issuer: optional string or null`

              The federation issuer's URL. Null when the presented credential failed verification.

        - `ip_address: optional string or null`

        - `subject: optional string or null`

          The provider's verified identifier for the caller; its form depends on the provider.

        - `user_agent: optional string or null`

      - `AttestedDeviceActor object`

        An attested mobile device authenticated via Apple App Attest.

        - `type: optional "attested_device_actor"`

          default: attested_device_actor

        - `external_client_id: string`

        - `kid_hash: string`

        - `ip_address: optional string or null`

        - `user_agent: optional string or null`

    - `telemetry_destination_id: string`

      Tagged telemetry destination ID, e.g. "tdst_01HX...".

    - `id: optional string`

      Unique identifier for the activity e.g. 'activity_abcd1234'

    - `created_at: optional string`

      When this activity occurred.

      format: date-time

    - `organization_id: optional string or null`

      Organization ID this activity is associated with

    - `organization_uuid: optional string or null`

      Organization UUID where the activity occurred. Null when the activity is not tied to an organization (for example, login and logout events or calls to the Compliance API).

  - `PlatformTelemetryDestinationUpdated object`

    A telemetry destination's configuration was updated. State changes and changes of its workspace scope (the type, or the list through an update's workspace_ids) are included; the workspaces an update took off or put on the list are also recorded as workspace_removed and workspace_added activities. Previous and current values are recorded only for the endpoint URL, the traces URL, the content mode and the workspaces type.

    - `type: optional "platform_telemetry_destination_updated"`

      default: platform_telemetry_destination_updated

    - `actor: APIActor or UserActor or UnauthenticatedUserActor or 9 more`

      - `APIActor object`

        - `type: optional "api_actor"`

          default: api_actor

        - `api_key_id: string`

        - `ip_address: string`

        - `user_agent: string`

      - `UserActor object`

        - `type: optional "user_actor"`

          default: user_actor

        - `email_address: string`

          format: email

        - `ip_address: string`

        - `user_agent: string`

        - `user_id: string`

      - `UnauthenticatedUserActor object`

        - `type: optional "unauthenticated_user_actor"`

          default: unauthenticated_user_actor

        - `ip_address: string`

        - `user_agent: string`

        - `unauthenticated_email_address: optional string or null`

          format: email

      - `AnthropicActor object`

        - `type: optional "anthropic_actor"`

          default: anthropic_actor

        - `email_address: optional string or null`

          format: email

      - `SystemActor object`

        Automated background processing performed by Anthropic systems, acting
        without a user or customer credential.

        - `type: optional "system_actor"`

          default: system_actor

        - `service: optional string or null`

          Name of the automated process that performed the action, when known.

      - `AgentActor object`

        An agent acting under its own identity rather than a user's.

        - `type: optional "agent_actor"`

          default: agent_actor

        - `agent_id: string`

          The agent's ID, such as "cagt_01HX...".

      - `AdminAPIKeyActor object`

        - `type: optional "admin_api_key_actor"`

          default: admin_api_key_actor

        - `admin_api_key_id: string`

        - `ip_address: string`

        - `user_agent: string`

      - `ServiceAccountActor object`

        - `type: optional "service_account_actor"`

          default: service_account_actor

        - `ip_address: string`

        - `service_account_id: string`

        - `user_agent: string`

      - `ScimDirectorySyncActor object`

        - `type: optional "scim_directory_sync_actor"`

          default: scim_directory_sync_actor

        - `directory_id: string`

        - `workos_event_id: string`

        - `idp_connection_type: optional string or null`

      - `FederatedIdentityActor object`

        A federated external workload authenticated via a verified OIDC token.

        Carries the verified issuer, subject, and audience claims from the
        presented JWT.

        - `type: optional "federated_identity_actor"`

          default: federated_identity_actor

        - `issuer: string`

        - `subject: string`

        - `audience: optional array of string`

        - `ip_address: optional string or null`

        - `user_agent: optional string or null`

      - `FederatedActor object`

        An external identity asserted by a trusted provider — a cloud-provider
        gateway or a customer-registered federation issuer — acting without an
        Anthropic-provisioned account or service account.

        - `type: optional "federated_actor"`

          default: federated_actor

        - `provider: Aws or Azure or Gcp or Oidc`

          - `Aws object`

            Asserting party: the AWS account the organization is bound to.

            - `type: optional "aws"`

              default: aws

            - `account_id: string`

            - `signed_principal: string`

              The AWS-signed ARN of the IAM principal that requested the token.

          - `Azure object`

            Asserting party: the Azure subscription the organization is bound to.

            - `type: optional "azure"`

              default: azure

            - `subscription_id: string`

          - `Gcp object`

            Asserting party: the GCP project the organization is bound to.

            - `type: optional "gcp"`

              default: gcp

            - `project_number: string`

          - `Oidc object`

            Asserting party: a customer-registered OIDC federation issuer.

            - `type: optional "oidc"`

              default: oidc

            - `issuer: optional string or null`

              The federation issuer's URL. Null when the presented credential failed verification.

        - `ip_address: optional string or null`

        - `subject: optional string or null`

          The provider's verified identifier for the caller; its form depends on the provider.

        - `user_agent: optional string or null`

      - `AttestedDeviceActor object`

        An attested mobile device authenticated via Apple App Attest.

        - `type: optional "attested_device_actor"`

          default: attested_device_actor

        - `external_client_id: string`

        - `kid_hash: string`

        - `ip_address: optional string or null`

        - `user_agent: optional string or null`

    - `telemetry_destination_id: string`

      Tagged telemetry destination ID, e.g. "tdst_01HX...".

    - `id: optional string`

      Unique identifier for the activity e.g. 'activity_abcd1234'

    - `created_at: optional string`

      When this activity occurred.

      format: date-time

    - `organization_id: optional string or null`

      Organization ID this activity is associated with

    - `organization_uuid: optional string or null`

      Organization UUID where the activity occurred. Null when the activity is not tied to an organization (for example, login and logout events or calls to the Compliance API).

    - `updated_fields: optional array of string`

      Names of the configuration fields whose value changed, e.g. "endpoint_url", "headers", "state"; "traces" when any setting for traces changed. Header names and values are never included.

    - `updates: optional array of object`

      The field-level value changes in this update, in this order: an "endpoint_url" entry when the endpoint URL changed, a "traces_endpoint_url" entry when the traces URL changed, a "traces_content_mode" entry when the content mode changed, and a "workspaces" entry ("all", "include" or "exclude") when the workspaces type changed; empty otherwise.

      - `type: "endpoint_url" or "traces_content_mode" or "traces_endpoint_url" or 2 more`

        The destination field that changed

        - `"endpoint_url"`

        - `"traces_content_mode"`

        - `"traces_endpoint_url"`

        - `"unspecified"`

        - `"workspaces"`

      - `current_value: string`

        Field value immediately after this change

      - `previous_value: string`

        Field value immediately before this change

  - `PlatformTelemetryDestinationWorkspaceAdded object`

    A workspace was added to the workspace list of a telemetry destination. When the list type is "include", the destination starts to receive the spans of that workspace; when it is "exclude", the destination stops receiving them.

    - `type: optional "platform_telemetry_destination_workspace_added"`

      default: platform_telemetry_destination_workspace_added

    - `actor: APIActor or UserActor or UnauthenticatedUserActor or 9 more`

      - `APIActor object`

        - `type: optional "api_actor"`

          default: api_actor

        - `api_key_id: string`

        - `ip_address: string`

        - `user_agent: string`

      - `UserActor object`

        - `type: optional "user_actor"`

          default: user_actor

        - `email_address: string`

          format: email

        - `ip_address: string`

        - `user_agent: string`

        - `user_id: string`

      - `UnauthenticatedUserActor object`

        - `type: optional "unauthenticated_user_actor"`

          default: unauthenticated_user_actor

        - `ip_address: string`

        - `user_agent: string`

        - `unauthenticated_email_address: optional string or null`

          format: email

      - `AnthropicActor object`

        - `type: optional "anthropic_actor"`

          default: anthropic_actor

        - `email_address: optional string or null`

          format: email

      - `SystemActor object`

        Automated background processing performed by Anthropic systems, acting
        without a user or customer credential.

        - `type: optional "system_actor"`

          default: system_actor

        - `service: optional string or null`

          Name of the automated process that performed the action, when known.

      - `AgentActor object`

        An agent acting under its own identity rather than a user's.

        - `type: optional "agent_actor"`

          default: agent_actor

        - `agent_id: string`

          The agent's ID, such as "cagt_01HX...".

      - `AdminAPIKeyActor object`

        - `type: optional "admin_api_key_actor"`

          default: admin_api_key_actor

        - `admin_api_key_id: string`

        - `ip_address: string`

        - `user_agent: string`

      - `ServiceAccountActor object`

        - `type: optional "service_account_actor"`

          default: service_account_actor

        - `ip_address: string`

        - `service_account_id: string`

        - `user_agent: string`

      - `ScimDirectorySyncActor object`

        - `type: optional "scim_directory_sync_actor"`

          default: scim_directory_sync_actor

        - `directory_id: string`

        - `workos_event_id: string`

        - `idp_connection_type: optional string or null`

      - `FederatedIdentityActor object`

        A federated external workload authenticated via a verified OIDC token.

        Carries the verified issuer, subject, and audience claims from the
        presented JWT.

        - `type: optional "federated_identity_actor"`

          default: federated_identity_actor

        - `issuer: string`

        - `subject: string`

        - `audience: optional array of string`

        - `ip_address: optional string or null`

        - `user_agent: optional string or null`

      - `FederatedActor object`

        An external identity asserted by a trusted provider — a cloud-provider
        gateway or a customer-registered federation issuer — acting without an
        Anthropic-provisioned account or service account.

        - `type: optional "federated_actor"`

          default: federated_actor

        - `provider: Aws or Azure or Gcp or Oidc`

          - `Aws object`

            Asserting party: the AWS account the organization is bound to.

            - `type: optional "aws"`

              default: aws

            - `account_id: string`

            - `signed_principal: string`

              The AWS-signed ARN of the IAM principal that requested the token.

          - `Azure object`

            Asserting party: the Azure subscription the organization is bound to.

            - `type: optional "azure"`

              default: azure

            - `subscription_id: string`

          - `Gcp object`

            Asserting party: the GCP project the organization is bound to.

            - `type: optional "gcp"`

              default: gcp

            - `project_number: string`

          - `Oidc object`

            Asserting party: a customer-registered OIDC federation issuer.

            - `type: optional "oidc"`

              default: oidc

            - `issuer: optional string or null`

              The federation issuer's URL. Null when the presented credential failed verification.

        - `ip_address: optional string or null`

        - `subject: optional string or null`

          The provider's verified identifier for the caller; its form depends on the provider.

        - `user_agent: optional string or null`

      - `AttestedDeviceActor object`

        An attested mobile device authenticated via Apple App Attest.

        - `type: optional "attested_device_actor"`

          default: attested_device_actor

        - `external_client_id: string`

        - `kid_hash: string`

        - `ip_address: optional string or null`

        - `user_agent: optional string or null`

    - `telemetry_destination_id: string`

      Tagged telemetry destination ID, e.g. "tdst_01HX...".

    - `workspace_id: string`

      Tagged ID of the workspace put on the list, e.g. "wrkspc_01HX...".

    - `id: optional string`

      Unique identifier for the activity e.g. 'activity_abcd1234'

    - `created_at: optional string`

      When this activity occurred.

      format: date-time

    - `organization_id: optional string or null`

      Organization ID this activity is associated with

    - `organization_uuid: optional string or null`

      Organization UUID where the activity occurred. Null when the activity is not tied to an organization (for example, login and logout events or calls to the Compliance API).

  - `PlatformTelemetryDestinationWorkspaceRemoved object`

    A workspace was removed from the workspace list of a telemetry destination, by a change to the list or because the destination was deleted. When the list type is "include", the destination stops receiving the spans of that workspace; when it is "exclude", the destination receives them again unless the destination was deleted.

    - `type: optional "platform_telemetry_destination_workspace_removed"`

      default: platform_telemetry_destination_workspace_removed

    - `actor: APIActor or UserActor or UnauthenticatedUserActor or 9 more`

      - `APIActor object`

        - `type: optional "api_actor"`

          default: api_actor

        - `api_key_id: string`

        - `ip_address: string`

        - `user_agent: string`

      - `UserActor object`

        - `type: optional "user_actor"`

          default: user_actor

        - `email_address: string`

          format: email

        - `ip_address: string`

        - `user_agent: string`

        - `user_id: string`

      - `UnauthenticatedUserActor object`

        - `type: optional "unauthenticated_user_actor"`

          default: unauthenticated_user_actor

        - `ip_address: string`

        - `user_agent: string`

        - `unauthenticated_email_address: optional string or null`

          format: email

      - `AnthropicActor object`

        - `type: optional "anthropic_actor"`

          default: anthropic_actor

        - `email_address: optional string or null`

          format: email

      - `SystemActor object`

        Automated background processing performed by Anthropic systems, acting
        without a user or customer credential.

        - `type: optional "system_actor"`

          default: system_actor

        - `service: optional string or null`

          Name of the automated process that performed the action, when known.

      - `AgentActor object`

        An agent acting under its own identity rather than a user's.

        - `type: optional "agent_actor"`

          default: agent_actor

        - `agent_id: string`

          The agent's ID, such as "cagt_01HX...".

      - `AdminAPIKeyActor object`

        - `type: optional "admin_api_key_actor"`

          default: admin_api_key_actor

        - `admin_api_key_id: string`

        - `ip_address: string`

        - `user_agent: string`

      - `ServiceAccountActor object`

        - `type: optional "service_account_actor"`

          default: service_account_actor

        - `ip_address: string`

        - `service_account_id: string`

        - `user_agent: string`

      - `ScimDirectorySyncActor object`

        - `type: optional "scim_directory_sync_actor"`

          default: scim_directory_sync_actor

        - `directory_id: string`

        - `workos_event_id: string`

        - `idp_connection_type: optional string or null`

      - `FederatedIdentityActor object`

        A federated external workload authenticated via a verified OIDC token.

        Carries the verified issuer, subject, and audience claims from the
        presented JWT.

        - `type: optional "federated_identity_actor"`

          default: federated_identity_actor

        - `issuer: string`

        - `subject: string`

        - `audience: optional array of string`

        - `ip_address: optional string or null`

        - `user_agent: optional string or null`

      - `FederatedActor object`

        An external identity asserted by a trusted provider — a cloud-provider
        gateway or a customer-registered federation issuer — acting without an
        Anthropic-provisioned account or service account.

        - `type: optional "federated_actor"`

          default: federated_actor

        - `provider: Aws or Azure or Gcp or Oidc`

          - `Aws object`

            Asserting party: the AWS account the organization is bound to.

            - `type: optional "aws"`

              default: aws

            - `account_id: string`

            - `signed_principal: string`

              The AWS-signed ARN of the IAM principal that requested the token.

          - `Azure object`

            Asserting party: the Azure subscription the organization is bound to.

            - `type: optional "azure"`

              default: azure

            - `subscription_id: string`

          - `Gcp object`

            Asserting party: the GCP project the organization is bound to.

            - `type: optional "gcp"`

              default: gcp

            - `project_number: string`

          - `Oidc object`

            Asserting party: a customer-registered OIDC federation issuer.

            - `type: optional "oidc"`

              default: oidc

            - `issuer: optional string or null`

              The federation issuer's URL. Null when the presented credential failed verification.

        - `ip_address: optional string or null`

        - `subject: optional string or null`

          The provider's verified identifier for the caller; its form depends on the provider.

        - `user_agent: optional string or null`

      - `AttestedDeviceActor object`

        An attested mobile device authenticated via Apple App Attest.

        - `type: optional "attested_device_actor"`

          default: attested_device_actor

        - `external_client_id: string`

        - `kid_hash: string`

        - `ip_address: optional string or null`

        - `user_agent: optional string or null`

    - `telemetry_destination_id: string`

      Tagged telemetry destination ID, e.g. "tdst_01HX...".

    - `workspace_id: string`

      Tagged ID of the workspace taken off the list, e.g. "wrkspc_01HX...".

    - `id: optional string`

      Unique identifier for the activity e.g. 'activity_abcd1234'

    - `created_at: optional string`

      When this activity occurred.

      format: date-time

    - `organization_id: optional string or null`

      Organization ID this activity is associated with

    - `organization_uuid: optional string or null`

      Organization UUID where the activity occurred. Null when the activity is not tied to an organization (for example, login and logout events or calls to the Compliance API).

  - `PlatformUsageReportClaudeCodeViewed object`

    The Claude Code usage report was viewed.

    - `type: optional "platform_usage_report_claude_code_viewed"`

      default: platform_usage_report_claude_code_viewed

    - `actor: APIActor or UserActor or UnauthenticatedUserActor or 9 more`

      - `APIActor object`

        - `type: optional "api_actor"`

          default: api_actor

        - `api_key_id: string`

        - `ip_address: string`

        - `user_agent: string`

      - `UserActor object`

        - `type: optional "user_actor"`

          default: user_actor

        - `email_address: string`

          format: email

        - `ip_address: string`

        - `user_agent: string`

        - `user_id: string`

      - `UnauthenticatedUserActor object`

        - `type: optional "unauthenticated_user_actor"`

          default: unauthenticated_user_actor

        - `ip_address: string`

        - `user_agent: string`

        - `unauthenticated_email_address: optional string or null`

          format: email

      - `AnthropicActor object`

        - `type: optional "anthropic_actor"`

          default: anthropic_actor

        - `email_address: optional string or null`

          format: email

      - `SystemActor object`

        Automated background processing performed by Anthropic systems, acting
        without a user or customer credential.

        - `type: optional "system_actor"`

          default: system_actor

        - `service: optional string or null`

          Name of the automated process that performed the action, when known.

      - `AgentActor object`

        An agent acting under its own identity rather than a user's.

        - `type: optional "agent_actor"`

          default: agent_actor

        - `agent_id: string`

          The agent's ID, such as "cagt_01HX...".

      - `AdminAPIKeyActor object`

        - `type: optional "admin_api_key_actor"`

          default: admin_api_key_actor

        - `admin_api_key_id: string`

        - `ip_address: string`

        - `user_agent: string`

      - `ServiceAccountActor object`

        - `type: optional "service_account_actor"`

          default: service_account_actor

        - `ip_address: string`

        - `service_account_id: string`

        - `user_agent: string`

      - `ScimDirectorySyncActor object`

        - `type: optional "scim_directory_sync_actor"`

          default: scim_directory_sync_actor

        - `directory_id: string`

        - `workos_event_id: string`

        - `idp_connection_type: optional string or null`

      - `FederatedIdentityActor object`

        A federated external workload authenticated via a verified OIDC token.

        Carries the verified issuer, subject, and audience claims from the
        presented JWT.

        - `type: optional "federated_identity_actor"`

          default: federated_identity_actor

        - `issuer: string`

        - `subject: string`

        - `audience: optional array of string`

        - `ip_address: optional string or null`

        - `user_agent: optional string or null`

      - `FederatedActor object`

        An external identity asserted by a trusted provider — a cloud-provider
        gateway or a customer-registered federation issuer — acting without an
        Anthropic-provisioned account or service account.

        - `type: optional "federated_actor"`

          default: federated_actor

        - `provider: Aws or Azure or Gcp or Oidc`

          - `Aws object`

            Asserting party: the AWS account the organization is bound to.

            - `type: optional "aws"`

              default: aws

            - `account_id: string`

            - `signed_principal: string`

              The AWS-signed ARN of the IAM principal that requested the token.

          - `Azure object`

            Asserting party: the Azure subscription the organization is bound to.

            - `type: optional "azure"`

              default: azure

            - `subscription_id: string`

          - `Gcp object`

            Asserting party: the GCP project the organization is bound to.

            - `type: optional "gcp"`

              default: gcp

            - `project_number: string`

          - `Oidc object`

            Asserting party: a customer-registered OIDC federation issuer.

            - `type: optional "oidc"`

              default: oidc

            - `issuer: optional string or null`

              The federation issuer's URL. Null when the presented credential failed verification.

        - `ip_address: optional string or null`

        - `subject: optional string or null`

          The provider's verified identifier for the caller; its form depends on the provider.

        - `user_agent: optional string or null`

      - `AttestedDeviceActor object`

        An attested mobile device authenticated via Apple App Attest.

        - `type: optional "attested_device_actor"`

          default: attested_device_actor

        - `external_client_id: string`

        - `kid_hash: string`

        - `ip_address: optional string or null`

        - `user_agent: optional string or null`

    - `id: optional string`

      Unique identifier for the activity e.g. 'activity_abcd1234'

    - `created_at: optional string`

      When this activity occurred.

      format: date-time

    - `organization_id: optional string or null`

      Organization ID this activity is associated with

    - `organization_uuid: optional string or null`

      Organization UUID where the activity occurred. Null when the activity is not tied to an organization (for example, login and logout events or calls to the Compliance API).

  - `PlatformUsageReportMessagesViewed object`

    The messages usage report was viewed.

    - `type: optional "platform_usage_report_messages_viewed"`

      default: platform_usage_report_messages_viewed

    - `actor: APIActor or UserActor or UnauthenticatedUserActor or 9 more`

      - `APIActor object`

        - `type: optional "api_actor"`

          default: api_actor

        - `api_key_id: string`

        - `ip_address: string`

        - `user_agent: string`

      - `UserActor object`

        - `type: optional "user_actor"`

          default: user_actor

        - `email_address: string`

          format: email

        - `ip_address: string`

        - `user_agent: string`

        - `user_id: string`

      - `UnauthenticatedUserActor object`

        - `type: optional "unauthenticated_user_actor"`

          default: unauthenticated_user_actor

        - `ip_address: string`

        - `user_agent: string`

        - `unauthenticated_email_address: optional string or null`

          format: email

      - `AnthropicActor object`

        - `type: optional "anthropic_actor"`

          default: anthropic_actor

        - `email_address: optional string or null`

          format: email

      - `SystemActor object`

        Automated background processing performed by Anthropic systems, acting
        without a user or customer credential.

        - `type: optional "system_actor"`

          default: system_actor

        - `service: optional string or null`

          Name of the automated process that performed the action, when known.

      - `AgentActor object`

        An agent acting under its own identity rather than a user's.

        - `type: optional "agent_actor"`

          default: agent_actor

        - `agent_id: string`

          The agent's ID, such as "cagt_01HX...".

      - `AdminAPIKeyActor object`

        - `type: optional "admin_api_key_actor"`

          default: admin_api_key_actor

        - `admin_api_key_id: string`

        - `ip_address: string`

        - `user_agent: string`

      - `ServiceAccountActor object`

        - `type: optional "service_account_actor"`

          default: service_account_actor

        - `ip_address: string`

        - `service_account_id: string`

        - `user_agent: string`

      - `ScimDirectorySyncActor object`

        - `type: optional "scim_directory_sync_actor"`

          default: scim_directory_sync_actor

        - `directory_id: string`

        - `workos_event_id: string`

        - `idp_connection_type: optional string or null`

      - `FederatedIdentityActor object`

        A federated external workload authenticated via a verified OIDC token.

        Carries the verified issuer, subject, and audience claims from the
        presented JWT.

        - `type: optional "federated_identity_actor"`

          default: federated_identity_actor

        - `issuer: string`

        - `subject: string`

        - `audience: optional array of string`

        - `ip_address: optional string or null`

        - `user_agent: optional string or null`

      - `FederatedActor object`

        An external identity asserted by a trusted provider — a cloud-provider
        gateway or a customer-registered federation issuer — acting without an
        Anthropic-provisioned account or service account.

        - `type: optional "federated_actor"`

          default: federated_actor

        - `provider: Aws or Azure or Gcp or Oidc`

          - `Aws object`

            Asserting party: the AWS account the organization is bound to.

            - `type: optional "aws"`

              default: aws

            - `account_id: string`

            - `signed_principal: string`

              The AWS-signed ARN of the IAM principal that requested the token.

          - `Azure object`

            Asserting party: the Azure subscription the organization is bound to.

            - `type: optional "azure"`

              default: azure

            - `subscription_id: string`

          - `Gcp object`

            Asserting party: the GCP project the organization is bound to.

            - `type: optional "gcp"`

              default: gcp

            - `project_number: string`

          - `Oidc object`

            Asserting party: a customer-registered OIDC federation issuer.

            - `type: optional "oidc"`

              default: oidc

            - `issuer: optional string or null`

              The federation issuer's URL. Null when the presented credential failed verification.

        - `ip_address: optional string or null`

        - `subject: optional string or null`

          The provider's verified identifier for the caller; its form depends on the provider.

        - `user_agent: optional string or null`

      - `AttestedDeviceActor object`

        An attested mobile device authenticated via Apple App Attest.

        - `type: optional "attested_device_actor"`

          default: attested_device_actor

        - `external_client_id: string`

        - `kid_hash: string`

        - `ip_address: optional string or null`

        - `user_agent: optional string or null`

    - `id: optional string`

      Unique identifier for the activity e.g. 'activity_abcd1234'

    - `created_at: optional string`

      When this activity occurred.

      format: date-time

    - `organization_id: optional string or null`

      Organization ID this activity is associated with

    - `organization_uuid: optional string or null`

      Organization UUID where the activity occurred. Null when the activity is not tied to an organization (for example, login and logout events or calls to the Compliance API).

  - `PlatformUserProfileDeleted object`

    A user profile was deleted.

    - `type: optional "platform_user_profile_deleted"`

      default: platform_user_profile_deleted

    - `actor: APIActor or UserActor or UnauthenticatedUserActor or 9 more`

      - `APIActor object`

        - `type: optional "api_actor"`

          default: api_actor

        - `api_key_id: string`

        - `ip_address: string`

        - `user_agent: string`

      - `UserActor object`

        - `type: optional "user_actor"`

          default: user_actor

        - `email_address: string`

          format: email

        - `ip_address: string`

        - `user_agent: string`

        - `user_id: string`

      - `UnauthenticatedUserActor object`

        - `type: optional "unauthenticated_user_actor"`

          default: unauthenticated_user_actor

        - `ip_address: string`

        - `user_agent: string`

        - `unauthenticated_email_address: optional string or null`

          format: email

      - `AnthropicActor object`

        - `type: optional "anthropic_actor"`

          default: anthropic_actor

        - `email_address: optional string or null`

          format: email

      - `SystemActor object`

        Automated background processing performed by Anthropic systems, acting
        without a user or customer credential.

        - `type: optional "system_actor"`

          default: system_actor

        - `service: optional string or null`

          Name of the automated process that performed the action, when known.

      - `AgentActor object`

        An agent acting under its own identity rather than a user's.

        - `type: optional "agent_actor"`

          default: agent_actor

        - `agent_id: string`

          The agent's ID, such as "cagt_01HX...".

      - `AdminAPIKeyActor object`

        - `type: optional "admin_api_key_actor"`

          default: admin_api_key_actor

        - `admin_api_key_id: string`

        - `ip_address: string`

        - `user_agent: string`

      - `ServiceAccountActor object`

        - `type: optional "service_account_actor"`

          default: service_account_actor

        - `ip_address: string`

        - `service_account_id: string`

        - `user_agent: string`

      - `ScimDirectorySyncActor object`

        - `type: optional "scim_directory_sync_actor"`

          default: scim_directory_sync_actor

        - `directory_id: string`

        - `workos_event_id: string`

        - `idp_connection_type: optional string or null`

      - `FederatedIdentityActor object`

        A federated external workload authenticated via a verified OIDC token.

        Carries the verified issuer, subject, and audience claims from the
        presented JWT.

        - `type: optional "federated_identity_actor"`

          default: federated_identity_actor

        - `issuer: string`

        - `subject: string`

        - `audience: optional array of string`

        - `ip_address: optional string or null`

        - `user_agent: optional string or null`

      - `FederatedActor object`

        An external identity asserted by a trusted provider — a cloud-provider
        gateway or a customer-registered federation issuer — acting without an
        Anthropic-provisioned account or service account.

        - `type: optional "federated_actor"`

          default: federated_actor

        - `provider: Aws or Azure or Gcp or Oidc`

          - `Aws object`

            Asserting party: the AWS account the organization is bound to.

            - `type: optional "aws"`

              default: aws

            - `account_id: string`

            - `signed_principal: string`

              The AWS-signed ARN of the IAM principal that requested the token.

          - `Azure object`

            Asserting party: the Azure subscription the organization is bound to.

            - `type: optional "azure"`

              default: azure

            - `subscription_id: string`

          - `Gcp object`

            Asserting party: the GCP project the organization is bound to.

            - `type: optional "gcp"`

              default: gcp

            - `project_number: string`

          - `Oidc object`

            Asserting party: a customer-registered OIDC federation issuer.

            - `type: optional "oidc"`

              default: oidc

            - `issuer: optional string or null`

              The federation issuer's URL. Null when the presented credential failed verification.

        - `ip_address: optional string or null`

        - `subject: optional string or null`

          The provider's verified identifier for the caller; its form depends on the provider.

        - `user_agent: optional string or null`

      - `AttestedDeviceActor object`

        An attested mobile device authenticated via Apple App Attest.

        - `type: optional "attested_device_actor"`

          default: attested_device_actor

        - `external_client_id: string`

        - `kid_hash: string`

        - `ip_address: optional string or null`

        - `user_agent: optional string or null`

    - `user_profile_id: string`

      Tagged ID of the deleted user profile

    - `id: optional string`

      Unique identifier for the activity e.g. 'activity_abcd1234'

    - `created_at: optional string`

      When this activity occurred.

      format: date-time

    - `organization_id: optional string or null`

      Organization ID this activity is associated with

    - `organization_uuid: optional string or null`

      Organization UUID where the activity occurred. Null when the activity is not tied to an organization (for example, login and logout events or calls to the Compliance API).

  - `PlatformUserProfileGoogleManagedDataControlsUpdated object`

    The Google-managed data controls of a user profile were updated.

    - `type: optional "platform_user_profile_google_managed_data_controls_updated"`

      default: platform_user_profile_google_managed_data_controls_updated

    - `actor: APIActor or UserActor or UnauthenticatedUserActor or 9 more`

      - `APIActor object`

        - `type: optional "api_actor"`

          default: api_actor

        - `api_key_id: string`

        - `ip_address: string`

        - `user_agent: string`

      - `UserActor object`

        - `type: optional "user_actor"`

          default: user_actor

        - `email_address: string`

          format: email

        - `ip_address: string`

        - `user_agent: string`

        - `user_id: string`

      - `UnauthenticatedUserActor object`

        - `type: optional "unauthenticated_user_actor"`

          default: unauthenticated_user_actor

        - `ip_address: string`

        - `user_agent: string`

        - `unauthenticated_email_address: optional string or null`

          format: email

      - `AnthropicActor object`

        - `type: optional "anthropic_actor"`

          default: anthropic_actor

        - `email_address: optional string or null`

          format: email

      - `SystemActor object`

        Automated background processing performed by Anthropic systems, acting
        without a user or customer credential.

        - `type: optional "system_actor"`

          default: system_actor

        - `service: optional string or null`

          Name of the automated process that performed the action, when known.

      - `AgentActor object`

        An agent acting under its own identity rather than a user's.

        - `type: optional "agent_actor"`

          default: agent_actor

        - `agent_id: string`

          The agent's ID, such as "cagt_01HX...".

      - `AdminAPIKeyActor object`

        - `type: optional "admin_api_key_actor"`

          default: admin_api_key_actor

        - `admin_api_key_id: string`

        - `ip_address: string`

        - `user_agent: string`

      - `ServiceAccountActor object`

        - `type: optional "service_account_actor"`

          default: service_account_actor

        - `ip_address: string`

        - `service_account_id: string`

        - `user_agent: string`

      - `ScimDirectorySyncActor object`

        - `type: optional "scim_directory_sync_actor"`

          default: scim_directory_sync_actor

        - `directory_id: string`

        - `workos_event_id: string`

        - `idp_connection_type: optional string or null`

      - `FederatedIdentityActor object`

        A federated external workload authenticated via a verified OIDC token.

        Carries the verified issuer, subject, and audience claims from the
        presented JWT.

        - `type: optional "federated_identity_actor"`

          default: federated_identity_actor

        - `issuer: string`

        - `subject: string`

        - `audience: optional array of string`

        - `ip_address: optional string or null`

        - `user_agent: optional string or null`

      - `FederatedActor object`

        An external identity asserted by a trusted provider — a cloud-provider
        gateway or a customer-registered federation issuer — acting without an
        Anthropic-provisioned account or service account.

        - `type: optional "federated_actor"`

          default: federated_actor

        - `provider: Aws or Azure or Gcp or Oidc`

          - `Aws object`

            Asserting party: the AWS account the organization is bound to.

            - `type: optional "aws"`

              default: aws

            - `account_id: string`

            - `signed_principal: string`

              The AWS-signed ARN of the IAM principal that requested the token.

          - `Azure object`

            Asserting party: the Azure subscription the organization is bound to.

            - `type: optional "azure"`

              default: azure

            - `subscription_id: string`

          - `Gcp object`

            Asserting party: the GCP project the organization is bound to.

            - `type: optional "gcp"`

              default: gcp

            - `project_number: string`

          - `Oidc object`

            Asserting party: a customer-registered OIDC federation issuer.

            - `type: optional "oidc"`

              default: oidc

            - `issuer: optional string or null`

              The federation issuer's URL. Null when the presented credential failed verification.

        - `ip_address: optional string or null`

        - `subject: optional string or null`

          The provider's verified identifier for the caller; its form depends on the provider.

        - `user_agent: optional string or null`

      - `AttestedDeviceActor object`

        An attested mobile device authenticated via Apple App Attest.

        - `type: optional "attested_device_actor"`

          default: attested_device_actor

        - `external_client_id: string`

        - `kid_hash: string`

        - `ip_address: optional string or null`

        - `user_agent: optional string or null`

    - `user_profile_id: string`

      Tagged ID of the user profile

    - `id: optional string`

      Unique identifier for the activity e.g. 'activity_abcd1234'

    - `created_at: optional string`

      When this activity occurred.

      format: date-time

    - `organization_id: optional string or null`

      Organization ID this activity is associated with

    - `organization_uuid: optional string or null`

      Organization UUID where the activity occurred. Null when the activity is not tied to an organization (for example, login and logout events or calls to the Compliance API).

    - `updates: optional array of object`

      The changes applied in this update

      - `type: "cmek_external_key_id" or "storage_bucket" or "unspecified"`

        The setting that changed

        - `"cmek_external_key_id"`

          The customer-managed encryption key configured for the region changed. `previous_value` and `current_value` are the IDs of the old and new External Keys.

        - `"storage_bucket"`

          The Cloud Storage bucket configured for the region changed. `previous_value` and `current_value` are the numbers of the Google Cloud projects that hold the old and new buckets, and are equal when both buckets are in one project.

        - `"unspecified"`

          Not used. No activity is recorded with this value.

      - `region: string`

        Region code the setting applies to, for example `us`

      - `current_value: optional string or null`

        Setting value immediately after this change; absent when the region has no value

      - `previous_value: optional string or null`

        Setting value immediately before this change; absent when the region had no value

  - `PlatformVaultArchived object`

    A vault was archived on the API platform. Credentials stored in the vault were archived with it.

    - `type: optional "platform_vault_archived"`

      default: platform_vault_archived

    - `actor: APIActor or UserActor or UnauthenticatedUserActor or 9 more`

      - `APIActor object`

        - `type: optional "api_actor"`

          default: api_actor

        - `api_key_id: string`

        - `ip_address: string`

        - `user_agent: string`

      - `UserActor object`

        - `type: optional "user_actor"`

          default: user_actor

        - `email_address: string`

          format: email

        - `ip_address: string`

        - `user_agent: string`

        - `user_id: string`

      - `UnauthenticatedUserActor object`

        - `type: optional "unauthenticated_user_actor"`

          default: unauthenticated_user_actor

        - `ip_address: string`

        - `user_agent: string`

        - `unauthenticated_email_address: optional string or null`

          format: email

      - `AnthropicActor object`

        - `type: optional "anthropic_actor"`

          default: anthropic_actor

        - `email_address: optional string or null`

          format: email

      - `SystemActor object`

        Automated background processing performed by Anthropic systems, acting
        without a user or customer credential.

        - `type: optional "system_actor"`

          default: system_actor

        - `service: optional string or null`

          Name of the automated process that performed the action, when known.

      - `AgentActor object`

        An agent acting under its own identity rather than a user's.

        - `type: optional "agent_actor"`

          default: agent_actor

        - `agent_id: string`

          The agent's ID, such as "cagt_01HX...".

      - `AdminAPIKeyActor object`

        - `type: optional "admin_api_key_actor"`

          default: admin_api_key_actor

        - `admin_api_key_id: string`

        - `ip_address: string`

        - `user_agent: string`

      - `ServiceAccountActor object`

        - `type: optional "service_account_actor"`

          default: service_account_actor

        - `ip_address: string`

        - `service_account_id: string`

        - `user_agent: string`

      - `ScimDirectorySyncActor object`

        - `type: optional "scim_directory_sync_actor"`

          default: scim_directory_sync_actor

        - `directory_id: string`

        - `workos_event_id: string`

        - `idp_connection_type: optional string or null`

      - `FederatedIdentityActor object`

        A federated external workload authenticated via a verified OIDC token.

        Carries the verified issuer, subject, and audience claims from the
        presented JWT.

        - `type: optional "federated_identity_actor"`

          default: federated_identity_actor

        - `issuer: string`

        - `subject: string`

        - `audience: optional array of string`

        - `ip_address: optional string or null`

        - `user_agent: optional string or null`

      - `FederatedActor object`

        An external identity asserted by a trusted provider — a cloud-provider
        gateway or a customer-registered federation issuer — acting without an
        Anthropic-provisioned account or service account.

        - `type: optional "federated_actor"`

          default: federated_actor

        - `provider: Aws or Azure or Gcp or Oidc`

          - `Aws object`

            Asserting party: the AWS account the organization is bound to.

            - `type: optional "aws"`

              default: aws

            - `account_id: string`

            - `signed_principal: string`

              The AWS-signed ARN of the IAM principal that requested the token.

          - `Azure object`

            Asserting party: the Azure subscription the organization is bound to.

            - `type: optional "azure"`

              default: azure

            - `subscription_id: string`

          - `Gcp object`

            Asserting party: the GCP project the organization is bound to.

            - `type: optional "gcp"`

              default: gcp

            - `project_number: string`

          - `Oidc object`

            Asserting party: a customer-registered OIDC federation issuer.

            - `type: optional "oidc"`

              default: oidc

            - `issuer: optional string or null`

              The federation issuer's URL. Null when the presented credential failed verification.

        - `ip_address: optional string or null`

        - `subject: optional string or null`

          The provider's verified identifier for the caller; its form depends on the provider.

        - `user_agent: optional string or null`

      - `AttestedDeviceActor object`

        An attested mobile device authenticated via Apple App Attest.

        - `type: optional "attested_device_actor"`

          default: attested_device_actor

        - `external_client_id: string`

        - `kid_hash: string`

        - `ip_address: optional string or null`

        - `user_agent: optional string or null`

    - `vault_id: string`

      The vault that was archived, e.g. "vlt_01HX...".

    - `id: optional string`

      Unique identifier for the activity e.g. 'activity_abcd1234'

    - `created_at: optional string`

      When this activity occurred.

      format: date-time

    - `organization_id: optional string or null`

      Organization ID this activity is associated with

    - `organization_uuid: optional string or null`

      Organization UUID where the activity occurred. Null when the activity is not tied to an organization (for example, login and logout events or calls to the Compliance API).

    - `workspace_id: optional string or null`

      Tagged ID of the workspace the vault belongs to, e.g. "wrkspc_01HX...".

  - `PlatformVaultCreated object`

    A vault was created on the API platform. Vaults are workspace-scoped containers that store credentials that agents use to access external tools.

    - `type: optional "platform_vault_created"`

      default: platform_vault_created

    - `actor: APIActor or UserActor or UnauthenticatedUserActor or 9 more`

      - `APIActor object`

        - `type: optional "api_actor"`

          default: api_actor

        - `api_key_id: string`

        - `ip_address: string`

        - `user_agent: string`

      - `UserActor object`

        - `type: optional "user_actor"`

          default: user_actor

        - `email_address: string`

          format: email

        - `ip_address: string`

        - `user_agent: string`

        - `user_id: string`

      - `UnauthenticatedUserActor object`

        - `type: optional "unauthenticated_user_actor"`

          default: unauthenticated_user_actor

        - `ip_address: string`

        - `user_agent: string`

        - `unauthenticated_email_address: optional string or null`

          format: email

      - `AnthropicActor object`

        - `type: optional "anthropic_actor"`

          default: anthropic_actor

        - `email_address: optional string or null`

          format: email

      - `SystemActor object`

        Automated background processing performed by Anthropic systems, acting
        without a user or customer credential.

        - `type: optional "system_actor"`

          default: system_actor

        - `service: optional string or null`

          Name of the automated process that performed the action, when known.

      - `AgentActor object`

        An agent acting under its own identity rather than a user's.

        - `type: optional "agent_actor"`

          default: agent_actor

        - `agent_id: string`

          The agent's ID, such as "cagt_01HX...".

      - `AdminAPIKeyActor object`

        - `type: optional "admin_api_key_actor"`

          default: admin_api_key_actor

        - `admin_api_key_id: string`

        - `ip_address: string`

        - `user_agent: string`

      - `ServiceAccountActor object`

        - `type: optional "service_account_actor"`

          default: service_account_actor

        - `ip_address: string`

        - `service_account_id: string`

        - `user_agent: string`

      - `ScimDirectorySyncActor object`

        - `type: optional "scim_directory_sync_actor"`

          default: scim_directory_sync_actor

        - `directory_id: string`

        - `workos_event_id: string`

        - `idp_connection_type: optional string or null`

      - `FederatedIdentityActor object`

        A federated external workload authenticated via a verified OIDC token.

        Carries the verified issuer, subject, and audience claims from the
        presented JWT.

        - `type: optional "federated_identity_actor"`

          default: federated_identity_actor

        - `issuer: string`

        - `subject: string`

        - `audience: optional array of string`

        - `ip_address: optional string or null`

        - `user_agent: optional string or null`

      - `FederatedActor object`

        An external identity asserted by a trusted provider — a cloud-provider
        gateway or a customer-registered federation issuer — acting without an
        Anthropic-provisioned account or service account.

        - `type: optional "federated_actor"`

          default: federated_actor

        - `provider: Aws or Azure or Gcp or Oidc`

          - `Aws object`

            Asserting party: the AWS account the organization is bound to.

            - `type: optional "aws"`

              default: aws

            - `account_id: string`

            - `signed_principal: string`

              The AWS-signed ARN of the IAM principal that requested the token.

          - `Azure object`

            Asserting party: the Azure subscription the organization is bound to.

            - `type: optional "azure"`

              default: azure

            - `subscription_id: string`

          - `Gcp object`

            Asserting party: the GCP project the organization is bound to.

            - `type: optional "gcp"`

              default: gcp

            - `project_number: string`

          - `Oidc object`

            Asserting party: a customer-registered OIDC federation issuer.

            - `type: optional "oidc"`

              default: oidc

            - `issuer: optional string or null`

              The federation issuer's URL. Null when the presented credential failed verification.

        - `ip_address: optional string or null`

        - `subject: optional string or null`

          The provider's verified identifier for the caller; its form depends on the provider.

        - `user_agent: optional string or null`

      - `AttestedDeviceActor object`

        An attested mobile device authenticated via Apple App Attest.

        - `type: optional "attested_device_actor"`

          default: attested_device_actor

        - `external_client_id: string`

        - `kid_hash: string`

        - `ip_address: optional string or null`

        - `user_agent: optional string or null`

    - `vault_id: string`

      The vault that was created, e.g. "vlt_01HX...".

    - `id: optional string`

      Unique identifier for the activity e.g. 'activity_abcd1234'

    - `created_at: optional string`

      When this activity occurred.

      format: date-time

    - `organization_id: optional string or null`

      Organization ID this activity is associated with

    - `organization_uuid: optional string or null`

      Organization UUID where the activity occurred. Null when the activity is not tied to an organization (for example, login and logout events or calls to the Compliance API).

    - `workspace_id: optional string or null`

      Tagged ID of the workspace the vault belongs to, e.g. "wrkspc_01HX...".

  - `PlatformVaultCredentialArchived object`

    A vault credential was archived on the API platform.

    - `type: optional "platform_vault_credential_archived"`

      default: platform_vault_credential_archived

    - `actor: APIActor or UserActor or UnauthenticatedUserActor or 9 more`

      - `APIActor object`

        - `type: optional "api_actor"`

          default: api_actor

        - `api_key_id: string`

        - `ip_address: string`

        - `user_agent: string`

      - `UserActor object`

        - `type: optional "user_actor"`

          default: user_actor

        - `email_address: string`

          format: email

        - `ip_address: string`

        - `user_agent: string`

        - `user_id: string`

      - `UnauthenticatedUserActor object`

        - `type: optional "unauthenticated_user_actor"`

          default: unauthenticated_user_actor

        - `ip_address: string`

        - `user_agent: string`

        - `unauthenticated_email_address: optional string or null`

          format: email

      - `AnthropicActor object`

        - `type: optional "anthropic_actor"`

          default: anthropic_actor

        - `email_address: optional string or null`

          format: email

      - `SystemActor object`

        Automated background processing performed by Anthropic systems, acting
        without a user or customer credential.

        - `type: optional "system_actor"`

          default: system_actor

        - `service: optional string or null`

          Name of the automated process that performed the action, when known.

      - `AgentActor object`

        An agent acting under its own identity rather than a user's.

        - `type: optional "agent_actor"`

          default: agent_actor

        - `agent_id: string`

          The agent's ID, such as "cagt_01HX...".

      - `AdminAPIKeyActor object`

        - `type: optional "admin_api_key_actor"`

          default: admin_api_key_actor

        - `admin_api_key_id: string`

        - `ip_address: string`

        - `user_agent: string`

      - `ServiceAccountActor object`

        - `type: optional "service_account_actor"`

          default: service_account_actor

        - `ip_address: string`

        - `service_account_id: string`

        - `user_agent: string`

      - `ScimDirectorySyncActor object`

        - `type: optional "scim_directory_sync_actor"`

          default: scim_directory_sync_actor

        - `directory_id: string`

        - `workos_event_id: string`

        - `idp_connection_type: optional string or null`

      - `FederatedIdentityActor object`

        A federated external workload authenticated via a verified OIDC token.

        Carries the verified issuer, subject, and audience claims from the
        presented JWT.

        - `type: optional "federated_identity_actor"`

          default: federated_identity_actor

        - `issuer: string`

        - `subject: string`

        - `audience: optional array of string`

        - `ip_address: optional string or null`

        - `user_agent: optional string or null`

      - `FederatedActor object`

        An external identity asserted by a trusted provider — a cloud-provider
        gateway or a customer-registered federation issuer — acting without an
        Anthropic-provisioned account or service account.

        - `type: optional "federated_actor"`

          default: federated_actor

        - `provider: Aws or Azure or Gcp or Oidc`

          - `Aws object`

            Asserting party: the AWS account the organization is bound to.

            - `type: optional "aws"`

              default: aws

            - `account_id: string`

            - `signed_principal: string`

              The AWS-signed ARN of the IAM principal that requested the token.

          - `Azure object`

            Asserting party: the Azure subscription the organization is bound to.

            - `type: optional "azure"`

              default: azure

            - `subscription_id: string`

          - `Gcp object`

            Asserting party: the GCP project the organization is bound to.

            - `type: optional "gcp"`

              default: gcp

            - `project_number: string`

          - `Oidc object`

            Asserting party: a customer-registered OIDC federation issuer.

            - `type: optional "oidc"`

              default: oidc

            - `issuer: optional string or null`

              The federation issuer's URL. Null when the presented credential failed verification.

        - `ip_address: optional string or null`

        - `subject: optional string or null`

          The provider's verified identifier for the caller; its form depends on the provider.

        - `user_agent: optional string or null`

      - `AttestedDeviceActor object`

        An attested mobile device authenticated via Apple App Attest.

        - `type: optional "attested_device_actor"`

          default: attested_device_actor

        - `external_client_id: string`

        - `kid_hash: string`

        - `ip_address: optional string or null`

        - `user_agent: optional string or null`

    - `credential_id: string`

      The credential that was archived, e.g. "vcrd_01HX...".

    - `vault_id: string`

      The vault the credential belongs to, e.g. "vlt_01HX...".

    - `id: optional string`

      Unique identifier for the activity e.g. 'activity_abcd1234'

    - `created_at: optional string`

      When this activity occurred.

      format: date-time

    - `organization_id: optional string or null`

      Organization ID this activity is associated with

    - `organization_uuid: optional string or null`

      Organization UUID where the activity occurred. Null when the activity is not tied to an organization (for example, login and logout events or calls to the Compliance API).

    - `workspace_id: optional string or null`

      Tagged ID of the workspace the vault belongs to, e.g. "wrkspc_01HX...".

  - `PlatformVaultCredentialCreated object`

    A credential was added to a vault on the API platform.

    - `type: optional "platform_vault_credential_created"`

      default: platform_vault_credential_created

    - `actor: APIActor or UserActor or UnauthenticatedUserActor or 9 more`

      - `APIActor object`

        - `type: optional "api_actor"`

          default: api_actor

        - `api_key_id: string`

        - `ip_address: string`

        - `user_agent: string`

      - `UserActor object`

        - `type: optional "user_actor"`

          default: user_actor

        - `email_address: string`

          format: email

        - `ip_address: string`

        - `user_agent: string`

        - `user_id: string`

      - `UnauthenticatedUserActor object`

        - `type: optional "unauthenticated_user_actor"`

          default: unauthenticated_user_actor

        - `ip_address: string`

        - `user_agent: string`

        - `unauthenticated_email_address: optional string or null`

          format: email

      - `AnthropicActor object`

        - `type: optional "anthropic_actor"`

          default: anthropic_actor

        - `email_address: optional string or null`

          format: email

      - `SystemActor object`

        Automated background processing performed by Anthropic systems, acting
        without a user or customer credential.

        - `type: optional "system_actor"`

          default: system_actor

        - `service: optional string or null`

          Name of the automated process that performed the action, when known.

      - `AgentActor object`

        An agent acting under its own identity rather than a user's.

        - `type: optional "agent_actor"`

          default: agent_actor

        - `agent_id: string`

          The agent's ID, such as "cagt_01HX...".

      - `AdminAPIKeyActor object`

        - `type: optional "admin_api_key_actor"`

          default: admin_api_key_actor

        - `admin_api_key_id: string`

        - `ip_address: string`

        - `user_agent: string`

      - `ServiceAccountActor object`

        - `type: optional "service_account_actor"`

          default: service_account_actor

        - `ip_address: string`

        - `service_account_id: string`

        - `user_agent: string`

      - `ScimDirectorySyncActor object`

        - `type: optional "scim_directory_sync_actor"`

          default: scim_directory_sync_actor

        - `directory_id: string`

        - `workos_event_id: string`

        - `idp_connection_type: optional string or null`

      - `FederatedIdentityActor object`

        A federated external workload authenticated via a verified OIDC token.

        Carries the verified issuer, subject, and audience claims from the
        presented JWT.

        - `type: optional "federated_identity_actor"`

          default: federated_identity_actor

        - `issuer: string`

        - `subject: string`

        - `audience: optional array of string`

        - `ip_address: optional string or null`

        - `user_agent: optional string or null`

      - `FederatedActor object`

        An external identity asserted by a trusted provider — a cloud-provider
        gateway or a customer-registered federation issuer — acting without an
        Anthropic-provisioned account or service account.

        - `type: optional "federated_actor"`

          default: federated_actor

        - `provider: Aws or Azure or Gcp or Oidc`

          - `Aws object`

            Asserting party: the AWS account the organization is bound to.

            - `type: optional "aws"`

              default: aws

            - `account_id: string`

            - `signed_principal: string`

              The AWS-signed ARN of the IAM principal that requested the token.

          - `Azure object`

            Asserting party: the Azure subscription the organization is bound to.

            - `type: optional "azure"`

              default: azure

            - `subscription_id: string`

          - `Gcp object`

            Asserting party: the GCP project the organization is bound to.

            - `type: optional "gcp"`

              default: gcp

            - `project_number: string`

          - `Oidc object`

            Asserting party: a customer-registered OIDC federation issuer.

            - `type: optional "oidc"`

              default: oidc

            - `issuer: optional string or null`

              The federation issuer's URL. Null when the presented credential failed verification.

        - `ip_address: optional string or null`

        - `subject: optional string or null`

          The provider's verified identifier for the caller; its form depends on the provider.

        - `user_agent: optional string or null`

      - `AttestedDeviceActor object`

        An attested mobile device authenticated via Apple App Attest.

        - `type: optional "attested_device_actor"`

          default: attested_device_actor

        - `external_client_id: string`

        - `kid_hash: string`

        - `ip_address: optional string or null`

        - `user_agent: optional string or null`

    - `credential_id: string`

      The credential that was created, e.g. "vcrd_01HX...".

    - `vault_id: string`

      The vault the credential belongs to, e.g. "vlt_01HX...".

    - `id: optional string`

      Unique identifier for the activity e.g. 'activity_abcd1234'

    - `created_at: optional string`

      When this activity occurred.

      format: date-time

    - `organization_id: optional string or null`

      Organization ID this activity is associated with

    - `organization_uuid: optional string or null`

      Organization UUID where the activity occurred. Null when the activity is not tied to an organization (for example, login and logout events or calls to the Compliance API).

    - `workspace_id: optional string or null`

      Tagged ID of the workspace the vault belongs to, e.g. "wrkspc_01HX...".

  - `PlatformVaultCredentialDeleted object`

    A vault credential was permanently deleted on the API platform.

    - `type: optional "platform_vault_credential_deleted"`

      default: platform_vault_credential_deleted

    - `actor: APIActor or UserActor or UnauthenticatedUserActor or 9 more`

      - `APIActor object`

        - `type: optional "api_actor"`

          default: api_actor

        - `api_key_id: string`

        - `ip_address: string`

        - `user_agent: string`

      - `UserActor object`

        - `type: optional "user_actor"`

          default: user_actor

        - `email_address: string`

          format: email

        - `ip_address: string`

        - `user_agent: string`

        - `user_id: string`

      - `UnauthenticatedUserActor object`

        - `type: optional "unauthenticated_user_actor"`

          default: unauthenticated_user_actor

        - `ip_address: string`

        - `user_agent: string`

        - `unauthenticated_email_address: optional string or null`

          format: email

      - `AnthropicActor object`

        - `type: optional "anthropic_actor"`

          default: anthropic_actor

        - `email_address: optional string or null`

          format: email

      - `SystemActor object`

        Automated background processing performed by Anthropic systems, acting
        without a user or customer credential.

        - `type: optional "system_actor"`

          default: system_actor

        - `service: optional string or null`

          Name of the automated process that performed the action, when known.

      - `AgentActor object`

        An agent acting under its own identity rather than a user's.

        - `type: optional "agent_actor"`

          default: agent_actor

        - `agent_id: string`

          The agent's ID, such as "cagt_01HX...".

      - `AdminAPIKeyActor object`

        - `type: optional "admin_api_key_actor"`

          default: admin_api_key_actor

        - `admin_api_key_id: string`

        - `ip_address: string`

        - `user_agent: string`

      - `ServiceAccountActor object`

        - `type: optional "service_account_actor"`

          default: service_account_actor

        - `ip_address: string`

        - `service_account_id: string`

        - `user_agent: string`

      - `ScimDirectorySyncActor object`

        - `type: optional "scim_directory_sync_actor"`

          default: scim_directory_sync_actor

        - `directory_id: string`

        - `workos_event_id: string`

        - `idp_connection_type: optional string or null`

      - `FederatedIdentityActor object`

        A federated external workload authenticated via a verified OIDC token.

        Carries the verified issuer, subject, and audience claims from the
        presented JWT.

        - `type: optional "federated_identity_actor"`

          default: federated_identity_actor

        - `issuer: string`

        - `subject: string`

        - `audience: optional array of string`

        - `ip_address: optional string or null`

        - `user_agent: optional string or null`

      - `FederatedActor object`

        An external identity asserted by a trusted provider — a cloud-provider
        gateway or a customer-registered federation issuer — acting without an
        Anthropic-provisioned account or service account.

        - `type: optional "federated_actor"`

          default: federated_actor

        - `provider: Aws or Azure or Gcp or Oidc`

          - `Aws object`

            Asserting party: the AWS account the organization is bound to.

            - `type: optional "aws"`

              default: aws

            - `account_id: string`

            - `signed_principal: string`

              The AWS-signed ARN of the IAM principal that requested the token.

          - `Azure object`

            Asserting party: the Azure subscription the organization is bound to.

            - `type: optional "azure"`

              default: azure

            - `subscription_id: string`

          - `Gcp object`

            Asserting party: the GCP project the organization is bound to.

            - `type: optional "gcp"`

              default: gcp

            - `project_number: string`

          - `Oidc object`

            Asserting party: a customer-registered OIDC federation issuer.

            - `type: optional "oidc"`

              default: oidc

            - `issuer: optional string or null`

              The federation issuer's URL. Null when the presented credential failed verification.

        - `ip_address: optional string or null`

        - `subject: optional string or null`

          The provider's verified identifier for the caller; its form depends on the provider.

        - `user_agent: optional string or null`

      - `AttestedDeviceActor object`

        An attested mobile device authenticated via Apple App Attest.

        - `type: optional "attested_device_actor"`

          default: attested_device_actor

        - `external_client_id: string`

        - `kid_hash: string`

        - `ip_address: optional string or null`

        - `user_agent: optional string or null`

    - `credential_id: string`

      The credential that was deleted, e.g. "vcrd_01HX...".

    - `vault_id: string`

      The vault the credential belonged to, e.g. "vlt_01HX...".

    - `id: optional string`

      Unique identifier for the activity e.g. 'activity_abcd1234'

    - `created_at: optional string`

      When this activity occurred.

      format: date-time

    - `organization_id: optional string or null`

      Organization ID this activity is associated with

    - `organization_uuid: optional string or null`

      Organization UUID where the activity occurred. Null when the activity is not tied to an organization (for example, login and logout events or calls to the Compliance API).

    - `workspace_id: optional string or null`

      Tagged ID of the workspace the vault belongs to, e.g. "wrkspc_01HX...".

  - `PlatformVaultCredentialUpdated object`

    A vault credential's settings were updated on the API platform.

    - `type: optional "platform_vault_credential_updated"`

      default: platform_vault_credential_updated

    - `actor: APIActor or UserActor or UnauthenticatedUserActor or 9 more`

      - `APIActor object`

        - `type: optional "api_actor"`

          default: api_actor

        - `api_key_id: string`

        - `ip_address: string`

        - `user_agent: string`

      - `UserActor object`

        - `type: optional "user_actor"`

          default: user_actor

        - `email_address: string`

          format: email

        - `ip_address: string`

        - `user_agent: string`

        - `user_id: string`

      - `UnauthenticatedUserActor object`

        - `type: optional "unauthenticated_user_actor"`

          default: unauthenticated_user_actor

        - `ip_address: string`

        - `user_agent: string`

        - `unauthenticated_email_address: optional string or null`

          format: email

      - `AnthropicActor object`

        - `type: optional "anthropic_actor"`

          default: anthropic_actor

        - `email_address: optional string or null`

          format: email

      - `SystemActor object`

        Automated background processing performed by Anthropic systems, acting
        without a user or customer credential.

        - `type: optional "system_actor"`

          default: system_actor

        - `service: optional string or null`

          Name of the automated process that performed the action, when known.

      - `AgentActor object`

        An agent acting under its own identity rather than a user's.

        - `type: optional "agent_actor"`

          default: agent_actor

        - `agent_id: string`

          The agent's ID, such as "cagt_01HX...".

      - `AdminAPIKeyActor object`

        - `type: optional "admin_api_key_actor"`

          default: admin_api_key_actor

        - `admin_api_key_id: string`

        - `ip_address: string`

        - `user_agent: string`

      - `ServiceAccountActor object`

        - `type: optional "service_account_actor"`

          default: service_account_actor

        - `ip_address: string`

        - `service_account_id: string`

        - `user_agent: string`

      - `ScimDirectorySyncActor object`

        - `type: optional "scim_directory_sync_actor"`

          default: scim_directory_sync_actor

        - `directory_id: string`

        - `workos_event_id: string`

        - `idp_connection_type: optional string or null`

      - `FederatedIdentityActor object`

        A federated external workload authenticated via a verified OIDC token.

        Carries the verified issuer, subject, and audience claims from the
        presented JWT.

        - `type: optional "federated_identity_actor"`

          default: federated_identity_actor

        - `issuer: string`

        - `subject: string`

        - `audience: optional array of string`

        - `ip_address: optional string or null`

        - `user_agent: optional string or null`

      - `FederatedActor object`

        An external identity asserted by a trusted provider — a cloud-provider
        gateway or a customer-registered federation issuer — acting without an
        Anthropic-provisioned account or service account.

        - `type: optional "federated_actor"`

          default: federated_actor

        - `provider: Aws or Azure or Gcp or Oidc`

          - `Aws object`

            Asserting party: the AWS account the organization is bound to.

            - `type: optional "aws"`

              default: aws

            - `account_id: string`

            - `signed_principal: string`

              The AWS-signed ARN of the IAM principal that requested the token.

          - `Azure object`

            Asserting party: the Azure subscription the organization is bound to.

            - `type: optional "azure"`

              default: azure

            - `subscription_id: string`

          - `Gcp object`

            Asserting party: the GCP project the organization is bound to.

            - `type: optional "gcp"`

              default: gcp

            - `project_number: string`

          - `Oidc object`

            Asserting party: a customer-registered OIDC federation issuer.

            - `type: optional "oidc"`

              default: oidc

            - `issuer: optional string or null`

              The federation issuer's URL. Null when the presented credential failed verification.

        - `ip_address: optional string or null`

        - `subject: optional string or null`

          The provider's verified identifier for the caller; its form depends on the provider.

        - `user_agent: optional string or null`

      - `AttestedDeviceActor object`

        An attested mobile device authenticated via Apple App Attest.

        - `type: optional "attested_device_actor"`

          default: attested_device_actor

        - `external_client_id: string`

        - `kid_hash: string`

        - `ip_address: optional string or null`

        - `user_agent: optional string or null`

    - `credential_id: string`

      The credential that was updated, e.g. "vcrd_01HX...".

    - `vault_id: string`

      The vault the credential belongs to, e.g. "vlt_01HX...".

    - `id: optional string`

      Unique identifier for the activity e.g. 'activity_abcd1234'

    - `created_at: optional string`

      When this activity occurred.

      format: date-time

    - `organization_id: optional string or null`

      Organization ID this activity is associated with

    - `organization_uuid: optional string or null`

      Organization UUID where the activity occurred. Null when the activity is not tied to an organization (for example, login and logout events or calls to the Compliance API).

    - `updated_fields: optional array of string`

      Names of the settings included in the update, e.g. "display_name", "metadata", "auth". Values are not recorded.

    - `workspace_id: optional string or null`

      Tagged ID of the workspace the vault belongs to, e.g. "wrkspc_01HX...".

  - `PlatformVaultDeleted object`

    A vault was permanently deleted on the API platform. Credentials stored in the vault were deleted with it.

    - `type: optional "platform_vault_deleted"`

      default: platform_vault_deleted

    - `actor: APIActor or UserActor or UnauthenticatedUserActor or 9 more`

      - `APIActor object`

        - `type: optional "api_actor"`

          default: api_actor

        - `api_key_id: string`

        - `ip_address: string`

        - `user_agent: string`

      - `UserActor object`

        - `type: optional "user_actor"`

          default: user_actor

        - `email_address: string`

          format: email

        - `ip_address: string`

        - `user_agent: string`

        - `user_id: string`

      - `UnauthenticatedUserActor object`

        - `type: optional "unauthenticated_user_actor"`

          default: unauthenticated_user_actor

        - `ip_address: string`

        - `user_agent: string`

        - `unauthenticated_email_address: optional string or null`

          format: email

      - `AnthropicActor object`

        - `type: optional "anthropic_actor"`

          default: anthropic_actor

        - `email_address: optional string or null`

          format: email

      - `SystemActor object`

        Automated background processing performed by Anthropic systems, acting
        without a user or customer credential.

        - `type: optional "system_actor"`

          default: system_actor

        - `service: optional string or null`

          Name of the automated process that performed the action, when known.

      - `AgentActor object`

        An agent acting under its own identity rather than a user's.

        - `type: optional "agent_actor"`

          default: agent_actor

        - `agent_id: string`

          The agent's ID, such as "cagt_01HX...".

      - `AdminAPIKeyActor object`

        - `type: optional "admin_api_key_actor"`

          default: admin_api_key_actor

        - `admin_api_key_id: string`

        - `ip_address: string`

        - `user_agent: string`

      - `ServiceAccountActor object`

        - `type: optional "service_account_actor"`

          default: service_account_actor

        - `ip_address: string`

        - `service_account_id: string`

        - `user_agent: string`

      - `ScimDirectorySyncActor object`

        - `type: optional "scim_directory_sync_actor"`

          default: scim_directory_sync_actor

        - `directory_id: string`

        - `workos_event_id: string`

        - `idp_connection_type: optional string or null`

      - `FederatedIdentityActor object`

        A federated external workload authenticated via a verified OIDC token.

        Carries the verified issuer, subject, and audience claims from the
        presented JWT.

        - `type: optional "federated_identity_actor"`

          default: federated_identity_actor

        - `issuer: string`

        - `subject: string`

        - `audience: optional array of string`

        - `ip_address: optional string or null`

        - `user_agent: optional string or null`

      - `FederatedActor object`

        An external identity asserted by a trusted provider — a cloud-provider
        gateway or a customer-registered federation issuer — acting without an
        Anthropic-provisioned account or service account.

        - `type: optional "federated_actor"`

          default: federated_actor

        - `provider: Aws or Azure or Gcp or Oidc`

          - `Aws object`

            Asserting party: the AWS account the organization is bound to.

            - `type: optional "aws"`

              default: aws

            - `account_id: string`

            - `signed_principal: string`

              The AWS-signed ARN of the IAM principal that requested the token.

          - `Azure object`

            Asserting party: the Azure subscription the organization is bound to.

            - `type: optional "azure"`

              default: azure

            - `subscription_id: string`

          - `Gcp object`

            Asserting party: the GCP project the organization is bound to.

            - `type: optional "gcp"`

              default: gcp

            - `project_number: string`

          - `Oidc object`

            Asserting party: a customer-registered OIDC federation issuer.

            - `type: optional "oidc"`

              default: oidc

            - `issuer: optional string or null`

              The federation issuer's URL. Null when the presented credential failed verification.

        - `ip_address: optional string or null`

        - `subject: optional string or null`

          The provider's verified identifier for the caller; its form depends on the provider.

        - `user_agent: optional string or null`

      - `AttestedDeviceActor object`

        An attested mobile device authenticated via Apple App Attest.

        - `type: optional "attested_device_actor"`

          default: attested_device_actor

        - `external_client_id: string`

        - `kid_hash: string`

        - `ip_address: optional string or null`

        - `user_agent: optional string or null`

    - `vault_id: string`

      The vault that was deleted, e.g. "vlt_01HX...".

    - `id: optional string`

      Unique identifier for the activity e.g. 'activity_abcd1234'

    - `created_at: optional string`

      When this activity occurred.

      format: date-time

    - `organization_id: optional string or null`

      Organization ID this activity is associated with

    - `organization_uuid: optional string or null`

      Organization UUID where the activity occurred. Null when the activity is not tied to an organization (for example, login and logout events or calls to the Compliance API).

    - `workspace_id: optional string or null`

      Tagged ID of the workspace the vault belongs to, e.g. "wrkspc_01HX...".

  - `PlatformVaultUpdated object`

    A vault's settings were updated on the API platform.

    - `type: optional "platform_vault_updated"`

      default: platform_vault_updated

    - `actor: APIActor or UserActor or UnauthenticatedUserActor or 9 more`

      - `APIActor object`

        - `type: optional "api_actor"`

          default: api_actor

        - `api_key_id: string`

        - `ip_address: string`

        - `user_agent: string`

      - `UserActor object`

        - `type: optional "user_actor"`

          default: user_actor

        - `email_address: string`

          format: email

        - `ip_address: string`

        - `user_agent: string`

        - `user_id: string`

      - `UnauthenticatedUserActor object`

        - `type: optional "unauthenticated_user_actor"`

          default: unauthenticated_user_actor

        - `ip_address: string`

        - `user_agent: string`

        - `unauthenticated_email_address: optional string or null`

          format: email

      - `AnthropicActor object`

        - `type: optional "anthropic_actor"`

          default: anthropic_actor

        - `email_address: optional string or null`

          format: email

      - `SystemActor object`

        Automated background processing performed by Anthropic systems, acting
        without a user or customer credential.

        - `type: optional "system_actor"`

          default: system_actor

        - `service: optional string or null`

          Name of the automated process that performed the action, when known.

      - `AgentActor object`

        An agent acting under its own identity rather than a user's.

        - `type: optional "agent_actor"`

          default: agent_actor

        - `agent_id: string`

          The agent's ID, such as "cagt_01HX...".

      - `AdminAPIKeyActor object`

        - `type: optional "admin_api_key_actor"`

          default: admin_api_key_actor

        - `admin_api_key_id: string`

        - `ip_address: string`

        - `user_agent: string`

      - `ServiceAccountActor object`

        - `type: optional "service_account_actor"`

          default: service_account_actor

        - `ip_address: string`

        - `service_account_id: string`

        - `user_agent: string`

      - `ScimDirectorySyncActor object`

        - `type: optional "scim_directory_sync_actor"`

          default: scim_directory_sync_actor

        - `directory_id: string`

        - `workos_event_id: string`

        - `idp_connection_type: optional string or null`

      - `FederatedIdentityActor object`

        A federated external workload authenticated via a verified OIDC token.

        Carries the verified issuer, subject, and audience claims from the
        presented JWT.

        - `type: optional "federated_identity_actor"`

          default: federated_identity_actor

        - `issuer: string`

        - `subject: string`

        - `audience: optional array of string`

        - `ip_address: optional string or null`

        - `user_agent: optional string or null`

      - `FederatedActor object`

        An external identity asserted by a trusted provider — a cloud-provider
        gateway or a customer-registered federation issuer — acting without an
        Anthropic-provisioned account or service account.

        - `type: optional "federated_actor"`

          default: federated_actor

        - `provider: Aws or Azure or Gcp or Oidc`

          - `Aws object`

            Asserting party: the AWS account the organization is bound to.

            - `type: optional "aws"`

              default: aws

            - `account_id: string`

            - `signed_principal: string`

              The AWS-signed ARN of the IAM principal that requested the token.

          - `Azure object`

            Asserting party: the Azure subscription the organization is bound to.

            - `type: optional "azure"`

              default: azure

            - `subscription_id: string`

          - `Gcp object`

            Asserting party: the GCP project the organization is bound to.

            - `type: optional "gcp"`

              default: gcp

            - `project_number: string`

          - `Oidc object`

            Asserting party: a customer-registered OIDC federation issuer.

            - `type: optional "oidc"`

              default: oidc

            - `issuer: optional string or null`

              The federation issuer's URL. Null when the presented credential failed verification.

        - `ip_address: optional string or null`

        - `subject: optional string or null`

          The provider's verified identifier for the caller; its form depends on the provider.

        - `user_agent: optional string or null`

      - `AttestedDeviceActor object`

        An attested mobile device authenticated via Apple App Attest.

        - `type: optional "attested_device_actor"`

          default: attested_device_actor

        - `external_client_id: string`

        - `kid_hash: string`

        - `ip_address: optional string or null`

        - `user_agent: optional string or null`

    - `vault_id: string`

      The vault that was updated, e.g. "vlt_01HX...".

    - `id: optional string`

      Unique identifier for the activity e.g. 'activity_abcd1234'

    - `created_at: optional string`

      When this activity occurred.

      format: date-time

    - `organization_id: optional string or null`

      Organization ID this activity is associated with

    - `organization_uuid: optional string or null`

      Organization UUID where the activity occurred. Null when the activity is not tied to an organization (for example, login and logout events or calls to the Compliance API).

    - `updated_fields: optional array of string`

      Names of the settings included in the update, e.g. "display_name", "metadata". Values are not recorded.

    - `workspace_id: optional string or null`

      Tagged ID of the workspace the vault belongs to, e.g. "wrkspc_01HX...".

  - `PlatformWebhookEndpointCreated object`

    A webhook endpoint was created.

    - `type: optional "platform_webhook_endpoint_created"`

      default: platform_webhook_endpoint_created

    - `actor: APIActor or UserActor or UnauthenticatedUserActor or 9 more`

      - `APIActor object`

        - `type: optional "api_actor"`

          default: api_actor

        - `api_key_id: string`

        - `ip_address: string`

        - `user_agent: string`

      - `UserActor object`

        - `type: optional "user_actor"`

          default: user_actor

        - `email_address: string`

          format: email

        - `ip_address: string`

        - `user_agent: string`

        - `user_id: string`

      - `UnauthenticatedUserActor object`

        - `type: optional "unauthenticated_user_actor"`

          default: unauthenticated_user_actor

        - `ip_address: string`

        - `user_agent: string`

        - `unauthenticated_email_address: optional string or null`

          format: email

      - `AnthropicActor object`

        - `type: optional "anthropic_actor"`

          default: anthropic_actor

        - `email_address: optional string or null`

          format: email

      - `SystemActor object`

        Automated background processing performed by Anthropic systems, acting
        without a user or customer credential.

        - `type: optional "system_actor"`

          default: system_actor

        - `service: optional string or null`

          Name of the automated process that performed the action, when known.

      - `AgentActor object`

        An agent acting under its own identity rather than a user's.

        - `type: optional "agent_actor"`

          default: agent_actor

        - `agent_id: string`

          The agent's ID, such as "cagt_01HX...".

      - `AdminAPIKeyActor object`

        - `type: optional "admin_api_key_actor"`

          default: admin_api_key_actor

        - `admin_api_key_id: string`

        - `ip_address: string`

        - `user_agent: string`

      - `ServiceAccountActor object`

        - `type: optional "service_account_actor"`

          default: service_account_actor

        - `ip_address: string`

        - `service_account_id: string`

        - `user_agent: string`

      - `ScimDirectorySyncActor object`

        - `type: optional "scim_directory_sync_actor"`

          default: scim_directory_sync_actor

        - `directory_id: string`

        - `workos_event_id: string`

        - `idp_connection_type: optional string or null`

      - `FederatedIdentityActor object`

        A federated external workload authenticated via a verified OIDC token.

        Carries the verified issuer, subject, and audience claims from the
        presented JWT.

        - `type: optional "federated_identity_actor"`

          default: federated_identity_actor

        - `issuer: string`

        - `subject: string`

        - `audience: optional array of string`

        - `ip_address: optional string or null`

        - `user_agent: optional string or null`

      - `FederatedActor object`

        An external identity asserted by a trusted provider — a cloud-provider
        gateway or a customer-registered federation issuer — acting without an
        Anthropic-provisioned account or service account.

        - `type: optional "federated_actor"`

          default: federated_actor

        - `provider: Aws or Azure or Gcp or Oidc`

          - `Aws object`

            Asserting party: the AWS account the organization is bound to.

            - `type: optional "aws"`

              default: aws

            - `account_id: string`

            - `signed_principal: string`

              The AWS-signed ARN of the IAM principal that requested the token.

          - `Azure object`

            Asserting party: the Azure subscription the organization is bound to.

            - `type: optional "azure"`

              default: azure

            - `subscription_id: string`

          - `Gcp object`

            Asserting party: the GCP project the organization is bound to.

            - `type: optional "gcp"`

              default: gcp

            - `project_number: string`

          - `Oidc object`

            Asserting party: a customer-registered OIDC federation issuer.

            - `type: optional "oidc"`

              default: oidc

            - `issuer: optional string or null`

              The federation issuer's URL. Null when the presented credential failed verification.

        - `ip_address: optional string or null`

        - `subject: optional string or null`

          The provider's verified identifier for the caller; its form depends on the provider.

        - `user_agent: optional string or null`

      - `AttestedDeviceActor object`

        An attested mobile device authenticated via Apple App Attest.

        - `type: optional "attested_device_actor"`

          default: attested_device_actor

        - `external_client_id: string`

        - `kid_hash: string`

        - `ip_address: optional string or null`

        - `user_agent: optional string or null`

    - `url: string`

      Always empty: the endpoint's destination URL is not recorded. Use `webhook_endpoint_id` to identify the endpoint.

    - `webhook_endpoint_id: string`

      Tagged webhook endpoint ID, e.g. "wep_01HX...".

    - `id: optional string`

      Unique identifier for the activity e.g. 'activity_abcd1234'

    - `created_at: optional string`

      When this activity occurred.

      format: date-time

    - `organization_id: optional string or null`

      Organization ID this activity is associated with

    - `organization_uuid: optional string or null`

      Organization UUID where the activity occurred. Null when the activity is not tied to an organization (for example, login and logout events or calls to the Compliance API).

    - `workspace_id: optional string or null`

      Tagged ID of the workspace the endpoint belongs to, e.g. "wrkspc_01HX...". Omitted when no workspace was recorded, as for an organization webhook endpoint, which belongs to the organization rather than a workspace.

  - `PlatformWebhookEndpointDeleted object`

    A webhook endpoint was deleted.

    - `type: optional "platform_webhook_endpoint_deleted"`

      default: platform_webhook_endpoint_deleted

    - `actor: APIActor or UserActor or UnauthenticatedUserActor or 9 more`

      - `APIActor object`

        - `type: optional "api_actor"`

          default: api_actor

        - `api_key_id: string`

        - `ip_address: string`

        - `user_agent: string`

      - `UserActor object`

        - `type: optional "user_actor"`

          default: user_actor

        - `email_address: string`

          format: email

        - `ip_address: string`

        - `user_agent: string`

        - `user_id: string`

      - `UnauthenticatedUserActor object`

        - `type: optional "unauthenticated_user_actor"`

          default: unauthenticated_user_actor

        - `ip_address: string`

        - `user_agent: string`

        - `unauthenticated_email_address: optional string or null`

          format: email

      - `AnthropicActor object`

        - `type: optional "anthropic_actor"`

          default: anthropic_actor

        - `email_address: optional string or null`

          format: email

      - `SystemActor object`

        Automated background processing performed by Anthropic systems, acting
        without a user or customer credential.

        - `type: optional "system_actor"`

          default: system_actor

        - `service: optional string or null`

          Name of the automated process that performed the action, when known.

      - `AgentActor object`

        An agent acting under its own identity rather than a user's.

        - `type: optional "agent_actor"`

          default: agent_actor

        - `agent_id: string`

          The agent's ID, such as "cagt_01HX...".

      - `AdminAPIKeyActor object`

        - `type: optional "admin_api_key_actor"`

          default: admin_api_key_actor

        - `admin_api_key_id: string`

        - `ip_address: string`

        - `user_agent: string`

      - `ServiceAccountActor object`

        - `type: optional "service_account_actor"`

          default: service_account_actor

        - `ip_address: string`

        - `service_account_id: string`

        - `user_agent: string`

      - `ScimDirectorySyncActor object`

        - `type: optional "scim_directory_sync_actor"`

          default: scim_directory_sync_actor

        - `directory_id: string`

        - `workos_event_id: string`

        - `idp_connection_type: optional string or null`

      - `FederatedIdentityActor object`

        A federated external workload authenticated via a verified OIDC token.

        Carries the verified issuer, subject, and audience claims from the
        presented JWT.

        - `type: optional "federated_identity_actor"`

          default: federated_identity_actor

        - `issuer: string`

        - `subject: string`

        - `audience: optional array of string`

        - `ip_address: optional string or null`

        - `user_agent: optional string or null`

      - `FederatedActor object`

        An external identity asserted by a trusted provider — a cloud-provider
        gateway or a customer-registered federation issuer — acting without an
        Anthropic-provisioned account or service account.

        - `type: optional "federated_actor"`

          default: federated_actor

        - `provider: Aws or Azure or Gcp or Oidc`

          - `Aws object`

            Asserting party: the AWS account the organization is bound to.

            - `type: optional "aws"`

              default: aws

            - `account_id: string`

            - `signed_principal: string`

              The AWS-signed ARN of the IAM principal that requested the token.

          - `Azure object`

            Asserting party: the Azure subscription the organization is bound to.

            - `type: optional "azure"`

              default: azure

            - `subscription_id: string`

          - `Gcp object`

            Asserting party: the GCP project the organization is bound to.

            - `type: optional "gcp"`

              default: gcp

            - `project_number: string`

          - `Oidc object`

            Asserting party: a customer-registered OIDC federation issuer.

            - `type: optional "oidc"`

              default: oidc

            - `issuer: optional string or null`

              The federation issuer's URL. Null when the presented credential failed verification.

        - `ip_address: optional string or null`

        - `subject: optional string or null`

          The provider's verified identifier for the caller; its form depends on the provider.

        - `user_agent: optional string or null`

      - `AttestedDeviceActor object`

        An attested mobile device authenticated via Apple App Attest.

        - `type: optional "attested_device_actor"`

          default: attested_device_actor

        - `external_client_id: string`

        - `kid_hash: string`

        - `ip_address: optional string or null`

        - `user_agent: optional string or null`

    - `webhook_endpoint_id: string`

      Tagged webhook endpoint ID, e.g. "wep_01HX...".

    - `id: optional string`

      Unique identifier for the activity e.g. 'activity_abcd1234'

    - `created_at: optional string`

      When this activity occurred.

      format: date-time

    - `organization_id: optional string or null`

      Organization ID this activity is associated with

    - `organization_uuid: optional string or null`

      Organization UUID where the activity occurred. Null when the activity is not tied to an organization (for example, login and logout events or calls to the Compliance API).

    - `workspace_id: optional string or null`

      Tagged ID of the workspace the endpoint belongs to, e.g. "wrkspc_01HX...". Omitted when no workspace was recorded, as for an organization webhook endpoint, which belongs to the organization rather than a workspace.

  - `PlatformWebhookEndpointSecretUpdated object`

    A webhook endpoint's signing secret was rotated. The previous secret was invalidated immediately.

    - `type: optional "platform_webhook_endpoint_secret_updated"`

      default: platform_webhook_endpoint_secret_updated

    - `actor: APIActor or UserActor or UnauthenticatedUserActor or 9 more`

      - `APIActor object`

        - `type: optional "api_actor"`

          default: api_actor

        - `api_key_id: string`

        - `ip_address: string`

        - `user_agent: string`

      - `UserActor object`

        - `type: optional "user_actor"`

          default: user_actor

        - `email_address: string`

          format: email

        - `ip_address: string`

        - `user_agent: string`

        - `user_id: string`

      - `UnauthenticatedUserActor object`

        - `type: optional "unauthenticated_user_actor"`

          default: unauthenticated_user_actor

        - `ip_address: string`

        - `user_agent: string`

        - `unauthenticated_email_address: optional string or null`

          format: email

      - `AnthropicActor object`

        - `type: optional "anthropic_actor"`

          default: anthropic_actor

        - `email_address: optional string or null`

          format: email

      - `SystemActor object`

        Automated background processing performed by Anthropic systems, acting
        without a user or customer credential.

        - `type: optional "system_actor"`

          default: system_actor

        - `service: optional string or null`

          Name of the automated process that performed the action, when known.

      - `AgentActor object`

        An agent acting under its own identity rather than a user's.

        - `type: optional "agent_actor"`

          default: agent_actor

        - `agent_id: string`

          The agent's ID, such as "cagt_01HX...".

      - `AdminAPIKeyActor object`

        - `type: optional "admin_api_key_actor"`

          default: admin_api_key_actor

        - `admin_api_key_id: string`

        - `ip_address: string`

        - `user_agent: string`

      - `ServiceAccountActor object`

        - `type: optional "service_account_actor"`

          default: service_account_actor

        - `ip_address: string`

        - `service_account_id: string`

        - `user_agent: string`

      - `ScimDirectorySyncActor object`

        - `type: optional "scim_directory_sync_actor"`

          default: scim_directory_sync_actor

        - `directory_id: string`

        - `workos_event_id: string`

        - `idp_connection_type: optional string or null`

      - `FederatedIdentityActor object`

        A federated external workload authenticated via a verified OIDC token.

        Carries the verified issuer, subject, and audience claims from the
        presented JWT.

        - `type: optional "federated_identity_actor"`

          default: federated_identity_actor

        - `issuer: string`

        - `subject: string`

        - `audience: optional array of string`

        - `ip_address: optional string or null`

        - `user_agent: optional string or null`

      - `FederatedActor object`

        An external identity asserted by a trusted provider — a cloud-provider
        gateway or a customer-registered federation issuer — acting without an
        Anthropic-provisioned account or service account.

        - `type: optional "federated_actor"`

          default: federated_actor

        - `provider: Aws or Azure or Gcp or Oidc`

          - `Aws object`

            Asserting party: the AWS account the organization is bound to.

            - `type: optional "aws"`

              default: aws

            - `account_id: string`

            - `signed_principal: string`

              The AWS-signed ARN of the IAM principal that requested the token.

          - `Azure object`

            Asserting party: the Azure subscription the organization is bound to.

            - `type: optional "azure"`

              default: azure

            - `subscription_id: string`

          - `Gcp object`

            Asserting party: the GCP project the organization is bound to.

            - `type: optional "gcp"`

              default: gcp

            - `project_number: string`

          - `Oidc object`

            Asserting party: a customer-registered OIDC federation issuer.

            - `type: optional "oidc"`

              default: oidc

            - `issuer: optional string or null`

              The federation issuer's URL. Null when the presented credential failed verification.

        - `ip_address: optional string or null`

        - `subject: optional string or null`

          The provider's verified identifier for the caller; its form depends on the provider.

        - `user_agent: optional string or null`

      - `AttestedDeviceActor object`

        An attested mobile device authenticated via Apple App Attest.

        - `type: optional "attested_device_actor"`

          default: attested_device_actor

        - `external_client_id: string`

        - `kid_hash: string`

        - `ip_address: optional string or null`

        - `user_agent: optional string or null`

    - `webhook_endpoint_id: string`

      Tagged webhook endpoint ID, e.g. "wep_01HX...".

    - `id: optional string`

      Unique identifier for the activity e.g. 'activity_abcd1234'

    - `created_at: optional string`

      When this activity occurred.

      format: date-time

    - `organization_id: optional string or null`

      Organization ID this activity is associated with

    - `organization_uuid: optional string or null`

      Organization UUID where the activity occurred. Null when the activity is not tied to an organization (for example, login and logout events or calls to the Compliance API).

    - `workspace_id: optional string or null`

      Tagged ID of the workspace the endpoint belongs to, e.g. "wrkspc_01HX...". Omitted when no workspace was recorded, as for an organization webhook endpoint, which belongs to the organization rather than a workspace.

  - `PlatformWebhookEndpointUpdated object`

    A webhook endpoint's configuration was updated.

    - `type: optional "platform_webhook_endpoint_updated"`

      default: platform_webhook_endpoint_updated

    - `actor: APIActor or UserActor or UnauthenticatedUserActor or 9 more`

      - `APIActor object`

        - `type: optional "api_actor"`

          default: api_actor

        - `api_key_id: string`

        - `ip_address: string`

        - `user_agent: string`

      - `UserActor object`

        - `type: optional "user_actor"`

          default: user_actor

        - `email_address: string`

          format: email

        - `ip_address: string`

        - `user_agent: string`

        - `user_id: string`

      - `UnauthenticatedUserActor object`

        - `type: optional "unauthenticated_user_actor"`

          default: unauthenticated_user_actor

        - `ip_address: string`

        - `user_agent: string`

        - `unauthenticated_email_address: optional string or null`

          format: email

      - `AnthropicActor object`

        - `type: optional "anthropic_actor"`

          default: anthropic_actor

        - `email_address: optional string or null`

          format: email

      - `SystemActor object`

        Automated background processing performed by Anthropic systems, acting
        without a user or customer credential.

        - `type: optional "system_actor"`

          default: system_actor

        - `service: optional string or null`

          Name of the automated process that performed the action, when known.

      - `AgentActor object`

        An agent acting under its own identity rather than a user's.

        - `type: optional "agent_actor"`

          default: agent_actor

        - `agent_id: string`

          The agent's ID, such as "cagt_01HX...".

      - `AdminAPIKeyActor object`

        - `type: optional "admin_api_key_actor"`

          default: admin_api_key_actor

        - `admin_api_key_id: string`

        - `ip_address: string`

        - `user_agent: string`

      - `ServiceAccountActor object`

        - `type: optional "service_account_actor"`

          default: service_account_actor

        - `ip_address: string`

        - `service_account_id: string`

        - `user_agent: string`

      - `ScimDirectorySyncActor object`

        - `type: optional "scim_directory_sync_actor"`

          default: scim_directory_sync_actor

        - `directory_id: string`

        - `workos_event_id: string`

        - `idp_connection_type: optional string or null`

      - `FederatedIdentityActor object`

        A federated external workload authenticated via a verified OIDC token.

        Carries the verified issuer, subject, and audience claims from the
        presented JWT.

        - `type: optional "federated_identity_actor"`

          default: federated_identity_actor

        - `issuer: string`

        - `subject: string`

        - `audience: optional array of string`

        - `ip_address: optional string or null`

        - `user_agent: optional string or null`

      - `FederatedActor object`

        An external identity asserted by a trusted provider — a cloud-provider
        gateway or a customer-registered federation issuer — acting without an
        Anthropic-provisioned account or service account.

        - `type: optional "federated_actor"`

          default: federated_actor

        - `provider: Aws or Azure or Gcp or Oidc`

          - `Aws object`

            Asserting party: the AWS account the organization is bound to.

            - `type: optional "aws"`

              default: aws

            - `account_id: string`

            - `signed_principal: string`

              The AWS-signed ARN of the IAM principal that requested the token.

          - `Azure object`

            Asserting party: the Azure subscription the organization is bound to.

            - `type: optional "azure"`

              default: azure

            - `subscription_id: string`

          - `Gcp object`

            Asserting party: the GCP project the organization is bound to.

            - `type: optional "gcp"`

              default: gcp

            - `project_number: string`

          - `Oidc object`

            Asserting party: a customer-registered OIDC federation issuer.

            - `type: optional "oidc"`

              default: oidc

            - `issuer: optional string or null`

              The federation issuer's URL. Null when the presented credential failed verification.

        - `ip_address: optional string or null`

        - `subject: optional string or null`

          The provider's verified identifier for the caller; its form depends on the provider.

        - `user_agent: optional string or null`

      - `AttestedDeviceActor object`

        An attested mobile device authenticated via Apple App Attest.

        - `type: optional "attested_device_actor"`

          default: attested_device_actor

        - `external_client_id: string`

        - `kid_hash: string`

        - `ip_address: optional string or null`

        - `user_agent: optional string or null`

    - `webhook_endpoint_id: string`

      Tagged webhook endpoint ID, e.g. "wep_01HX...".

    - `id: optional string`

      Unique identifier for the activity e.g. 'activity_abcd1234'

    - `created_at: optional string`

      When this activity occurred.

      format: date-time

    - `organization_id: optional string or null`

      Organization ID this activity is associated with

    - `organization_uuid: optional string or null`

      Organization UUID where the activity occurred. Null when the activity is not tied to an organization (for example, login and logout events or calls to the Compliance API).

    - `workspace_id: optional string or null`

      Tagged ID of the workspace the endpoint belongs to, e.g. "wrkspc_01HX...". Omitted when no workspace was recorded, as for an organization webhook endpoint, which belongs to the organization rather than a workspace.

  - `PlatformWorkspaceAnthropicHumanReviewUpdated object`

    The Anthropic human review setting of a workspace was enabled or disabled.

    - `type: optional "platform_workspace_anthropic_human_review_updated"`

      default: platform_workspace_anthropic_human_review_updated

    - `actor: APIActor or UserActor or UnauthenticatedUserActor or 9 more`

      - `APIActor object`

        - `type: optional "api_actor"`

          default: api_actor

        - `api_key_id: string`

        - `ip_address: string`

        - `user_agent: string`

      - `UserActor object`

        - `type: optional "user_actor"`

          default: user_actor

        - `email_address: string`

          format: email

        - `ip_address: string`

        - `user_agent: string`

        - `user_id: string`

      - `UnauthenticatedUserActor object`

        - `type: optional "unauthenticated_user_actor"`

          default: unauthenticated_user_actor

        - `ip_address: string`

        - `user_agent: string`

        - `unauthenticated_email_address: optional string or null`

          format: email

      - `AnthropicActor object`

        - `type: optional "anthropic_actor"`

          default: anthropic_actor

        - `email_address: optional string or null`

          format: email

      - `SystemActor object`

        Automated background processing performed by Anthropic systems, acting
        without a user or customer credential.

        - `type: optional "system_actor"`

          default: system_actor

        - `service: optional string or null`

          Name of the automated process that performed the action, when known.

      - `AgentActor object`

        An agent acting under its own identity rather than a user's.

        - `type: optional "agent_actor"`

          default: agent_actor

        - `agent_id: string`

          The agent's ID, such as "cagt_01HX...".

      - `AdminAPIKeyActor object`

        - `type: optional "admin_api_key_actor"`

          default: admin_api_key_actor

        - `admin_api_key_id: string`

        - `ip_address: string`

        - `user_agent: string`

      - `ServiceAccountActor object`

        - `type: optional "service_account_actor"`

          default: service_account_actor

        - `ip_address: string`

        - `service_account_id: string`

        - `user_agent: string`

      - `ScimDirectorySyncActor object`

        - `type: optional "scim_directory_sync_actor"`

          default: scim_directory_sync_actor

        - `directory_id: string`

        - `workos_event_id: string`

        - `idp_connection_type: optional string or null`

      - `FederatedIdentityActor object`

        A federated external workload authenticated via a verified OIDC token.

        Carries the verified issuer, subject, and audience claims from the
        presented JWT.

        - `type: optional "federated_identity_actor"`

          default: federated_identity_actor

        - `issuer: string`

        - `subject: string`

        - `audience: optional array of string`

        - `ip_address: optional string or null`

        - `user_agent: optional string or null`

      - `FederatedActor object`

        An external identity asserted by a trusted provider — a cloud-provider
        gateway or a customer-registered federation issuer — acting without an
        Anthropic-provisioned account or service account.

        - `type: optional "federated_actor"`

          default: federated_actor

        - `provider: Aws or Azure or Gcp or Oidc`

          - `Aws object`

            Asserting party: the AWS account the organization is bound to.

            - `type: optional "aws"`

              default: aws

            - `account_id: string`

            - `signed_principal: string`

              The AWS-signed ARN of the IAM principal that requested the token.

          - `Azure object`

            Asserting party: the Azure subscription the organization is bound to.

            - `type: optional "azure"`

              default: azure

            - `subscription_id: string`

          - `Gcp object`

            Asserting party: the GCP project the organization is bound to.

            - `type: optional "gcp"`

              default: gcp

            - `project_number: string`

          - `Oidc object`

            Asserting party: a customer-registered OIDC federation issuer.

            - `type: optional "oidc"`

              default: oidc

            - `issuer: optional string or null`

              The federation issuer's URL. Null when the presented credential failed verification.

        - `ip_address: optional string or null`

        - `subject: optional string or null`

          The provider's verified identifier for the caller; its form depends on the provider.

        - `user_agent: optional string or null`

      - `AttestedDeviceActor object`

        An attested mobile device authenticated via Apple App Attest.

        - `type: optional "attested_device_actor"`

          default: attested_device_actor

        - `external_client_id: string`

        - `kid_hash: string`

        - `ip_address: optional string or null`

        - `user_agent: optional string or null`

    - `workspace_id: string`

      Tagged ID of the workspace

    - `id: optional string`

      Unique identifier for the activity e.g. 'activity_abcd1234'

    - `created_at: optional string`

      When this activity occurred.

      format: date-time

    - `current_value: optional boolean or null`

      Whether the workspace's Anthropic human review setting is enabled immediately after this change

    - `organization_id: optional string or null`

      Organization ID this activity is associated with

    - `organization_uuid: optional string or null`

      Organization UUID where the activity occurred. Null when the activity is not tied to an organization (for example, login and logout events or calls to the Compliance API).

    - `previous_value: optional boolean or null`

      Whether the workspace's Anthropic human review setting was enabled immediately before this change

  - `PlatformWorkspaceArchived object`

    A workspace was archived.

    - `type: optional "platform_workspace_archived"`

      default: platform_workspace_archived

    - `actor: APIActor or UserActor or UnauthenticatedUserActor or 9 more`

      - `APIActor object`

        - `type: optional "api_actor"`

          default: api_actor

        - `api_key_id: string`

        - `ip_address: string`

        - `user_agent: string`

      - `UserActor object`

        - `type: optional "user_actor"`

          default: user_actor

        - `email_address: string`

          format: email

        - `ip_address: string`

        - `user_agent: string`

        - `user_id: string`

      - `UnauthenticatedUserActor object`

        - `type: optional "unauthenticated_user_actor"`

          default: unauthenticated_user_actor

        - `ip_address: string`

        - `user_agent: string`

        - `unauthenticated_email_address: optional string or null`

          format: email

      - `AnthropicActor object`

        - `type: optional "anthropic_actor"`

          default: anthropic_actor

        - `email_address: optional string or null`

          format: email

      - `SystemActor object`

        Automated background processing performed by Anthropic systems, acting
        without a user or customer credential.

        - `type: optional "system_actor"`

          default: system_actor

        - `service: optional string or null`

          Name of the automated process that performed the action, when known.

      - `AgentActor object`

        An agent acting under its own identity rather than a user's.

        - `type: optional "agent_actor"`

          default: agent_actor

        - `agent_id: string`

          The agent's ID, such as "cagt_01HX...".

      - `AdminAPIKeyActor object`

        - `type: optional "admin_api_key_actor"`

          default: admin_api_key_actor

        - `admin_api_key_id: string`

        - `ip_address: string`

        - `user_agent: string`

      - `ServiceAccountActor object`

        - `type: optional "service_account_actor"`

          default: service_account_actor

        - `ip_address: string`

        - `service_account_id: string`

        - `user_agent: string`

      - `ScimDirectorySyncActor object`

        - `type: optional "scim_directory_sync_actor"`

          default: scim_directory_sync_actor

        - `directory_id: string`

        - `workos_event_id: string`

        - `idp_connection_type: optional string or null`

      - `FederatedIdentityActor object`

        A federated external workload authenticated via a verified OIDC token.

        Carries the verified issuer, subject, and audience claims from the
        presented JWT.

        - `type: optional "federated_identity_actor"`

          default: federated_identity_actor

        - `issuer: string`

        - `subject: string`

        - `audience: optional array of string`

        - `ip_address: optional string or null`

        - `user_agent: optional string or null`

      - `FederatedActor object`

        An external identity asserted by a trusted provider — a cloud-provider
        gateway or a customer-registered federation issuer — acting without an
        Anthropic-provisioned account or service account.

        - `type: optional "federated_actor"`

          default: federated_actor

        - `provider: Aws or Azure or Gcp or Oidc`

          - `Aws object`

            Asserting party: the AWS account the organization is bound to.

            - `type: optional "aws"`

              default: aws

            - `account_id: string`

            - `signed_principal: string`

              The AWS-signed ARN of the IAM principal that requested the token.

          - `Azure object`

            Asserting party: the Azure subscription the organization is bound to.

            - `type: optional "azure"`

              default: azure

            - `subscription_id: string`

          - `Gcp object`

            Asserting party: the GCP project the organization is bound to.

            - `type: optional "gcp"`

              default: gcp

            - `project_number: string`

          - `Oidc object`

            Asserting party: a customer-registered OIDC federation issuer.

            - `type: optional "oidc"`

              default: oidc

            - `issuer: optional string or null`

              The federation issuer's URL. Null when the presented credential failed verification.

        - `ip_address: optional string or null`

        - `subject: optional string or null`

          The provider's verified identifier for the caller; its form depends on the provider.

        - `user_agent: optional string or null`

      - `AttestedDeviceActor object`

        An attested mobile device authenticated via Apple App Attest.

        - `type: optional "attested_device_actor"`

          default: attested_device_actor

        - `external_client_id: string`

        - `kid_hash: string`

        - `ip_address: optional string or null`

        - `user_agent: optional string or null`

    - `workspace_id: string`

      Tagged ID of the archived workspace

    - `id: optional string`

      Unique identifier for the activity e.g. 'activity_abcd1234'

    - `created_at: optional string`

      When this activity occurred.

      format: date-time

    - `organization_id: optional string or null`

      Organization ID this activity is associated with

    - `organization_uuid: optional string or null`

      Organization UUID where the activity occurred. Null when the activity is not tied to an organization (for example, login and logout events or calls to the Compliance API).

  - `PlatformWorkspaceCreated object`

    A workspace was created.

    - `type: optional "platform_workspace_created"`

      default: platform_workspace_created

    - `actor: APIActor or UserActor or UnauthenticatedUserActor or 9 more`

      - `APIActor object`

        - `type: optional "api_actor"`

          default: api_actor

        - `api_key_id: string`

        - `ip_address: string`

        - `user_agent: string`

      - `UserActor object`

        - `type: optional "user_actor"`

          default: user_actor

        - `email_address: string`

          format: email

        - `ip_address: string`

        - `user_agent: string`

        - `user_id: string`

      - `UnauthenticatedUserActor object`

        - `type: optional "unauthenticated_user_actor"`

          default: unauthenticated_user_actor

        - `ip_address: string`

        - `user_agent: string`

        - `unauthenticated_email_address: optional string or null`

          format: email

      - `AnthropicActor object`

        - `type: optional "anthropic_actor"`

          default: anthropic_actor

        - `email_address: optional string or null`

          format: email

      - `SystemActor object`

        Automated background processing performed by Anthropic systems, acting
        without a user or customer credential.

        - `type: optional "system_actor"`

          default: system_actor

        - `service: optional string or null`

          Name of the automated process that performed the action, when known.

      - `AgentActor object`

        An agent acting under its own identity rather than a user's.

        - `type: optional "agent_actor"`

          default: agent_actor

        - `agent_id: string`

          The agent's ID, such as "cagt_01HX...".

      - `AdminAPIKeyActor object`

        - `type: optional "admin_api_key_actor"`

          default: admin_api_key_actor

        - `admin_api_key_id: string`

        - `ip_address: string`

        - `user_agent: string`

      - `ServiceAccountActor object`

        - `type: optional "service_account_actor"`

          default: service_account_actor

        - `ip_address: string`

        - `service_account_id: string`

        - `user_agent: string`

      - `ScimDirectorySyncActor object`

        - `type: optional "scim_directory_sync_actor"`

          default: scim_directory_sync_actor

        - `directory_id: string`

        - `workos_event_id: string`

        - `idp_connection_type: optional string or null`

      - `FederatedIdentityActor object`

        A federated external workload authenticated via a verified OIDC token.

        Carries the verified issuer, subject, and audience claims from the
        presented JWT.

        - `type: optional "federated_identity_actor"`

          default: federated_identity_actor

        - `issuer: string`

        - `subject: string`

        - `audience: optional array of string`

        - `ip_address: optional string or null`

        - `user_agent: optional string or null`

      - `FederatedActor object`

        An external identity asserted by a trusted provider — a cloud-provider
        gateway or a customer-registered federation issuer — acting without an
        Anthropic-provisioned account or service account.

        - `type: optional "federated_actor"`

          default: federated_actor

        - `provider: Aws or Azure or Gcp or Oidc`

          - `Aws object`

            Asserting party: the AWS account the organization is bound to.

            - `type: optional "aws"`

              default: aws

            - `account_id: string`

            - `signed_principal: string`

              The AWS-signed ARN of the IAM principal that requested the token.

          - `Azure object`

            Asserting party: the Azure subscription the organization is bound to.

            - `type: optional "azure"`

              default: azure

            - `subscription_id: string`

          - `Gcp object`

            Asserting party: the GCP project the organization is bound to.

            - `type: optional "gcp"`

              default: gcp

            - `project_number: string`

          - `Oidc object`

            Asserting party: a customer-registered OIDC federation issuer.

            - `type: optional "oidc"`

              default: oidc

            - `issuer: optional string or null`

              The federation issuer's URL. Null when the presented credential failed verification.

        - `ip_address: optional string or null`

        - `subject: optional string or null`

          The provider's verified identifier for the caller; its form depends on the provider.

        - `user_agent: optional string or null`

      - `AttestedDeviceActor object`

        An attested mobile device authenticated via Apple App Attest.

        - `type: optional "attested_device_actor"`

          default: attested_device_actor

        - `external_client_id: string`

        - `kid_hash: string`

        - `ip_address: optional string or null`

        - `user_agent: optional string or null`

    - `workspace_id: string`

      Tagged ID of the created workspace

    - `id: optional string`

      Unique identifier for the activity e.g. 'activity_abcd1234'

    - `allowed_inference_geos: optional string or null`

      Inference geos the workspace allows, as a comma-separated list such as "global,us", or "unrestricted" when every geo is allowed

    - `created_at: optional string`

      When this activity occurred.

      format: date-time

    - `default_inference_geo: optional string or null`

      Inference geo the workspace uses when a request does not specify one

    - `display_color: optional string or null`

      Display color of the workspace, as a hex code such as "#ACA1CC"

    - `external_key_id: optional string or null`

      Tagged ID of the customer-managed encryption key the workspace uses; absent when it has none

    - `name: optional string or null`

      Name of the workspace

    - `organization_id: optional string or null`

      Organization ID this activity is associated with

    - `organization_uuid: optional string or null`

      Organization UUID where the activity occurred. Null when the activity is not tied to an organization (for example, login and logout events or calls to the Compliance API).

    - `source: optional "claude_code_sign_in" or "unspecified" or null`

      `claude_code_sign_in` when the workspace was created automatically because the actor signed in to Claude Code; absent otherwise

      - `"claude_code_sign_in"`

      - `"unspecified"`

    - `tag_count: optional number or null`

      Number of tags the workspace was created with; tag keys and values are never recorded

  - `PlatformWorkspaceExternalStorageAttached object`

    External Storage was attached to a workspace. Once the attach takes effect, the prompts and completions Anthropic retains from the workspace go to the storage's bucket.

    - `type: optional "platform_workspace_external_storage_attached"`

      default: platform_workspace_external_storage_attached

    - `actor: APIActor or UserActor or UnauthenticatedUserActor or 9 more`

      - `APIActor object`

        - `type: optional "api_actor"`

          default: api_actor

        - `api_key_id: string`

        - `ip_address: string`

        - `user_agent: string`

      - `UserActor object`

        - `type: optional "user_actor"`

          default: user_actor

        - `email_address: string`

          format: email

        - `ip_address: string`

        - `user_agent: string`

        - `user_id: string`

      - `UnauthenticatedUserActor object`

        - `type: optional "unauthenticated_user_actor"`

          default: unauthenticated_user_actor

        - `ip_address: string`

        - `user_agent: string`

        - `unauthenticated_email_address: optional string or null`

          format: email

      - `AnthropicActor object`

        - `type: optional "anthropic_actor"`

          default: anthropic_actor

        - `email_address: optional string or null`

          format: email

      - `SystemActor object`

        Automated background processing performed by Anthropic systems, acting
        without a user or customer credential.

        - `type: optional "system_actor"`

          default: system_actor

        - `service: optional string or null`

          Name of the automated process that performed the action, when known.

      - `AgentActor object`

        An agent acting under its own identity rather than a user's.

        - `type: optional "agent_actor"`

          default: agent_actor

        - `agent_id: string`

          The agent's ID, such as "cagt_01HX...".

      - `AdminAPIKeyActor object`

        - `type: optional "admin_api_key_actor"`

          default: admin_api_key_actor

        - `admin_api_key_id: string`

        - `ip_address: string`

        - `user_agent: string`

      - `ServiceAccountActor object`

        - `type: optional "service_account_actor"`

          default: service_account_actor

        - `ip_address: string`

        - `service_account_id: string`

        - `user_agent: string`

      - `ScimDirectorySyncActor object`

        - `type: optional "scim_directory_sync_actor"`

          default: scim_directory_sync_actor

        - `directory_id: string`

        - `workos_event_id: string`

        - `idp_connection_type: optional string or null`

      - `FederatedIdentityActor object`

        A federated external workload authenticated via a verified OIDC token.

        Carries the verified issuer, subject, and audience claims from the
        presented JWT.

        - `type: optional "federated_identity_actor"`

          default: federated_identity_actor

        - `issuer: string`

        - `subject: string`

        - `audience: optional array of string`

        - `ip_address: optional string or null`

        - `user_agent: optional string or null`

      - `FederatedActor object`

        An external identity asserted by a trusted provider — a cloud-provider
        gateway or a customer-registered federation issuer — acting without an
        Anthropic-provisioned account or service account.

        - `type: optional "federated_actor"`

          default: federated_actor

        - `provider: Aws or Azure or Gcp or Oidc`

          - `Aws object`

            Asserting party: the AWS account the organization is bound to.

            - `type: optional "aws"`

              default: aws

            - `account_id: string`

            - `signed_principal: string`

              The AWS-signed ARN of the IAM principal that requested the token.

          - `Azure object`

            Asserting party: the Azure subscription the organization is bound to.

            - `type: optional "azure"`

              default: azure

            - `subscription_id: string`

          - `Gcp object`

            Asserting party: the GCP project the organization is bound to.

            - `type: optional "gcp"`

              default: gcp

            - `project_number: string`

          - `Oidc object`

            Asserting party: a customer-registered OIDC federation issuer.

            - `type: optional "oidc"`

              default: oidc

            - `issuer: optional string or null`

              The federation issuer's URL. Null when the presented credential failed verification.

        - `ip_address: optional string or null`

        - `subject: optional string or null`

          The provider's verified identifier for the caller; its form depends on the provider.

        - `user_agent: optional string or null`

      - `AttestedDeviceActor object`

        An attested mobile device authenticated via Apple App Attest.

        - `type: optional "attested_device_actor"`

          default: attested_device_actor

        - `external_client_id: string`

        - `kid_hash: string`

        - `ip_address: optional string or null`

        - `user_agent: optional string or null`

    - `external_storage_id: string`

      Tagged ID of the attached External Storage

    - `workspace_id: string`

      Tagged ID of the workspace

    - `id: optional string`

      Unique identifier for the activity e.g. 'activity_abcd1234'

    - `created_at: optional string`

      When this activity occurred.

      format: date-time

    - `organization_id: optional string or null`

      Organization ID this activity is associated with

    - `organization_uuid: optional string or null`

      Organization UUID where the activity occurred. Null when the activity is not tied to an organization (for example, login and logout events or calls to the Compliance API).

  - `PlatformWorkspaceExternalStorageDetached object`

    External Storage was detached from a workspace, by an update that cleared or changed the workspace's storage, or by archiving the workspace.

    - `type: optional "platform_workspace_external_storage_detached"`

      default: platform_workspace_external_storage_detached

    - `actor: APIActor or UserActor or UnauthenticatedUserActor or 9 more`

      - `APIActor object`

        - `type: optional "api_actor"`

          default: api_actor

        - `api_key_id: string`

        - `ip_address: string`

        - `user_agent: string`

      - `UserActor object`

        - `type: optional "user_actor"`

          default: user_actor

        - `email_address: string`

          format: email

        - `ip_address: string`

        - `user_agent: string`

        - `user_id: string`

      - `UnauthenticatedUserActor object`

        - `type: optional "unauthenticated_user_actor"`

          default: unauthenticated_user_actor

        - `ip_address: string`

        - `user_agent: string`

        - `unauthenticated_email_address: optional string or null`

          format: email

      - `AnthropicActor object`

        - `type: optional "anthropic_actor"`

          default: anthropic_actor

        - `email_address: optional string or null`

          format: email

      - `SystemActor object`

        Automated background processing performed by Anthropic systems, acting
        without a user or customer credential.

        - `type: optional "system_actor"`

          default: system_actor

        - `service: optional string or null`

          Name of the automated process that performed the action, when known.

      - `AgentActor object`

        An agent acting under its own identity rather than a user's.

        - `type: optional "agent_actor"`

          default: agent_actor

        - `agent_id: string`

          The agent's ID, such as "cagt_01HX...".

      - `AdminAPIKeyActor object`

        - `type: optional "admin_api_key_actor"`

          default: admin_api_key_actor

        - `admin_api_key_id: string`

        - `ip_address: string`

        - `user_agent: string`

      - `ServiceAccountActor object`

        - `type: optional "service_account_actor"`

          default: service_account_actor

        - `ip_address: string`

        - `service_account_id: string`

        - `user_agent: string`

      - `ScimDirectorySyncActor object`

        - `type: optional "scim_directory_sync_actor"`

          default: scim_directory_sync_actor

        - `directory_id: string`

        - `workos_event_id: string`

        - `idp_connection_type: optional string or null`

      - `FederatedIdentityActor object`

        A federated external workload authenticated via a verified OIDC token.

        Carries the verified issuer, subject, and audience claims from the
        presented JWT.

        - `type: optional "federated_identity_actor"`

          default: federated_identity_actor

        - `issuer: string`

        - `subject: string`

        - `audience: optional array of string`

        - `ip_address: optional string or null`

        - `user_agent: optional string or null`

      - `FederatedActor object`

        An external identity asserted by a trusted provider — a cloud-provider
        gateway or a customer-registered federation issuer — acting without an
        Anthropic-provisioned account or service account.

        - `type: optional "federated_actor"`

          default: federated_actor

        - `provider: Aws or Azure or Gcp or Oidc`

          - `Aws object`

            Asserting party: the AWS account the organization is bound to.

            - `type: optional "aws"`

              default: aws

            - `account_id: string`

            - `signed_principal: string`

              The AWS-signed ARN of the IAM principal that requested the token.

          - `Azure object`

            Asserting party: the Azure subscription the organization is bound to.

            - `type: optional "azure"`

              default: azure

            - `subscription_id: string`

          - `Gcp object`

            Asserting party: the GCP project the organization is bound to.

            - `type: optional "gcp"`

              default: gcp

            - `project_number: string`

          - `Oidc object`

            Asserting party: a customer-registered OIDC federation issuer.

            - `type: optional "oidc"`

              default: oidc

            - `issuer: optional string or null`

              The federation issuer's URL. Null when the presented credential failed verification.

        - `ip_address: optional string or null`

        - `subject: optional string or null`

          The provider's verified identifier for the caller; its form depends on the provider.

        - `user_agent: optional string or null`

      - `AttestedDeviceActor object`

        An attested mobile device authenticated via Apple App Attest.

        - `type: optional "attested_device_actor"`

          default: attested_device_actor

        - `external_client_id: string`

        - `kid_hash: string`

        - `ip_address: optional string or null`

        - `user_agent: optional string or null`

    - `external_storage_id: string`

      Tagged ID of the detached External Storage

    - `workspace_id: string`

      Tagged ID of the workspace

    - `id: optional string`

      Unique identifier for the activity e.g. 'activity_abcd1234'

    - `created_at: optional string`

      When this activity occurred.

      format: date-time

    - `organization_id: optional string or null`

      Organization ID this activity is associated with

    - `organization_uuid: optional string or null`

      Organization UUID where the activity occurred. Null when the activity is not tied to an organization (for example, login and logout events or calls to the Compliance API).

  - `PlatformWorkspaceInferenceDataRetentionDisabled object`

    The zero data retention override was disabled for a workspace.

    - `type: optional "platform_workspace_inference_data_retention_disabled"`

      default: platform_workspace_inference_data_retention_disabled

    - `actor: APIActor or UserActor or UnauthenticatedUserActor or 9 more`

      - `APIActor object`

        - `type: optional "api_actor"`

          default: api_actor

        - `api_key_id: string`

        - `ip_address: string`

        - `user_agent: string`

      - `UserActor object`

        - `type: optional "user_actor"`

          default: user_actor

        - `email_address: string`

          format: email

        - `ip_address: string`

        - `user_agent: string`

        - `user_id: string`

      - `UnauthenticatedUserActor object`

        - `type: optional "unauthenticated_user_actor"`

          default: unauthenticated_user_actor

        - `ip_address: string`

        - `user_agent: string`

        - `unauthenticated_email_address: optional string or null`

          format: email

      - `AnthropicActor object`

        - `type: optional "anthropic_actor"`

          default: anthropic_actor

        - `email_address: optional string or null`

          format: email

      - `SystemActor object`

        Automated background processing performed by Anthropic systems, acting
        without a user or customer credential.

        - `type: optional "system_actor"`

          default: system_actor

        - `service: optional string or null`

          Name of the automated process that performed the action, when known.

      - `AgentActor object`

        An agent acting under its own identity rather than a user's.

        - `type: optional "agent_actor"`

          default: agent_actor

        - `agent_id: string`

          The agent's ID, such as "cagt_01HX...".

      - `AdminAPIKeyActor object`

        - `type: optional "admin_api_key_actor"`

          default: admin_api_key_actor

        - `admin_api_key_id: string`

        - `ip_address: string`

        - `user_agent: string`

      - `ServiceAccountActor object`

        - `type: optional "service_account_actor"`

          default: service_account_actor

        - `ip_address: string`

        - `service_account_id: string`

        - `user_agent: string`

      - `ScimDirectorySyncActor object`

        - `type: optional "scim_directory_sync_actor"`

          default: scim_directory_sync_actor

        - `directory_id: string`

        - `workos_event_id: string`

        - `idp_connection_type: optional string or null`

      - `FederatedIdentityActor object`

        A federated external workload authenticated via a verified OIDC token.

        Carries the verified issuer, subject, and audience claims from the
        presented JWT.

        - `type: optional "federated_identity_actor"`

          default: federated_identity_actor

        - `issuer: string`

        - `subject: string`

        - `audience: optional array of string`

        - `ip_address: optional string or null`

        - `user_agent: optional string or null`

      - `FederatedActor object`

        An external identity asserted by a trusted provider — a cloud-provider
        gateway or a customer-registered federation issuer — acting without an
        Anthropic-provisioned account or service account.

        - `type: optional "federated_actor"`

          default: federated_actor

        - `provider: Aws or Azure or Gcp or Oidc`

          - `Aws object`

            Asserting party: the AWS account the organization is bound to.

            - `type: optional "aws"`

              default: aws

            - `account_id: string`

            - `signed_principal: string`

              The AWS-signed ARN of the IAM principal that requested the token.

          - `Azure object`

            Asserting party: the Azure subscription the organization is bound to.

            - `type: optional "azure"`

              default: azure

            - `subscription_id: string`

          - `Gcp object`

            Asserting party: the GCP project the organization is bound to.

            - `type: optional "gcp"`

              default: gcp

            - `project_number: string`

          - `Oidc object`

            Asserting party: a customer-registered OIDC federation issuer.

            - `type: optional "oidc"`

              default: oidc

            - `issuer: optional string or null`

              The federation issuer's URL. Null when the presented credential failed verification.

        - `ip_address: optional string or null`

        - `subject: optional string or null`

          The provider's verified identifier for the caller; its form depends on the provider.

        - `user_agent: optional string or null`

      - `AttestedDeviceActor object`

        An attested mobile device authenticated via Apple App Attest.

        - `type: optional "attested_device_actor"`

          default: attested_device_actor

        - `external_client_id: string`

        - `kid_hash: string`

        - `ip_address: optional string or null`

        - `user_agent: optional string or null`

    - `workspace_id: string`

      Tagged ID of the workspace

    - `id: optional string`

      Unique identifier for the activity e.g. 'activity_abcd1234'

    - `created_at: optional string`

      When this activity occurred.

      format: date-time

    - `organization_id: optional string or null`

      Organization ID this activity is associated with

    - `organization_uuid: optional string or null`

      Organization UUID where the activity occurred. Null when the activity is not tied to an organization (for example, login and logout events or calls to the Compliance API).

    - `previous_value: optional boolean or null`

      Override state immediately before this change

  - `PlatformWorkspaceInferenceDataRetentionEnabled object`

    The zero data retention override was enabled for a workspace.

    - `type: optional "platform_workspace_inference_data_retention_enabled"`

      default: platform_workspace_inference_data_retention_enabled

    - `actor: APIActor or UserActor or UnauthenticatedUserActor or 9 more`

      - `APIActor object`

        - `type: optional "api_actor"`

          default: api_actor

        - `api_key_id: string`

        - `ip_address: string`

        - `user_agent: string`

      - `UserActor object`

        - `type: optional "user_actor"`

          default: user_actor

        - `email_address: string`

          format: email

        - `ip_address: string`

        - `user_agent: string`

        - `user_id: string`

      - `UnauthenticatedUserActor object`

        - `type: optional "unauthenticated_user_actor"`

          default: unauthenticated_user_actor

        - `ip_address: string`

        - `user_agent: string`

        - `unauthenticated_email_address: optional string or null`

          format: email

      - `AnthropicActor object`

        - `type: optional "anthropic_actor"`

          default: anthropic_actor

        - `email_address: optional string or null`

          format: email

      - `SystemActor object`

        Automated background processing performed by Anthropic systems, acting
        without a user or customer credential.

        - `type: optional "system_actor"`

          default: system_actor

        - `service: optional string or null`

          Name of the automated process that performed the action, when known.

      - `AgentActor object`

        An agent acting under its own identity rather than a user's.

        - `type: optional "agent_actor"`

          default: agent_actor

        - `agent_id: string`

          The agent's ID, such as "cagt_01HX...".

      - `AdminAPIKeyActor object`

        - `type: optional "admin_api_key_actor"`

          default: admin_api_key_actor

        - `admin_api_key_id: string`

        - `ip_address: string`

        - `user_agent: string`

      - `ServiceAccountActor object`

        - `type: optional "service_account_actor"`

          default: service_account_actor

        - `ip_address: string`

        - `service_account_id: string`

        - `user_agent: string`

      - `ScimDirectorySyncActor object`

        - `type: optional "scim_directory_sync_actor"`

          default: scim_directory_sync_actor

        - `directory_id: string`

        - `workos_event_id: string`

        - `idp_connection_type: optional string or null`

      - `FederatedIdentityActor object`

        A federated external workload authenticated via a verified OIDC token.

        Carries the verified issuer, subject, and audience claims from the
        presented JWT.

        - `type: optional "federated_identity_actor"`

          default: federated_identity_actor

        - `issuer: string`

        - `subject: string`

        - `audience: optional array of string`

        - `ip_address: optional string or null`

        - `user_agent: optional string or null`

      - `FederatedActor object`

        An external identity asserted by a trusted provider — a cloud-provider
        gateway or a customer-registered federation issuer — acting without an
        Anthropic-provisioned account or service account.

        - `type: optional "federated_actor"`

          default: federated_actor

        - `provider: Aws or Azure or Gcp or Oidc`

          - `Aws object`

            Asserting party: the AWS account the organization is bound to.

            - `type: optional "aws"`

              default: aws

            - `account_id: string`

            - `signed_principal: string`

              The AWS-signed ARN of the IAM principal that requested the token.

          - `Azure object`

            Asserting party: the Azure subscription the organization is bound to.

            - `type: optional "azure"`

              default: azure

            - `subscription_id: string`

          - `Gcp object`

            Asserting party: the GCP project the organization is bound to.

            - `type: optional "gcp"`

              default: gcp

            - `project_number: string`

          - `Oidc object`

            Asserting party: a customer-registered OIDC federation issuer.

            - `type: optional "oidc"`

              default: oidc

            - `issuer: optional string or null`

              The federation issuer's URL. Null when the presented credential failed verification.

        - `ip_address: optional string or null`

        - `subject: optional string or null`

          The provider's verified identifier for the caller; its form depends on the provider.

        - `user_agent: optional string or null`

      - `AttestedDeviceActor object`

        An attested mobile device authenticated via Apple App Attest.

        - `type: optional "attested_device_actor"`

          default: attested_device_actor

        - `external_client_id: string`

        - `kid_hash: string`

        - `ip_address: optional string or null`

        - `user_agent: optional string or null`

    - `workspace_id: string`

      Tagged ID of the workspace

    - `id: optional string`

      Unique identifier for the activity e.g. 'activity_abcd1234'

    - `created_at: optional string`

      When this activity occurred.

      format: date-time

    - `organization_id: optional string or null`

      Organization ID this activity is associated with

    - `organization_uuid: optional string or null`

      Organization UUID where the activity occurred. Null when the activity is not tied to an organization (for example, login and logout events or calls to the Compliance API).

    - `previous_value: optional boolean or null`

      Override state immediately before this change

  - `PlatformWorkspaceMemberAdded object`

    A member was added to a workspace.

    - `type: optional "platform_workspace_member_added"`

      default: platform_workspace_member_added

    - `actor: APIActor or UserActor or UnauthenticatedUserActor or 9 more`

      - `APIActor object`

        - `type: optional "api_actor"`

          default: api_actor

        - `api_key_id: string`

        - `ip_address: string`

        - `user_agent: string`

      - `UserActor object`

        - `type: optional "user_actor"`

          default: user_actor

        - `email_address: string`

          format: email

        - `ip_address: string`

        - `user_agent: string`

        - `user_id: string`

      - `UnauthenticatedUserActor object`

        - `type: optional "unauthenticated_user_actor"`

          default: unauthenticated_user_actor

        - `ip_address: string`

        - `user_agent: string`

        - `unauthenticated_email_address: optional string or null`

          format: email

      - `AnthropicActor object`

        - `type: optional "anthropic_actor"`

          default: anthropic_actor

        - `email_address: optional string or null`

          format: email

      - `SystemActor object`

        Automated background processing performed by Anthropic systems, acting
        without a user or customer credential.

        - `type: optional "system_actor"`

          default: system_actor

        - `service: optional string or null`

          Name of the automated process that performed the action, when known.

      - `AgentActor object`

        An agent acting under its own identity rather than a user's.

        - `type: optional "agent_actor"`

          default: agent_actor

        - `agent_id: string`

          The agent's ID, such as "cagt_01HX...".

      - `AdminAPIKeyActor object`

        - `type: optional "admin_api_key_actor"`

          default: admin_api_key_actor

        - `admin_api_key_id: string`

        - `ip_address: string`

        - `user_agent: string`

      - `ServiceAccountActor object`

        - `type: optional "service_account_actor"`

          default: service_account_actor

        - `ip_address: string`

        - `service_account_id: string`

        - `user_agent: string`

      - `ScimDirectorySyncActor object`

        - `type: optional "scim_directory_sync_actor"`

          default: scim_directory_sync_actor

        - `directory_id: string`

        - `workos_event_id: string`

        - `idp_connection_type: optional string or null`

      - `FederatedIdentityActor object`

        A federated external workload authenticated via a verified OIDC token.

        Carries the verified issuer, subject, and audience claims from the
        presented JWT.

        - `type: optional "federated_identity_actor"`

          default: federated_identity_actor

        - `issuer: string`

        - `subject: string`

        - `audience: optional array of string`

        - `ip_address: optional string or null`

        - `user_agent: optional string or null`

      - `FederatedActor object`

        An external identity asserted by a trusted provider — a cloud-provider
        gateway or a customer-registered federation issuer — acting without an
        Anthropic-provisioned account or service account.

        - `type: optional "federated_actor"`

          default: federated_actor

        - `provider: Aws or Azure or Gcp or Oidc`

          - `Aws object`

            Asserting party: the AWS account the organization is bound to.

            - `type: optional "aws"`

              default: aws

            - `account_id: string`

            - `signed_principal: string`

              The AWS-signed ARN of the IAM principal that requested the token.

          - `Azure object`

            Asserting party: the Azure subscription the organization is bound to.

            - `type: optional "azure"`

              default: azure

            - `subscription_id: string`

          - `Gcp object`

            Asserting party: the GCP project the organization is bound to.

            - `type: optional "gcp"`

              default: gcp

            - `project_number: string`

          - `Oidc object`

            Asserting party: a customer-registered OIDC federation issuer.

            - `type: optional "oidc"`

              default: oidc

            - `issuer: optional string or null`

              The federation issuer's URL. Null when the presented credential failed verification.

        - `ip_address: optional string or null`

        - `subject: optional string or null`

          The provider's verified identifier for the caller; its form depends on the provider.

        - `user_agent: optional string or null`

      - `AttestedDeviceActor object`

        An attested mobile device authenticated via Apple App Attest.

        - `type: optional "attested_device_actor"`

          default: attested_device_actor

        - `external_client_id: string`

        - `kid_hash: string`

        - `ip_address: optional string or null`

        - `user_agent: optional string or null`

    - `user_id: string`

      Tagged ID of the added member

    - `workspace_id: string`

      Tagged ID of the workspace

    - `id: optional string`

      Unique identifier for the activity e.g. 'activity_abcd1234'

    - `created_at: optional string`

      When this activity occurred.

      format: date-time

    - `organization_id: optional string or null`

      Organization ID this activity is associated with

    - `organization_uuid: optional string or null`

      Organization UUID where the activity occurred. Null when the activity is not tied to an organization (for example, login and logout events or calls to the Compliance API).

    - `source: optional "claude_code_sign_in" or "unspecified" or null`

      `claude_code_sign_in` when the member was added automatically because they signed in to Claude Code; absent otherwise

      - `"claude_code_sign_in"`

      - `"unspecified"`

  - `PlatformWorkspaceMemberRemoved object`

    A member was removed from a workspace.

    - `type: optional "platform_workspace_member_removed"`

      default: platform_workspace_member_removed

    - `actor: APIActor or UserActor or UnauthenticatedUserActor or 9 more`

      - `APIActor object`

        - `type: optional "api_actor"`

          default: api_actor

        - `api_key_id: string`

        - `ip_address: string`

        - `user_agent: string`

      - `UserActor object`

        - `type: optional "user_actor"`

          default: user_actor

        - `email_address: string`

          format: email

        - `ip_address: string`

        - `user_agent: string`

        - `user_id: string`

      - `UnauthenticatedUserActor object`

        - `type: optional "unauthenticated_user_actor"`

          default: unauthenticated_user_actor

        - `ip_address: string`

        - `user_agent: string`

        - `unauthenticated_email_address: optional string or null`

          format: email

      - `AnthropicActor object`

        - `type: optional "anthropic_actor"`

          default: anthropic_actor

        - `email_address: optional string or null`

          format: email

      - `SystemActor object`

        Automated background processing performed by Anthropic systems, acting
        without a user or customer credential.

        - `type: optional "system_actor"`

          default: system_actor

        - `service: optional string or null`

          Name of the automated process that performed the action, when known.

      - `AgentActor object`

        An agent acting under its own identity rather than a user's.

        - `type: optional "agent_actor"`

          default: agent_actor

        - `agent_id: string`

          The agent's ID, such as "cagt_01HX...".

      - `AdminAPIKeyActor object`

        - `type: optional "admin_api_key_actor"`

          default: admin_api_key_actor

        - `admin_api_key_id: string`

        - `ip_address: string`

        - `user_agent: string`

      - `ServiceAccountActor object`

        - `type: optional "service_account_actor"`

          default: service_account_actor

        - `ip_address: string`

        - `service_account_id: string`

        - `user_agent: string`

      - `ScimDirectorySyncActor object`

        - `type: optional "scim_directory_sync_actor"`

          default: scim_directory_sync_actor

        - `directory_id: string`

        - `workos_event_id: string`

        - `idp_connection_type: optional string or null`

      - `FederatedIdentityActor object`

        A federated external workload authenticated via a verified OIDC token.

        Carries the verified issuer, subject, and audience claims from the
        presented JWT.

        - `type: optional "federated_identity_actor"`

          default: federated_identity_actor

        - `issuer: string`

        - `subject: string`

        - `audience: optional array of string`

        - `ip_address: optional string or null`

        - `user_agent: optional string or null`

      - `FederatedActor object`

        An external identity asserted by a trusted provider — a cloud-provider
        gateway or a customer-registered federation issuer — acting without an
        Anthropic-provisioned account or service account.

        - `type: optional "federated_actor"`

          default: federated_actor

        - `provider: Aws or Azure or Gcp or Oidc`

          - `Aws object`

            Asserting party: the AWS account the organization is bound to.

            - `type: optional "aws"`

              default: aws

            - `account_id: string`

            - `signed_principal: string`

              The AWS-signed ARN of the IAM principal that requested the token.

          - `Azure object`

            Asserting party: the Azure subscription the organization is bound to.

            - `type: optional "azure"`

              default: azure

            - `subscription_id: string`

          - `Gcp object`

            Asserting party: the GCP project the organization is bound to.

            - `type: optional "gcp"`

              default: gcp

            - `project_number: string`

          - `Oidc object`

            Asserting party: a customer-registered OIDC federation issuer.

            - `type: optional "oidc"`

              default: oidc

            - `issuer: optional string or null`

              The federation issuer's URL. Null when the presented credential failed verification.

        - `ip_address: optional string or null`

        - `subject: optional string or null`

          The provider's verified identifier for the caller; its form depends on the provider.

        - `user_agent: optional string or null`

      - `AttestedDeviceActor object`

        An attested mobile device authenticated via Apple App Attest.

        - `type: optional "attested_device_actor"`

          default: attested_device_actor

        - `external_client_id: string`

        - `kid_hash: string`

        - `ip_address: optional string or null`

        - `user_agent: optional string or null`

    - `user_id: string`

      Tagged ID of the removed member

    - `workspace_id: string`

      Tagged ID of the workspace

    - `id: optional string`

      Unique identifier for the activity e.g. 'activity_abcd1234'

    - `created_at: optional string`

      When this activity occurred.

      format: date-time

    - `organization_id: optional string or null`

      Organization ID this activity is associated with

    - `organization_uuid: optional string or null`

      Organization UUID where the activity occurred. Null when the activity is not tied to an organization (for example, login and logout events or calls to the Compliance API).

  - `PlatformWorkspaceMemberUpdated object`

    A workspace member was updated.

    - `type: optional "platform_workspace_member_updated"`

      default: platform_workspace_member_updated

    - `actor: APIActor or UserActor or UnauthenticatedUserActor or 9 more`

      - `APIActor object`

        - `type: optional "api_actor"`

          default: api_actor

        - `api_key_id: string`

        - `ip_address: string`

        - `user_agent: string`

      - `UserActor object`

        - `type: optional "user_actor"`

          default: user_actor

        - `email_address: string`

          format: email

        - `ip_address: string`

        - `user_agent: string`

        - `user_id: string`

      - `UnauthenticatedUserActor object`

        - `type: optional "unauthenticated_user_actor"`

          default: unauthenticated_user_actor

        - `ip_address: string`

        - `user_agent: string`

        - `unauthenticated_email_address: optional string or null`

          format: email

      - `AnthropicActor object`

        - `type: optional "anthropic_actor"`

          default: anthropic_actor

        - `email_address: optional string or null`

          format: email

      - `SystemActor object`

        Automated background processing performed by Anthropic systems, acting
        without a user or customer credential.

        - `type: optional "system_actor"`

          default: system_actor

        - `service: optional string or null`

          Name of the automated process that performed the action, when known.

      - `AgentActor object`

        An agent acting under its own identity rather than a user's.

        - `type: optional "agent_actor"`

          default: agent_actor

        - `agent_id: string`

          The agent's ID, such as "cagt_01HX...".

      - `AdminAPIKeyActor object`

        - `type: optional "admin_api_key_actor"`

          default: admin_api_key_actor

        - `admin_api_key_id: string`

        - `ip_address: string`

        - `user_agent: string`

      - `ServiceAccountActor object`

        - `type: optional "service_account_actor"`

          default: service_account_actor

        - `ip_address: string`

        - `service_account_id: string`

        - `user_agent: string`

      - `ScimDirectorySyncActor object`

        - `type: optional "scim_directory_sync_actor"`

          default: scim_directory_sync_actor

        - `directory_id: string`

        - `workos_event_id: string`

        - `idp_connection_type: optional string or null`

      - `FederatedIdentityActor object`

        A federated external workload authenticated via a verified OIDC token.

        Carries the verified issuer, subject, and audience claims from the
        presented JWT.

        - `type: optional "federated_identity_actor"`

          default: federated_identity_actor

        - `issuer: string`

        - `subject: string`

        - `audience: optional array of string`

        - `ip_address: optional string or null`

        - `user_agent: optional string or null`

      - `FederatedActor object`

        An external identity asserted by a trusted provider — a cloud-provider
        gateway or a customer-registered federation issuer — acting without an
        Anthropic-provisioned account or service account.

        - `type: optional "federated_actor"`

          default: federated_actor

        - `provider: Aws or Azure or Gcp or Oidc`

          - `Aws object`

            Asserting party: the AWS account the organization is bound to.

            - `type: optional "aws"`

              default: aws

            - `account_id: string`

            - `signed_principal: string`

              The AWS-signed ARN of the IAM principal that requested the token.

          - `Azure object`

            Asserting party: the Azure subscription the organization is bound to.

            - `type: optional "azure"`

              default: azure

            - `subscription_id: string`

          - `Gcp object`

            Asserting party: the GCP project the organization is bound to.

            - `type: optional "gcp"`

              default: gcp

            - `project_number: string`

          - `Oidc object`

            Asserting party: a customer-registered OIDC federation issuer.

            - `type: optional "oidc"`

              default: oidc

            - `issuer: optional string or null`

              The federation issuer's URL. Null when the presented credential failed verification.

        - `ip_address: optional string or null`

        - `subject: optional string or null`

          The provider's verified identifier for the caller; its form depends on the provider.

        - `user_agent: optional string or null`

      - `AttestedDeviceActor object`

        An attested mobile device authenticated via Apple App Attest.

        - `type: optional "attested_device_actor"`

          default: attested_device_actor

        - `external_client_id: string`

        - `kid_hash: string`

        - `ip_address: optional string or null`

        - `user_agent: optional string or null`

    - `user_id: string`

      Tagged ID of the updated member

    - `workspace_id: string`

      Tagged ID of the workspace

    - `id: optional string`

      Unique identifier for the activity e.g. 'activity_abcd1234'

    - `created_at: optional string`

      When this activity occurred.

      format: date-time

    - `organization_id: optional string or null`

      Organization ID this activity is associated with

    - `organization_uuid: optional string or null`

      Organization UUID where the activity occurred. Null when the activity is not tied to an organization (for example, login and logout events or calls to the Compliance API).

    - `updates: optional array of object`

      The field-level changes applied in this update

      - `type: "unspecified" or "workspace_role"`

        The workspace member field that changed

        - `"unspecified"`

        - `"workspace_role"`

      - `current_value: string`

        Field value immediately after this change

      - `previous_value: string`

        Field value immediately before this change

  - `PlatformWorkspaceMemberViewed object`

    A workspace member was viewed.

    - `type: optional "platform_workspace_member_viewed"`

      default: platform_workspace_member_viewed

    - `actor: APIActor or UserActor or UnauthenticatedUserActor or 9 more`

      - `APIActor object`

        - `type: optional "api_actor"`

          default: api_actor

        - `api_key_id: string`

        - `ip_address: string`

        - `user_agent: string`

      - `UserActor object`

        - `type: optional "user_actor"`

          default: user_actor

        - `email_address: string`

          format: email

        - `ip_address: string`

        - `user_agent: string`

        - `user_id: string`

      - `UnauthenticatedUserActor object`

        - `type: optional "unauthenticated_user_actor"`

          default: unauthenticated_user_actor

        - `ip_address: string`

        - `user_agent: string`

        - `unauthenticated_email_address: optional string or null`

          format: email

      - `AnthropicActor object`

        - `type: optional "anthropic_actor"`

          default: anthropic_actor

        - `email_address: optional string or null`

          format: email

      - `SystemActor object`

        Automated background processing performed by Anthropic systems, acting
        without a user or customer credential.

        - `type: optional "system_actor"`

          default: system_actor

        - `service: optional string or null`

          Name of the automated process that performed the action, when known.

      - `AgentActor object`

        An agent acting under its own identity rather than a user's.

        - `type: optional "agent_actor"`

          default: agent_actor

        - `agent_id: string`

          The agent's ID, such as "cagt_01HX...".

      - `AdminAPIKeyActor object`

        - `type: optional "admin_api_key_actor"`

          default: admin_api_key_actor

        - `admin_api_key_id: string`

        - `ip_address: string`

        - `user_agent: string`

      - `ServiceAccountActor object`

        - `type: optional "service_account_actor"`

          default: service_account_actor

        - `ip_address: string`

        - `service_account_id: string`

        - `user_agent: string`

      - `ScimDirectorySyncActor object`

        - `type: optional "scim_directory_sync_actor"`

          default: scim_directory_sync_actor

        - `directory_id: string`

        - `workos_event_id: string`

        - `idp_connection_type: optional string or null`

      - `FederatedIdentityActor object`

        A federated external workload authenticated via a verified OIDC token.

        Carries the verified issuer, subject, and audience claims from the
        presented JWT.

        - `type: optional "federated_identity_actor"`

          default: federated_identity_actor

        - `issuer: string`

        - `subject: string`

        - `audience: optional array of string`

        - `ip_address: optional string or null`

        - `user_agent: optional string or null`

      - `FederatedActor object`

        An external identity asserted by a trusted provider — a cloud-provider
        gateway or a customer-registered federation issuer — acting without an
        Anthropic-provisioned account or service account.

        - `type: optional "federated_actor"`

          default: federated_actor

        - `provider: Aws or Azure or Gcp or Oidc`

          - `Aws object`

            Asserting party: the AWS account the organization is bound to.

            - `type: optional "aws"`

              default: aws

            - `account_id: string`

            - `signed_principal: string`

              The AWS-signed ARN of the IAM principal that requested the token.

          - `Azure object`

            Asserting party: the Azure subscription the organization is bound to.

            - `type: optional "azure"`

              default: azure

            - `subscription_id: string`

          - `Gcp object`

            Asserting party: the GCP project the organization is bound to.

            - `type: optional "gcp"`

              default: gcp

            - `project_number: string`

          - `Oidc object`

            Asserting party: a customer-registered OIDC federation issuer.

            - `type: optional "oidc"`

              default: oidc

            - `issuer: optional string or null`

              The federation issuer's URL. Null when the presented credential failed verification.

        - `ip_address: optional string or null`

        - `subject: optional string or null`

          The provider's verified identifier for the caller; its form depends on the provider.

        - `user_agent: optional string or null`

      - `AttestedDeviceActor object`

        An attested mobile device authenticated via Apple App Attest.

        - `type: optional "attested_device_actor"`

          default: attested_device_actor

        - `external_client_id: string`

        - `kid_hash: string`

        - `ip_address: optional string or null`

        - `user_agent: optional string or null`

    - `user_id: string`

      Tagged ID of the viewed member

    - `workspace_id: string`

      Tagged ID of the workspace

    - `id: optional string`

      Unique identifier for the activity e.g. 'activity_abcd1234'

    - `created_at: optional string`

      When this activity occurred.

      format: date-time

    - `organization_id: optional string or null`

      Organization ID this activity is associated with

    - `organization_uuid: optional string or null`

      Organization UUID where the activity occurred. Null when the activity is not tied to an organization (for example, login and logout events or calls to the Compliance API).

  - `PlatformWorkspaceMembersListed object`

    Workspace members were listed.

    - `type: optional "platform_workspace_members_listed"`

      default: platform_workspace_members_listed

    - `actor: APIActor or UserActor or UnauthenticatedUserActor or 9 more`

      - `APIActor object`

        - `type: optional "api_actor"`

          default: api_actor

        - `api_key_id: string`

        - `ip_address: string`

        - `user_agent: string`

      - `UserActor object`

        - `type: optional "user_actor"`

          default: user_actor

        - `email_address: string`

          format: email

        - `ip_address: string`

        - `user_agent: string`

        - `user_id: string`

      - `UnauthenticatedUserActor object`

        - `type: optional "unauthenticated_user_actor"`

          default: unauthenticated_user_actor

        - `ip_address: string`

        - `user_agent: string`

        - `unauthenticated_email_address: optional string or null`

          format: email

      - `AnthropicActor object`

        - `type: optional "anthropic_actor"`

          default: anthropic_actor

        - `email_address: optional string or null`

          format: email

      - `SystemActor object`

        Automated background processing performed by Anthropic systems, acting
        without a user or customer credential.

        - `type: optional "system_actor"`

          default: system_actor

        - `service: optional string or null`

          Name of the automated process that performed the action, when known.

      - `AgentActor object`

        An agent acting under its own identity rather than a user's.

        - `type: optional "agent_actor"`

          default: agent_actor

        - `agent_id: string`

          The agent's ID, such as "cagt_01HX...".

      - `AdminAPIKeyActor object`

        - `type: optional "admin_api_key_actor"`

          default: admin_api_key_actor

        - `admin_api_key_id: string`

        - `ip_address: string`

        - `user_agent: string`

      - `ServiceAccountActor object`

        - `type: optional "service_account_actor"`

          default: service_account_actor

        - `ip_address: string`

        - `service_account_id: string`

        - `user_agent: string`

      - `ScimDirectorySyncActor object`

        - `type: optional "scim_directory_sync_actor"`

          default: scim_directory_sync_actor

        - `directory_id: string`

        - `workos_event_id: string`

        - `idp_connection_type: optional string or null`

      - `FederatedIdentityActor object`

        A federated external workload authenticated via a verified OIDC token.

        Carries the verified issuer, subject, and audience claims from the
        presented JWT.

        - `type: optional "federated_identity_actor"`

          default: federated_identity_actor

        - `issuer: string`

        - `subject: string`

        - `audience: optional array of string`

        - `ip_address: optional string or null`

        - `user_agent: optional string or null`

      - `FederatedActor object`

        An external identity asserted by a trusted provider — a cloud-provider
        gateway or a customer-registered federation issuer — acting without an
        Anthropic-provisioned account or service account.

        - `type: optional "federated_actor"`

          default: federated_actor

        - `provider: Aws or Azure or Gcp or Oidc`

          - `Aws object`

            Asserting party: the AWS account the organization is bound to.

            - `type: optional "aws"`

              default: aws

            - `account_id: string`

            - `signed_principal: string`

              The AWS-signed ARN of the IAM principal that requested the token.

          - `Azure object`

            Asserting party: the Azure subscription the organization is bound to.

            - `type: optional "azure"`

              default: azure

            - `subscription_id: string`

          - `Gcp object`

            Asserting party: the GCP project the organization is bound to.

            - `type: optional "gcp"`

              default: gcp

            - `project_number: string`

          - `Oidc object`

            Asserting party: a customer-registered OIDC federation issuer.

            - `type: optional "oidc"`

              default: oidc

            - `issuer: optional string or null`

              The federation issuer's URL. Null when the presented credential failed verification.

        - `ip_address: optional string or null`

        - `subject: optional string or null`

          The provider's verified identifier for the caller; its form depends on the provider.

        - `user_agent: optional string or null`

      - `AttestedDeviceActor object`

        An attested mobile device authenticated via Apple App Attest.

        - `type: optional "attested_device_actor"`

          default: attested_device_actor

        - `external_client_id: string`

        - `kid_hash: string`

        - `ip_address: optional string or null`

        - `user_agent: optional string or null`

    - `workspace_id: string`

      Tagged ID of the workspace

    - `id: optional string`

      Unique identifier for the activity e.g. 'activity_abcd1234'

    - `created_at: optional string`

      When this activity occurred.

      format: date-time

    - `organization_id: optional string or null`

      Organization ID this activity is associated with

    - `organization_uuid: optional string or null`

      Organization UUID where the activity occurred. Null when the activity is not tied to an organization (for example, login and logout events or calls to the Compliance API).

  - `PlatformWorkspaceRateLimitDeleted object`

    A workspace rate limit was deleted.

    - `type: optional "platform_workspace_rate_limit_deleted"`

      default: platform_workspace_rate_limit_deleted

    - `actor: APIActor or UserActor or UnauthenticatedUserActor or 9 more`

      - `APIActor object`

        - `type: optional "api_actor"`

          default: api_actor

        - `api_key_id: string`

        - `ip_address: string`

        - `user_agent: string`

      - `UserActor object`

        - `type: optional "user_actor"`

          default: user_actor

        - `email_address: string`

          format: email

        - `ip_address: string`

        - `user_agent: string`

        - `user_id: string`

      - `UnauthenticatedUserActor object`

        - `type: optional "unauthenticated_user_actor"`

          default: unauthenticated_user_actor

        - `ip_address: string`

        - `user_agent: string`

        - `unauthenticated_email_address: optional string or null`

          format: email

      - `AnthropicActor object`

        - `type: optional "anthropic_actor"`

          default: anthropic_actor

        - `email_address: optional string or null`

          format: email

      - `SystemActor object`

        Automated background processing performed by Anthropic systems, acting
        without a user or customer credential.

        - `type: optional "system_actor"`

          default: system_actor

        - `service: optional string or null`

          Name of the automated process that performed the action, when known.

      - `AgentActor object`

        An agent acting under its own identity rather than a user's.

        - `type: optional "agent_actor"`

          default: agent_actor

        - `agent_id: string`

          The agent's ID, such as "cagt_01HX...".

      - `AdminAPIKeyActor object`

        - `type: optional "admin_api_key_actor"`

          default: admin_api_key_actor

        - `admin_api_key_id: string`

        - `ip_address: string`

        - `user_agent: string`

      - `ServiceAccountActor object`

        - `type: optional "service_account_actor"`

          default: service_account_actor

        - `ip_address: string`

        - `service_account_id: string`

        - `user_agent: string`

      - `ScimDirectorySyncActor object`

        - `type: optional "scim_directory_sync_actor"`

          default: scim_directory_sync_actor

        - `directory_id: string`

        - `workos_event_id: string`

        - `idp_connection_type: optional string or null`

      - `FederatedIdentityActor object`

        A federated external workload authenticated via a verified OIDC token.

        Carries the verified issuer, subject, and audience claims from the
        presented JWT.

        - `type: optional "federated_identity_actor"`

          default: federated_identity_actor

        - `issuer: string`

        - `subject: string`

        - `audience: optional array of string`

        - `ip_address: optional string or null`

        - `user_agent: optional string or null`

      - `FederatedActor object`

        An external identity asserted by a trusted provider — a cloud-provider
        gateway or a customer-registered federation issuer — acting without an
        Anthropic-provisioned account or service account.

        - `type: optional "federated_actor"`

          default: federated_actor

        - `provider: Aws or Azure or Gcp or Oidc`

          - `Aws object`

            Asserting party: the AWS account the organization is bound to.

            - `type: optional "aws"`

              default: aws

            - `account_id: string`

            - `signed_principal: string`

              The AWS-signed ARN of the IAM principal that requested the token.

          - `Azure object`

            Asserting party: the Azure subscription the organization is bound to.

            - `type: optional "azure"`

              default: azure

            - `subscription_id: string`

          - `Gcp object`

            Asserting party: the GCP project the organization is bound to.

            - `type: optional "gcp"`

              default: gcp

            - `project_number: string`

          - `Oidc object`

            Asserting party: a customer-registered OIDC federation issuer.

            - `type: optional "oidc"`

              default: oidc

            - `issuer: optional string or null`

              The federation issuer's URL. Null when the presented credential failed verification.

        - `ip_address: optional string or null`

        - `subject: optional string or null`

          The provider's verified identifier for the caller; its form depends on the provider.

        - `user_agent: optional string or null`

      - `AttestedDeviceActor object`

        An attested mobile device authenticated via Apple App Attest.

        - `type: optional "attested_device_actor"`

          default: attested_device_actor

        - `external_client_id: string`

        - `kid_hash: string`

        - `ip_address: optional string or null`

        - `user_agent: optional string or null`

    - `limiter_type: string`

      Type of rate limiter

    - `model_group: string`

      Model group the rate limit applied to

    - `workspace_id: string`

      Tagged ID of the workspace

    - `id: optional string`

      Unique identifier for the activity e.g. 'activity_abcd1234'

    - `created_at: optional string`

      When this activity occurred.

      format: date-time

    - `organization_id: optional string or null`

      Organization ID this activity is associated with

    - `organization_uuid: optional string or null`

      Organization UUID where the activity occurred. Null when the activity is not tied to an organization (for example, login and logout events or calls to the Compliance API).

  - `PlatformWorkspaceRateLimitUpdated object`

    A workspace rate limit was created or updated.

    - `type: optional "platform_workspace_rate_limit_updated"`

      default: platform_workspace_rate_limit_updated

    - `actor: APIActor or UserActor or UnauthenticatedUserActor or 9 more`

      - `APIActor object`

        - `type: optional "api_actor"`

          default: api_actor

        - `api_key_id: string`

        - `ip_address: string`

        - `user_agent: string`

      - `UserActor object`

        - `type: optional "user_actor"`

          default: user_actor

        - `email_address: string`

          format: email

        - `ip_address: string`

        - `user_agent: string`

        - `user_id: string`

      - `UnauthenticatedUserActor object`

        - `type: optional "unauthenticated_user_actor"`

          default: unauthenticated_user_actor

        - `ip_address: string`

        - `user_agent: string`

        - `unauthenticated_email_address: optional string or null`

          format: email

      - `AnthropicActor object`

        - `type: optional "anthropic_actor"`

          default: anthropic_actor

        - `email_address: optional string or null`

          format: email

      - `SystemActor object`

        Automated background processing performed by Anthropic systems, acting
        without a user or customer credential.

        - `type: optional "system_actor"`

          default: system_actor

        - `service: optional string or null`

          Name of the automated process that performed the action, when known.

      - `AgentActor object`

        An agent acting under its own identity rather than a user's.

        - `type: optional "agent_actor"`

          default: agent_actor

        - `agent_id: string`

          The agent's ID, such as "cagt_01HX...".

      - `AdminAPIKeyActor object`

        - `type: optional "admin_api_key_actor"`

          default: admin_api_key_actor

        - `admin_api_key_id: string`

        - `ip_address: string`

        - `user_agent: string`

      - `ServiceAccountActor object`

        - `type: optional "service_account_actor"`

          default: service_account_actor

        - `ip_address: string`

        - `service_account_id: string`

        - `user_agent: string`

      - `ScimDirectorySyncActor object`

        - `type: optional "scim_directory_sync_actor"`

          default: scim_directory_sync_actor

        - `directory_id: string`

        - `workos_event_id: string`

        - `idp_connection_type: optional string or null`

      - `FederatedIdentityActor object`

        A federated external workload authenticated via a verified OIDC token.

        Carries the verified issuer, subject, and audience claims from the
        presented JWT.

        - `type: optional "federated_identity_actor"`

          default: federated_identity_actor

        - `issuer: string`

        - `subject: string`

        - `audience: optional array of string`

        - `ip_address: optional string or null`

        - `user_agent: optional string or null`

      - `FederatedActor object`

        An external identity asserted by a trusted provider — a cloud-provider
        gateway or a customer-registered federation issuer — acting without an
        Anthropic-provisioned account or service account.

        - `type: optional "federated_actor"`

          default: federated_actor

        - `provider: Aws or Azure or Gcp or Oidc`

          - `Aws object`

            Asserting party: the AWS account the organization is bound to.

            - `type: optional "aws"`

              default: aws

            - `account_id: string`

            - `signed_principal: string`

              The AWS-signed ARN of the IAM principal that requested the token.

          - `Azure object`

            Asserting party: the Azure subscription the organization is bound to.

            - `type: optional "azure"`

              default: azure

            - `subscription_id: string`

          - `Gcp object`

            Asserting party: the GCP project the organization is bound to.

            - `type: optional "gcp"`

              default: gcp

            - `project_number: string`

          - `Oidc object`

            Asserting party: a customer-registered OIDC federation issuer.

            - `type: optional "oidc"`

              default: oidc

            - `issuer: optional string or null`

              The federation issuer's URL. Null when the presented credential failed verification.

        - `ip_address: optional string or null`

        - `subject: optional string or null`

          The provider's verified identifier for the caller; its form depends on the provider.

        - `user_agent: optional string or null`

      - `AttestedDeviceActor object`

        An attested mobile device authenticated via Apple App Attest.

        - `type: optional "attested_device_actor"`

          default: attested_device_actor

        - `external_client_id: string`

        - `kid_hash: string`

        - `ip_address: optional string or null`

        - `user_agent: optional string or null`

    - `limiter_type: string`

      Type of rate limiter

    - `model_group: string`

      Model group the rate limit applies to

    - `value: number`

      New rate limit value

    - `workspace_id: string`

      Tagged ID of the workspace

    - `id: optional string`

      Unique identifier for the activity e.g. 'activity_abcd1234'

    - `created_at: optional string`

      When this activity occurred.

      format: date-time

    - `organization_id: optional string or null`

      Organization ID this activity is associated with

    - `organization_uuid: optional string or null`

      Organization UUID where the activity occurred. Null when the activity is not tied to an organization (for example, login and logout events or calls to the Compliance API).

  - `PlatformWorkspaceUpdated object`

    A workspace was updated.

    - `type: optional "platform_workspace_updated"`

      default: platform_workspace_updated

    - `actor: APIActor or UserActor or UnauthenticatedUserActor or 9 more`

      - `APIActor object`

        - `type: optional "api_actor"`

          default: api_actor

        - `api_key_id: string`

        - `ip_address: string`

        - `user_agent: string`

      - `UserActor object`

        - `type: optional "user_actor"`

          default: user_actor

        - `email_address: string`

          format: email

        - `ip_address: string`

        - `user_agent: string`

        - `user_id: string`

      - `UnauthenticatedUserActor object`

        - `type: optional "unauthenticated_user_actor"`

          default: unauthenticated_user_actor

        - `ip_address: string`

        - `user_agent: string`

        - `unauthenticated_email_address: optional string or null`

          format: email

      - `AnthropicActor object`

        - `type: optional "anthropic_actor"`

          default: anthropic_actor

        - `email_address: optional string or null`

          format: email

      - `SystemActor object`

        Automated background processing performed by Anthropic systems, acting
        without a user or customer credential.

        - `type: optional "system_actor"`

          default: system_actor

        - `service: optional string or null`

          Name of the automated process that performed the action, when known.

      - `AgentActor object`

        An agent acting under its own identity rather than a user's.

        - `type: optional "agent_actor"`

          default: agent_actor

        - `agent_id: string`

          The agent's ID, such as "cagt_01HX...".

      - `AdminAPIKeyActor object`

        - `type: optional "admin_api_key_actor"`

          default: admin_api_key_actor

        - `admin_api_key_id: string`

        - `ip_address: string`

        - `user_agent: string`

      - `ServiceAccountActor object`

        - `type: optional "service_account_actor"`

          default: service_account_actor

        - `ip_address: string`

        - `service_account_id: string`

        - `user_agent: string`

      - `ScimDirectorySyncActor object`

        - `type: optional "scim_directory_sync_actor"`

          default: scim_directory_sync_actor

        - `directory_id: string`

        - `workos_event_id: string`

        - `idp_connection_type: optional string or null`

      - `FederatedIdentityActor object`

        A federated external workload authenticated via a verified OIDC token.

        Carries the verified issuer, subject, and audience claims from the
        presented JWT.

        - `type: optional "federated_identity_actor"`

          default: federated_identity_actor

        - `issuer: string`

        - `subject: string`

        - `audience: optional array of string`

        - `ip_address: optional string or null`

        - `user_agent: optional string or null`

      - `FederatedActor object`

        An external identity asserted by a trusted provider — a cloud-provider
        gateway or a customer-registered federation issuer — acting without an
        Anthropic-provisioned account or service account.

        - `type: optional "federated_actor"`

          default: federated_actor

        - `provider: Aws or Azure or Gcp or Oidc`

          - `Aws object`

            Asserting party: the AWS account the organization is bound to.

            - `type: optional "aws"`

              default: aws

            - `account_id: string`

            - `signed_principal: string`

              The AWS-signed ARN of the IAM principal that requested the token.

          - `Azure object`

            Asserting party: the Azure subscription the organization is bound to.

            - `type: optional "azure"`

              default: azure

            - `subscription_id: string`

          - `Gcp object`

            Asserting party: the GCP project the organization is bound to.

            - `type: optional "gcp"`

              default: gcp

            - `project_number: string`

          - `Oidc object`

            Asserting party: a customer-registered OIDC federation issuer.

            - `type: optional "oidc"`

              default: oidc

            - `issuer: optional string or null`

              The federation issuer's URL. Null when the presented credential failed verification.

        - `ip_address: optional string or null`

        - `subject: optional string or null`

          The provider's verified identifier for the caller; its form depends on the provider.

        - `user_agent: optional string or null`

      - `AttestedDeviceActor object`

        An attested mobile device authenticated via Apple App Attest.

        - `type: optional "attested_device_actor"`

          default: attested_device_actor

        - `external_client_id: string`

        - `kid_hash: string`

        - `ip_address: optional string or null`

        - `user_agent: optional string or null`

    - `workspace_id: string`

      Tagged ID of the updated workspace

    - `id: optional string`

      Unique identifier for the activity e.g. 'activity_abcd1234'

    - `created_at: optional string`

      When this activity occurred.

      format: date-time

    - `organization_id: optional string or null`

      Organization ID this activity is associated with

    - `organization_uuid: optional string or null`

      Organization UUID where the activity occurred. Null when the activity is not tied to an organization (for example, login and logout events or calls to the Compliance API).

    - `updates: optional array of object`

      The field-level changes applied in this update

      - `type: "allowed_inference_geos" or "default_inference_geo" or "display_color" or 9 more`

        The workspace field that changed. The types that start with `max_` are limits, and an empty value means that the workspace has no such limit.

        - `"allowed_inference_geos"`

        - `"default_inference_geo"`

        - `"display_color"`

        - `"external_key_config_id"`

        - `"inference_data_retention"`

        - `"max_api_key_age_hours"`

        - `"max_api_keys"`

        - `"max_members"`

        - `"max_oauth_apps"`

        - `"name"`

        - `"tag_count"`

        - `"unspecified"`

      - `current_value: string`

        Field value immediately after this change. For tag_count, the number of tags as a decimal string; tag keys and values are never recorded.

      - `previous_value: string`

        Field value immediately before this change. For tag_count, the number of tags as a decimal string; tag keys and values are never recorded.

  - `PlatformWorkspaceUserProfileAttached object`

    A user profile was attached to a workspace, so that inference requests served by the workspace must name that profile.

    - `type: optional "platform_workspace_user_profile_attached"`

      default: platform_workspace_user_profile_attached

    - `actor: APIActor or UserActor or UnauthenticatedUserActor or 9 more`

      - `APIActor object`

        - `type: optional "api_actor"`

          default: api_actor

        - `api_key_id: string`

        - `ip_address: string`

        - `user_agent: string`

      - `UserActor object`

        - `type: optional "user_actor"`

          default: user_actor

        - `email_address: string`

          format: email

        - `ip_address: string`

        - `user_agent: string`

        - `user_id: string`

      - `UnauthenticatedUserActor object`

        - `type: optional "unauthenticated_user_actor"`

          default: unauthenticated_user_actor

        - `ip_address: string`

        - `user_agent: string`

        - `unauthenticated_email_address: optional string or null`

          format: email

      - `AnthropicActor object`

        - `type: optional "anthropic_actor"`

          default: anthropic_actor

        - `email_address: optional string or null`

          format: email

      - `SystemActor object`

        Automated background processing performed by Anthropic systems, acting
        without a user or customer credential.

        - `type: optional "system_actor"`

          default: system_actor

        - `service: optional string or null`

          Name of the automated process that performed the action, when known.

      - `AgentActor object`

        An agent acting under its own identity rather than a user's.

        - `type: optional "agent_actor"`

          default: agent_actor

        - `agent_id: string`

          The agent's ID, such as "cagt_01HX...".

      - `AdminAPIKeyActor object`

        - `type: optional "admin_api_key_actor"`

          default: admin_api_key_actor

        - `admin_api_key_id: string`

        - `ip_address: string`

        - `user_agent: string`

      - `ServiceAccountActor object`

        - `type: optional "service_account_actor"`

          default: service_account_actor

        - `ip_address: string`

        - `service_account_id: string`

        - `user_agent: string`

      - `ScimDirectorySyncActor object`

        - `type: optional "scim_directory_sync_actor"`

          default: scim_directory_sync_actor

        - `directory_id: string`

        - `workos_event_id: string`

        - `idp_connection_type: optional string or null`

      - `FederatedIdentityActor object`

        A federated external workload authenticated via a verified OIDC token.

        Carries the verified issuer, subject, and audience claims from the
        presented JWT.

        - `type: optional "federated_identity_actor"`

          default: federated_identity_actor

        - `issuer: string`

        - `subject: string`

        - `audience: optional array of string`

        - `ip_address: optional string or null`

        - `user_agent: optional string or null`

      - `FederatedActor object`

        An external identity asserted by a trusted provider — a cloud-provider
        gateway or a customer-registered federation issuer — acting without an
        Anthropic-provisioned account or service account.

        - `type: optional "federated_actor"`

          default: federated_actor

        - `provider: Aws or Azure or Gcp or Oidc`

          - `Aws object`

            Asserting party: the AWS account the organization is bound to.

            - `type: optional "aws"`

              default: aws

            - `account_id: string`

            - `signed_principal: string`

              The AWS-signed ARN of the IAM principal that requested the token.

          - `Azure object`

            Asserting party: the Azure subscription the organization is bound to.

            - `type: optional "azure"`

              default: azure

            - `subscription_id: string`

          - `Gcp object`

            Asserting party: the GCP project the organization is bound to.

            - `type: optional "gcp"`

              default: gcp

            - `project_number: string`

          - `Oidc object`

            Asserting party: a customer-registered OIDC federation issuer.

            - `type: optional "oidc"`

              default: oidc

            - `issuer: optional string or null`

              The federation issuer's URL. Null when the presented credential failed verification.

        - `ip_address: optional string or null`

        - `subject: optional string or null`

          The provider's verified identifier for the caller; its form depends on the provider.

        - `user_agent: optional string or null`

      - `AttestedDeviceActor object`

        An attested mobile device authenticated via Apple App Attest.

        - `type: optional "attested_device_actor"`

          default: attested_device_actor

        - `external_client_id: string`

        - `kid_hash: string`

        - `ip_address: optional string or null`

        - `user_agent: optional string or null`

    - `user_profile_id: string`

      Tagged ID of the attached user profile

    - `workspace_id: string`

      Tagged ID of the workspace

    - `id: optional string`

      Unique identifier for the activity e.g. 'activity_abcd1234'

    - `created_at: optional string`

      When this activity occurred.

      format: date-time

    - `organization_id: optional string or null`

      Organization ID this activity is associated with

    - `organization_uuid: optional string or null`

      Organization UUID where the activity occurred. Null when the activity is not tied to an organization (for example, login and logout events or calls to the Compliance API).

  - `ClaudePluginCreated object`

    Plugin was created.

    - `type: optional "claude_plugin_created"`

      default: claude_plugin_created

    - `actor: APIActor or UserActor or UnauthenticatedUserActor or 9 more`

      - `APIActor object`

        - `type: optional "api_actor"`

          default: api_actor

        - `api_key_id: string`

        - `ip_address: string`

        - `user_agent: string`

      - `UserActor object`

        - `type: optional "user_actor"`

          default: user_actor

        - `email_address: string`

          format: email

        - `ip_address: string`

        - `user_agent: string`

        - `user_id: string`

      - `UnauthenticatedUserActor object`

        - `type: optional "unauthenticated_user_actor"`

          default: unauthenticated_user_actor

        - `ip_address: string`

        - `user_agent: string`

        - `unauthenticated_email_address: optional string or null`

          format: email

      - `AnthropicActor object`

        - `type: optional "anthropic_actor"`

          default: anthropic_actor

        - `email_address: optional string or null`

          format: email

      - `SystemActor object`

        Automated background processing performed by Anthropic systems, acting
        without a user or customer credential.

        - `type: optional "system_actor"`

          default: system_actor

        - `service: optional string or null`

          Name of the automated process that performed the action, when known.

      - `AgentActor object`

        An agent acting under its own identity rather than a user's.

        - `type: optional "agent_actor"`

          default: agent_actor

        - `agent_id: string`

          The agent's ID, such as "cagt_01HX...".

      - `AdminAPIKeyActor object`

        - `type: optional "admin_api_key_actor"`

          default: admin_api_key_actor

        - `admin_api_key_id: string`

        - `ip_address: string`

        - `user_agent: string`

      - `ServiceAccountActor object`

        - `type: optional "service_account_actor"`

          default: service_account_actor

        - `ip_address: string`

        - `service_account_id: string`

        - `user_agent: string`

      - `ScimDirectorySyncActor object`

        - `type: optional "scim_directory_sync_actor"`

          default: scim_directory_sync_actor

        - `directory_id: string`

        - `workos_event_id: string`

        - `idp_connection_type: optional string or null`

      - `FederatedIdentityActor object`

        A federated external workload authenticated via a verified OIDC token.

        Carries the verified issuer, subject, and audience claims from the
        presented JWT.

        - `type: optional "federated_identity_actor"`

          default: federated_identity_actor

        - `issuer: string`

        - `subject: string`

        - `audience: optional array of string`

        - `ip_address: optional string or null`

        - `user_agent: optional string or null`

      - `FederatedActor object`

        An external identity asserted by a trusted provider — a cloud-provider
        gateway or a customer-registered federation issuer — acting without an
        Anthropic-provisioned account or service account.

        - `type: optional "federated_actor"`

          default: federated_actor

        - `provider: Aws or Azure or Gcp or Oidc`

          - `Aws object`

            Asserting party: the AWS account the organization is bound to.

            - `type: optional "aws"`

              default: aws

            - `account_id: string`

            - `signed_principal: string`

              The AWS-signed ARN of the IAM principal that requested the token.

          - `Azure object`

            Asserting party: the Azure subscription the organization is bound to.

            - `type: optional "azure"`

              default: azure

            - `subscription_id: string`

          - `Gcp object`

            Asserting party: the GCP project the organization is bound to.

            - `type: optional "gcp"`

              default: gcp

            - `project_number: string`

          - `Oidc object`

            Asserting party: a customer-registered OIDC federation issuer.

            - `type: optional "oidc"`

              default: oidc

            - `issuer: optional string or null`

              The federation issuer's URL. Null when the presented credential failed verification.

        - `ip_address: optional string or null`

        - `subject: optional string or null`

          The provider's verified identifier for the caller; its form depends on the provider.

        - `user_agent: optional string or null`

      - `AttestedDeviceActor object`

        An attested mobile device authenticated via Apple App Attest.

        - `type: optional "attested_device_actor"`

          default: attested_device_actor

        - `external_client_id: string`

        - `kid_hash: string`

        - `ip_address: optional string or null`

        - `user_agent: optional string or null`

    - `id: optional string`

      Unique identifier for the activity e.g. 'activity_abcd1234'

    - `created_at: optional string`

      When this activity occurred.

      format: date-time

    - `organization_id: optional string or null`

      Organization ID this activity is associated with

    - `organization_uuid: optional string or null`

      Organization UUID where the activity occurred. Null when the activity is not tied to an organization (for example, login and logout events or calls to the Compliance API).

    - `plugin_id: optional string or null`

    - `plugin_name: optional string or null`

  - `ClaudePluginDeleted object`

    Plugin was deleted.

    - `type: optional "claude_plugin_deleted"`

      default: claude_plugin_deleted

    - `actor: APIActor or UserActor or UnauthenticatedUserActor or 9 more`

      - `APIActor object`

        - `type: optional "api_actor"`

          default: api_actor

        - `api_key_id: string`

        - `ip_address: string`

        - `user_agent: string`

      - `UserActor object`

        - `type: optional "user_actor"`

          default: user_actor

        - `email_address: string`

          format: email

        - `ip_address: string`

        - `user_agent: string`

        - `user_id: string`

      - `UnauthenticatedUserActor object`

        - `type: optional "unauthenticated_user_actor"`

          default: unauthenticated_user_actor

        - `ip_address: string`

        - `user_agent: string`

        - `unauthenticated_email_address: optional string or null`

          format: email

      - `AnthropicActor object`

        - `type: optional "anthropic_actor"`

          default: anthropic_actor

        - `email_address: optional string or null`

          format: email

      - `SystemActor object`

        Automated background processing performed by Anthropic systems, acting
        without a user or customer credential.

        - `type: optional "system_actor"`

          default: system_actor

        - `service: optional string or null`

          Name of the automated process that performed the action, when known.

      - `AgentActor object`

        An agent acting under its own identity rather than a user's.

        - `type: optional "agent_actor"`

          default: agent_actor

        - `agent_id: string`

          The agent's ID, such as "cagt_01HX...".

      - `AdminAPIKeyActor object`

        - `type: optional "admin_api_key_actor"`

          default: admin_api_key_actor

        - `admin_api_key_id: string`

        - `ip_address: string`

        - `user_agent: string`

      - `ServiceAccountActor object`

        - `type: optional "service_account_actor"`

          default: service_account_actor

        - `ip_address: string`

        - `service_account_id: string`

        - `user_agent: string`

      - `ScimDirectorySyncActor object`

        - `type: optional "scim_directory_sync_actor"`

          default: scim_directory_sync_actor

        - `directory_id: string`

        - `workos_event_id: string`

        - `idp_connection_type: optional string or null`

      - `FederatedIdentityActor object`

        A federated external workload authenticated via a verified OIDC token.

        Carries the verified issuer, subject, and audience claims from the
        presented JWT.

        - `type: optional "federated_identity_actor"`

          default: federated_identity_actor

        - `issuer: string`

        - `subject: string`

        - `audience: optional array of string`

        - `ip_address: optional string or null`

        - `user_agent: optional string or null`

      - `FederatedActor object`

        An external identity asserted by a trusted provider — a cloud-provider
        gateway or a customer-registered federation issuer — acting without an
        Anthropic-provisioned account or service account.

        - `type: optional "federated_actor"`

          default: federated_actor

        - `provider: Aws or Azure or Gcp or Oidc`

          - `Aws object`

            Asserting party: the AWS account the organization is bound to.

            - `type: optional "aws"`

              default: aws

            - `account_id: string`

            - `signed_principal: string`

              The AWS-signed ARN of the IAM principal that requested the token.

          - `Azure object`

            Asserting party: the Azure subscription the organization is bound to.

            - `type: optional "azure"`

              default: azure

            - `subscription_id: string`

          - `Gcp object`

            Asserting party: the GCP project the organization is bound to.

            - `type: optional "gcp"`

              default: gcp

            - `project_number: string`

          - `Oidc object`

            Asserting party: a customer-registered OIDC federation issuer.

            - `type: optional "oidc"`

              default: oidc

            - `issuer: optional string or null`

              The federation issuer's URL. Null when the presented credential failed verification.

        - `ip_address: optional string or null`

        - `subject: optional string or null`

          The provider's verified identifier for the caller; its form depends on the provider.

        - `user_agent: optional string or null`

      - `AttestedDeviceActor object`

        An attested mobile device authenticated via Apple App Attest.

        - `type: optional "attested_device_actor"`

          default: attested_device_actor

        - `external_client_id: string`

        - `kid_hash: string`

        - `ip_address: optional string or null`

        - `user_agent: optional string or null`

    - `id: optional string`

      Unique identifier for the activity e.g. 'activity_abcd1234'

    - `created_at: optional string`

      When this activity occurred.

      format: date-time

    - `organization_id: optional string or null`

      Organization ID this activity is associated with

    - `organization_uuid: optional string or null`

      Organization UUID where the activity occurred. Null when the activity is not tied to an organization (for example, login and logout events or calls to the Compliance API).

    - `plugin_id: optional string or null`

    - `plugin_name: optional string or null`

  - `ClaudePluginDisabled object`

    User disabled a plugin for their account.

    - `type: optional "claude_plugin_disabled"`

      default: claude_plugin_disabled

    - `actor: APIActor or UserActor or UnauthenticatedUserActor or 9 more`

      - `APIActor object`

        - `type: optional "api_actor"`

          default: api_actor

        - `api_key_id: string`

        - `ip_address: string`

        - `user_agent: string`

      - `UserActor object`

        - `type: optional "user_actor"`

          default: user_actor

        - `email_address: string`

          format: email

        - `ip_address: string`

        - `user_agent: string`

        - `user_id: string`

      - `UnauthenticatedUserActor object`

        - `type: optional "unauthenticated_user_actor"`

          default: unauthenticated_user_actor

        - `ip_address: string`

        - `user_agent: string`

        - `unauthenticated_email_address: optional string or null`

          format: email

      - `AnthropicActor object`

        - `type: optional "anthropic_actor"`

          default: anthropic_actor

        - `email_address: optional string or null`

          format: email

      - `SystemActor object`

        Automated background processing performed by Anthropic systems, acting
        without a user or customer credential.

        - `type: optional "system_actor"`

          default: system_actor

        - `service: optional string or null`

          Name of the automated process that performed the action, when known.

      - `AgentActor object`

        An agent acting under its own identity rather than a user's.

        - `type: optional "agent_actor"`

          default: agent_actor

        - `agent_id: string`

          The agent's ID, such as "cagt_01HX...".

      - `AdminAPIKeyActor object`

        - `type: optional "admin_api_key_actor"`

          default: admin_api_key_actor

        - `admin_api_key_id: string`

        - `ip_address: string`

        - `user_agent: string`

      - `ServiceAccountActor object`

        - `type: optional "service_account_actor"`

          default: service_account_actor

        - `ip_address: string`

        - `service_account_id: string`

        - `user_agent: string`

      - `ScimDirectorySyncActor object`

        - `type: optional "scim_directory_sync_actor"`

          default: scim_directory_sync_actor

        - `directory_id: string`

        - `workos_event_id: string`

        - `idp_connection_type: optional string or null`

      - `FederatedIdentityActor object`

        A federated external workload authenticated via a verified OIDC token.

        Carries the verified issuer, subject, and audience claims from the
        presented JWT.

        - `type: optional "federated_identity_actor"`

          default: federated_identity_actor

        - `issuer: string`

        - `subject: string`

        - `audience: optional array of string`

        - `ip_address: optional string or null`

        - `user_agent: optional string or null`

      - `FederatedActor object`

        An external identity asserted by a trusted provider — a cloud-provider
        gateway or a customer-registered federation issuer — acting without an
        Anthropic-provisioned account or service account.

        - `type: optional "federated_actor"`

          default: federated_actor

        - `provider: Aws or Azure or Gcp or Oidc`

          - `Aws object`

            Asserting party: the AWS account the organization is bound to.

            - `type: optional "aws"`

              default: aws

            - `account_id: string`

            - `signed_principal: string`

              The AWS-signed ARN of the IAM principal that requested the token.

          - `Azure object`

            Asserting party: the Azure subscription the organization is bound to.

            - `type: optional "azure"`

              default: azure

            - `subscription_id: string`

          - `Gcp object`

            Asserting party: the GCP project the organization is bound to.

            - `type: optional "gcp"`

              default: gcp

            - `project_number: string`

          - `Oidc object`

            Asserting party: a customer-registered OIDC federation issuer.

            - `type: optional "oidc"`

              default: oidc

            - `issuer: optional string or null`

              The federation issuer's URL. Null when the presented credential failed verification.

        - `ip_address: optional string or null`

        - `subject: optional string or null`

          The provider's verified identifier for the caller; its form depends on the provider.

        - `user_agent: optional string or null`

      - `AttestedDeviceActor object`

        An attested mobile device authenticated via Apple App Attest.

        - `type: optional "attested_device_actor"`

          default: attested_device_actor

        - `external_client_id: string`

        - `kid_hash: string`

        - `ip_address: optional string or null`

        - `user_agent: optional string or null`

    - `id: optional string`

      Unique identifier for the activity e.g. 'activity_abcd1234'

    - `created_at: optional string`

      When this activity occurred.

      format: date-time

    - `marketplace_id: optional string or null`

      Identifier of the marketplace the plugin was installed from.

    - `organization_id: optional string or null`

      Organization ID this activity is associated with

    - `organization_uuid: optional string or null`

      Organization UUID where the activity occurred. Null when the activity is not tied to an organization (for example, login and logout events or calls to the Compliance API).

    - `plugin_id: optional string or null`

      Identifier of the plugin that was disabled.

    - `plugin_name: optional string or null`

      Name of the plugin that was disabled.

  - `ClaudePluginEnabled object`

    User enabled a plugin for their account.

    - `type: optional "claude_plugin_enabled"`

      default: claude_plugin_enabled

    - `actor: APIActor or UserActor or UnauthenticatedUserActor or 9 more`

      - `APIActor object`

        - `type: optional "api_actor"`

          default: api_actor

        - `api_key_id: string`

        - `ip_address: string`

        - `user_agent: string`

      - `UserActor object`

        - `type: optional "user_actor"`

          default: user_actor

        - `email_address: string`

          format: email

        - `ip_address: string`

        - `user_agent: string`

        - `user_id: string`

      - `UnauthenticatedUserActor object`

        - `type: optional "unauthenticated_user_actor"`

          default: unauthenticated_user_actor

        - `ip_address: string`

        - `user_agent: string`

        - `unauthenticated_email_address: optional string or null`

          format: email

      - `AnthropicActor object`

        - `type: optional "anthropic_actor"`

          default: anthropic_actor

        - `email_address: optional string or null`

          format: email

      - `SystemActor object`

        Automated background processing performed by Anthropic systems, acting
        without a user or customer credential.

        - `type: optional "system_actor"`

          default: system_actor

        - `service: optional string or null`

          Name of the automated process that performed the action, when known.

      - `AgentActor object`

        An agent acting under its own identity rather than a user's.

        - `type: optional "agent_actor"`

          default: agent_actor

        - `agent_id: string`

          The agent's ID, such as "cagt_01HX...".

      - `AdminAPIKeyActor object`

        - `type: optional "admin_api_key_actor"`

          default: admin_api_key_actor

        - `admin_api_key_id: string`

        - `ip_address: string`

        - `user_agent: string`

      - `ServiceAccountActor object`

        - `type: optional "service_account_actor"`

          default: service_account_actor

        - `ip_address: string`

        - `service_account_id: string`

        - `user_agent: string`

      - `ScimDirectorySyncActor object`

        - `type: optional "scim_directory_sync_actor"`

          default: scim_directory_sync_actor

        - `directory_id: string`

        - `workos_event_id: string`

        - `idp_connection_type: optional string or null`

      - `FederatedIdentityActor object`

        A federated external workload authenticated via a verified OIDC token.

        Carries the verified issuer, subject, and audience claims from the
        presented JWT.

        - `type: optional "federated_identity_actor"`

          default: federated_identity_actor

        - `issuer: string`

        - `subject: string`

        - `audience: optional array of string`

        - `ip_address: optional string or null`

        - `user_agent: optional string or null`

      - `FederatedActor object`

        An external identity asserted by a trusted provider — a cloud-provider
        gateway or a customer-registered federation issuer — acting without an
        Anthropic-provisioned account or service account.

        - `type: optional "federated_actor"`

          default: federated_actor

        - `provider: Aws or Azure or Gcp or Oidc`

          - `Aws object`

            Asserting party: the AWS account the organization is bound to.

            - `type: optional "aws"`

              default: aws

            - `account_id: string`

            - `signed_principal: string`

              The AWS-signed ARN of the IAM principal that requested the token.

          - `Azure object`

            Asserting party: the Azure subscription the organization is bound to.

            - `type: optional "azure"`

              default: azure

            - `subscription_id: string`

          - `Gcp object`

            Asserting party: the GCP project the organization is bound to.

            - `type: optional "gcp"`

              default: gcp

            - `project_number: string`

          - `Oidc object`

            Asserting party: a customer-registered OIDC federation issuer.

            - `type: optional "oidc"`

              default: oidc

            - `issuer: optional string or null`

              The federation issuer's URL. Null when the presented credential failed verification.

        - `ip_address: optional string or null`

        - `subject: optional string or null`

          The provider's verified identifier for the caller; its form depends on the provider.

        - `user_agent: optional string or null`

      - `AttestedDeviceActor object`

        An attested mobile device authenticated via Apple App Attest.

        - `type: optional "attested_device_actor"`

          default: attested_device_actor

        - `external_client_id: string`

        - `kid_hash: string`

        - `ip_address: optional string or null`

        - `user_agent: optional string or null`

    - `id: optional string`

      Unique identifier for the activity e.g. 'activity_abcd1234'

    - `created_at: optional string`

      When this activity occurred.

      format: date-time

    - `marketplace_id: optional string or null`

      Identifier of the marketplace the plugin was installed from.

    - `organization_id: optional string or null`

      Organization ID this activity is associated with

    - `organization_uuid: optional string or null`

      Organization UUID where the activity occurred. Null when the activity is not tied to an organization (for example, login and logout events or calls to the Compliance API).

    - `plugin_id: optional string or null`

      Identifier of the plugin that was enabled.

    - `plugin_name: optional string or null`

      Name of the plugin that was enabled.

  - `PluginInstallationPreferenceUpdated object`

    An org admin changed the installation preference for a plugin.

    - `type: optional "plugin_installation_preference_updated"`

      default: plugin_installation_preference_updated

    - `actor: APIActor or UserActor or UnauthenticatedUserActor or 9 more`

      - `APIActor object`

        - `type: optional "api_actor"`

          default: api_actor

        - `api_key_id: string`

        - `ip_address: string`

        - `user_agent: string`

      - `UserActor object`

        - `type: optional "user_actor"`

          default: user_actor

        - `email_address: string`

          format: email

        - `ip_address: string`

        - `user_agent: string`

        - `user_id: string`

      - `UnauthenticatedUserActor object`

        - `type: optional "unauthenticated_user_actor"`

          default: unauthenticated_user_actor

        - `ip_address: string`

        - `user_agent: string`

        - `unauthenticated_email_address: optional string or null`

          format: email

      - `AnthropicActor object`

        - `type: optional "anthropic_actor"`

          default: anthropic_actor

        - `email_address: optional string or null`

          format: email

      - `SystemActor object`

        Automated background processing performed by Anthropic systems, acting
        without a user or customer credential.

        - `type: optional "system_actor"`

          default: system_actor

        - `service: optional string or null`

          Name of the automated process that performed the action, when known.

      - `AgentActor object`

        An agent acting under its own identity rather than a user's.

        - `type: optional "agent_actor"`

          default: agent_actor

        - `agent_id: string`

          The agent's ID, such as "cagt_01HX...".

      - `AdminAPIKeyActor object`

        - `type: optional "admin_api_key_actor"`

          default: admin_api_key_actor

        - `admin_api_key_id: string`

        - `ip_address: string`

        - `user_agent: string`

      - `ServiceAccountActor object`

        - `type: optional "service_account_actor"`

          default: service_account_actor

        - `ip_address: string`

        - `service_account_id: string`

        - `user_agent: string`

      - `ScimDirectorySyncActor object`

        - `type: optional "scim_directory_sync_actor"`

          default: scim_directory_sync_actor

        - `directory_id: string`

        - `workos_event_id: string`

        - `idp_connection_type: optional string or null`

      - `FederatedIdentityActor object`

        A federated external workload authenticated via a verified OIDC token.

        Carries the verified issuer, subject, and audience claims from the
        presented JWT.

        - `type: optional "federated_identity_actor"`

          default: federated_identity_actor

        - `issuer: string`

        - `subject: string`

        - `audience: optional array of string`

        - `ip_address: optional string or null`

        - `user_agent: optional string or null`

      - `FederatedActor object`

        An external identity asserted by a trusted provider — a cloud-provider
        gateway or a customer-registered federation issuer — acting without an
        Anthropic-provisioned account or service account.

        - `type: optional "federated_actor"`

          default: federated_actor

        - `provider: Aws or Azure or Gcp or Oidc`

          - `Aws object`

            Asserting party: the AWS account the organization is bound to.

            - `type: optional "aws"`

              default: aws

            - `account_id: string`

            - `signed_principal: string`

              The AWS-signed ARN of the IAM principal that requested the token.

          - `Azure object`

            Asserting party: the Azure subscription the organization is bound to.

            - `type: optional "azure"`

              default: azure

            - `subscription_id: string`

          - `Gcp object`

            Asserting party: the GCP project the organization is bound to.

            - `type: optional "gcp"`

              default: gcp

            - `project_number: string`

          - `Oidc object`

            Asserting party: a customer-registered OIDC federation issuer.

            - `type: optional "oidc"`

              default: oidc

            - `issuer: optional string or null`

              The federation issuer's URL. Null when the presented credential failed verification.

        - `ip_address: optional string or null`

        - `subject: optional string or null`

          The provider's verified identifier for the caller; its form depends on the provider.

        - `user_agent: optional string or null`

      - `AttestedDeviceActor object`

        An attested mobile device authenticated via Apple App Attest.

        - `type: optional "attested_device_actor"`

          default: attested_device_actor

        - `external_client_id: string`

        - `kid_hash: string`

        - `ip_address: optional string or null`

        - `user_agent: optional string or null`

    - `marketplace_id: string`

      Marketplace ID

    - `plugin_name: string`

      Plugin name

    - `id: optional string`

      Unique identifier for the activity e.g. 'activity_abcd1234'

    - `action: optional string or null`

      Action taken (e.g. 'deleted' for clearing an override)

    - `attestations: optional array of object`

      Legal attestations given with this change, such as "safe_for_phi"; empty when the request carried none.

      - `type: string`

        Attestation type, such as "safe_for_phi" (acceptance of the HIPAA notice shown for the change).

      - `content_hash: string`

        Digest of the legal text that was accepted, identifying its version, as the actor's client reported it (not verified against a known document).

    - `created_at: optional string`

      When this activity occurred.

      format: date-time

    - `group_id: optional string or null`

      Tagged group ID for group-level overrides (null for org-level)

    - `group_name: optional string or null`

      Group name for group-level overrides

    - `installation_preference: optional string or null`

      New installation preference value (set only when action is an update; null for delete actions)

    - `organization_id: optional string or null`

      Organization ID this activity is associated with

    - `organization_uuid: optional string or null`

      Organization UUID where the activity occurred. Null when the activity is not tied to an organization (for example, login and logout events or calls to the Compliance API).

    - `plugin_id: optional string or null`

      Identifier of the plugin that had this name in this marketplace when the change was made. May be null or absent on activities recorded before this field was introduced, or when the plugin could not be found, for example because it had already been deleted.

    - `previous_installation_preference: optional string or null`

      Installation preference value before this change, at the same level (organization or group); absent when none was set before

  - `ClaudePluginReplaced object`

    Plugin was replaced.

    - `type: optional "claude_plugin_replaced"`

      default: claude_plugin_replaced

    - `actor: APIActor or UserActor or UnauthenticatedUserActor or 9 more`

      - `APIActor object`

        - `type: optional "api_actor"`

          default: api_actor

        - `api_key_id: string`

        - `ip_address: string`

        - `user_agent: string`

      - `UserActor object`

        - `type: optional "user_actor"`

          default: user_actor

        - `email_address: string`

          format: email

        - `ip_address: string`

        - `user_agent: string`

        - `user_id: string`

      - `UnauthenticatedUserActor object`

        - `type: optional "unauthenticated_user_actor"`

          default: unauthenticated_user_actor

        - `ip_address: string`

        - `user_agent: string`

        - `unauthenticated_email_address: optional string or null`

          format: email

      - `AnthropicActor object`

        - `type: optional "anthropic_actor"`

          default: anthropic_actor

        - `email_address: optional string or null`

          format: email

      - `SystemActor object`

        Automated background processing performed by Anthropic systems, acting
        without a user or customer credential.

        - `type: optional "system_actor"`

          default: system_actor

        - `service: optional string or null`

          Name of the automated process that performed the action, when known.

      - `AgentActor object`

        An agent acting under its own identity rather than a user's.

        - `type: optional "agent_actor"`

          default: agent_actor

        - `agent_id: string`

          The agent's ID, such as "cagt_01HX...".

      - `AdminAPIKeyActor object`

        - `type: optional "admin_api_key_actor"`

          default: admin_api_key_actor

        - `admin_api_key_id: string`

        - `ip_address: string`

        - `user_agent: string`

      - `ServiceAccountActor object`

        - `type: optional "service_account_actor"`

          default: service_account_actor

        - `ip_address: string`

        - `service_account_id: string`

        - `user_agent: string`

      - `ScimDirectorySyncActor object`

        - `type: optional "scim_directory_sync_actor"`

          default: scim_directory_sync_actor

        - `directory_id: string`

        - `workos_event_id: string`

        - `idp_connection_type: optional string or null`

      - `FederatedIdentityActor object`

        A federated external workload authenticated via a verified OIDC token.

        Carries the verified issuer, subject, and audience claims from the
        presented JWT.

        - `type: optional "federated_identity_actor"`

          default: federated_identity_actor

        - `issuer: string`

        - `subject: string`

        - `audience: optional array of string`

        - `ip_address: optional string or null`

        - `user_agent: optional string or null`

      - `FederatedActor object`

        An external identity asserted by a trusted provider — a cloud-provider
        gateway or a customer-registered federation issuer — acting without an
        Anthropic-provisioned account or service account.

        - `type: optional "federated_actor"`

          default: federated_actor

        - `provider: Aws or Azure or Gcp or Oidc`

          - `Aws object`

            Asserting party: the AWS account the organization is bound to.

            - `type: optional "aws"`

              default: aws

            - `account_id: string`

            - `signed_principal: string`

              The AWS-signed ARN of the IAM principal that requested the token.

          - `Azure object`

            Asserting party: the Azure subscription the organization is bound to.

            - `type: optional "azure"`

              default: azure

            - `subscription_id: string`

          - `Gcp object`

            Asserting party: the GCP project the organization is bound to.

            - `type: optional "gcp"`

              default: gcp

            - `project_number: string`

          - `Oidc object`

            Asserting party: a customer-registered OIDC federation issuer.

            - `type: optional "oidc"`

              default: oidc

            - `issuer: optional string or null`

              The federation issuer's URL. Null when the presented credential failed verification.

        - `ip_address: optional string or null`

        - `subject: optional string or null`

          The provider's verified identifier for the caller; its form depends on the provider.

        - `user_agent: optional string or null`

      - `AttestedDeviceActor object`

        An attested mobile device authenticated via Apple App Attest.

        - `type: optional "attested_device_actor"`

          default: attested_device_actor

        - `external_client_id: string`

        - `kid_hash: string`

        - `ip_address: optional string or null`

        - `user_agent: optional string or null`

    - `id: optional string`

      Unique identifier for the activity e.g. 'activity_abcd1234'

    - `created_at: optional string`

      When this activity occurred.

      format: date-time

    - `organization_id: optional string or null`

      Organization ID this activity is associated with

    - `organization_uuid: optional string or null`

      Organization UUID where the activity occurred. Null when the activity is not tied to an organization (for example, login and logout events or calls to the Compliance API).

    - `plugin_id: optional string or null`

    - `plugin_name: optional string or null`

  - `ClaudePluginSecurityScanCompleted object`

    A security scan of a plugin completed and produced a verdict.

    - `type: optional "claude_plugin_security_scan_completed"`

      default: claude_plugin_security_scan_completed

    - `actor: APIActor or UserActor or UnauthenticatedUserActor or 9 more`

      - `APIActor object`

        - `type: optional "api_actor"`

          default: api_actor

        - `api_key_id: string`

        - `ip_address: string`

        - `user_agent: string`

      - `UserActor object`

        - `type: optional "user_actor"`

          default: user_actor

        - `email_address: string`

          format: email

        - `ip_address: string`

        - `user_agent: string`

        - `user_id: string`

      - `UnauthenticatedUserActor object`

        - `type: optional "unauthenticated_user_actor"`

          default: unauthenticated_user_actor

        - `ip_address: string`

        - `user_agent: string`

        - `unauthenticated_email_address: optional string or null`

          format: email

      - `AnthropicActor object`

        - `type: optional "anthropic_actor"`

          default: anthropic_actor

        - `email_address: optional string or null`

          format: email

      - `SystemActor object`

        Automated background processing performed by Anthropic systems, acting
        without a user or customer credential.

        - `type: optional "system_actor"`

          default: system_actor

        - `service: optional string or null`

          Name of the automated process that performed the action, when known.

      - `AgentActor object`

        An agent acting under its own identity rather than a user's.

        - `type: optional "agent_actor"`

          default: agent_actor

        - `agent_id: string`

          The agent's ID, such as "cagt_01HX...".

      - `AdminAPIKeyActor object`

        - `type: optional "admin_api_key_actor"`

          default: admin_api_key_actor

        - `admin_api_key_id: string`

        - `ip_address: string`

        - `user_agent: string`

      - `ServiceAccountActor object`

        - `type: optional "service_account_actor"`

          default: service_account_actor

        - `ip_address: string`

        - `service_account_id: string`

        - `user_agent: string`

      - `ScimDirectorySyncActor object`

        - `type: optional "scim_directory_sync_actor"`

          default: scim_directory_sync_actor

        - `directory_id: string`

        - `workos_event_id: string`

        - `idp_connection_type: optional string or null`

      - `FederatedIdentityActor object`

        A federated external workload authenticated via a verified OIDC token.

        Carries the verified issuer, subject, and audience claims from the
        presented JWT.

        - `type: optional "federated_identity_actor"`

          default: federated_identity_actor

        - `issuer: string`

        - `subject: string`

        - `audience: optional array of string`

        - `ip_address: optional string or null`

        - `user_agent: optional string or null`

      - `FederatedActor object`

        An external identity asserted by a trusted provider — a cloud-provider
        gateway or a customer-registered federation issuer — acting without an
        Anthropic-provisioned account or service account.

        - `type: optional "federated_actor"`

          default: federated_actor

        - `provider: Aws or Azure or Gcp or Oidc`

          - `Aws object`

            Asserting party: the AWS account the organization is bound to.

            - `type: optional "aws"`

              default: aws

            - `account_id: string`

            - `signed_principal: string`

              The AWS-signed ARN of the IAM principal that requested the token.

          - `Azure object`

            Asserting party: the Azure subscription the organization is bound to.

            - `type: optional "azure"`

              default: azure

            - `subscription_id: string`

          - `Gcp object`

            Asserting party: the GCP project the organization is bound to.

            - `type: optional "gcp"`

              default: gcp

            - `project_number: string`

          - `Oidc object`

            Asserting party: a customer-registered OIDC federation issuer.

            - `type: optional "oidc"`

              default: oidc

            - `issuer: optional string or null`

              The federation issuer's URL. Null when the presented credential failed verification.

        - `ip_address: optional string or null`

        - `subject: optional string or null`

          The provider's verified identifier for the caller; its form depends on the provider.

        - `user_agent: optional string or null`

      - `AttestedDeviceActor object`

        An attested mobile device authenticated via Apple App Attest.

        - `type: optional "attested_device_actor"`

          default: attested_device_actor

        - `external_client_id: string`

        - `kid_hash: string`

        - `ip_address: optional string or null`

        - `user_agent: optional string or null`

    - `scan_id: string`

      Identifier of the security scan.

    - `verdict: "fail" or "pass" or "unknown" or 2 more`

      Verdict the scan produced.

      - `"fail"`

      - `"pass"`

      - `"unknown"`

      - `"unspecified"`

      - `"warn"`

    - `id: optional string`

      Unique identifier for the activity e.g. 'activity_abcd1234'

    - `created_at: optional string`

      When this activity occurred.

      format: date-time

    - `organization_id: optional string or null`

      Organization ID this activity is associated with

    - `organization_uuid: optional string or null`

      Organization UUID where the activity occurred. Null when the activity is not tied to an organization (for example, login and logout events or calls to the Compliance API).

    - `plugin_id: optional string or null`

      Identifier of the plugin that was scanned.

    - `plugin_name: optional string or null`

      Name of the plugin that was scanned.

    - `plugin_version: optional string or null`

      Version of the plugin that was scanned.

  - `ClaudePluginUpdated object`

    Plugin was updated.

    - `type: optional "claude_plugin_updated"`

      default: claude_plugin_updated

    - `actor: APIActor or UserActor or UnauthenticatedUserActor or 9 more`

      - `APIActor object`

        - `type: optional "api_actor"`

          default: api_actor

        - `api_key_id: string`

        - `ip_address: string`

        - `user_agent: string`

      - `UserActor object`

        - `type: optional "user_actor"`

          default: user_actor

        - `email_address: string`

          format: email

        - `ip_address: string`

        - `user_agent: string`

        - `user_id: string`

      - `UnauthenticatedUserActor object`

        - `type: optional "unauthenticated_user_actor"`

          default: unauthenticated_user_actor

        - `ip_address: string`

        - `user_agent: string`

        - `unauthenticated_email_address: optional string or null`

          format: email

      - `AnthropicActor object`

        - `type: optional "anthropic_actor"`

          default: anthropic_actor

        - `email_address: optional string or null`

          format: email

      - `SystemActor object`

        Automated background processing performed by Anthropic systems, acting
        without a user or customer credential.

        - `type: optional "system_actor"`

          default: system_actor

        - `service: optional string or null`

          Name of the automated process that performed the action, when known.

      - `AgentActor object`

        An agent acting under its own identity rather than a user's.

        - `type: optional "agent_actor"`

          default: agent_actor

        - `agent_id: string`

          The agent's ID, such as "cagt_01HX...".

      - `AdminAPIKeyActor object`

        - `type: optional "admin_api_key_actor"`

          default: admin_api_key_actor

        - `admin_api_key_id: string`

        - `ip_address: string`

        - `user_agent: string`

      - `ServiceAccountActor object`

        - `type: optional "service_account_actor"`

          default: service_account_actor

        - `ip_address: string`

        - `service_account_id: string`

        - `user_agent: string`

      - `ScimDirectorySyncActor object`

        - `type: optional "scim_directory_sync_actor"`

          default: scim_directory_sync_actor

        - `directory_id: string`

        - `workos_event_id: string`

        - `idp_connection_type: optional string or null`

      - `FederatedIdentityActor object`

        A federated external workload authenticated via a verified OIDC token.

        Carries the verified issuer, subject, and audience claims from the
        presented JWT.

        - `type: optional "federated_identity_actor"`

          default: federated_identity_actor

        - `issuer: string`

        - `subject: string`

        - `audience: optional array of string`

        - `ip_address: optional string or null`

        - `user_agent: optional string or null`

      - `FederatedActor object`

        An external identity asserted by a trusted provider — a cloud-provider
        gateway or a customer-registered federation issuer — acting without an
        Anthropic-provisioned account or service account.

        - `type: optional "federated_actor"`

          default: federated_actor

        - `provider: Aws or Azure or Gcp or Oidc`

          - `Aws object`

            Asserting party: the AWS account the organization is bound to.

            - `type: optional "aws"`

              default: aws

            - `account_id: string`

            - `signed_principal: string`

              The AWS-signed ARN of the IAM principal that requested the token.

          - `Azure object`

            Asserting party: the Azure subscription the organization is bound to.

            - `type: optional "azure"`

              default: azure

            - `subscription_id: string`

          - `Gcp object`

            Asserting party: the GCP project the organization is bound to.

            - `type: optional "gcp"`

              default: gcp

            - `project_number: string`

          - `Oidc object`

            Asserting party: a customer-registered OIDC federation issuer.

            - `type: optional "oidc"`

              default: oidc

            - `issuer: optional string or null`

              The federation issuer's URL. Null when the presented credential failed verification.

        - `ip_address: optional string or null`

        - `subject: optional string or null`

          The provider's verified identifier for the caller; its form depends on the provider.

        - `user_agent: optional string or null`

      - `AttestedDeviceActor object`

        An attested mobile device authenticated via Apple App Attest.

        - `type: optional "attested_device_actor"`

          default: attested_device_actor

        - `external_client_id: string`

        - `kid_hash: string`

        - `ip_address: optional string or null`

        - `user_agent: optional string or null`

    - `id: optional string`

      Unique identifier for the activity e.g. 'activity_abcd1234'

    - `created_at: optional string`

      When this activity occurred.

      format: date-time

    - `organization_id: optional string or null`

      Organization ID this activity is associated with

    - `organization_uuid: optional string or null`

      Organization UUID where the activity occurred. Null when the activity is not tied to an organization (for example, login and logout events or calls to the Compliance API).

    - `plugin_id: optional string or null`

    - `plugin_name: optional string or null`

  - `PrepaidAutoRechargeDisabled object`

    Auto-recharge was disabled for API prepaid org.

    - `type: optional "prepaid_auto_recharge_disabled"`

      default: prepaid_auto_recharge_disabled

    - `actor: APIActor or UserActor or UnauthenticatedUserActor or 9 more`

      - `APIActor object`

        - `type: optional "api_actor"`

          default: api_actor

        - `api_key_id: string`

        - `ip_address: string`

        - `user_agent: string`

      - `UserActor object`

        - `type: optional "user_actor"`

          default: user_actor

        - `email_address: string`

          format: email

        - `ip_address: string`

        - `user_agent: string`

        - `user_id: string`

      - `UnauthenticatedUserActor object`

        - `type: optional "unauthenticated_user_actor"`

          default: unauthenticated_user_actor

        - `ip_address: string`

        - `user_agent: string`

        - `unauthenticated_email_address: optional string or null`

          format: email

      - `AnthropicActor object`

        - `type: optional "anthropic_actor"`

          default: anthropic_actor

        - `email_address: optional string or null`

          format: email

      - `SystemActor object`

        Automated background processing performed by Anthropic systems, acting
        without a user or customer credential.

        - `type: optional "system_actor"`

          default: system_actor

        - `service: optional string or null`

          Name of the automated process that performed the action, when known.

      - `AgentActor object`

        An agent acting under its own identity rather than a user's.

        - `type: optional "agent_actor"`

          default: agent_actor

        - `agent_id: string`

          The agent's ID, such as "cagt_01HX...".

      - `AdminAPIKeyActor object`

        - `type: optional "admin_api_key_actor"`

          default: admin_api_key_actor

        - `admin_api_key_id: string`

        - `ip_address: string`

        - `user_agent: string`

      - `ServiceAccountActor object`

        - `type: optional "service_account_actor"`

          default: service_account_actor

        - `ip_address: string`

        - `service_account_id: string`

        - `user_agent: string`

      - `ScimDirectorySyncActor object`

        - `type: optional "scim_directory_sync_actor"`

          default: scim_directory_sync_actor

        - `directory_id: string`

        - `workos_event_id: string`

        - `idp_connection_type: optional string or null`

      - `FederatedIdentityActor object`

        A federated external workload authenticated via a verified OIDC token.

        Carries the verified issuer, subject, and audience claims from the
        presented JWT.

        - `type: optional "federated_identity_actor"`

          default: federated_identity_actor

        - `issuer: string`

        - `subject: string`

        - `audience: optional array of string`

        - `ip_address: optional string or null`

        - `user_agent: optional string or null`

      - `FederatedActor object`

        An external identity asserted by a trusted provider — a cloud-provider
        gateway or a customer-registered federation issuer — acting without an
        Anthropic-provisioned account or service account.

        - `type: optional "federated_actor"`

          default: federated_actor

        - `provider: Aws or Azure or Gcp or Oidc`

          - `Aws object`

            Asserting party: the AWS account the organization is bound to.

            - `type: optional "aws"`

              default: aws

            - `account_id: string`

            - `signed_principal: string`

              The AWS-signed ARN of the IAM principal that requested the token.

          - `Azure object`

            Asserting party: the Azure subscription the organization is bound to.

            - `type: optional "azure"`

              default: azure

            - `subscription_id: string`

          - `Gcp object`

            Asserting party: the GCP project the organization is bound to.

            - `type: optional "gcp"`

              default: gcp

            - `project_number: string`

          - `Oidc object`

            Asserting party: a customer-registered OIDC federation issuer.

            - `type: optional "oidc"`

              default: oidc

            - `issuer: optional string or null`

              The federation issuer's URL. Null when the presented credential failed verification.

        - `ip_address: optional string or null`

        - `subject: optional string or null`

          The provider's verified identifier for the caller; its form depends on the provider.

        - `user_agent: optional string or null`

      - `AttestedDeviceActor object`

        An attested mobile device authenticated via Apple App Attest.

        - `type: optional "attested_device_actor"`

          default: attested_device_actor

        - `external_client_id: string`

        - `kid_hash: string`

        - `ip_address: optional string or null`

        - `user_agent: optional string or null`

    - `id: optional string`

      Unique identifier for the activity e.g. 'activity_abcd1234'

    - `created_at: optional string`

      When this activity occurred.

      format: date-time

    - `organization_id: optional string or null`

      Organization ID this activity is associated with

    - `organization_uuid: optional string or null`

      Organization UUID where the activity occurred. Null when the activity is not tied to an organization (for example, login and logout events or calls to the Compliance API).

  - `PrepaidAutoRechargeUpdated object`

    Auto-recharge settings were updated for API prepaid org.

    - `type: optional "prepaid_auto_recharge_updated"`

      default: prepaid_auto_recharge_updated

    - `actor: APIActor or UserActor or UnauthenticatedUserActor or 9 more`

      - `APIActor object`

        - `type: optional "api_actor"`

          default: api_actor

        - `api_key_id: string`

        - `ip_address: string`

        - `user_agent: string`

      - `UserActor object`

        - `type: optional "user_actor"`

          default: user_actor

        - `email_address: string`

          format: email

        - `ip_address: string`

        - `user_agent: string`

        - `user_id: string`

      - `UnauthenticatedUserActor object`

        - `type: optional "unauthenticated_user_actor"`

          default: unauthenticated_user_actor

        - `ip_address: string`

        - `user_agent: string`

        - `unauthenticated_email_address: optional string or null`

          format: email

      - `AnthropicActor object`

        - `type: optional "anthropic_actor"`

          default: anthropic_actor

        - `email_address: optional string or null`

          format: email

      - `SystemActor object`

        Automated background processing performed by Anthropic systems, acting
        without a user or customer credential.

        - `type: optional "system_actor"`

          default: system_actor

        - `service: optional string or null`

          Name of the automated process that performed the action, when known.

      - `AgentActor object`

        An agent acting under its own identity rather than a user's.

        - `type: optional "agent_actor"`

          default: agent_actor

        - `agent_id: string`

          The agent's ID, such as "cagt_01HX...".

      - `AdminAPIKeyActor object`

        - `type: optional "admin_api_key_actor"`

          default: admin_api_key_actor

        - `admin_api_key_id: string`

        - `ip_address: string`

        - `user_agent: string`

      - `ServiceAccountActor object`

        - `type: optional "service_account_actor"`

          default: service_account_actor

        - `ip_address: string`

        - `service_account_id: string`

        - `user_agent: string`

      - `ScimDirectorySyncActor object`

        - `type: optional "scim_directory_sync_actor"`

          default: scim_directory_sync_actor

        - `directory_id: string`

        - `workos_event_id: string`

        - `idp_connection_type: optional string or null`

      - `FederatedIdentityActor object`

        A federated external workload authenticated via a verified OIDC token.

        Carries the verified issuer, subject, and audience claims from the
        presented JWT.

        - `type: optional "federated_identity_actor"`

          default: federated_identity_actor

        - `issuer: string`

        - `subject: string`

        - `audience: optional array of string`

        - `ip_address: optional string or null`

        - `user_agent: optional string or null`

      - `FederatedActor object`

        An external identity asserted by a trusted provider — a cloud-provider
        gateway or a customer-registered federation issuer — acting without an
        Anthropic-provisioned account or service account.

        - `type: optional "federated_actor"`

          default: federated_actor

        - `provider: Aws or Azure or Gcp or Oidc`

          - `Aws object`

            Asserting party: the AWS account the organization is bound to.

            - `type: optional "aws"`

              default: aws

            - `account_id: string`

            - `signed_principal: string`

              The AWS-signed ARN of the IAM principal that requested the token.

          - `Azure object`

            Asserting party: the Azure subscription the organization is bound to.

            - `type: optional "azure"`

              default: azure

            - `subscription_id: string`

          - `Gcp object`

            Asserting party: the GCP project the organization is bound to.

            - `type: optional "gcp"`

              default: gcp

            - `project_number: string`

          - `Oidc object`

            Asserting party: a customer-registered OIDC federation issuer.

            - `type: optional "oidc"`

              default: oidc

            - `issuer: optional string or null`

              The federation issuer's URL. Null when the presented credential failed verification.

        - `ip_address: optional string or null`

        - `subject: optional string or null`

          The provider's verified identifier for the caller; its form depends on the provider.

        - `user_agent: optional string or null`

      - `AttestedDeviceActor object`

        An attested mobile device authenticated via Apple App Attest.

        - `type: optional "attested_device_actor"`

          default: attested_device_actor

        - `external_client_id: string`

        - `kid_hash: string`

        - `ip_address: optional string or null`

        - `user_agent: optional string or null`

    - `id: optional string`

      Unique identifier for the activity e.g. 'activity_abcd1234'

    - `created_at: optional string`

      When this activity occurred.

      format: date-time

    - `organization_id: optional string or null`

      Organization ID this activity is associated with

    - `organization_uuid: optional string or null`

      Organization UUID where the activity occurred. Null when the activity is not tied to an organization (for example, login and logout events or calls to the Compliance API).

    - `target_amount: optional number or null`

      Target recharge amount in minor units.

    - `threshold_amount: optional number or null`

      Threshold amount to trigger recharge in minor units.

  - `PrepaidExtraUsageAutoReloadDisabled object`

    Prepaid usage credit auto-reload was disabled.

    - `type: optional "prepaid_extra_usage_auto_reload_disabled"`

      default: prepaid_extra_usage_auto_reload_disabled

    - `actor: APIActor or UserActor or UnauthenticatedUserActor or 9 more`

      - `APIActor object`

        - `type: optional "api_actor"`

          default: api_actor

        - `api_key_id: string`

        - `ip_address: string`

        - `user_agent: string`

      - `UserActor object`

        - `type: optional "user_actor"`

          default: user_actor

        - `email_address: string`

          format: email

        - `ip_address: string`

        - `user_agent: string`

        - `user_id: string`

      - `UnauthenticatedUserActor object`

        - `type: optional "unauthenticated_user_actor"`

          default: unauthenticated_user_actor

        - `ip_address: string`

        - `user_agent: string`

        - `unauthenticated_email_address: optional string or null`

          format: email

      - `AnthropicActor object`

        - `type: optional "anthropic_actor"`

          default: anthropic_actor

        - `email_address: optional string or null`

          format: email

      - `SystemActor object`

        Automated background processing performed by Anthropic systems, acting
        without a user or customer credential.

        - `type: optional "system_actor"`

          default: system_actor

        - `service: optional string or null`

          Name of the automated process that performed the action, when known.

      - `AgentActor object`

        An agent acting under its own identity rather than a user's.

        - `type: optional "agent_actor"`

          default: agent_actor

        - `agent_id: string`

          The agent's ID, such as "cagt_01HX...".

      - `AdminAPIKeyActor object`

        - `type: optional "admin_api_key_actor"`

          default: admin_api_key_actor

        - `admin_api_key_id: string`

        - `ip_address: string`

        - `user_agent: string`

      - `ServiceAccountActor object`

        - `type: optional "service_account_actor"`

          default: service_account_actor

        - `ip_address: string`

        - `service_account_id: string`

        - `user_agent: string`

      - `ScimDirectorySyncActor object`

        - `type: optional "scim_directory_sync_actor"`

          default: scim_directory_sync_actor

        - `directory_id: string`

        - `workos_event_id: string`

        - `idp_connection_type: optional string or null`

      - `FederatedIdentityActor object`

        A federated external workload authenticated via a verified OIDC token.

        Carries the verified issuer, subject, and audience claims from the
        presented JWT.

        - `type: optional "federated_identity_actor"`

          default: federated_identity_actor

        - `issuer: string`

        - `subject: string`

        - `audience: optional array of string`

        - `ip_address: optional string or null`

        - `user_agent: optional string or null`

      - `FederatedActor object`

        An external identity asserted by a trusted provider — a cloud-provider
        gateway or a customer-registered federation issuer — acting without an
        Anthropic-provisioned account or service account.

        - `type: optional "federated_actor"`

          default: federated_actor

        - `provider: Aws or Azure or Gcp or Oidc`

          - `Aws object`

            Asserting party: the AWS account the organization is bound to.

            - `type: optional "aws"`

              default: aws

            - `account_id: string`

            - `signed_principal: string`

              The AWS-signed ARN of the IAM principal that requested the token.

          - `Azure object`

            Asserting party: the Azure subscription the organization is bound to.

            - `type: optional "azure"`

              default: azure

            - `subscription_id: string`

          - `Gcp object`

            Asserting party: the GCP project the organization is bound to.

            - `type: optional "gcp"`

              default: gcp

            - `project_number: string`

          - `Oidc object`

            Asserting party: a customer-registered OIDC federation issuer.

            - `type: optional "oidc"`

              default: oidc

            - `issuer: optional string or null`

              The federation issuer's URL. Null when the presented credential failed verification.

        - `ip_address: optional string or null`

        - `subject: optional string or null`

          The provider's verified identifier for the caller; its form depends on the provider.

        - `user_agent: optional string or null`

      - `AttestedDeviceActor object`

        An attested mobile device authenticated via Apple App Attest.

        - `type: optional "attested_device_actor"`

          default: attested_device_actor

        - `external_client_id: string`

        - `kid_hash: string`

        - `ip_address: optional string or null`

        - `user_agent: optional string or null`

    - `id: optional string`

      Unique identifier for the activity e.g. 'activity_abcd1234'

    - `created_at: optional string`

      When this activity occurred.

      format: date-time

    - `organization_id: optional string or null`

      Organization ID this activity is associated with

    - `organization_uuid: optional string or null`

      Organization UUID where the activity occurred. Null when the activity is not tied to an organization (for example, login and logout events or calls to the Compliance API).

  - `PrepaidExtraUsageAutoReloadEnabled object`

    Prepaid usage credit auto-reload was enabled.

    - `type: optional "prepaid_extra_usage_auto_reload_enabled"`

      default: prepaid_extra_usage_auto_reload_enabled

    - `actor: APIActor or UserActor or UnauthenticatedUserActor or 9 more`

      - `APIActor object`

        - `type: optional "api_actor"`

          default: api_actor

        - `api_key_id: string`

        - `ip_address: string`

        - `user_agent: string`

      - `UserActor object`

        - `type: optional "user_actor"`

          default: user_actor

        - `email_address: string`

          format: email

        - `ip_address: string`

        - `user_agent: string`

        - `user_id: string`

      - `UnauthenticatedUserActor object`

        - `type: optional "unauthenticated_user_actor"`

          default: unauthenticated_user_actor

        - `ip_address: string`

        - `user_agent: string`

        - `unauthenticated_email_address: optional string or null`

          format: email

      - `AnthropicActor object`

        - `type: optional "anthropic_actor"`

          default: anthropic_actor

        - `email_address: optional string or null`

          format: email

      - `SystemActor object`

        Automated background processing performed by Anthropic systems, acting
        without a user or customer credential.

        - `type: optional "system_actor"`

          default: system_actor

        - `service: optional string or null`

          Name of the automated process that performed the action, when known.

      - `AgentActor object`

        An agent acting under its own identity rather than a user's.

        - `type: optional "agent_actor"`

          default: agent_actor

        - `agent_id: string`

          The agent's ID, such as "cagt_01HX...".

      - `AdminAPIKeyActor object`

        - `type: optional "admin_api_key_actor"`

          default: admin_api_key_actor

        - `admin_api_key_id: string`

        - `ip_address: string`

        - `user_agent: string`

      - `ServiceAccountActor object`

        - `type: optional "service_account_actor"`

          default: service_account_actor

        - `ip_address: string`

        - `service_account_id: string`

        - `user_agent: string`

      - `ScimDirectorySyncActor object`

        - `type: optional "scim_directory_sync_actor"`

          default: scim_directory_sync_actor

        - `directory_id: string`

        - `workos_event_id: string`

        - `idp_connection_type: optional string or null`

      - `FederatedIdentityActor object`

        A federated external workload authenticated via a verified OIDC token.

        Carries the verified issuer, subject, and audience claims from the
        presented JWT.

        - `type: optional "federated_identity_actor"`

          default: federated_identity_actor

        - `issuer: string`

        - `subject: string`

        - `audience: optional array of string`

        - `ip_address: optional string or null`

        - `user_agent: optional string or null`

      - `FederatedActor object`

        An external identity asserted by a trusted provider — a cloud-provider
        gateway or a customer-registered federation issuer — acting without an
        Anthropic-provisioned account or service account.

        - `type: optional "federated_actor"`

          default: federated_actor

        - `provider: Aws or Azure or Gcp or Oidc`

          - `Aws object`

            Asserting party: the AWS account the organization is bound to.

            - `type: optional "aws"`

              default: aws

            - `account_id: string`

            - `signed_principal: string`

              The AWS-signed ARN of the IAM principal that requested the token.

          - `Azure object`

            Asserting party: the Azure subscription the organization is bound to.

            - `type: optional "azure"`

              default: azure

            - `subscription_id: string`

          - `Gcp object`

            Asserting party: the GCP project the organization is bound to.

            - `type: optional "gcp"`

              default: gcp

            - `project_number: string`

          - `Oidc object`

            Asserting party: a customer-registered OIDC federation issuer.

            - `type: optional "oidc"`

              default: oidc

            - `issuer: optional string or null`

              The federation issuer's URL. Null when the presented credential failed verification.

        - `ip_address: optional string or null`

        - `subject: optional string or null`

          The provider's verified identifier for the caller; its form depends on the provider.

        - `user_agent: optional string or null`

      - `AttestedDeviceActor object`

        An attested mobile device authenticated via Apple App Attest.

        - `type: optional "attested_device_actor"`

          default: attested_device_actor

        - `external_client_id: string`

        - `kid_hash: string`

        - `ip_address: optional string or null`

        - `user_agent: optional string or null`

    - `id: optional string`

      Unique identifier for the activity e.g. 'activity_abcd1234'

    - `created_at: optional string`

      When this activity occurred.

      format: date-time

    - `organization_id: optional string or null`

      Organization ID this activity is associated with

    - `organization_uuid: optional string or null`

      Organization UUID where the activity occurred. Null when the activity is not tied to an organization (for example, login and logout events or calls to the Compliance API).

  - `PrepaidExtraUsageAutoReloadSettingsUpdated object`

    Prepaid usage credit auto-reload settings were updated.

    - `type: optional "prepaid_extra_usage_auto_reload_settings_updated"`

      default: prepaid_extra_usage_auto_reload_settings_updated

    - `actor: APIActor or UserActor or UnauthenticatedUserActor or 9 more`

      - `APIActor object`

        - `type: optional "api_actor"`

          default: api_actor

        - `api_key_id: string`

        - `ip_address: string`

        - `user_agent: string`

      - `UserActor object`

        - `type: optional "user_actor"`

          default: user_actor

        - `email_address: string`

          format: email

        - `ip_address: string`

        - `user_agent: string`

        - `user_id: string`

      - `UnauthenticatedUserActor object`

        - `type: optional "unauthenticated_user_actor"`

          default: unauthenticated_user_actor

        - `ip_address: string`

        - `user_agent: string`

        - `unauthenticated_email_address: optional string or null`

          format: email

      - `AnthropicActor object`

        - `type: optional "anthropic_actor"`

          default: anthropic_actor

        - `email_address: optional string or null`

          format: email

      - `SystemActor object`

        Automated background processing performed by Anthropic systems, acting
        without a user or customer credential.

        - `type: optional "system_actor"`

          default: system_actor

        - `service: optional string or null`

          Name of the automated process that performed the action, when known.

      - `AgentActor object`

        An agent acting under its own identity rather than a user's.

        - `type: optional "agent_actor"`

          default: agent_actor

        - `agent_id: string`

          The agent's ID, such as "cagt_01HX...".

      - `AdminAPIKeyActor object`

        - `type: optional "admin_api_key_actor"`

          default: admin_api_key_actor

        - `admin_api_key_id: string`

        - `ip_address: string`

        - `user_agent: string`

      - `ServiceAccountActor object`

        - `type: optional "service_account_actor"`

          default: service_account_actor

        - `ip_address: string`

        - `service_account_id: string`

        - `user_agent: string`

      - `ScimDirectorySyncActor object`

        - `type: optional "scim_directory_sync_actor"`

          default: scim_directory_sync_actor

        - `directory_id: string`

        - `workos_event_id: string`

        - `idp_connection_type: optional string or null`

      - `FederatedIdentityActor object`

        A federated external workload authenticated via a verified OIDC token.

        Carries the verified issuer, subject, and audience claims from the
        presented JWT.

        - `type: optional "federated_identity_actor"`

          default: federated_identity_actor

        - `issuer: string`

        - `subject: string`

        - `audience: optional array of string`

        - `ip_address: optional string or null`

        - `user_agent: optional string or null`

      - `FederatedActor object`

        An external identity asserted by a trusted provider — a cloud-provider
        gateway or a customer-registered federation issuer — acting without an
        Anthropic-provisioned account or service account.

        - `type: optional "federated_actor"`

          default: federated_actor

        - `provider: Aws or Azure or Gcp or Oidc`

          - `Aws object`

            Asserting party: the AWS account the organization is bound to.

            - `type: optional "aws"`

              default: aws

            - `account_id: string`

            - `signed_principal: string`

              The AWS-signed ARN of the IAM principal that requested the token.

          - `Azure object`

            Asserting party: the Azure subscription the organization is bound to.

            - `type: optional "azure"`

              default: azure

            - `subscription_id: string`

          - `Gcp object`

            Asserting party: the GCP project the organization is bound to.

            - `type: optional "gcp"`

              default: gcp

            - `project_number: string`

          - `Oidc object`

            Asserting party: a customer-registered OIDC federation issuer.

            - `type: optional "oidc"`

              default: oidc

            - `issuer: optional string or null`

              The federation issuer's URL. Null when the presented credential failed verification.

        - `ip_address: optional string or null`

        - `subject: optional string or null`

          The provider's verified identifier for the caller; its form depends on the provider.

        - `user_agent: optional string or null`

      - `AttestedDeviceActor object`

        An attested mobile device authenticated via Apple App Attest.

        - `type: optional "attested_device_actor"`

          default: attested_device_actor

        - `external_client_id: string`

        - `kid_hash: string`

        - `ip_address: optional string or null`

        - `user_agent: optional string or null`

    - `id: optional string`

      Unique identifier for the activity e.g. 'activity_abcd1234'

    - `created_at: optional string`

      When this activity occurred.

      format: date-time

    - `organization_id: optional string or null`

      Organization ID this activity is associated with

    - `organization_uuid: optional string or null`

      Organization UUID where the activity occurred. Null when the activity is not tied to an organization (for example, login and logout events or calls to the Compliance API).

  - `PrimaryOwnerTransferred object`

    Primary owner role was transferred to another org member.

    - `type: optional "primary_owner_transferred"`

      default: primary_owner_transferred

    - `actor: APIActor or UserActor or UnauthenticatedUserActor or 9 more`

      - `APIActor object`

        - `type: optional "api_actor"`

          default: api_actor

        - `api_key_id: string`

        - `ip_address: string`

        - `user_agent: string`

      - `UserActor object`

        - `type: optional "user_actor"`

          default: user_actor

        - `email_address: string`

          format: email

        - `ip_address: string`

        - `user_agent: string`

        - `user_id: string`

      - `UnauthenticatedUserActor object`

        - `type: optional "unauthenticated_user_actor"`

          default: unauthenticated_user_actor

        - `ip_address: string`

        - `user_agent: string`

        - `unauthenticated_email_address: optional string or null`

          format: email

      - `AnthropicActor object`

        - `type: optional "anthropic_actor"`

          default: anthropic_actor

        - `email_address: optional string or null`

          format: email

      - `SystemActor object`

        Automated background processing performed by Anthropic systems, acting
        without a user or customer credential.

        - `type: optional "system_actor"`

          default: system_actor

        - `service: optional string or null`

          Name of the automated process that performed the action, when known.

      - `AgentActor object`

        An agent acting under its own identity rather than a user's.

        - `type: optional "agent_actor"`

          default: agent_actor

        - `agent_id: string`

          The agent's ID, such as "cagt_01HX...".

      - `AdminAPIKeyActor object`

        - `type: optional "admin_api_key_actor"`

          default: admin_api_key_actor

        - `admin_api_key_id: string`

        - `ip_address: string`

        - `user_agent: string`

      - `ServiceAccountActor object`

        - `type: optional "service_account_actor"`

          default: service_account_actor

        - `ip_address: string`

        - `service_account_id: string`

        - `user_agent: string`

      - `ScimDirectorySyncActor object`

        - `type: optional "scim_directory_sync_actor"`

          default: scim_directory_sync_actor

        - `directory_id: string`

        - `workos_event_id: string`

        - `idp_connection_type: optional string or null`

      - `FederatedIdentityActor object`

        A federated external workload authenticated via a verified OIDC token.

        Carries the verified issuer, subject, and audience claims from the
        presented JWT.

        - `type: optional "federated_identity_actor"`

          default: federated_identity_actor

        - `issuer: string`

        - `subject: string`

        - `audience: optional array of string`

        - `ip_address: optional string or null`

        - `user_agent: optional string or null`

      - `FederatedActor object`

        An external identity asserted by a trusted provider — a cloud-provider
        gateway or a customer-registered federation issuer — acting without an
        Anthropic-provisioned account or service account.

        - `type: optional "federated_actor"`

          default: federated_actor

        - `provider: Aws or Azure or Gcp or Oidc`

          - `Aws object`

            Asserting party: the AWS account the organization is bound to.

            - `type: optional "aws"`

              default: aws

            - `account_id: string`

            - `signed_principal: string`

              The AWS-signed ARN of the IAM principal that requested the token.

          - `Azure object`

            Asserting party: the Azure subscription the organization is bound to.

            - `type: optional "azure"`

              default: azure

            - `subscription_id: string`

          - `Gcp object`

            Asserting party: the GCP project the organization is bound to.

            - `type: optional "gcp"`

              default: gcp

            - `project_number: string`

          - `Oidc object`

            Asserting party: a customer-registered OIDC federation issuer.

            - `type: optional "oidc"`

              default: oidc

            - `issuer: optional string or null`

              The federation issuer's URL. Null when the presented credential failed verification.

        - `ip_address: optional string or null`

        - `subject: optional string or null`

          The provider's verified identifier for the caller; its form depends on the provider.

        - `user_agent: optional string or null`

      - `AttestedDeviceActor object`

        An attested mobile device authenticated via Apple App Attest.

        - `type: optional "attested_device_actor"`

          default: attested_device_actor

        - `external_client_id: string`

        - `kid_hash: string`

        - `ip_address: optional string or null`

        - `user_agent: optional string or null`

    - `new_owner_id: string`

      Tagged ID of the member who became the primary owner.

    - `previous_owner_id: string`

      Tagged ID of the member who was the primary owner before the transfer.

    - `id: optional string`

      Unique identifier for the activity e.g. 'activity_abcd1234'

    - `created_at: optional string`

      When this activity occurred.

      format: date-time

    - `organization_id: optional string or null`

      Organization ID this activity is associated with

    - `organization_uuid: optional string or null`

      Organization UUID where the activity occurred. Null when the activity is not tied to an organization (for example, login and logout events or calls to the Compliance API).

  - `ClaudeProjectArchived object`

    A Claude project was archived.

    - `type: optional "claude_project_archived"`

      default: claude_project_archived

    - `actor: APIActor or UserActor or UnauthenticatedUserActor or 9 more`

      - `APIActor object`

        - `type: optional "api_actor"`

          default: api_actor

        - `api_key_id: string`

        - `ip_address: string`

        - `user_agent: string`

      - `UserActor object`

        - `type: optional "user_actor"`

          default: user_actor

        - `email_address: string`

          format: email

        - `ip_address: string`

        - `user_agent: string`

        - `user_id: string`

      - `UnauthenticatedUserActor object`

        - `type: optional "unauthenticated_user_actor"`

          default: unauthenticated_user_actor

        - `ip_address: string`

        - `user_agent: string`

        - `unauthenticated_email_address: optional string or null`

          format: email

      - `AnthropicActor object`

        - `type: optional "anthropic_actor"`

          default: anthropic_actor

        - `email_address: optional string or null`

          format: email

      - `SystemActor object`

        Automated background processing performed by Anthropic systems, acting
        without a user or customer credential.

        - `type: optional "system_actor"`

          default: system_actor

        - `service: optional string or null`

          Name of the automated process that performed the action, when known.

      - `AgentActor object`

        An agent acting under its own identity rather than a user's.

        - `type: optional "agent_actor"`

          default: agent_actor

        - `agent_id: string`

          The agent's ID, such as "cagt_01HX...".

      - `AdminAPIKeyActor object`

        - `type: optional "admin_api_key_actor"`

          default: admin_api_key_actor

        - `admin_api_key_id: string`

        - `ip_address: string`

        - `user_agent: string`

      - `ServiceAccountActor object`

        - `type: optional "service_account_actor"`

          default: service_account_actor

        - `ip_address: string`

        - `service_account_id: string`

        - `user_agent: string`

      - `ScimDirectorySyncActor object`

        - `type: optional "scim_directory_sync_actor"`

          default: scim_directory_sync_actor

        - `directory_id: string`

        - `workos_event_id: string`

        - `idp_connection_type: optional string or null`

      - `FederatedIdentityActor object`

        A federated external workload authenticated via a verified OIDC token.

        Carries the verified issuer, subject, and audience claims from the
        presented JWT.

        - `type: optional "federated_identity_actor"`

          default: federated_identity_actor

        - `issuer: string`

        - `subject: string`

        - `audience: optional array of string`

        - `ip_address: optional string or null`

        - `user_agent: optional string or null`

      - `FederatedActor object`

        An external identity asserted by a trusted provider — a cloud-provider
        gateway or a customer-registered federation issuer — acting without an
        Anthropic-provisioned account or service account.

        - `type: optional "federated_actor"`

          default: federated_actor

        - `provider: Aws or Azure or Gcp or Oidc`

          - `Aws object`

            Asserting party: the AWS account the organization is bound to.

            - `type: optional "aws"`

              default: aws

            - `account_id: string`

            - `signed_principal: string`

              The AWS-signed ARN of the IAM principal that requested the token.

          - `Azure object`

            Asserting party: the Azure subscription the organization is bound to.

            - `type: optional "azure"`

              default: azure

            - `subscription_id: string`

          - `Gcp object`

            Asserting party: the GCP project the organization is bound to.

            - `type: optional "gcp"`

              default: gcp

            - `project_number: string`

          - `Oidc object`

            Asserting party: a customer-registered OIDC federation issuer.

            - `type: optional "oidc"`

              default: oidc

            - `issuer: optional string or null`

              The federation issuer's URL. Null when the presented credential failed verification.

        - `ip_address: optional string or null`

        - `subject: optional string or null`

          The provider's verified identifier for the caller; its form depends on the provider.

        - `user_agent: optional string or null`

      - `AttestedDeviceActor object`

        An attested mobile device authenticated via Apple App Attest.

        - `type: optional "attested_device_actor"`

          default: attested_device_actor

        - `external_client_id: string`

        - `kid_hash: string`

        - `ip_address: optional string or null`

        - `user_agent: optional string or null`

    - `claude_project_id: string`

      Tagged ID of the project that was archived, e.g. "claude_proj_01HX...".

    - `id: optional string`

      Unique identifier for the activity e.g. 'activity_abcd1234'

    - `created_at: optional string`

      When this activity occurred.

      format: date-time

    - `organization_id: optional string or null`

      Organization ID this activity is associated with

    - `organization_uuid: optional string or null`

      Organization UUID where the activity occurred. Null when the activity is not tied to an organization (for example, login and logout events or calls to the Compliance API).

  - `ClaudeProjectCreated object`

    A Claude project was created.

    - `type: optional "claude_project_created"`

      default: claude_project_created

    - `actor: APIActor or UserActor or UnauthenticatedUserActor or 9 more`

      - `APIActor object`

        - `type: optional "api_actor"`

          default: api_actor

        - `api_key_id: string`

        - `ip_address: string`

        - `user_agent: string`

      - `UserActor object`

        - `type: optional "user_actor"`

          default: user_actor

        - `email_address: string`

          format: email

        - `ip_address: string`

        - `user_agent: string`

        - `user_id: string`

      - `UnauthenticatedUserActor object`

        - `type: optional "unauthenticated_user_actor"`

          default: unauthenticated_user_actor

        - `ip_address: string`

        - `user_agent: string`

        - `unauthenticated_email_address: optional string or null`

          format: email

      - `AnthropicActor object`

        - `type: optional "anthropic_actor"`

          default: anthropic_actor

        - `email_address: optional string or null`

          format: email

      - `SystemActor object`

        Automated background processing performed by Anthropic systems, acting
        without a user or customer credential.

        - `type: optional "system_actor"`

          default: system_actor

        - `service: optional string or null`

          Name of the automated process that performed the action, when known.

      - `AgentActor object`

        An agent acting under its own identity rather than a user's.

        - `type: optional "agent_actor"`

          default: agent_actor

        - `agent_id: string`

          The agent's ID, such as "cagt_01HX...".

      - `AdminAPIKeyActor object`

        - `type: optional "admin_api_key_actor"`

          default: admin_api_key_actor

        - `admin_api_key_id: string`

        - `ip_address: string`

        - `user_agent: string`

      - `ServiceAccountActor object`

        - `type: optional "service_account_actor"`

          default: service_account_actor

        - `ip_address: string`

        - `service_account_id: string`

        - `user_agent: string`

      - `ScimDirectorySyncActor object`

        - `type: optional "scim_directory_sync_actor"`

          default: scim_directory_sync_actor

        - `directory_id: string`

        - `workos_event_id: string`

        - `idp_connection_type: optional string or null`

      - `FederatedIdentityActor object`

        A federated external workload authenticated via a verified OIDC token.

        Carries the verified issuer, subject, and audience claims from the
        presented JWT.

        - `type: optional "federated_identity_actor"`

          default: federated_identity_actor

        - `issuer: string`

        - `subject: string`

        - `audience: optional array of string`

        - `ip_address: optional string or null`

        - `user_agent: optional string or null`

      - `FederatedActor object`

        An external identity asserted by a trusted provider — a cloud-provider
        gateway or a customer-registered federation issuer — acting without an
        Anthropic-provisioned account or service account.

        - `type: optional "federated_actor"`

          default: federated_actor

        - `provider: Aws or Azure or Gcp or Oidc`

          - `Aws object`

            Asserting party: the AWS account the organization is bound to.

            - `type: optional "aws"`

              default: aws

            - `account_id: string`

            - `signed_principal: string`

              The AWS-signed ARN of the IAM principal that requested the token.

          - `Azure object`

            Asserting party: the Azure subscription the organization is bound to.

            - `type: optional "azure"`

              default: azure

            - `subscription_id: string`

          - `Gcp object`

            Asserting party: the GCP project the organization is bound to.

            - `type: optional "gcp"`

              default: gcp

            - `project_number: string`

          - `Oidc object`

            Asserting party: a customer-registered OIDC federation issuer.

            - `type: optional "oidc"`

              default: oidc

            - `issuer: optional string or null`

              The federation issuer's URL. Null when the presented credential failed verification.

        - `ip_address: optional string or null`

        - `subject: optional string or null`

          The provider's verified identifier for the caller; its form depends on the provider.

        - `user_agent: optional string or null`

      - `AttestedDeviceActor object`

        An attested mobile device authenticated via Apple App Attest.

        - `type: optional "attested_device_actor"`

          default: attested_device_actor

        - `external_client_id: string`

        - `kid_hash: string`

        - `ip_address: optional string or null`

        - `user_agent: optional string or null`

    - `claude_project_id: string`

      Tagged ID of the project that was created, e.g. "claude_proj_01HX...".

    - `id: optional string`

      Unique identifier for the activity e.g. 'activity_abcd1234'

    - `created_at: optional string`

      When this activity occurred.

      format: date-time

    - `organization_id: optional string or null`

      Organization ID this activity is associated with

    - `organization_uuid: optional string or null`

      Organization UUID where the activity occurred. Null when the activity is not tied to an organization (for example, login and logout events or calls to the Compliance API).

  - `ClaudeProjectDeleted object`

    A Claude project was deleted.

    - `type: optional "claude_project_deleted"`

      default: claude_project_deleted

    - `actor: APIActor or UserActor or UnauthenticatedUserActor or 9 more`

      - `APIActor object`

        - `type: optional "api_actor"`

          default: api_actor

        - `api_key_id: string`

        - `ip_address: string`

        - `user_agent: string`

      - `UserActor object`

        - `type: optional "user_actor"`

          default: user_actor

        - `email_address: string`

          format: email

        - `ip_address: string`

        - `user_agent: string`

        - `user_id: string`

      - `UnauthenticatedUserActor object`

        - `type: optional "unauthenticated_user_actor"`

          default: unauthenticated_user_actor

        - `ip_address: string`

        - `user_agent: string`

        - `unauthenticated_email_address: optional string or null`

          format: email

      - `AnthropicActor object`

        - `type: optional "anthropic_actor"`

          default: anthropic_actor

        - `email_address: optional string or null`

          format: email

      - `SystemActor object`

        Automated background processing performed by Anthropic systems, acting
        without a user or customer credential.

        - `type: optional "system_actor"`

          default: system_actor

        - `service: optional string or null`

          Name of the automated process that performed the action, when known.

      - `AgentActor object`

        An agent acting under its own identity rather than a user's.

        - `type: optional "agent_actor"`

          default: agent_actor

        - `agent_id: string`

          The agent's ID, such as "cagt_01HX...".

      - `AdminAPIKeyActor object`

        - `type: optional "admin_api_key_actor"`

          default: admin_api_key_actor

        - `admin_api_key_id: string`

        - `ip_address: string`

        - `user_agent: string`

      - `ServiceAccountActor object`

        - `type: optional "service_account_actor"`

          default: service_account_actor

        - `ip_address: string`

        - `service_account_id: string`

        - `user_agent: string`

      - `ScimDirectorySyncActor object`

        - `type: optional "scim_directory_sync_actor"`

          default: scim_directory_sync_actor

        - `directory_id: string`

        - `workos_event_id: string`

        - `idp_connection_type: optional string or null`

      - `FederatedIdentityActor object`

        A federated external workload authenticated via a verified OIDC token.

        Carries the verified issuer, subject, and audience claims from the
        presented JWT.

        - `type: optional "federated_identity_actor"`

          default: federated_identity_actor

        - `issuer: string`

        - `subject: string`

        - `audience: optional array of string`

        - `ip_address: optional string or null`

        - `user_agent: optional string or null`

      - `FederatedActor object`

        An external identity asserted by a trusted provider — a cloud-provider
        gateway or a customer-registered federation issuer — acting without an
        Anthropic-provisioned account or service account.

        - `type: optional "federated_actor"`

          default: federated_actor

        - `provider: Aws or Azure or Gcp or Oidc`

          - `Aws object`

            Asserting party: the AWS account the organization is bound to.

            - `type: optional "aws"`

              default: aws

            - `account_id: string`

            - `signed_principal: string`

              The AWS-signed ARN of the IAM principal that requested the token.

          - `Azure object`

            Asserting party: the Azure subscription the organization is bound to.

            - `type: optional "azure"`

              default: azure

            - `subscription_id: string`

          - `Gcp object`

            Asserting party: the GCP project the organization is bound to.

            - `type: optional "gcp"`

              default: gcp

            - `project_number: string`

          - `Oidc object`

            Asserting party: a customer-registered OIDC federation issuer.

            - `type: optional "oidc"`

              default: oidc

            - `issuer: optional string or null`

              The federation issuer's URL. Null when the presented credential failed verification.

        - `ip_address: optional string or null`

        - `subject: optional string or null`

          The provider's verified identifier for the caller; its form depends on the provider.

        - `user_agent: optional string or null`

      - `AttestedDeviceActor object`

        An attested mobile device authenticated via Apple App Attest.

        - `type: optional "attested_device_actor"`

          default: attested_device_actor

        - `external_client_id: string`

        - `kid_hash: string`

        - `ip_address: optional string or null`

        - `user_agent: optional string or null`

    - `claude_project_id: string`

      Tagged ID of the project that was deleted, e.g. "claude_proj_01HX...".

    - `id: optional string`

      Unique identifier for the activity e.g. 'activity_abcd1234'

    - `created_at: optional string`

      When this activity occurred.

      format: date-time

    - `organization_id: optional string or null`

      Organization ID this activity is associated with

    - `organization_uuid: optional string or null`

      Organization UUID where the activity occurred. Null when the activity is not tied to an organization (for example, login and logout events or calls to the Compliance API).

  - `ClaudeProjectDocumentAccessFailed object`

    An attempt to access a document in a Claude project failed.

    - `type: optional "claude_project_document_access_failed"`

      default: claude_project_document_access_failed

    - `actor: APIActor or UserActor or UnauthenticatedUserActor or 9 more`

      - `APIActor object`

        - `type: optional "api_actor"`

          default: api_actor

        - `api_key_id: string`

        - `ip_address: string`

        - `user_agent: string`

      - `UserActor object`

        - `type: optional "user_actor"`

          default: user_actor

        - `email_address: string`

          format: email

        - `ip_address: string`

        - `user_agent: string`

        - `user_id: string`

      - `UnauthenticatedUserActor object`

        - `type: optional "unauthenticated_user_actor"`

          default: unauthenticated_user_actor

        - `ip_address: string`

        - `user_agent: string`

        - `unauthenticated_email_address: optional string or null`

          format: email

      - `AnthropicActor object`

        - `type: optional "anthropic_actor"`

          default: anthropic_actor

        - `email_address: optional string or null`

          format: email

      - `SystemActor object`

        Automated background processing performed by Anthropic systems, acting
        without a user or customer credential.

        - `type: optional "system_actor"`

          default: system_actor

        - `service: optional string or null`

          Name of the automated process that performed the action, when known.

      - `AgentActor object`

        An agent acting under its own identity rather than a user's.

        - `type: optional "agent_actor"`

          default: agent_actor

        - `agent_id: string`

          The agent's ID, such as "cagt_01HX...".

      - `AdminAPIKeyActor object`

        - `type: optional "admin_api_key_actor"`

          default: admin_api_key_actor

        - `admin_api_key_id: string`

        - `ip_address: string`

        - `user_agent: string`

      - `ServiceAccountActor object`

        - `type: optional "service_account_actor"`

          default: service_account_actor

        - `ip_address: string`

        - `service_account_id: string`

        - `user_agent: string`

      - `ScimDirectorySyncActor object`

        - `type: optional "scim_directory_sync_actor"`

          default: scim_directory_sync_actor

        - `directory_id: string`

        - `workos_event_id: string`

        - `idp_connection_type: optional string or null`

      - `FederatedIdentityActor object`

        A federated external workload authenticated via a verified OIDC token.

        Carries the verified issuer, subject, and audience claims from the
        presented JWT.

        - `type: optional "federated_identity_actor"`

          default: federated_identity_actor

        - `issuer: string`

        - `subject: string`

        - `audience: optional array of string`

        - `ip_address: optional string or null`

        - `user_agent: optional string or null`

      - `FederatedActor object`

        An external identity asserted by a trusted provider — a cloud-provider
        gateway or a customer-registered federation issuer — acting without an
        Anthropic-provisioned account or service account.

        - `type: optional "federated_actor"`

          default: federated_actor

        - `provider: Aws or Azure or Gcp or Oidc`

          - `Aws object`

            Asserting party: the AWS account the organization is bound to.

            - `type: optional "aws"`

              default: aws

            - `account_id: string`

            - `signed_principal: string`

              The AWS-signed ARN of the IAM principal that requested the token.

          - `Azure object`

            Asserting party: the Azure subscription the organization is bound to.

            - `type: optional "azure"`

              default: azure

            - `subscription_id: string`

          - `Gcp object`

            Asserting party: the GCP project the organization is bound to.

            - `type: optional "gcp"`

              default: gcp

            - `project_number: string`

          - `Oidc object`

            Asserting party: a customer-registered OIDC federation issuer.

            - `type: optional "oidc"`

              default: oidc

            - `issuer: optional string or null`

              The federation issuer's URL. Null when the presented credential failed verification.

        - `ip_address: optional string or null`

        - `subject: optional string or null`

          The provider's verified identifier for the caller; its form depends on the provider.

        - `user_agent: optional string or null`

      - `AttestedDeviceActor object`

        An attested mobile device authenticated via Apple App Attest.

        - `type: optional "attested_device_actor"`

          default: attested_device_actor

        - `external_client_id: string`

        - `kid_hash: string`

        - `ip_address: optional string or null`

        - `user_agent: optional string or null`

    - `claude_project_id: string`

      Tagged ID of the project the request targeted, e.g. "claude_proj_01HX...".

    - `id: optional string`

      Unique identifier for the activity e.g. 'activity_abcd1234'

    - `claude_project_document_id: optional string or null`

      Tagged ID of the document the request tried to access, e.g. "claude_proj_doc_01HX...". Absent when the request did not carry a well-formed document identifier.

    - `created_at: optional string`

      When this activity occurred.

      format: date-time

    - `organization_id: optional string or null`

      Organization ID this activity is associated with

    - `organization_uuid: optional string or null`

      Organization UUID where the activity occurred. Null when the activity is not tied to an organization (for example, login and logout events or calls to the Compliance API).

    - `filename: optional string or null`

      **Deprecated**

      No longer populated. Where `claude_project_document_id` is present, resolve the name via the Compliance API project documents endpoint.

  - `ClaudeProjectDocumentBulkDeletionAuditTruncated object`

    A bulk request to delete documents from a Claude project failed with more documents requested than were individually recorded in the audit log.

    - `type: optional "claude_project_document_bulk_deletion_audit_truncated"`

      default: claude_project_document_bulk_deletion_audit_truncated

    - `actor: APIActor or UserActor or UnauthenticatedUserActor or 9 more`

      - `APIActor object`

        - `type: optional "api_actor"`

          default: api_actor

        - `api_key_id: string`

        - `ip_address: string`

        - `user_agent: string`

      - `UserActor object`

        - `type: optional "user_actor"`

          default: user_actor

        - `email_address: string`

          format: email

        - `ip_address: string`

        - `user_agent: string`

        - `user_id: string`

      - `UnauthenticatedUserActor object`

        - `type: optional "unauthenticated_user_actor"`

          default: unauthenticated_user_actor

        - `ip_address: string`

        - `user_agent: string`

        - `unauthenticated_email_address: optional string or null`

          format: email

      - `AnthropicActor object`

        - `type: optional "anthropic_actor"`

          default: anthropic_actor

        - `email_address: optional string or null`

          format: email

      - `SystemActor object`

        Automated background processing performed by Anthropic systems, acting
        without a user or customer credential.

        - `type: optional "system_actor"`

          default: system_actor

        - `service: optional string or null`

          Name of the automated process that performed the action, when known.

      - `AgentActor object`

        An agent acting under its own identity rather than a user's.

        - `type: optional "agent_actor"`

          default: agent_actor

        - `agent_id: string`

          The agent's ID, such as "cagt_01HX...".

      - `AdminAPIKeyActor object`

        - `type: optional "admin_api_key_actor"`

          default: admin_api_key_actor

        - `admin_api_key_id: string`

        - `ip_address: string`

        - `user_agent: string`

      - `ServiceAccountActor object`

        - `type: optional "service_account_actor"`

          default: service_account_actor

        - `ip_address: string`

        - `service_account_id: string`

        - `user_agent: string`

      - `ScimDirectorySyncActor object`

        - `type: optional "scim_directory_sync_actor"`

          default: scim_directory_sync_actor

        - `directory_id: string`

        - `workos_event_id: string`

        - `idp_connection_type: optional string or null`

      - `FederatedIdentityActor object`

        A federated external workload authenticated via a verified OIDC token.

        Carries the verified issuer, subject, and audience claims from the
        presented JWT.

        - `type: optional "federated_identity_actor"`

          default: federated_identity_actor

        - `issuer: string`

        - `subject: string`

        - `audience: optional array of string`

        - `ip_address: optional string or null`

        - `user_agent: optional string or null`

      - `FederatedActor object`

        An external identity asserted by a trusted provider — a cloud-provider
        gateway or a customer-registered federation issuer — acting without an
        Anthropic-provisioned account or service account.

        - `type: optional "federated_actor"`

          default: federated_actor

        - `provider: Aws or Azure or Gcp or Oidc`

          - `Aws object`

            Asserting party: the AWS account the organization is bound to.

            - `type: optional "aws"`

              default: aws

            - `account_id: string`

            - `signed_principal: string`

              The AWS-signed ARN of the IAM principal that requested the token.

          - `Azure object`

            Asserting party: the Azure subscription the organization is bound to.

            - `type: optional "azure"`

              default: azure

            - `subscription_id: string`

          - `Gcp object`

            Asserting party: the GCP project the organization is bound to.

            - `type: optional "gcp"`

              default: gcp

            - `project_number: string`

          - `Oidc object`

            Asserting party: a customer-registered OIDC federation issuer.

            - `type: optional "oidc"`

              default: oidc

            - `issuer: optional string or null`

              The federation issuer's URL. Null when the presented credential failed verification.

        - `ip_address: optional string or null`

        - `subject: optional string or null`

          The provider's verified identifier for the caller; its form depends on the provider.

        - `user_agent: optional string or null`

      - `AttestedDeviceActor object`

        An attested mobile device authenticated via Apple App Attest.

        - `type: optional "attested_device_actor"`

          default: attested_device_actor

        - `external_client_id: string`

        - `kid_hash: string`

        - `ip_address: optional string or null`

        - `user_agent: optional string or null`

    - `audited_count: number`

      Number of documents that received an individual audit record.

    - `claude_project_id: string`

      Tagged ID of the project the bulk deletion targeted, e.g. "claude_proj_01HX...".

    - `requested_count: number`

      Total number of documents the request asked to delete.

    - `id: optional string`

      Unique identifier for the activity e.g. 'activity_abcd1234'

    - `created_at: optional string`

      When this activity occurred.

      format: date-time

    - `organization_id: optional string or null`

      Organization ID this activity is associated with

    - `organization_uuid: optional string or null`

      Organization UUID where the activity occurred. Null when the activity is not tied to an organization (for example, login and logout events or calls to the Compliance API).

  - `ClaudeProjectDocumentDeleted object`

    A document was deleted from a Claude project.

    - `type: optional "claude_project_document_deleted"`

      default: claude_project_document_deleted

    - `actor: APIActor or UserActor or UnauthenticatedUserActor or 9 more`

      - `APIActor object`

        - `type: optional "api_actor"`

          default: api_actor

        - `api_key_id: string`

        - `ip_address: string`

        - `user_agent: string`

      - `UserActor object`

        - `type: optional "user_actor"`

          default: user_actor

        - `email_address: string`

          format: email

        - `ip_address: string`

        - `user_agent: string`

        - `user_id: string`

      - `UnauthenticatedUserActor object`

        - `type: optional "unauthenticated_user_actor"`

          default: unauthenticated_user_actor

        - `ip_address: string`

        - `user_agent: string`

        - `unauthenticated_email_address: optional string or null`

          format: email

      - `AnthropicActor object`

        - `type: optional "anthropic_actor"`

          default: anthropic_actor

        - `email_address: optional string or null`

          format: email

      - `SystemActor object`

        Automated background processing performed by Anthropic systems, acting
        without a user or customer credential.

        - `type: optional "system_actor"`

          default: system_actor

        - `service: optional string or null`

          Name of the automated process that performed the action, when known.

      - `AgentActor object`

        An agent acting under its own identity rather than a user's.

        - `type: optional "agent_actor"`

          default: agent_actor

        - `agent_id: string`

          The agent's ID, such as "cagt_01HX...".

      - `AdminAPIKeyActor object`

        - `type: optional "admin_api_key_actor"`

          default: admin_api_key_actor

        - `admin_api_key_id: string`

        - `ip_address: string`

        - `user_agent: string`

      - `ServiceAccountActor object`

        - `type: optional "service_account_actor"`

          default: service_account_actor

        - `ip_address: string`

        - `service_account_id: string`

        - `user_agent: string`

      - `ScimDirectorySyncActor object`

        - `type: optional "scim_directory_sync_actor"`

          default: scim_directory_sync_actor

        - `directory_id: string`

        - `workos_event_id: string`

        - `idp_connection_type: optional string or null`

      - `FederatedIdentityActor object`

        A federated external workload authenticated via a verified OIDC token.

        Carries the verified issuer, subject, and audience claims from the
        presented JWT.

        - `type: optional "federated_identity_actor"`

          default: federated_identity_actor

        - `issuer: string`

        - `subject: string`

        - `audience: optional array of string`

        - `ip_address: optional string or null`

        - `user_agent: optional string or null`

      - `FederatedActor object`

        An external identity asserted by a trusted provider — a cloud-provider
        gateway or a customer-registered federation issuer — acting without an
        Anthropic-provisioned account or service account.

        - `type: optional "federated_actor"`

          default: federated_actor

        - `provider: Aws or Azure or Gcp or Oidc`

          - `Aws object`

            Asserting party: the AWS account the organization is bound to.

            - `type: optional "aws"`

              default: aws

            - `account_id: string`

            - `signed_principal: string`

              The AWS-signed ARN of the IAM principal that requested the token.

          - `Azure object`

            Asserting party: the Azure subscription the organization is bound to.

            - `type: optional "azure"`

              default: azure

            - `subscription_id: string`

          - `Gcp object`

            Asserting party: the GCP project the organization is bound to.

            - `type: optional "gcp"`

              default: gcp

            - `project_number: string`

          - `Oidc object`

            Asserting party: a customer-registered OIDC federation issuer.

            - `type: optional "oidc"`

              default: oidc

            - `issuer: optional string or null`

              The federation issuer's URL. Null when the presented credential failed verification.

        - `ip_address: optional string or null`

        - `subject: optional string or null`

          The provider's verified identifier for the caller; its form depends on the provider.

        - `user_agent: optional string or null`

      - `AttestedDeviceActor object`

        An attested mobile device authenticated via Apple App Attest.

        - `type: optional "attested_device_actor"`

          default: attested_device_actor

        - `external_client_id: string`

        - `kid_hash: string`

        - `ip_address: optional string or null`

        - `user_agent: optional string or null`

    - `claude_project_document_id: string`

      Tagged ID of the document that was deleted, e.g. "claude_proj_doc_01HX...".

    - `claude_project_id: string`

      Tagged ID of the project the document was deleted from, e.g. "claude_proj_01HX...".

    - `id: optional string`

      Unique identifier for the activity e.g. 'activity_abcd1234'

    - `created_at: optional string`

      When this activity occurred.

      format: date-time

    - `organization_id: optional string or null`

      Organization ID this activity is associated with

    - `organization_uuid: optional string or null`

      Organization UUID where the activity occurred. Null when the activity is not tied to an organization (for example, login and logout events or calls to the Compliance API).

    - `filename: optional string or null`

      **Deprecated**

      No longer populated. The name can't be looked up once the document is deleted.

  - `ClaudeProjectDocumentDeletionFailed object`

    A request to delete a document from a Claude project failed.

    - `type: optional "claude_project_document_deletion_failed"`

      default: claude_project_document_deletion_failed

    - `actor: APIActor or UserActor or UnauthenticatedUserActor or 9 more`

      - `APIActor object`

        - `type: optional "api_actor"`

          default: api_actor

        - `api_key_id: string`

        - `ip_address: string`

        - `user_agent: string`

      - `UserActor object`

        - `type: optional "user_actor"`

          default: user_actor

        - `email_address: string`

          format: email

        - `ip_address: string`

        - `user_agent: string`

        - `user_id: string`

      - `UnauthenticatedUserActor object`

        - `type: optional "unauthenticated_user_actor"`

          default: unauthenticated_user_actor

        - `ip_address: string`

        - `user_agent: string`

        - `unauthenticated_email_address: optional string or null`

          format: email

      - `AnthropicActor object`

        - `type: optional "anthropic_actor"`

          default: anthropic_actor

        - `email_address: optional string or null`

          format: email

      - `SystemActor object`

        Automated background processing performed by Anthropic systems, acting
        without a user or customer credential.

        - `type: optional "system_actor"`

          default: system_actor

        - `service: optional string or null`

          Name of the automated process that performed the action, when known.

      - `AgentActor object`

        An agent acting under its own identity rather than a user's.

        - `type: optional "agent_actor"`

          default: agent_actor

        - `agent_id: string`

          The agent's ID, such as "cagt_01HX...".

      - `AdminAPIKeyActor object`

        - `type: optional "admin_api_key_actor"`

          default: admin_api_key_actor

        - `admin_api_key_id: string`

        - `ip_address: string`

        - `user_agent: string`

      - `ServiceAccountActor object`

        - `type: optional "service_account_actor"`

          default: service_account_actor

        - `ip_address: string`

        - `service_account_id: string`

        - `user_agent: string`

      - `ScimDirectorySyncActor object`

        - `type: optional "scim_directory_sync_actor"`

          default: scim_directory_sync_actor

        - `directory_id: string`

        - `workos_event_id: string`

        - `idp_connection_type: optional string or null`

      - `FederatedIdentityActor object`

        A federated external workload authenticated via a verified OIDC token.

        Carries the verified issuer, subject, and audience claims from the
        presented JWT.

        - `type: optional "federated_identity_actor"`

          default: federated_identity_actor

        - `issuer: string`

        - `subject: string`

        - `audience: optional array of string`

        - `ip_address: optional string or null`

        - `user_agent: optional string or null`

      - `FederatedActor object`

        An external identity asserted by a trusted provider — a cloud-provider
        gateway or a customer-registered federation issuer — acting without an
        Anthropic-provisioned account or service account.

        - `type: optional "federated_actor"`

          default: federated_actor

        - `provider: Aws or Azure or Gcp or Oidc`

          - `Aws object`

            Asserting party: the AWS account the organization is bound to.

            - `type: optional "aws"`

              default: aws

            - `account_id: string`

            - `signed_principal: string`

              The AWS-signed ARN of the IAM principal that requested the token.

          - `Azure object`

            Asserting party: the Azure subscription the organization is bound to.

            - `type: optional "azure"`

              default: azure

            - `subscription_id: string`

          - `Gcp object`

            Asserting party: the GCP project the organization is bound to.

            - `type: optional "gcp"`

              default: gcp

            - `project_number: string`

          - `Oidc object`

            Asserting party: a customer-registered OIDC federation issuer.

            - `type: optional "oidc"`

              default: oidc

            - `issuer: optional string or null`

              The federation issuer's URL. Null when the presented credential failed verification.

        - `ip_address: optional string or null`

        - `subject: optional string or null`

          The provider's verified identifier for the caller; its form depends on the provider.

        - `user_agent: optional string or null`

      - `AttestedDeviceActor object`

        An attested mobile device authenticated via Apple App Attest.

        - `type: optional "attested_device_actor"`

          default: attested_device_actor

        - `external_client_id: string`

        - `kid_hash: string`

        - `ip_address: optional string or null`

        - `user_agent: optional string or null`

    - `claude_project_id: string`

      Tagged ID of the project the deletion targeted, e.g. "claude_proj_01HX...".

    - `id: optional string`

      Unique identifier for the activity e.g. 'activity_abcd1234'

    - `claude_project_document_id: optional string or null`

      Tagged ID of the document the deletion targeted, e.g. "claude_proj_doc_01HX...".

    - `created_at: optional string`

      When this activity occurred.

      format: date-time

    - `filename: optional string or null`

      Name of the document, when known.

    - `organization_id: optional string or null`

      Organization ID this activity is associated with

    - `organization_uuid: optional string or null`

      Organization UUID where the activity occurred. Null when the activity is not tied to an organization (for example, login and logout events or calls to the Compliance API).

  - `ClaudeProjectDocumentUpdated object`

    The content of a document in a Claude project was replaced in place.

    - `type: optional "claude_project_document_updated"`

      default: claude_project_document_updated

    - `actor: APIActor or UserActor or UnauthenticatedUserActor or 9 more`

      - `APIActor object`

        - `type: optional "api_actor"`

          default: api_actor

        - `api_key_id: string`

        - `ip_address: string`

        - `user_agent: string`

      - `UserActor object`

        - `type: optional "user_actor"`

          default: user_actor

        - `email_address: string`

          format: email

        - `ip_address: string`

        - `user_agent: string`

        - `user_id: string`

      - `UnauthenticatedUserActor object`

        - `type: optional "unauthenticated_user_actor"`

          default: unauthenticated_user_actor

        - `ip_address: string`

        - `user_agent: string`

        - `unauthenticated_email_address: optional string or null`

          format: email

      - `AnthropicActor object`

        - `type: optional "anthropic_actor"`

          default: anthropic_actor

        - `email_address: optional string or null`

          format: email

      - `SystemActor object`

        Automated background processing performed by Anthropic systems, acting
        without a user or customer credential.

        - `type: optional "system_actor"`

          default: system_actor

        - `service: optional string or null`

          Name of the automated process that performed the action, when known.

      - `AgentActor object`

        An agent acting under its own identity rather than a user's.

        - `type: optional "agent_actor"`

          default: agent_actor

        - `agent_id: string`

          The agent's ID, such as "cagt_01HX...".

      - `AdminAPIKeyActor object`

        - `type: optional "admin_api_key_actor"`

          default: admin_api_key_actor

        - `admin_api_key_id: string`

        - `ip_address: string`

        - `user_agent: string`

      - `ServiceAccountActor object`

        - `type: optional "service_account_actor"`

          default: service_account_actor

        - `ip_address: string`

        - `service_account_id: string`

        - `user_agent: string`

      - `ScimDirectorySyncActor object`

        - `type: optional "scim_directory_sync_actor"`

          default: scim_directory_sync_actor

        - `directory_id: string`

        - `workos_event_id: string`

        - `idp_connection_type: optional string or null`

      - `FederatedIdentityActor object`

        A federated external workload authenticated via a verified OIDC token.

        Carries the verified issuer, subject, and audience claims from the
        presented JWT.

        - `type: optional "federated_identity_actor"`

          default: federated_identity_actor

        - `issuer: string`

        - `subject: string`

        - `audience: optional array of string`

        - `ip_address: optional string or null`

        - `user_agent: optional string or null`

      - `FederatedActor object`

        An external identity asserted by a trusted provider — a cloud-provider
        gateway or a customer-registered federation issuer — acting without an
        Anthropic-provisioned account or service account.

        - `type: optional "federated_actor"`

          default: federated_actor

        - `provider: Aws or Azure or Gcp or Oidc`

          - `Aws object`

            Asserting party: the AWS account the organization is bound to.

            - `type: optional "aws"`

              default: aws

            - `account_id: string`

            - `signed_principal: string`

              The AWS-signed ARN of the IAM principal that requested the token.

          - `Azure object`

            Asserting party: the Azure subscription the organization is bound to.

            - `type: optional "azure"`

              default: azure

            - `subscription_id: string`

          - `Gcp object`

            Asserting party: the GCP project the organization is bound to.

            - `type: optional "gcp"`

              default: gcp

            - `project_number: string`

          - `Oidc object`

            Asserting party: a customer-registered OIDC federation issuer.

            - `type: optional "oidc"`

              default: oidc

            - `issuer: optional string or null`

              The federation issuer's URL. Null when the presented credential failed verification.

        - `ip_address: optional string or null`

        - `subject: optional string or null`

          The provider's verified identifier for the caller; its form depends on the provider.

        - `user_agent: optional string or null`

      - `AttestedDeviceActor object`

        An attested mobile device authenticated via Apple App Attest.

        - `type: optional "attested_device_actor"`

          default: attested_device_actor

        - `external_client_id: string`

        - `kid_hash: string`

        - `ip_address: optional string or null`

        - `user_agent: optional string or null`

    - `claude_project_document_id: string`

      Tagged ID of the document whose content was replaced, e.g. "claude_proj_doc_01HX...".

    - `claude_project_id: string`

      Tagged ID of the project containing the document, e.g. "claude_proj_01HX...".

    - `id: optional string`

      Unique identifier for the activity e.g. 'activity_abcd1234'

    - `created_at: optional string`

      When this activity occurred.

      format: date-time

    - `inference_hooks_not_checked_reason: optional "circuit_breaker_tripped" or "failed_open" or "unspecified" or null`

      Why the new content was stored with no verdict from the Inference hooks endpoint. Absent when the content was checked. Absence does not prove that a check ran. The field is also absent in shadow mode, when the Inference hooks rollout percentage left the content out, where no check applies to this upload, and on records from before this field existed.

      - `"circuit_breaker_tripped"`

      - `"failed_open"`

      - `"unspecified"`

    - `organization_id: optional string or null`

      Organization ID this activity is associated with

    - `organization_uuid: optional string or null`

      Organization UUID where the activity occurred. Null when the activity is not tied to an organization (for example, login and logout events or calls to the Compliance API).

    - `filename: optional string or null`

      **Deprecated**

      No longer populated: the feed carries the object id; resolve the name via the Compliance API.

  - `ClaudeProjectDocumentUploaded object`

    A document was uploaded to a Claude project.

    - `type: optional "claude_project_document_uploaded"`

      default: claude_project_document_uploaded

    - `actor: APIActor or UserActor or UnauthenticatedUserActor or 9 more`

      - `APIActor object`

        - `type: optional "api_actor"`

          default: api_actor

        - `api_key_id: string`

        - `ip_address: string`

        - `user_agent: string`

      - `UserActor object`

        - `type: optional "user_actor"`

          default: user_actor

        - `email_address: string`

          format: email

        - `ip_address: string`

        - `user_agent: string`

        - `user_id: string`

      - `UnauthenticatedUserActor object`

        - `type: optional "unauthenticated_user_actor"`

          default: unauthenticated_user_actor

        - `ip_address: string`

        - `user_agent: string`

        - `unauthenticated_email_address: optional string or null`

          format: email

      - `AnthropicActor object`

        - `type: optional "anthropic_actor"`

          default: anthropic_actor

        - `email_address: optional string or null`

          format: email

      - `SystemActor object`

        Automated background processing performed by Anthropic systems, acting
        without a user or customer credential.

        - `type: optional "system_actor"`

          default: system_actor

        - `service: optional string or null`

          Name of the automated process that performed the action, when known.

      - `AgentActor object`

        An agent acting under its own identity rather than a user's.

        - `type: optional "agent_actor"`

          default: agent_actor

        - `agent_id: string`

          The agent's ID, such as "cagt_01HX...".

      - `AdminAPIKeyActor object`

        - `type: optional "admin_api_key_actor"`

          default: admin_api_key_actor

        - `admin_api_key_id: string`

        - `ip_address: string`

        - `user_agent: string`

      - `ServiceAccountActor object`

        - `type: optional "service_account_actor"`

          default: service_account_actor

        - `ip_address: string`

        - `service_account_id: string`

        - `user_agent: string`

      - `ScimDirectorySyncActor object`

        - `type: optional "scim_directory_sync_actor"`

          default: scim_directory_sync_actor

        - `directory_id: string`

        - `workos_event_id: string`

        - `idp_connection_type: optional string or null`

      - `FederatedIdentityActor object`

        A federated external workload authenticated via a verified OIDC token.

        Carries the verified issuer, subject, and audience claims from the
        presented JWT.

        - `type: optional "federated_identity_actor"`

          default: federated_identity_actor

        - `issuer: string`

        - `subject: string`

        - `audience: optional array of string`

        - `ip_address: optional string or null`

        - `user_agent: optional string or null`

      - `FederatedActor object`

        An external identity asserted by a trusted provider — a cloud-provider
        gateway or a customer-registered federation issuer — acting without an
        Anthropic-provisioned account or service account.

        - `type: optional "federated_actor"`

          default: federated_actor

        - `provider: Aws or Azure or Gcp or Oidc`

          - `Aws object`

            Asserting party: the AWS account the organization is bound to.

            - `type: optional "aws"`

              default: aws

            - `account_id: string`

            - `signed_principal: string`

              The AWS-signed ARN of the IAM principal that requested the token.

          - `Azure object`

            Asserting party: the Azure subscription the organization is bound to.

            - `type: optional "azure"`

              default: azure

            - `subscription_id: string`

          - `Gcp object`

            Asserting party: the GCP project the organization is bound to.

            - `type: optional "gcp"`

              default: gcp

            - `project_number: string`

          - `Oidc object`

            Asserting party: a customer-registered OIDC federation issuer.

            - `type: optional "oidc"`

              default: oidc

            - `issuer: optional string or null`

              The federation issuer's URL. Null when the presented credential failed verification.

        - `ip_address: optional string or null`

        - `subject: optional string or null`

          The provider's verified identifier for the caller; its form depends on the provider.

        - `user_agent: optional string or null`

      - `AttestedDeviceActor object`

        An attested mobile device authenticated via Apple App Attest.

        - `type: optional "attested_device_actor"`

          default: attested_device_actor

        - `external_client_id: string`

        - `kid_hash: string`

        - `ip_address: optional string or null`

        - `user_agent: optional string or null`

    - `claude_project_document_id: string`

      Tagged ID of the document that was uploaded, e.g. "claude_proj_doc_01HX...".

    - `claude_project_id: string`

      Tagged ID of the project the document was uploaded to, e.g. "claude_proj_01HX...".

    - `id: optional string`

      Unique identifier for the activity e.g. 'activity_abcd1234'

    - `created_at: optional string`

      When this activity occurred.

      format: date-time

    - `inference_hooks_not_checked_reason: optional "circuit_breaker_tripped" or "failed_open" or "unspecified" or null`

      Why this document was stored with no verdict from the Inference hooks endpoint. Absent when the document was checked. Absence does not prove that a check ran. The field is also absent in shadow mode, when the Inference hooks rollout percentage left the document out, where no check applies to this upload, and on records from before this field existed.

      - `"circuit_breaker_tripped"`

      - `"failed_open"`

      - `"unspecified"`

    - `organization_id: optional string or null`

      Organization ID this activity is associated with

    - `organization_uuid: optional string or null`

      Organization UUID where the activity occurred. Null when the activity is not tied to an organization (for example, login and logout events or calls to the Compliance API).

    - `purview_sensitivity_labels: optional Found or NotApplicable or Unreadable or NotChecked or null`

      The Microsoft Purview sensitivity labels of the file that the document's text was extracted from. Null or absent when no answer was recorded, for example because Anthropic had not enabled this field for the organization, or because the document was saved from text alone, without its file. An absent value does not show that the field was off. Only `found` with an empty `labels` means that no label was found in the file. `found` alone does not mean that there was one, so a rule that looks for labeled files must test the entries of `labels` and not only `type`. Treat a `type` that you do not recognize as an answer that is not known. The values come from unsigned text inside the file, so they are a signal to alert on and not proof of how the file is classified. They are not encrypted with the organization's customer-managed key, if it has one.

      - `Found object`

        The file's labels were read. If `labels` is empty, every place where a file of this type can store a label was read, and the file has no label other than ones marked disabled or removed.

        - `type: optional "found"`

          default: found

        - `labels: optional array of object`

          The labels that the file applies, in no particular order: at most 16, and no two with the same `label_id` and `entra_tenant_id`. If there is at least one, others may exist, because part of the file could not be read, the file names more than 16, or an ID in it is not a GUID.

          - `label_id: string`

            ID of the label in Microsoft Purview, a lowercase GUID.

          - `entra_tenant_id: optional string or null`

            Directory (tenant) ID of the Microsoft Entra tenant that the label belongs to, a lowercase GUID. Null or absent when the file does not name exactly one tenant for the label, or names something that is not a GUID.

          - `has_protection: optional boolean or null`

            Whether the file says that the label encrypts it. Null or absent when the file does not say.

          - `label_name: optional string or null`

            The name that the file gives the label, at most 256 characters. Returned only in file metadata and on the files of chat messages, not in the Activity Feed. It can differ from the label's display name in Microsoft Purview, so use `label_id` to look that up. Null or absent when no name was recorded, for example because the file stores no usable name or was uploaded before Anthropic began recording names.

          - `set_at: optional string or null`

            When the file says the label was applied, in UTC and whole seconds. Null or absent when it gives no time that can be read.

            format: date-time

      - `NotApplicable object`

        Labels are not read from files of this type, whether or not such a file could hold one.

        - `type: optional "not_applicable"`

          default: not_applicable

      - `Unreadable object`

        No label could be read because of the file itself, for example because it is damaged or in an older Office format such as .doc.

        - `type: optional "unreadable"`

          default: unreadable

      - `NotChecked object`

        The read was not made or not completed for a reason that has nothing to do with the file's content, such as a timeout.

        - `type: optional "not_checked"`

          default: not_checked

    - `filename: optional string or null`

      **Deprecated**

      No longer populated: the feed carries the object id; resolve the name via the Compliance API.

  - `ClaudeProjectDocumentViewed object`

    A document in a Claude project was viewed.

    - `type: optional "claude_project_document_viewed"`

      default: claude_project_document_viewed

    - `actor: APIActor or UserActor or UnauthenticatedUserActor or 9 more`

      - `APIActor object`

        - `type: optional "api_actor"`

          default: api_actor

        - `api_key_id: string`

        - `ip_address: string`

        - `user_agent: string`

      - `UserActor object`

        - `type: optional "user_actor"`

          default: user_actor

        - `email_address: string`

          format: email

        - `ip_address: string`

        - `user_agent: string`

        - `user_id: string`

      - `UnauthenticatedUserActor object`

        - `type: optional "unauthenticated_user_actor"`

          default: unauthenticated_user_actor

        - `ip_address: string`

        - `user_agent: string`

        - `unauthenticated_email_address: optional string or null`

          format: email

      - `AnthropicActor object`

        - `type: optional "anthropic_actor"`

          default: anthropic_actor

        - `email_address: optional string or null`

          format: email

      - `SystemActor object`

        Automated background processing performed by Anthropic systems, acting
        without a user or customer credential.

        - `type: optional "system_actor"`

          default: system_actor

        - `service: optional string or null`

          Name of the automated process that performed the action, when known.

      - `AgentActor object`

        An agent acting under its own identity rather than a user's.

        - `type: optional "agent_actor"`

          default: agent_actor

        - `agent_id: string`

          The agent's ID, such as "cagt_01HX...".

      - `AdminAPIKeyActor object`

        - `type: optional "admin_api_key_actor"`

          default: admin_api_key_actor

        - `admin_api_key_id: string`

        - `ip_address: string`

        - `user_agent: string`

      - `ServiceAccountActor object`

        - `type: optional "service_account_actor"`

          default: service_account_actor

        - `ip_address: string`

        - `service_account_id: string`

        - `user_agent: string`

      - `ScimDirectorySyncActor object`

        - `type: optional "scim_directory_sync_actor"`

          default: scim_directory_sync_actor

        - `directory_id: string`

        - `workos_event_id: string`

        - `idp_connection_type: optional string or null`

      - `FederatedIdentityActor object`

        A federated external workload authenticated via a verified OIDC token.

        Carries the verified issuer, subject, and audience claims from the
        presented JWT.

        - `type: optional "federated_identity_actor"`

          default: federated_identity_actor

        - `issuer: string`

        - `subject: string`

        - `audience: optional array of string`

        - `ip_address: optional string or null`

        - `user_agent: optional string or null`

      - `FederatedActor object`

        An external identity asserted by a trusted provider — a cloud-provider
        gateway or a customer-registered federation issuer — acting without an
        Anthropic-provisioned account or service account.

        - `type: optional "federated_actor"`

          default: federated_actor

        - `provider: Aws or Azure or Gcp or Oidc`

          - `Aws object`

            Asserting party: the AWS account the organization is bound to.

            - `type: optional "aws"`

              default: aws

            - `account_id: string`

            - `signed_principal: string`

              The AWS-signed ARN of the IAM principal that requested the token.

          - `Azure object`

            Asserting party: the Azure subscription the organization is bound to.

            - `type: optional "azure"`

              default: azure

            - `subscription_id: string`

          - `Gcp object`

            Asserting party: the GCP project the organization is bound to.

            - `type: optional "gcp"`

              default: gcp

            - `project_number: string`

          - `Oidc object`

            Asserting party: a customer-registered OIDC federation issuer.

            - `type: optional "oidc"`

              default: oidc

            - `issuer: optional string or null`

              The federation issuer's URL. Null when the presented credential failed verification.

        - `ip_address: optional string or null`

        - `subject: optional string or null`

          The provider's verified identifier for the caller; its form depends on the provider.

        - `user_agent: optional string or null`

      - `AttestedDeviceActor object`

        An attested mobile device authenticated via Apple App Attest.

        - `type: optional "attested_device_actor"`

          default: attested_device_actor

        - `external_client_id: string`

        - `kid_hash: string`

        - `ip_address: optional string or null`

        - `user_agent: optional string or null`

    - `claude_project_document_id: string`

      Tagged ID of the document that was viewed, e.g. "claude_proj_doc_01HX...".

    - `claude_project_id: string`

      Tagged ID of the project containing the document, e.g. "claude_proj_01HX...".

    - `id: optional string`

      Unique identifier for the activity e.g. 'activity_abcd1234'

    - `created_at: optional string`

      When this activity occurred.

      format: date-time

    - `organization_id: optional string or null`

      Organization ID this activity is associated with

    - `organization_uuid: optional string or null`

      Organization UUID where the activity occurred. Null when the activity is not tied to an organization (for example, login and logout events or calls to the Compliance API).

    - `filename: optional string or null`

      **Deprecated**

      No longer populated: the feed carries the object id; resolve the name via the Compliance API.

  - `ClaudeProjectFileAccessFailed object`

    An attempt to access a file in a Claude project failed.

    - `type: optional "claude_project_file_access_failed"`

      default: claude_project_file_access_failed

    - `actor: APIActor or UserActor or UnauthenticatedUserActor or 9 more`

      - `APIActor object`

        - `type: optional "api_actor"`

          default: api_actor

        - `api_key_id: string`

        - `ip_address: string`

        - `user_agent: string`

      - `UserActor object`

        - `type: optional "user_actor"`

          default: user_actor

        - `email_address: string`

          format: email

        - `ip_address: string`

        - `user_agent: string`

        - `user_id: string`

      - `UnauthenticatedUserActor object`

        - `type: optional "unauthenticated_user_actor"`

          default: unauthenticated_user_actor

        - `ip_address: string`

        - `user_agent: string`

        - `unauthenticated_email_address: optional string or null`

          format: email

      - `AnthropicActor object`

        - `type: optional "anthropic_actor"`

          default: anthropic_actor

        - `email_address: optional string or null`

          format: email

      - `SystemActor object`

        Automated background processing performed by Anthropic systems, acting
        without a user or customer credential.

        - `type: optional "system_actor"`

          default: system_actor

        - `service: optional string or null`

          Name of the automated process that performed the action, when known.

      - `AgentActor object`

        An agent acting under its own identity rather than a user's.

        - `type: optional "agent_actor"`

          default: agent_actor

        - `agent_id: string`

          The agent's ID, such as "cagt_01HX...".

      - `AdminAPIKeyActor object`

        - `type: optional "admin_api_key_actor"`

          default: admin_api_key_actor

        - `admin_api_key_id: string`

        - `ip_address: string`

        - `user_agent: string`

      - `ServiceAccountActor object`

        - `type: optional "service_account_actor"`

          default: service_account_actor

        - `ip_address: string`

        - `service_account_id: string`

        - `user_agent: string`

      - `ScimDirectorySyncActor object`

        - `type: optional "scim_directory_sync_actor"`

          default: scim_directory_sync_actor

        - `directory_id: string`

        - `workos_event_id: string`

        - `idp_connection_type: optional string or null`

      - `FederatedIdentityActor object`

        A federated external workload authenticated via a verified OIDC token.

        Carries the verified issuer, subject, and audience claims from the
        presented JWT.

        - `type: optional "federated_identity_actor"`

          default: federated_identity_actor

        - `issuer: string`

        - `subject: string`

        - `audience: optional array of string`

        - `ip_address: optional string or null`

        - `user_agent: optional string or null`

      - `FederatedActor object`

        An external identity asserted by a trusted provider — a cloud-provider
        gateway or a customer-registered federation issuer — acting without an
        Anthropic-provisioned account or service account.

        - `type: optional "federated_actor"`

          default: federated_actor

        - `provider: Aws or Azure or Gcp or Oidc`

          - `Aws object`

            Asserting party: the AWS account the organization is bound to.

            - `type: optional "aws"`

              default: aws

            - `account_id: string`

            - `signed_principal: string`

              The AWS-signed ARN of the IAM principal that requested the token.

          - `Azure object`

            Asserting party: the Azure subscription the organization is bound to.

            - `type: optional "azure"`

              default: azure

            - `subscription_id: string`

          - `Gcp object`

            Asserting party: the GCP project the organization is bound to.

            - `type: optional "gcp"`

              default: gcp

            - `project_number: string`

          - `Oidc object`

            Asserting party: a customer-registered OIDC federation issuer.

            - `type: optional "oidc"`

              default: oidc

            - `issuer: optional string or null`

              The federation issuer's URL. Null when the presented credential failed verification.

        - `ip_address: optional string or null`

        - `subject: optional string or null`

          The provider's verified identifier for the caller; its form depends on the provider.

        - `user_agent: optional string or null`

      - `AttestedDeviceActor object`

        An attested mobile device authenticated via Apple App Attest.

        - `type: optional "attested_device_actor"`

          default: attested_device_actor

        - `external_client_id: string`

        - `kid_hash: string`

        - `ip_address: optional string or null`

        - `user_agent: optional string or null`

    - `claude_file_id: string`

      Tagged ID of the file the request tried to access, e.g. "claude_file_01HX...".

    - `claude_project_id: string`

      Tagged ID of the project the request targeted, e.g. "claude_proj_01HX...".

    - `id: optional string`

      Unique identifier for the activity e.g. 'activity_abcd1234'

    - `created_at: optional string`

      When this activity occurred.

      format: date-time

    - `organization_id: optional string or null`

      Organization ID this activity is associated with

    - `organization_uuid: optional string or null`

      Organization UUID where the activity occurred. Null when the activity is not tied to an organization (for example, login and logout events or calls to the Compliance API).

  - `ClaudeProjectFileBulkDeletionAuditTruncated object`

    A bulk request to delete files from a Claude project failed with more files requested than were individually recorded in the audit log.

    - `type: optional "claude_project_file_bulk_deletion_audit_truncated"`

      default: claude_project_file_bulk_deletion_audit_truncated

    - `actor: APIActor or UserActor or UnauthenticatedUserActor or 9 more`

      - `APIActor object`

        - `type: optional "api_actor"`

          default: api_actor

        - `api_key_id: string`

        - `ip_address: string`

        - `user_agent: string`

      - `UserActor object`

        - `type: optional "user_actor"`

          default: user_actor

        - `email_address: string`

          format: email

        - `ip_address: string`

        - `user_agent: string`

        - `user_id: string`

      - `UnauthenticatedUserActor object`

        - `type: optional "unauthenticated_user_actor"`

          default: unauthenticated_user_actor

        - `ip_address: string`

        - `user_agent: string`

        - `unauthenticated_email_address: optional string or null`

          format: email

      - `AnthropicActor object`

        - `type: optional "anthropic_actor"`

          default: anthropic_actor

        - `email_address: optional string or null`

          format: email

      - `SystemActor object`

        Automated background processing performed by Anthropic systems, acting
        without a user or customer credential.

        - `type: optional "system_actor"`

          default: system_actor

        - `service: optional string or null`

          Name of the automated process that performed the action, when known.

      - `AgentActor object`

        An agent acting under its own identity rather than a user's.

        - `type: optional "agent_actor"`

          default: agent_actor

        - `agent_id: string`

          The agent's ID, such as "cagt_01HX...".

      - `AdminAPIKeyActor object`

        - `type: optional "admin_api_key_actor"`

          default: admin_api_key_actor

        - `admin_api_key_id: string`

        - `ip_address: string`

        - `user_agent: string`

      - `ServiceAccountActor object`

        - `type: optional "service_account_actor"`

          default: service_account_actor

        - `ip_address: string`

        - `service_account_id: string`

        - `user_agent: string`

      - `ScimDirectorySyncActor object`

        - `type: optional "scim_directory_sync_actor"`

          default: scim_directory_sync_actor

        - `directory_id: string`

        - `workos_event_id: string`

        - `idp_connection_type: optional string or null`

      - `FederatedIdentityActor object`

        A federated external workload authenticated via a verified OIDC token.

        Carries the verified issuer, subject, and audience claims from the
        presented JWT.

        - `type: optional "federated_identity_actor"`

          default: federated_identity_actor

        - `issuer: string`

        - `subject: string`

        - `audience: optional array of string`

        - `ip_address: optional string or null`

        - `user_agent: optional string or null`

      - `FederatedActor object`

        An external identity asserted by a trusted provider — a cloud-provider
        gateway or a customer-registered federation issuer — acting without an
        Anthropic-provisioned account or service account.

        - `type: optional "federated_actor"`

          default: federated_actor

        - `provider: Aws or Azure or Gcp or Oidc`

          - `Aws object`

            Asserting party: the AWS account the organization is bound to.

            - `type: optional "aws"`

              default: aws

            - `account_id: string`

            - `signed_principal: string`

              The AWS-signed ARN of the IAM principal that requested the token.

          - `Azure object`

            Asserting party: the Azure subscription the organization is bound to.

            - `type: optional "azure"`

              default: azure

            - `subscription_id: string`

          - `Gcp object`

            Asserting party: the GCP project the organization is bound to.

            - `type: optional "gcp"`

              default: gcp

            - `project_number: string`

          - `Oidc object`

            Asserting party: a customer-registered OIDC federation issuer.

            - `type: optional "oidc"`

              default: oidc

            - `issuer: optional string or null`

              The federation issuer's URL. Null when the presented credential failed verification.

        - `ip_address: optional string or null`

        - `subject: optional string or null`

          The provider's verified identifier for the caller; its form depends on the provider.

        - `user_agent: optional string or null`

      - `AttestedDeviceActor object`

        An attested mobile device authenticated via Apple App Attest.

        - `type: optional "attested_device_actor"`

          default: attested_device_actor

        - `external_client_id: string`

        - `kid_hash: string`

        - `ip_address: optional string or null`

        - `user_agent: optional string or null`

    - `audited_count: number`

      Number of files that received an individual audit record.

    - `claude_project_id: string`

      Tagged ID of the project the bulk deletion targeted, e.g. "claude_proj_01HX...".

    - `requested_count: number`

      Total number of files the request asked to delete.

    - `id: optional string`

      Unique identifier for the activity e.g. 'activity_abcd1234'

    - `created_at: optional string`

      When this activity occurred.

      format: date-time

    - `organization_id: optional string or null`

      Organization ID this activity is associated with

    - `organization_uuid: optional string or null`

      Organization UUID where the activity occurred. Null when the activity is not tied to an organization (for example, login and logout events or calls to the Compliance API).

  - `ClaudeProjectFileDeleted object`

    A file was deleted from a Claude project.

    - `type: optional "claude_project_file_deleted"`

      default: claude_project_file_deleted

    - `actor: APIActor or UserActor or UnauthenticatedUserActor or 9 more`

      - `APIActor object`

        - `type: optional "api_actor"`

          default: api_actor

        - `api_key_id: string`

        - `ip_address: string`

        - `user_agent: string`

      - `UserActor object`

        - `type: optional "user_actor"`

          default: user_actor

        - `email_address: string`

          format: email

        - `ip_address: string`

        - `user_agent: string`

        - `user_id: string`

      - `UnauthenticatedUserActor object`

        - `type: optional "unauthenticated_user_actor"`

          default: unauthenticated_user_actor

        - `ip_address: string`

        - `user_agent: string`

        - `unauthenticated_email_address: optional string or null`

          format: email

      - `AnthropicActor object`

        - `type: optional "anthropic_actor"`

          default: anthropic_actor

        - `email_address: optional string or null`

          format: email

      - `SystemActor object`

        Automated background processing performed by Anthropic systems, acting
        without a user or customer credential.

        - `type: optional "system_actor"`

          default: system_actor

        - `service: optional string or null`

          Name of the automated process that performed the action, when known.

      - `AgentActor object`

        An agent acting under its own identity rather than a user's.

        - `type: optional "agent_actor"`

          default: agent_actor

        - `agent_id: string`

          The agent's ID, such as "cagt_01HX...".

      - `AdminAPIKeyActor object`

        - `type: optional "admin_api_key_actor"`

          default: admin_api_key_actor

        - `admin_api_key_id: string`

        - `ip_address: string`

        - `user_agent: string`

      - `ServiceAccountActor object`

        - `type: optional "service_account_actor"`

          default: service_account_actor

        - `ip_address: string`

        - `service_account_id: string`

        - `user_agent: string`

      - `ScimDirectorySyncActor object`

        - `type: optional "scim_directory_sync_actor"`

          default: scim_directory_sync_actor

        - `directory_id: string`

        - `workos_event_id: string`

        - `idp_connection_type: optional string or null`

      - `FederatedIdentityActor object`

        A federated external workload authenticated via a verified OIDC token.

        Carries the verified issuer, subject, and audience claims from the
        presented JWT.

        - `type: optional "federated_identity_actor"`

          default: federated_identity_actor

        - `issuer: string`

        - `subject: string`

        - `audience: optional array of string`

        - `ip_address: optional string or null`

        - `user_agent: optional string or null`

      - `FederatedActor object`

        An external identity asserted by a trusted provider — a cloud-provider
        gateway or a customer-registered federation issuer — acting without an
        Anthropic-provisioned account or service account.

        - `type: optional "federated_actor"`

          default: federated_actor

        - `provider: Aws or Azure or Gcp or Oidc`

          - `Aws object`

            Asserting party: the AWS account the organization is bound to.

            - `type: optional "aws"`

              default: aws

            - `account_id: string`

            - `signed_principal: string`

              The AWS-signed ARN of the IAM principal that requested the token.

          - `Azure object`

            Asserting party: the Azure subscription the organization is bound to.

            - `type: optional "azure"`

              default: azure

            - `subscription_id: string`

          - `Gcp object`

            Asserting party: the GCP project the organization is bound to.

            - `type: optional "gcp"`

              default: gcp

            - `project_number: string`

          - `Oidc object`

            Asserting party: a customer-registered OIDC federation issuer.

            - `type: optional "oidc"`

              default: oidc

            - `issuer: optional string or null`

              The federation issuer's URL. Null when the presented credential failed verification.

        - `ip_address: optional string or null`

        - `subject: optional string or null`

          The provider's verified identifier for the caller; its form depends on the provider.

        - `user_agent: optional string or null`

      - `AttestedDeviceActor object`

        An attested mobile device authenticated via Apple App Attest.

        - `type: optional "attested_device_actor"`

          default: attested_device_actor

        - `external_client_id: string`

        - `kid_hash: string`

        - `ip_address: optional string or null`

        - `user_agent: optional string or null`

    - `claude_file_id: string`

      Tagged ID of the file that was deleted, e.g. "claude_file_01HX...".

    - `claude_project_id: string`

      Tagged ID of the project the file was deleted from, e.g. "claude_proj_01HX...".

    - `id: optional string`

      Unique identifier for the activity e.g. 'activity_abcd1234'

    - `created_at: optional string`

      When this activity occurred.

      format: date-time

    - `organization_id: optional string or null`

      Organization ID this activity is associated with

    - `organization_uuid: optional string or null`

      Organization UUID where the activity occurred. Null when the activity is not tied to an organization (for example, login and logout events or calls to the Compliance API).

  - `ClaudeProjectFileDeletionFailed object`

    A request to delete a file from a Claude project failed.

    - `type: optional "claude_project_file_deletion_failed"`

      default: claude_project_file_deletion_failed

    - `actor: APIActor or UserActor or UnauthenticatedUserActor or 9 more`

      - `APIActor object`

        - `type: optional "api_actor"`

          default: api_actor

        - `api_key_id: string`

        - `ip_address: string`

        - `user_agent: string`

      - `UserActor object`

        - `type: optional "user_actor"`

          default: user_actor

        - `email_address: string`

          format: email

        - `ip_address: string`

        - `user_agent: string`

        - `user_id: string`

      - `UnauthenticatedUserActor object`

        - `type: optional "unauthenticated_user_actor"`

          default: unauthenticated_user_actor

        - `ip_address: string`

        - `user_agent: string`

        - `unauthenticated_email_address: optional string or null`

          format: email

      - `AnthropicActor object`

        - `type: optional "anthropic_actor"`

          default: anthropic_actor

        - `email_address: optional string or null`

          format: email

      - `SystemActor object`

        Automated background processing performed by Anthropic systems, acting
        without a user or customer credential.

        - `type: optional "system_actor"`

          default: system_actor

        - `service: optional string or null`

          Name of the automated process that performed the action, when known.

      - `AgentActor object`

        An agent acting under its own identity rather than a user's.

        - `type: optional "agent_actor"`

          default: agent_actor

        - `agent_id: string`

          The agent's ID, such as "cagt_01HX...".

      - `AdminAPIKeyActor object`

        - `type: optional "admin_api_key_actor"`

          default: admin_api_key_actor

        - `admin_api_key_id: string`

        - `ip_address: string`

        - `user_agent: string`

      - `ServiceAccountActor object`

        - `type: optional "service_account_actor"`

          default: service_account_actor

        - `ip_address: string`

        - `service_account_id: string`

        - `user_agent: string`

      - `ScimDirectorySyncActor object`

        - `type: optional "scim_directory_sync_actor"`

          default: scim_directory_sync_actor

        - `directory_id: string`

        - `workos_event_id: string`

        - `idp_connection_type: optional string or null`

      - `FederatedIdentityActor object`

        A federated external workload authenticated via a verified OIDC token.

        Carries the verified issuer, subject, and audience claims from the
        presented JWT.

        - `type: optional "federated_identity_actor"`

          default: federated_identity_actor

        - `issuer: string`

        - `subject: string`

        - `audience: optional array of string`

        - `ip_address: optional string or null`

        - `user_agent: optional string or null`

      - `FederatedActor object`

        An external identity asserted by a trusted provider — a cloud-provider
        gateway or a customer-registered federation issuer — acting without an
        Anthropic-provisioned account or service account.

        - `type: optional "federated_actor"`

          default: federated_actor

        - `provider: Aws or Azure or Gcp or Oidc`

          - `Aws object`

            Asserting party: the AWS account the organization is bound to.

            - `type: optional "aws"`

              default: aws

            - `account_id: string`

            - `signed_principal: string`

              The AWS-signed ARN of the IAM principal that requested the token.

          - `Azure object`

            Asserting party: the Azure subscription the organization is bound to.

            - `type: optional "azure"`

              default: azure

            - `subscription_id: string`

          - `Gcp object`

            Asserting party: the GCP project the organization is bound to.

            - `type: optional "gcp"`

              default: gcp

            - `project_number: string`

          - `Oidc object`

            Asserting party: a customer-registered OIDC federation issuer.

            - `type: optional "oidc"`

              default: oidc

            - `issuer: optional string or null`

              The federation issuer's URL. Null when the presented credential failed verification.

        - `ip_address: optional string or null`

        - `subject: optional string or null`

          The provider's verified identifier for the caller; its form depends on the provider.

        - `user_agent: optional string or null`

      - `AttestedDeviceActor object`

        An attested mobile device authenticated via Apple App Attest.

        - `type: optional "attested_device_actor"`

          default: attested_device_actor

        - `external_client_id: string`

        - `kid_hash: string`

        - `ip_address: optional string or null`

        - `user_agent: optional string or null`

    - `claude_project_id: string`

      Tagged ID of the project the deletion targeted, e.g. "claude_proj_01HX...".

    - `id: optional string`

      Unique identifier for the activity e.g. 'activity_abcd1234'

    - `claude_file_id: optional string or null`

      Tagged ID of the file that was not deleted, e.g. "claude_file_01HX...".

    - `created_at: optional string`

      When this activity occurred.

      format: date-time

    - `organization_id: optional string or null`

      Organization ID this activity is associated with

    - `organization_uuid: optional string or null`

      Organization UUID where the activity occurred. Null when the activity is not tied to an organization (for example, login and logout events or calls to the Compliance API).

  - `ClaudeProjectFileUploaded object`

    A file was uploaded to a Claude project.

    - `type: optional "claude_project_file_uploaded"`

      default: claude_project_file_uploaded

    - `actor: APIActor or UserActor or UnauthenticatedUserActor or 9 more`

      - `APIActor object`

        - `type: optional "api_actor"`

          default: api_actor

        - `api_key_id: string`

        - `ip_address: string`

        - `user_agent: string`

      - `UserActor object`

        - `type: optional "user_actor"`

          default: user_actor

        - `email_address: string`

          format: email

        - `ip_address: string`

        - `user_agent: string`

        - `user_id: string`

      - `UnauthenticatedUserActor object`

        - `type: optional "unauthenticated_user_actor"`

          default: unauthenticated_user_actor

        - `ip_address: string`

        - `user_agent: string`

        - `unauthenticated_email_address: optional string or null`

          format: email

      - `AnthropicActor object`

        - `type: optional "anthropic_actor"`

          default: anthropic_actor

        - `email_address: optional string or null`

          format: email

      - `SystemActor object`

        Automated background processing performed by Anthropic systems, acting
        without a user or customer credential.

        - `type: optional "system_actor"`

          default: system_actor

        - `service: optional string or null`

          Name of the automated process that performed the action, when known.

      - `AgentActor object`

        An agent acting under its own identity rather than a user's.

        - `type: optional "agent_actor"`

          default: agent_actor

        - `agent_id: string`

          The agent's ID, such as "cagt_01HX...".

      - `AdminAPIKeyActor object`

        - `type: optional "admin_api_key_actor"`

          default: admin_api_key_actor

        - `admin_api_key_id: string`

        - `ip_address: string`

        - `user_agent: string`

      - `ServiceAccountActor object`

        - `type: optional "service_account_actor"`

          default: service_account_actor

        - `ip_address: string`

        - `service_account_id: string`

        - `user_agent: string`

      - `ScimDirectorySyncActor object`

        - `type: optional "scim_directory_sync_actor"`

          default: scim_directory_sync_actor

        - `directory_id: string`

        - `workos_event_id: string`

        - `idp_connection_type: optional string or null`

      - `FederatedIdentityActor object`

        A federated external workload authenticated via a verified OIDC token.

        Carries the verified issuer, subject, and audience claims from the
        presented JWT.

        - `type: optional "federated_identity_actor"`

          default: federated_identity_actor

        - `issuer: string`

        - `subject: string`

        - `audience: optional array of string`

        - `ip_address: optional string or null`

        - `user_agent: optional string or null`

      - `FederatedActor object`

        An external identity asserted by a trusted provider — a cloud-provider
        gateway or a customer-registered federation issuer — acting without an
        Anthropic-provisioned account or service account.

        - `type: optional "federated_actor"`

          default: federated_actor

        - `provider: Aws or Azure or Gcp or Oidc`

          - `Aws object`

            Asserting party: the AWS account the organization is bound to.

            - `type: optional "aws"`

              default: aws

            - `account_id: string`

            - `signed_principal: string`

              The AWS-signed ARN of the IAM principal that requested the token.

          - `Azure object`

            Asserting party: the Azure subscription the organization is bound to.

            - `type: optional "azure"`

              default: azure

            - `subscription_id: string`

          - `Gcp object`

            Asserting party: the GCP project the organization is bound to.

            - `type: optional "gcp"`

              default: gcp

            - `project_number: string`

          - `Oidc object`

            Asserting party: a customer-registered OIDC federation issuer.

            - `type: optional "oidc"`

              default: oidc

            - `issuer: optional string or null`

              The federation issuer's URL. Null when the presented credential failed verification.

        - `ip_address: optional string or null`

        - `subject: optional string or null`

          The provider's verified identifier for the caller; its form depends on the provider.

        - `user_agent: optional string or null`

      - `AttestedDeviceActor object`

        An attested mobile device authenticated via Apple App Attest.

        - `type: optional "attested_device_actor"`

          default: attested_device_actor

        - `external_client_id: string`

        - `kid_hash: string`

        - `ip_address: optional string or null`

        - `user_agent: optional string or null`

    - `claude_file_id: string`

      Tagged ID of the file that was uploaded, e.g. "claude_file_01HX...".

    - `claude_project_id: string`

      Tagged ID of the project the file was uploaded to, e.g. "claude_proj_01HX...".

    - `id: optional string`

      Unique identifier for the activity e.g. 'activity_abcd1234'

    - `created_at: optional string`

      When this activity occurred.

      format: date-time

    - `inference_hooks_not_checked_reason: optional "circuit_breaker_tripped" or "failed_open" or "unspecified" or null`

      Why this file was stored with no verdict from the Inference hooks endpoint. Absent when the file was checked. Absence does not prove that a check ran. The field is also absent in shadow mode, when the Inference hooks rollout percentage left the file out, where no check applies to this upload, and on records from before this field existed.

      - `"circuit_breaker_tripped"`

      - `"failed_open"`

      - `"unspecified"`

    - `organization_id: optional string or null`

      Organization ID this activity is associated with

    - `organization_uuid: optional string or null`

      Organization UUID where the activity occurred. Null when the activity is not tied to an organization (for example, login and logout events or calls to the Compliance API).

    - `purview_sensitivity_labels: optional Found or NotApplicable or Unreadable or NotChecked or null`

      The Microsoft Purview sensitivity labels that the file had when it was uploaded. Null or absent when no answer was recorded, for example because Anthropic had not enabled this field for the organization when the file was uploaded. An absent value does not show that the field was off. Only `found` with an empty `labels` means that the file had no label. `found` alone does not mean that the file had one, so a rule that looks for labeled files must test the entries of `labels` and not only `type`. Treat a `type` that you do not recognize as an answer that is not known. The values come from unsigned text inside the file, so they are a signal to alert on and not proof of how the file is classified. They are not encrypted with the organization's customer-managed key, if it has one.

      - `Found object`

        The file's labels were read. If `labels` is empty, every place where a file of this type can store a label was read, and the file has no label other than ones marked disabled or removed.

        - `type: optional "found"`

          default: found

        - `labels: optional array of object`

          The labels that the file applies, in no particular order: at most 16, and no two with the same `label_id` and `entra_tenant_id`. If there is at least one, others may exist, because part of the file could not be read, the file names more than 16, or an ID in it is not a GUID.

          - `label_id: string`

            ID of the label in Microsoft Purview, a lowercase GUID.

          - `entra_tenant_id: optional string or null`

            Directory (tenant) ID of the Microsoft Entra tenant that the label belongs to, a lowercase GUID. Null or absent when the file does not name exactly one tenant for the label, or names something that is not a GUID.

          - `has_protection: optional boolean or null`

            Whether the file says that the label encrypts it. Null or absent when the file does not say.

          - `label_name: optional string or null`

            The name that the file gives the label, at most 256 characters. Returned only in file metadata and on the files of chat messages, not in the Activity Feed. It can differ from the label's display name in Microsoft Purview, so use `label_id` to look that up. Null or absent when no name was recorded, for example because the file stores no usable name or was uploaded before Anthropic began recording names.

          - `set_at: optional string or null`

            When the file says the label was applied, in UTC and whole seconds. Null or absent when it gives no time that can be read.

            format: date-time

      - `NotApplicable object`

        Labels are not read from files of this type, whether or not such a file could hold one.

        - `type: optional "not_applicable"`

          default: not_applicable

      - `Unreadable object`

        No label could be read because of the file itself, for example because it is damaged or in an older Office format such as .doc.

        - `type: optional "unreadable"`

          default: unreadable

      - `NotChecked object`

        The read was not made or not completed for a reason that has nothing to do with the file's content, such as a timeout.

        - `type: optional "not_checked"`

          default: not_checked

    - `filename: optional string or null`

      **Deprecated**

      No longer populated: the feed carries the object id; resolve the name via the Compliance API.

  - `ClaudeProjectReported object`

    A Claude project was reported.

    - `type: optional "claude_project_reported"`

      default: claude_project_reported

    - `actor: APIActor or UserActor or UnauthenticatedUserActor or 9 more`

      - `APIActor object`

        - `type: optional "api_actor"`

          default: api_actor

        - `api_key_id: string`

        - `ip_address: string`

        - `user_agent: string`

      - `UserActor object`

        - `type: optional "user_actor"`

          default: user_actor

        - `email_address: string`

          format: email

        - `ip_address: string`

        - `user_agent: string`

        - `user_id: string`

      - `UnauthenticatedUserActor object`

        - `type: optional "unauthenticated_user_actor"`

          default: unauthenticated_user_actor

        - `ip_address: string`

        - `user_agent: string`

        - `unauthenticated_email_address: optional string or null`

          format: email

      - `AnthropicActor object`

        - `type: optional "anthropic_actor"`

          default: anthropic_actor

        - `email_address: optional string or null`

          format: email

      - `SystemActor object`

        Automated background processing performed by Anthropic systems, acting
        without a user or customer credential.

        - `type: optional "system_actor"`

          default: system_actor

        - `service: optional string or null`

          Name of the automated process that performed the action, when known.

      - `AgentActor object`

        An agent acting under its own identity rather than a user's.

        - `type: optional "agent_actor"`

          default: agent_actor

        - `agent_id: string`

          The agent's ID, such as "cagt_01HX...".

      - `AdminAPIKeyActor object`

        - `type: optional "admin_api_key_actor"`

          default: admin_api_key_actor

        - `admin_api_key_id: string`

        - `ip_address: string`

        - `user_agent: string`

      - `ServiceAccountActor object`

        - `type: optional "service_account_actor"`

          default: service_account_actor

        - `ip_address: string`

        - `service_account_id: string`

        - `user_agent: string`

      - `ScimDirectorySyncActor object`

        - `type: optional "scim_directory_sync_actor"`

          default: scim_directory_sync_actor

        - `directory_id: string`

        - `workos_event_id: string`

        - `idp_connection_type: optional string or null`

      - `FederatedIdentityActor object`

        A federated external workload authenticated via a verified OIDC token.

        Carries the verified issuer, subject, and audience claims from the
        presented JWT.

        - `type: optional "federated_identity_actor"`

          default: federated_identity_actor

        - `issuer: string`

        - `subject: string`

        - `audience: optional array of string`

        - `ip_address: optional string or null`

        - `user_agent: optional string or null`

      - `FederatedActor object`

        An external identity asserted by a trusted provider — a cloud-provider
        gateway or a customer-registered federation issuer — acting without an
        Anthropic-provisioned account or service account.

        - `type: optional "federated_actor"`

          default: federated_actor

        - `provider: Aws or Azure or Gcp or Oidc`

          - `Aws object`

            Asserting party: the AWS account the organization is bound to.

            - `type: optional "aws"`

              default: aws

            - `account_id: string`

            - `signed_principal: string`

              The AWS-signed ARN of the IAM principal that requested the token.

          - `Azure object`

            Asserting party: the Azure subscription the organization is bound to.

            - `type: optional "azure"`

              default: azure

            - `subscription_id: string`

          - `Gcp object`

            Asserting party: the GCP project the organization is bound to.

            - `type: optional "gcp"`

              default: gcp

            - `project_number: string`

          - `Oidc object`

            Asserting party: a customer-registered OIDC federation issuer.

            - `type: optional "oidc"`

              default: oidc

            - `issuer: optional string or null`

              The federation issuer's URL. Null when the presented credential failed verification.

        - `ip_address: optional string or null`

        - `subject: optional string or null`

          The provider's verified identifier for the caller; its form depends on the provider.

        - `user_agent: optional string or null`

      - `AttestedDeviceActor object`

        An attested mobile device authenticated via Apple App Attest.

        - `type: optional "attested_device_actor"`

          default: attested_device_actor

        - `external_client_id: string`

        - `kid_hash: string`

        - `ip_address: optional string or null`

        - `user_agent: optional string or null`

    - `claude_project_id: string`

      Tagged ID of the project that was reported, e.g. "claude_proj_01HX...".

    - `id: optional string`

      Unique identifier for the activity e.g. 'activity_abcd1234'

    - `created_at: optional string`

      When this activity occurred.

      format: date-time

    - `organization_id: optional string or null`

      Organization ID this activity is associated with

    - `organization_uuid: optional string or null`

      Organization UUID where the activity occurred. Null when the activity is not tied to an organization (for example, login and logout events or calls to the Compliance API).

  - `ClaudeProjectSharingUpdated object`

    A Claude project's sharing settings were updated.

    - `type: optional "claude_project_sharing_updated"`

      default: claude_project_sharing_updated

    - `actor: APIActor or UserActor or UnauthenticatedUserActor or 9 more`

      - `APIActor object`

        - `type: optional "api_actor"`

          default: api_actor

        - `api_key_id: string`

        - `ip_address: string`

        - `user_agent: string`

      - `UserActor object`

        - `type: optional "user_actor"`

          default: user_actor

        - `email_address: string`

          format: email

        - `ip_address: string`

        - `user_agent: string`

        - `user_id: string`

      - `UnauthenticatedUserActor object`

        - `type: optional "unauthenticated_user_actor"`

          default: unauthenticated_user_actor

        - `ip_address: string`

        - `user_agent: string`

        - `unauthenticated_email_address: optional string or null`

          format: email

      - `AnthropicActor object`

        - `type: optional "anthropic_actor"`

          default: anthropic_actor

        - `email_address: optional string or null`

          format: email

      - `SystemActor object`

        Automated background processing performed by Anthropic systems, acting
        without a user or customer credential.

        - `type: optional "system_actor"`

          default: system_actor

        - `service: optional string or null`

          Name of the automated process that performed the action, when known.

      - `AgentActor object`

        An agent acting under its own identity rather than a user's.

        - `type: optional "agent_actor"`

          default: agent_actor

        - `agent_id: string`

          The agent's ID, such as "cagt_01HX...".

      - `AdminAPIKeyActor object`

        - `type: optional "admin_api_key_actor"`

          default: admin_api_key_actor

        - `admin_api_key_id: string`

        - `ip_address: string`

        - `user_agent: string`

      - `ServiceAccountActor object`

        - `type: optional "service_account_actor"`

          default: service_account_actor

        - `ip_address: string`

        - `service_account_id: string`

        - `user_agent: string`

      - `ScimDirectorySyncActor object`

        - `type: optional "scim_directory_sync_actor"`

          default: scim_directory_sync_actor

        - `directory_id: string`

        - `workos_event_id: string`

        - `idp_connection_type: optional string or null`

      - `FederatedIdentityActor object`

        A federated external workload authenticated via a verified OIDC token.

        Carries the verified issuer, subject, and audience claims from the
        presented JWT.

        - `type: optional "federated_identity_actor"`

          default: federated_identity_actor

        - `issuer: string`

        - `subject: string`

        - `audience: optional array of string`

        - `ip_address: optional string or null`

        - `user_agent: optional string or null`

      - `FederatedActor object`

        An external identity asserted by a trusted provider — a cloud-provider
        gateway or a customer-registered federation issuer — acting without an
        Anthropic-provisioned account or service account.

        - `type: optional "federated_actor"`

          default: federated_actor

        - `provider: Aws or Azure or Gcp or Oidc`

          - `Aws object`

            Asserting party: the AWS account the organization is bound to.

            - `type: optional "aws"`

              default: aws

            - `account_id: string`

            - `signed_principal: string`

              The AWS-signed ARN of the IAM principal that requested the token.

          - `Azure object`

            Asserting party: the Azure subscription the organization is bound to.

            - `type: optional "azure"`

              default: azure

            - `subscription_id: string`

          - `Gcp object`

            Asserting party: the GCP project the organization is bound to.

            - `type: optional "gcp"`

              default: gcp

            - `project_number: string`

          - `Oidc object`

            Asserting party: a customer-registered OIDC federation issuer.

            - `type: optional "oidc"`

              default: oidc

            - `issuer: optional string or null`

              The federation issuer's URL. Null when the presented credential failed verification.

        - `ip_address: optional string or null`

        - `subject: optional string or null`

          The provider's verified identifier for the caller; its form depends on the provider.

        - `user_agent: optional string or null`

      - `AttestedDeviceActor object`

        An attested mobile device authenticated via Apple App Attest.

        - `type: optional "attested_device_actor"`

          default: attested_device_actor

        - `external_client_id: string`

        - `kid_hash: string`

        - `ip_address: optional string or null`

        - `user_agent: optional string or null`

    - `audience: array of Public or Organization`

      Sharing audience for the project. If empty, it's only visible to the creating user.

      - `Public object`

        Sharing audience: public.

        - `type: optional "public"`

          default: public

      - `Organization object`

        Sharing audience: the project is visible to members of the owning organization.

        - `type: optional "organization"`

          default: organization

    - `claude_project_id: string`

      The project's identifier, e.g. "claude_proj_01Ab...".

    - `id: optional string`

      Unique identifier for the activity e.g. 'activity_abcd1234'

    - `created_at: optional string`

      When this activity occurred.

      format: date-time

    - `organization_id: optional string or null`

      Organization ID this activity is associated with

    - `organization_uuid: optional string or null`

      Organization UUID where the activity occurred. Null when the activity is not tied to an organization (for example, login and logout events or calls to the Compliance API).

  - `ClaudeProjectViewed object`

    A Claude project was viewed.

    - `type: optional "claude_project_viewed"`

      default: claude_project_viewed

    - `actor: APIActor or UserActor or UnauthenticatedUserActor or 9 more`

      - `APIActor object`

        - `type: optional "api_actor"`

          default: api_actor

        - `api_key_id: string`

        - `ip_address: string`

        - `user_agent: string`

      - `UserActor object`

        - `type: optional "user_actor"`

          default: user_actor

        - `email_address: string`

          format: email

        - `ip_address: string`

        - `user_agent: string`

        - `user_id: string`

      - `UnauthenticatedUserActor object`

        - `type: optional "unauthenticated_user_actor"`

          default: unauthenticated_user_actor

        - `ip_address: string`

        - `user_agent: string`

        - `unauthenticated_email_address: optional string or null`

          format: email

      - `AnthropicActor object`

        - `type: optional "anthropic_actor"`

          default: anthropic_actor

        - `email_address: optional string or null`

          format: email

      - `SystemActor object`

        Automated background processing performed by Anthropic systems, acting
        without a user or customer credential.

        - `type: optional "system_actor"`

          default: system_actor

        - `service: optional string or null`

          Name of the automated process that performed the action, when known.

      - `AgentActor object`

        An agent acting under its own identity rather than a user's.

        - `type: optional "agent_actor"`

          default: agent_actor

        - `agent_id: string`

          The agent's ID, such as "cagt_01HX...".

      - `AdminAPIKeyActor object`

        - `type: optional "admin_api_key_actor"`

          default: admin_api_key_actor

        - `admin_api_key_id: string`

        - `ip_address: string`

        - `user_agent: string`

      - `ServiceAccountActor object`

        - `type: optional "service_account_actor"`

          default: service_account_actor

        - `ip_address: string`

        - `service_account_id: string`

        - `user_agent: string`

      - `ScimDirectorySyncActor object`

        - `type: optional "scim_directory_sync_actor"`

          default: scim_directory_sync_actor

        - `directory_id: string`

        - `workos_event_id: string`

        - `idp_connection_type: optional string or null`

      - `FederatedIdentityActor object`

        A federated external workload authenticated via a verified OIDC token.

        Carries the verified issuer, subject, and audience claims from the
        presented JWT.

        - `type: optional "federated_identity_actor"`

          default: federated_identity_actor

        - `issuer: string`

        - `subject: string`

        - `audience: optional array of string`

        - `ip_address: optional string or null`

        - `user_agent: optional string or null`

      - `FederatedActor object`

        An external identity asserted by a trusted provider — a cloud-provider
        gateway or a customer-registered federation issuer — acting without an
        Anthropic-provisioned account or service account.

        - `type: optional "federated_actor"`

          default: federated_actor

        - `provider: Aws or Azure or Gcp or Oidc`

          - `Aws object`

            Asserting party: the AWS account the organization is bound to.

            - `type: optional "aws"`

              default: aws

            - `account_id: string`

            - `signed_principal: string`

              The AWS-signed ARN of the IAM principal that requested the token.

          - `Azure object`

            Asserting party: the Azure subscription the organization is bound to.

            - `type: optional "azure"`

              default: azure

            - `subscription_id: string`

          - `Gcp object`

            Asserting party: the GCP project the organization is bound to.

            - `type: optional "gcp"`

              default: gcp

            - `project_number: string`

          - `Oidc object`

            Asserting party: a customer-registered OIDC federation issuer.

            - `type: optional "oidc"`

              default: oidc

            - `issuer: optional string or null`

              The federation issuer's URL. Null when the presented credential failed verification.

        - `ip_address: optional string or null`

        - `subject: optional string or null`

          The provider's verified identifier for the caller; its form depends on the provider.

        - `user_agent: optional string or null`

      - `AttestedDeviceActor object`

        An attested mobile device authenticated via Apple App Attest.

        - `type: optional "attested_device_actor"`

          default: attested_device_actor

        - `external_client_id: string`

        - `kid_hash: string`

        - `ip_address: optional string or null`

        - `user_agent: optional string or null`

    - `claude_project_id: string`

      Tagged ID of the project that was viewed, e.g. "claude_proj_01HX...".

    - `id: optional string`

      Unique identifier for the activity e.g. 'activity_abcd1234'

    - `created_at: optional string`

      When this activity occurred.

      format: date-time

    - `organization_id: optional string or null`

      Organization ID this activity is associated with

    - `organization_uuid: optional string or null`

      Organization UUID where the activity occurred. Null when the activity is not tied to an organization (for example, login and logout events or calls to the Compliance API).

    - `preview_only: optional boolean or null`

      Whether only the project's summary metadata was viewed rather than the full project.

  - `ClaudePubsecIdentityConfigured object`

    SAML IdP configuration updated for a public sector organization.

    - `type: optional "claude_pubsec_identity_configured"`

      default: claude_pubsec_identity_configured

    - `actor: APIActor or UserActor or UnauthenticatedUserActor or 9 more`

      - `APIActor object`

        - `type: optional "api_actor"`

          default: api_actor

        - `api_key_id: string`

        - `ip_address: string`

        - `user_agent: string`

      - `UserActor object`

        - `type: optional "user_actor"`

          default: user_actor

        - `email_address: string`

          format: email

        - `ip_address: string`

        - `user_agent: string`

        - `user_id: string`

      - `UnauthenticatedUserActor object`

        - `type: optional "unauthenticated_user_actor"`

          default: unauthenticated_user_actor

        - `ip_address: string`

        - `user_agent: string`

        - `unauthenticated_email_address: optional string or null`

          format: email

      - `AnthropicActor object`

        - `type: optional "anthropic_actor"`

          default: anthropic_actor

        - `email_address: optional string or null`

          format: email

      - `SystemActor object`

        Automated background processing performed by Anthropic systems, acting
        without a user or customer credential.

        - `type: optional "system_actor"`

          default: system_actor

        - `service: optional string or null`

          Name of the automated process that performed the action, when known.

      - `AgentActor object`

        An agent acting under its own identity rather than a user's.

        - `type: optional "agent_actor"`

          default: agent_actor

        - `agent_id: string`

          The agent's ID, such as "cagt_01HX...".

      - `AdminAPIKeyActor object`

        - `type: optional "admin_api_key_actor"`

          default: admin_api_key_actor

        - `admin_api_key_id: string`

        - `ip_address: string`

        - `user_agent: string`

      - `ServiceAccountActor object`

        - `type: optional "service_account_actor"`

          default: service_account_actor

        - `ip_address: string`

        - `service_account_id: string`

        - `user_agent: string`

      - `ScimDirectorySyncActor object`

        - `type: optional "scim_directory_sync_actor"`

          default: scim_directory_sync_actor

        - `directory_id: string`

        - `workos_event_id: string`

        - `idp_connection_type: optional string or null`

      - `FederatedIdentityActor object`

        A federated external workload authenticated via a verified OIDC token.

        Carries the verified issuer, subject, and audience claims from the
        presented JWT.

        - `type: optional "federated_identity_actor"`

          default: federated_identity_actor

        - `issuer: string`

        - `subject: string`

        - `audience: optional array of string`

        - `ip_address: optional string or null`

        - `user_agent: optional string or null`

      - `FederatedActor object`

        An external identity asserted by a trusted provider — a cloud-provider
        gateway or a customer-registered federation issuer — acting without an
        Anthropic-provisioned account or service account.

        - `type: optional "federated_actor"`

          default: federated_actor

        - `provider: Aws or Azure or Gcp or Oidc`

          - `Aws object`

            Asserting party: the AWS account the organization is bound to.

            - `type: optional "aws"`

              default: aws

            - `account_id: string`

            - `signed_principal: string`

              The AWS-signed ARN of the IAM principal that requested the token.

          - `Azure object`

            Asserting party: the Azure subscription the organization is bound to.

            - `type: optional "azure"`

              default: azure

            - `subscription_id: string`

          - `Gcp object`

            Asserting party: the GCP project the organization is bound to.

            - `type: optional "gcp"`

              default: gcp

            - `project_number: string`

          - `Oidc object`

            Asserting party: a customer-registered OIDC federation issuer.

            - `type: optional "oidc"`

              default: oidc

            - `issuer: optional string or null`

              The federation issuer's URL. Null when the presented credential failed verification.

        - `ip_address: optional string or null`

        - `subject: optional string or null`

          The provider's verified identifier for the caller; its form depends on the provider.

        - `user_agent: optional string or null`

      - `AttestedDeviceActor object`

        An attested mobile device authenticated via Apple App Attest.

        - `type: optional "attested_device_actor"`

          default: attested_device_actor

        - `external_client_id: string`

        - `kid_hash: string`

        - `ip_address: optional string or null`

        - `user_agent: optional string or null`

    - `idp_saml_config_updated: boolean`

    - `magic_link_toggled: boolean`

    - `id: optional string`

      Unique identifier for the activity e.g. 'activity_abcd1234'

    - `created_at: optional string`

      When this activity occurred.

      format: date-time

    - `magic_link_enabled: optional boolean or null`

    - `organization_id: optional string or null`

      Organization ID this activity is associated with

    - `organization_uuid: optional string or null`

      Organization UUID where the activity occurred. Null when the activity is not tied to an organization (for example, login and logout events or calls to the Compliance API).

  - `RbacRoleAssigned object`

    Admin assigned an RBAC custom role to a principal.

    - `type: optional "rbac_role_assigned"`

      default: rbac_role_assigned

    - `actor: APIActor or UserActor or UnauthenticatedUserActor or 9 more`

      - `APIActor object`

        - `type: optional "api_actor"`

          default: api_actor

        - `api_key_id: string`

        - `ip_address: string`

        - `user_agent: string`

      - `UserActor object`

        - `type: optional "user_actor"`

          default: user_actor

        - `email_address: string`

          format: email

        - `ip_address: string`

        - `user_agent: string`

        - `user_id: string`

      - `UnauthenticatedUserActor object`

        - `type: optional "unauthenticated_user_actor"`

          default: unauthenticated_user_actor

        - `ip_address: string`

        - `user_agent: string`

        - `unauthenticated_email_address: optional string or null`

          format: email

      - `AnthropicActor object`

        - `type: optional "anthropic_actor"`

          default: anthropic_actor

        - `email_address: optional string or null`

          format: email

      - `SystemActor object`

        Automated background processing performed by Anthropic systems, acting
        without a user or customer credential.

        - `type: optional "system_actor"`

          default: system_actor

        - `service: optional string or null`

          Name of the automated process that performed the action, when known.

      - `AgentActor object`

        An agent acting under its own identity rather than a user's.

        - `type: optional "agent_actor"`

          default: agent_actor

        - `agent_id: string`

          The agent's ID, such as "cagt_01HX...".

      - `AdminAPIKeyActor object`

        - `type: optional "admin_api_key_actor"`

          default: admin_api_key_actor

        - `admin_api_key_id: string`

        - `ip_address: string`

        - `user_agent: string`

      - `ServiceAccountActor object`

        - `type: optional "service_account_actor"`

          default: service_account_actor

        - `ip_address: string`

        - `service_account_id: string`

        - `user_agent: string`

      - `ScimDirectorySyncActor object`

        - `type: optional "scim_directory_sync_actor"`

          default: scim_directory_sync_actor

        - `directory_id: string`

        - `workos_event_id: string`

        - `idp_connection_type: optional string or null`

      - `FederatedIdentityActor object`

        A federated external workload authenticated via a verified OIDC token.

        Carries the verified issuer, subject, and audience claims from the
        presented JWT.

        - `type: optional "federated_identity_actor"`

          default: federated_identity_actor

        - `issuer: string`

        - `subject: string`

        - `audience: optional array of string`

        - `ip_address: optional string or null`

        - `user_agent: optional string or null`

      - `FederatedActor object`

        An external identity asserted by a trusted provider — a cloud-provider
        gateway or a customer-registered federation issuer — acting without an
        Anthropic-provisioned account or service account.

        - `type: optional "federated_actor"`

          default: federated_actor

        - `provider: Aws or Azure or Gcp or Oidc`

          - `Aws object`

            Asserting party: the AWS account the organization is bound to.

            - `type: optional "aws"`

              default: aws

            - `account_id: string`

            - `signed_principal: string`

              The AWS-signed ARN of the IAM principal that requested the token.

          - `Azure object`

            Asserting party: the Azure subscription the organization is bound to.

            - `type: optional "azure"`

              default: azure

            - `subscription_id: string`

          - `Gcp object`

            Asserting party: the GCP project the organization is bound to.

            - `type: optional "gcp"`

              default: gcp

            - `project_number: string`

          - `Oidc object`

            Asserting party: a customer-registered OIDC federation issuer.

            - `type: optional "oidc"`

              default: oidc

            - `issuer: optional string or null`

              The federation issuer's URL. Null when the presented credential failed verification.

        - `ip_address: optional string or null`

        - `subject: optional string or null`

          The provider's verified identifier for the caller; its form depends on the provider.

        - `user_agent: optional string or null`

      - `AttestedDeviceActor object`

        An attested mobile device authenticated via Apple App Attest.

        - `type: optional "attested_device_actor"`

          default: attested_device_actor

        - `external_client_id: string`

        - `kid_hash: string`

        - `ip_address: optional string or null`

        - `user_agent: optional string or null`

    - `principal_id: string`

      Tagged ID of the principal

    - `principal_type: string`

      Type of principal: account, group, or service_account

    - `role_id: string`

      Tagged ID of the role

    - `id: optional string`

      Unique identifier for the activity e.g. 'activity_abcd1234'

    - `created_at: optional string`

      When this activity occurred.

      format: date-time

    - `organization_id: optional string or null`

      Organization ID this activity is associated with

    - `organization_uuid: optional string or null`

      Organization UUID where the activity occurred. Null when the activity is not tied to an organization (for example, login and logout events or calls to the Compliance API).

  - `RbacRoleCreated object`

    Admin created an RBAC custom role.

    - `type: optional "rbac_role_created"`

      default: rbac_role_created

    - `actor: APIActor or UserActor or UnauthenticatedUserActor or 9 more`

      - `APIActor object`

        - `type: optional "api_actor"`

          default: api_actor

        - `api_key_id: string`

        - `ip_address: string`

        - `user_agent: string`

      - `UserActor object`

        - `type: optional "user_actor"`

          default: user_actor

        - `email_address: string`

          format: email

        - `ip_address: string`

        - `user_agent: string`

        - `user_id: string`

      - `UnauthenticatedUserActor object`

        - `type: optional "unauthenticated_user_actor"`

          default: unauthenticated_user_actor

        - `ip_address: string`

        - `user_agent: string`

        - `unauthenticated_email_address: optional string or null`

          format: email

      - `AnthropicActor object`

        - `type: optional "anthropic_actor"`

          default: anthropic_actor

        - `email_address: optional string or null`

          format: email

      - `SystemActor object`

        Automated background processing performed by Anthropic systems, acting
        without a user or customer credential.

        - `type: optional "system_actor"`

          default: system_actor

        - `service: optional string or null`

          Name of the automated process that performed the action, when known.

      - `AgentActor object`

        An agent acting under its own identity rather than a user's.

        - `type: optional "agent_actor"`

          default: agent_actor

        - `agent_id: string`

          The agent's ID, such as "cagt_01HX...".

      - `AdminAPIKeyActor object`

        - `type: optional "admin_api_key_actor"`

          default: admin_api_key_actor

        - `admin_api_key_id: string`

        - `ip_address: string`

        - `user_agent: string`

      - `ServiceAccountActor object`

        - `type: optional "service_account_actor"`

          default: service_account_actor

        - `ip_address: string`

        - `service_account_id: string`

        - `user_agent: string`

      - `ScimDirectorySyncActor object`

        - `type: optional "scim_directory_sync_actor"`

          default: scim_directory_sync_actor

        - `directory_id: string`

        - `workos_event_id: string`

        - `idp_connection_type: optional string or null`

      - `FederatedIdentityActor object`

        A federated external workload authenticated via a verified OIDC token.

        Carries the verified issuer, subject, and audience claims from the
        presented JWT.

        - `type: optional "federated_identity_actor"`

          default: federated_identity_actor

        - `issuer: string`

        - `subject: string`

        - `audience: optional array of string`

        - `ip_address: optional string or null`

        - `user_agent: optional string or null`

      - `FederatedActor object`

        An external identity asserted by a trusted provider — a cloud-provider
        gateway or a customer-registered federation issuer — acting without an
        Anthropic-provisioned account or service account.

        - `type: optional "federated_actor"`

          default: federated_actor

        - `provider: Aws or Azure or Gcp or Oidc`

          - `Aws object`

            Asserting party: the AWS account the organization is bound to.

            - `type: optional "aws"`

              default: aws

            - `account_id: string`

            - `signed_principal: string`

              The AWS-signed ARN of the IAM principal that requested the token.

          - `Azure object`

            Asserting party: the Azure subscription the organization is bound to.

            - `type: optional "azure"`

              default: azure

            - `subscription_id: string`

          - `Gcp object`

            Asserting party: the GCP project the organization is bound to.

            - `type: optional "gcp"`

              default: gcp

            - `project_number: string`

          - `Oidc object`

            Asserting party: a customer-registered OIDC federation issuer.

            - `type: optional "oidc"`

              default: oidc

            - `issuer: optional string or null`

              The federation issuer's URL. Null when the presented credential failed verification.

        - `ip_address: optional string or null`

        - `subject: optional string or null`

          The provider's verified identifier for the caller; its form depends on the provider.

        - `user_agent: optional string or null`

      - `AttestedDeviceActor object`

        An attested mobile device authenticated via Apple App Attest.

        - `type: optional "attested_device_actor"`

          default: attested_device_actor

        - `external_client_id: string`

        - `kid_hash: string`

        - `ip_address: optional string or null`

        - `user_agent: optional string or null`

    - `role_id: string`

      Tagged ID of the created role

    - `role_name: string`

      Name of the created role

    - `id: optional string`

      Unique identifier for the activity e.g. 'activity_abcd1234'

    - `created_at: optional string`

      When this activity occurred.

      format: date-time

    - `organization_id: optional string or null`

      Organization ID this activity is associated with

    - `organization_uuid: optional string or null`

      Organization UUID where the activity occurred. Null when the activity is not tied to an organization (for example, login and logout events or calls to the Compliance API).

  - `RbacRoleDeleted object`

    Admin deleted an RBAC custom role.

    - `type: optional "rbac_role_deleted"`

      default: rbac_role_deleted

    - `actor: APIActor or UserActor or UnauthenticatedUserActor or 9 more`

      - `APIActor object`

        - `type: optional "api_actor"`

          default: api_actor

        - `api_key_id: string`

        - `ip_address: string`

        - `user_agent: string`

      - `UserActor object`

        - `type: optional "user_actor"`

          default: user_actor

        - `email_address: string`

          format: email

        - `ip_address: string`

        - `user_agent: string`

        - `user_id: string`

      - `UnauthenticatedUserActor object`

        - `type: optional "unauthenticated_user_actor"`

          default: unauthenticated_user_actor

        - `ip_address: string`

        - `user_agent: string`

        - `unauthenticated_email_address: optional string or null`

          format: email

      - `AnthropicActor object`

        - `type: optional "anthropic_actor"`

          default: anthropic_actor

        - `email_address: optional string or null`

          format: email

      - `SystemActor object`

        Automated background processing performed by Anthropic systems, acting
        without a user or customer credential.

        - `type: optional "system_actor"`

          default: system_actor

        - `service: optional string or null`

          Name of the automated process that performed the action, when known.

      - `AgentActor object`

        An agent acting under its own identity rather than a user's.

        - `type: optional "agent_actor"`

          default: agent_actor

        - `agent_id: string`

          The agent's ID, such as "cagt_01HX...".

      - `AdminAPIKeyActor object`

        - `type: optional "admin_api_key_actor"`

          default: admin_api_key_actor

        - `admin_api_key_id: string`

        - `ip_address: string`

        - `user_agent: string`

      - `ServiceAccountActor object`

        - `type: optional "service_account_actor"`

          default: service_account_actor

        - `ip_address: string`

        - `service_account_id: string`

        - `user_agent: string`

      - `ScimDirectorySyncActor object`

        - `type: optional "scim_directory_sync_actor"`

          default: scim_directory_sync_actor

        - `directory_id: string`

        - `workos_event_id: string`

        - `idp_connection_type: optional string or null`

      - `FederatedIdentityActor object`

        A federated external workload authenticated via a verified OIDC token.

        Carries the verified issuer, subject, and audience claims from the
        presented JWT.

        - `type: optional "federated_identity_actor"`

          default: federated_identity_actor

        - `issuer: string`

        - `subject: string`

        - `audience: optional array of string`

        - `ip_address: optional string or null`

        - `user_agent: optional string or null`

      - `FederatedActor object`

        An external identity asserted by a trusted provider — a cloud-provider
        gateway or a customer-registered federation issuer — acting without an
        Anthropic-provisioned account or service account.

        - `type: optional "federated_actor"`

          default: federated_actor

        - `provider: Aws or Azure or Gcp or Oidc`

          - `Aws object`

            Asserting party: the AWS account the organization is bound to.

            - `type: optional "aws"`

              default: aws

            - `account_id: string`

            - `signed_principal: string`

              The AWS-signed ARN of the IAM principal that requested the token.

          - `Azure object`

            Asserting party: the Azure subscription the organization is bound to.

            - `type: optional "azure"`

              default: azure

            - `subscription_id: string`

          - `Gcp object`

            Asserting party: the GCP project the organization is bound to.

            - `type: optional "gcp"`

              default: gcp

            - `project_number: string`

          - `Oidc object`

            Asserting party: a customer-registered OIDC federation issuer.

            - `type: optional "oidc"`

              default: oidc

            - `issuer: optional string or null`

              The federation issuer's URL. Null when the presented credential failed verification.

        - `ip_address: optional string or null`

        - `subject: optional string or null`

          The provider's verified identifier for the caller; its form depends on the provider.

        - `user_agent: optional string or null`

      - `AttestedDeviceActor object`

        An attested mobile device authenticated via Apple App Attest.

        - `type: optional "attested_device_actor"`

          default: attested_device_actor

        - `external_client_id: string`

        - `kid_hash: string`

        - `ip_address: optional string or null`

        - `user_agent: optional string or null`

    - `role_id: string`

      Tagged ID of the deleted role

    - `id: optional string`

      Unique identifier for the activity e.g. 'activity_abcd1234'

    - `created_at: optional string`

      When this activity occurred.

      format: date-time

    - `organization_id: optional string or null`

      Organization ID this activity is associated with

    - `organization_uuid: optional string or null`

      Organization UUID where the activity occurred. Null when the activity is not tied to an organization (for example, login and logout events or calls to the Compliance API).

  - `RbacRoleGrantUpdated object`

    Admin requested a capability grant for an RBAC custom role, or removed it.

    Records the admin's change to the role. Whether the grant is currently in
    effect on the role is reported separately.

    - `type: optional "rbac_role_grant_updated"`

      default: rbac_role_grant_updated

    - `action: "removed" or "requested" or "unspecified"`

      Whether the grant was requested for the role or removed from it

      - `"removed"`

      - `"requested"`

      - `"unspecified"`

    - `actor: APIActor or UserActor or UnauthenticatedUserActor or 9 more`

      - `APIActor object`

        - `type: optional "api_actor"`

          default: api_actor

        - `api_key_id: string`

        - `ip_address: string`

        - `user_agent: string`

      - `UserActor object`

        - `type: optional "user_actor"`

          default: user_actor

        - `email_address: string`

          format: email

        - `ip_address: string`

        - `user_agent: string`

        - `user_id: string`

      - `UnauthenticatedUserActor object`

        - `type: optional "unauthenticated_user_actor"`

          default: unauthenticated_user_actor

        - `ip_address: string`

        - `user_agent: string`

        - `unauthenticated_email_address: optional string or null`

          format: email

      - `AnthropicActor object`

        - `type: optional "anthropic_actor"`

          default: anthropic_actor

        - `email_address: optional string or null`

          format: email

      - `SystemActor object`

        Automated background processing performed by Anthropic systems, acting
        without a user or customer credential.

        - `type: optional "system_actor"`

          default: system_actor

        - `service: optional string or null`

          Name of the automated process that performed the action, when known.

      - `AgentActor object`

        An agent acting under its own identity rather than a user's.

        - `type: optional "agent_actor"`

          default: agent_actor

        - `agent_id: string`

          The agent's ID, such as "cagt_01HX...".

      - `AdminAPIKeyActor object`

        - `type: optional "admin_api_key_actor"`

          default: admin_api_key_actor

        - `admin_api_key_id: string`

        - `ip_address: string`

        - `user_agent: string`

      - `ServiceAccountActor object`

        - `type: optional "service_account_actor"`

          default: service_account_actor

        - `ip_address: string`

        - `service_account_id: string`

        - `user_agent: string`

      - `ScimDirectorySyncActor object`

        - `type: optional "scim_directory_sync_actor"`

          default: scim_directory_sync_actor

        - `directory_id: string`

        - `workos_event_id: string`

        - `idp_connection_type: optional string or null`

      - `FederatedIdentityActor object`

        A federated external workload authenticated via a verified OIDC token.

        Carries the verified issuer, subject, and audience claims from the
        presented JWT.

        - `type: optional "federated_identity_actor"`

          default: federated_identity_actor

        - `issuer: string`

        - `subject: string`

        - `audience: optional array of string`

        - `ip_address: optional string or null`

        - `user_agent: optional string or null`

      - `FederatedActor object`

        An external identity asserted by a trusted provider — a cloud-provider
        gateway or a customer-registered federation issuer — acting without an
        Anthropic-provisioned account or service account.

        - `type: optional "federated_actor"`

          default: federated_actor

        - `provider: Aws or Azure or Gcp or Oidc`

          - `Aws object`

            Asserting party: the AWS account the organization is bound to.

            - `type: optional "aws"`

              default: aws

            - `account_id: string`

            - `signed_principal: string`

              The AWS-signed ARN of the IAM principal that requested the token.

          - `Azure object`

            Asserting party: the Azure subscription the organization is bound to.

            - `type: optional "azure"`

              default: azure

            - `subscription_id: string`

          - `Gcp object`

            Asserting party: the GCP project the organization is bound to.

            - `type: optional "gcp"`

              default: gcp

            - `project_number: string`

          - `Oidc object`

            Asserting party: a customer-registered OIDC federation issuer.

            - `type: optional "oidc"`

              default: oidc

            - `issuer: optional string or null`

              The federation issuer's URL. Null when the presented credential failed verification.

        - `ip_address: optional string or null`

        - `subject: optional string or null`

          The provider's verified identifier for the caller; its form depends on the provider.

        - `user_agent: optional string or null`

      - `AttestedDeviceActor object`

        An attested mobile device authenticated via Apple App Attest.

        - `type: optional "attested_device_actor"`

          default: attested_device_actor

        - `external_client_id: string`

        - `kid_hash: string`

        - `ip_address: optional string or null`

        - `user_agent: optional string or null`

    - `grant_type: string`

      The type of capability grant

    - `role_id: string`

      Tagged ID of the role

    - `id: optional string`

      Unique identifier for the activity e.g. 'activity_abcd1234'

    - `created_at: optional string`

      When this activity occurred.

      format: date-time

    - `organization_id: optional string or null`

      Organization ID this activity is associated with

    - `organization_uuid: optional string or null`

      Organization UUID where the activity occurred. Null when the activity is not tied to an organization (for example, login and logout events or calls to the Compliance API).

  - `RbacRolePermissionAdded object`

    A permission was added to an RBAC custom role.

    A request records one activity per permission it asks to add, including any
    the role already had, so a retry still leaves a complete audit record.

    - `type: optional "rbac_role_permission_added"`

      default: rbac_role_permission_added

    - `action: string`

      Action permitted on the resource

    - `actor: APIActor or UserActor or UnauthenticatedUserActor or 9 more`

      - `APIActor object`

        - `type: optional "api_actor"`

          default: api_actor

        - `api_key_id: string`

        - `ip_address: string`

        - `user_agent: string`

      - `UserActor object`

        - `type: optional "user_actor"`

          default: user_actor

        - `email_address: string`

          format: email

        - `ip_address: string`

        - `user_agent: string`

        - `user_id: string`

      - `UnauthenticatedUserActor object`

        - `type: optional "unauthenticated_user_actor"`

          default: unauthenticated_user_actor

        - `ip_address: string`

        - `user_agent: string`

        - `unauthenticated_email_address: optional string or null`

          format: email

      - `AnthropicActor object`

        - `type: optional "anthropic_actor"`

          default: anthropic_actor

        - `email_address: optional string or null`

          format: email

      - `SystemActor object`

        Automated background processing performed by Anthropic systems, acting
        without a user or customer credential.

        - `type: optional "system_actor"`

          default: system_actor

        - `service: optional string or null`

          Name of the automated process that performed the action, when known.

      - `AgentActor object`

        An agent acting under its own identity rather than a user's.

        - `type: optional "agent_actor"`

          default: agent_actor

        - `agent_id: string`

          The agent's ID, such as "cagt_01HX...".

      - `AdminAPIKeyActor object`

        - `type: optional "admin_api_key_actor"`

          default: admin_api_key_actor

        - `admin_api_key_id: string`

        - `ip_address: string`

        - `user_agent: string`

      - `ServiceAccountActor object`

        - `type: optional "service_account_actor"`

          default: service_account_actor

        - `ip_address: string`

        - `service_account_id: string`

        - `user_agent: string`

      - `ScimDirectorySyncActor object`

        - `type: optional "scim_directory_sync_actor"`

          default: scim_directory_sync_actor

        - `directory_id: string`

        - `workos_event_id: string`

        - `idp_connection_type: optional string or null`

      - `FederatedIdentityActor object`

        A federated external workload authenticated via a verified OIDC token.

        Carries the verified issuer, subject, and audience claims from the
        presented JWT.

        - `type: optional "federated_identity_actor"`

          default: federated_identity_actor

        - `issuer: string`

        - `subject: string`

        - `audience: optional array of string`

        - `ip_address: optional string or null`

        - `user_agent: optional string or null`

      - `FederatedActor object`

        An external identity asserted by a trusted provider — a cloud-provider
        gateway or a customer-registered federation issuer — acting without an
        Anthropic-provisioned account or service account.

        - `type: optional "federated_actor"`

          default: federated_actor

        - `provider: Aws or Azure or Gcp or Oidc`

          - `Aws object`

            Asserting party: the AWS account the organization is bound to.

            - `type: optional "aws"`

              default: aws

            - `account_id: string`

            - `signed_principal: string`

              The AWS-signed ARN of the IAM principal that requested the token.

          - `Azure object`

            Asserting party: the Azure subscription the organization is bound to.

            - `type: optional "azure"`

              default: azure

            - `subscription_id: string`

          - `Gcp object`

            Asserting party: the GCP project the organization is bound to.

            - `type: optional "gcp"`

              default: gcp

            - `project_number: string`

          - `Oidc object`

            Asserting party: a customer-registered OIDC federation issuer.

            - `type: optional "oidc"`

              default: oidc

            - `issuer: optional string or null`

              The federation issuer's URL. Null when the presented credential failed verification.

        - `ip_address: optional string or null`

        - `subject: optional string or null`

          The provider's verified identifier for the caller; its form depends on the provider.

        - `user_agent: optional string or null`

      - `AttestedDeviceActor object`

        An attested mobile device authenticated via Apple App Attest.

        - `type: optional "attested_device_actor"`

          default: attested_device_actor

        - `external_client_id: string`

        - `kid_hash: string`

        - `ip_address: optional string or null`

        - `user_agent: optional string or null`

    - `resource_id: string`

      ID of the resource

    - `resource_type: string`

      Type of resource the permission applies to

    - `role_id: string`

      Tagged ID of the role

    - `id: optional string`

      Unique identifier for the activity e.g. 'activity_abcd1234'

    - `created_at: optional string`

      When this activity occurred.

      format: date-time

    - `organization_id: optional string or null`

      Organization ID this activity is associated with

    - `organization_uuid: optional string or null`

      Organization UUID where the activity occurred. Null when the activity is not tied to an organization (for example, login and logout events or calls to the Compliance API).

  - `RbacRolePermissionRemoved object`

    A permission was removed from an RBAC custom role.

    A request records one activity per permission it asks to remove, including
    any the role already lacked, so a retry still leaves a complete audit
    record.

    - `type: optional "rbac_role_permission_removed"`

      default: rbac_role_permission_removed

    - `action: string`

      Action that was permitted on the resource

    - `actor: APIActor or UserActor or UnauthenticatedUserActor or 9 more`

      - `APIActor object`

        - `type: optional "api_actor"`

          default: api_actor

        - `api_key_id: string`

        - `ip_address: string`

        - `user_agent: string`

      - `UserActor object`

        - `type: optional "user_actor"`

          default: user_actor

        - `email_address: string`

          format: email

        - `ip_address: string`

        - `user_agent: string`

        - `user_id: string`

      - `UnauthenticatedUserActor object`

        - `type: optional "unauthenticated_user_actor"`

          default: unauthenticated_user_actor

        - `ip_address: string`

        - `user_agent: string`

        - `unauthenticated_email_address: optional string or null`

          format: email

      - `AnthropicActor object`

        - `type: optional "anthropic_actor"`

          default: anthropic_actor

        - `email_address: optional string or null`

          format: email

      - `SystemActor object`

        Automated background processing performed by Anthropic systems, acting
        without a user or customer credential.

        - `type: optional "system_actor"`

          default: system_actor

        - `service: optional string or null`

          Name of the automated process that performed the action, when known.

      - `AgentActor object`

        An agent acting under its own identity rather than a user's.

        - `type: optional "agent_actor"`

          default: agent_actor

        - `agent_id: string`

          The agent's ID, such as "cagt_01HX...".

      - `AdminAPIKeyActor object`

        - `type: optional "admin_api_key_actor"`

          default: admin_api_key_actor

        - `admin_api_key_id: string`

        - `ip_address: string`

        - `user_agent: string`

      - `ServiceAccountActor object`

        - `type: optional "service_account_actor"`

          default: service_account_actor

        - `ip_address: string`

        - `service_account_id: string`

        - `user_agent: string`

      - `ScimDirectorySyncActor object`

        - `type: optional "scim_directory_sync_actor"`

          default: scim_directory_sync_actor

        - `directory_id: string`

        - `workos_event_id: string`

        - `idp_connection_type: optional string or null`

      - `FederatedIdentityActor object`

        A federated external workload authenticated via a verified OIDC token.

        Carries the verified issuer, subject, and audience claims from the
        presented JWT.

        - `type: optional "federated_identity_actor"`

          default: federated_identity_actor

        - `issuer: string`

        - `subject: string`

        - `audience: optional array of string`

        - `ip_address: optional string or null`

        - `user_agent: optional string or null`

      - `FederatedActor object`

        An external identity asserted by a trusted provider — a cloud-provider
        gateway or a customer-registered federation issuer — acting without an
        Anthropic-provisioned account or service account.

        - `type: optional "federated_actor"`

          default: federated_actor

        - `provider: Aws or Azure or Gcp or Oidc`

          - `Aws object`

            Asserting party: the AWS account the organization is bound to.

            - `type: optional "aws"`

              default: aws

            - `account_id: string`

            - `signed_principal: string`

              The AWS-signed ARN of the IAM principal that requested the token.

          - `Azure object`

            Asserting party: the Azure subscription the organization is bound to.

            - `type: optional "azure"`

              default: azure

            - `subscription_id: string`

          - `Gcp object`

            Asserting party: the GCP project the organization is bound to.

            - `type: optional "gcp"`

              default: gcp

            - `project_number: string`

          - `Oidc object`

            Asserting party: a customer-registered OIDC federation issuer.

            - `type: optional "oidc"`

              default: oidc

            - `issuer: optional string or null`

              The federation issuer's URL. Null when the presented credential failed verification.

        - `ip_address: optional string or null`

        - `subject: optional string or null`

          The provider's verified identifier for the caller; its form depends on the provider.

        - `user_agent: optional string or null`

      - `AttestedDeviceActor object`

        An attested mobile device authenticated via Apple App Attest.

        - `type: optional "attested_device_actor"`

          default: attested_device_actor

        - `external_client_id: string`

        - `kid_hash: string`

        - `ip_address: optional string or null`

        - `user_agent: optional string or null`

    - `resource_id: string`

      ID of the resource

    - `resource_type: string`

      Type of resource the permission applied to

    - `role_id: string`

      Tagged ID of the role

    - `id: optional string`

      Unique identifier for the activity e.g. 'activity_abcd1234'

    - `created_at: optional string`

      When this activity occurred.

      format: date-time

    - `organization_id: optional string or null`

      Organization ID this activity is associated with

    - `organization_uuid: optional string or null`

      Organization UUID where the activity occurred. Null when the activity is not tied to an organization (for example, login and logout events or calls to the Compliance API).

  - `RbacRoleUnassigned object`

    Admin unassigned an RBAC custom role from a principal.

    - `type: optional "rbac_role_unassigned"`

      default: rbac_role_unassigned

    - `actor: APIActor or UserActor or UnauthenticatedUserActor or 9 more`

      - `APIActor object`

        - `type: optional "api_actor"`

          default: api_actor

        - `api_key_id: string`

        - `ip_address: string`

        - `user_agent: string`

      - `UserActor object`

        - `type: optional "user_actor"`

          default: user_actor

        - `email_address: string`

          format: email

        - `ip_address: string`

        - `user_agent: string`

        - `user_id: string`

      - `UnauthenticatedUserActor object`

        - `type: optional "unauthenticated_user_actor"`

          default: unauthenticated_user_actor

        - `ip_address: string`

        - `user_agent: string`

        - `unauthenticated_email_address: optional string or null`

          format: email

      - `AnthropicActor object`

        - `type: optional "anthropic_actor"`

          default: anthropic_actor

        - `email_address: optional string or null`

          format: email

      - `SystemActor object`

        Automated background processing performed by Anthropic systems, acting
        without a user or customer credential.

        - `type: optional "system_actor"`

          default: system_actor

        - `service: optional string or null`

          Name of the automated process that performed the action, when known.

      - `AgentActor object`

        An agent acting under its own identity rather than a user's.

        - `type: optional "agent_actor"`

          default: agent_actor

        - `agent_id: string`

          The agent's ID, such as "cagt_01HX...".

      - `AdminAPIKeyActor object`

        - `type: optional "admin_api_key_actor"`

          default: admin_api_key_actor

        - `admin_api_key_id: string`

        - `ip_address: string`

        - `user_agent: string`

      - `ServiceAccountActor object`

        - `type: optional "service_account_actor"`

          default: service_account_actor

        - `ip_address: string`

        - `service_account_id: string`

        - `user_agent: string`

      - `ScimDirectorySyncActor object`

        - `type: optional "scim_directory_sync_actor"`

          default: scim_directory_sync_actor

        - `directory_id: string`

        - `workos_event_id: string`

        - `idp_connection_type: optional string or null`

      - `FederatedIdentityActor object`

        A federated external workload authenticated via a verified OIDC token.

        Carries the verified issuer, subject, and audience claims from the
        presented JWT.

        - `type: optional "federated_identity_actor"`

          default: federated_identity_actor

        - `issuer: string`

        - `subject: string`

        - `audience: optional array of string`

        - `ip_address: optional string or null`

        - `user_agent: optional string or null`

      - `FederatedActor object`

        An external identity asserted by a trusted provider — a cloud-provider
        gateway or a customer-registered federation issuer — acting without an
        Anthropic-provisioned account or service account.

        - `type: optional "federated_actor"`

          default: federated_actor

        - `provider: Aws or Azure or Gcp or Oidc`

          - `Aws object`

            Asserting party: the AWS account the organization is bound to.

            - `type: optional "aws"`

              default: aws

            - `account_id: string`

            - `signed_principal: string`

              The AWS-signed ARN of the IAM principal that requested the token.

          - `Azure object`

            Asserting party: the Azure subscription the organization is bound to.

            - `type: optional "azure"`

              default: azure

            - `subscription_id: string`

          - `Gcp object`

            Asserting party: the GCP project the organization is bound to.

            - `type: optional "gcp"`

              default: gcp

            - `project_number: string`

          - `Oidc object`

            Asserting party: a customer-registered OIDC federation issuer.

            - `type: optional "oidc"`

              default: oidc

            - `issuer: optional string or null`

              The federation issuer's URL. Null when the presented credential failed verification.

        - `ip_address: optional string or null`

        - `subject: optional string or null`

          The provider's verified identifier for the caller; its form depends on the provider.

        - `user_agent: optional string or null`

      - `AttestedDeviceActor object`

        An attested mobile device authenticated via Apple App Attest.

        - `type: optional "attested_device_actor"`

          default: attested_device_actor

        - `external_client_id: string`

        - `kid_hash: string`

        - `ip_address: optional string or null`

        - `user_agent: optional string or null`

    - `principal_id: string`

      Tagged ID of the principal

    - `principal_type: string`

      Type of principal: account, group, or service_account

    - `role_id: string`

      Tagged ID of the role

    - `id: optional string`

      Unique identifier for the activity e.g. 'activity_abcd1234'

    - `created_at: optional string`

      When this activity occurred.

      format: date-time

    - `organization_id: optional string or null`

      Organization ID this activity is associated with

    - `organization_uuid: optional string or null`

      Organization UUID where the activity occurred. Null when the activity is not tied to an organization (for example, login and logout events or calls to the Compliance API).

  - `RbacRoleUpdated object`

    Admin updated an RBAC custom role.

    - `type: optional "rbac_role_updated"`

      default: rbac_role_updated

    - `actor: APIActor or UserActor or UnauthenticatedUserActor or 9 more`

      - `APIActor object`

        - `type: optional "api_actor"`

          default: api_actor

        - `api_key_id: string`

        - `ip_address: string`

        - `user_agent: string`

      - `UserActor object`

        - `type: optional "user_actor"`

          default: user_actor

        - `email_address: string`

          format: email

        - `ip_address: string`

        - `user_agent: string`

        - `user_id: string`

      - `UnauthenticatedUserActor object`

        - `type: optional "unauthenticated_user_actor"`

          default: unauthenticated_user_actor

        - `ip_address: string`

        - `user_agent: string`

        - `unauthenticated_email_address: optional string or null`

          format: email

      - `AnthropicActor object`

        - `type: optional "anthropic_actor"`

          default: anthropic_actor

        - `email_address: optional string or null`

          format: email

      - `SystemActor object`

        Automated background processing performed by Anthropic systems, acting
        without a user or customer credential.

        - `type: optional "system_actor"`

          default: system_actor

        - `service: optional string or null`

          Name of the automated process that performed the action, when known.

      - `AgentActor object`

        An agent acting under its own identity rather than a user's.

        - `type: optional "agent_actor"`

          default: agent_actor

        - `agent_id: string`

          The agent's ID, such as "cagt_01HX...".

      - `AdminAPIKeyActor object`

        - `type: optional "admin_api_key_actor"`

          default: admin_api_key_actor

        - `admin_api_key_id: string`

        - `ip_address: string`

        - `user_agent: string`

      - `ServiceAccountActor object`

        - `type: optional "service_account_actor"`

          default: service_account_actor

        - `ip_address: string`

        - `service_account_id: string`

        - `user_agent: string`

      - `ScimDirectorySyncActor object`

        - `type: optional "scim_directory_sync_actor"`

          default: scim_directory_sync_actor

        - `directory_id: string`

        - `workos_event_id: string`

        - `idp_connection_type: optional string or null`

      - `FederatedIdentityActor object`

        A federated external workload authenticated via a verified OIDC token.

        Carries the verified issuer, subject, and audience claims from the
        presented JWT.

        - `type: optional "federated_identity_actor"`

          default: federated_identity_actor

        - `issuer: string`

        - `subject: string`

        - `audience: optional array of string`

        - `ip_address: optional string or null`

        - `user_agent: optional string or null`

      - `FederatedActor object`

        An external identity asserted by a trusted provider — a cloud-provider
        gateway or a customer-registered federation issuer — acting without an
        Anthropic-provisioned account or service account.

        - `type: optional "federated_actor"`

          default: federated_actor

        - `provider: Aws or Azure or Gcp or Oidc`

          - `Aws object`

            Asserting party: the AWS account the organization is bound to.

            - `type: optional "aws"`

              default: aws

            - `account_id: string`

            - `signed_principal: string`

              The AWS-signed ARN of the IAM principal that requested the token.

          - `Azure object`

            Asserting party: the Azure subscription the organization is bound to.

            - `type: optional "azure"`

              default: azure

            - `subscription_id: string`

          - `Gcp object`

            Asserting party: the GCP project the organization is bound to.

            - `type: optional "gcp"`

              default: gcp

            - `project_number: string`

          - `Oidc object`

            Asserting party: a customer-registered OIDC federation issuer.

            - `type: optional "oidc"`

              default: oidc

            - `issuer: optional string or null`

              The federation issuer's URL. Null when the presented credential failed verification.

        - `ip_address: optional string or null`

        - `subject: optional string or null`

          The provider's verified identifier for the caller; its form depends on the provider.

        - `user_agent: optional string or null`

      - `AttestedDeviceActor object`

        An attested mobile device authenticated via Apple App Attest.

        - `type: optional "attested_device_actor"`

          default: attested_device_actor

        - `external_client_id: string`

        - `kid_hash: string`

        - `ip_address: optional string or null`

        - `user_agent: optional string or null`

    - `role_id: string`

      Tagged ID of the updated role

    - `id: optional string`

      Unique identifier for the activity e.g. 'activity_abcd1234'

    - `created_at: optional string`

      When this activity occurred.

      format: date-time

    - `organization_id: optional string or null`

      Organization ID this activity is associated with

    - `organization_uuid: optional string or null`

      Organization UUID where the activity occurred. Null when the activity is not tied to an organization (for example, login and logout events or calls to the Compliance API).

  - `RoleAssignmentGranted object`

    Role assignment was granted.

    - `type: optional "role_assignment_granted"`

      default: role_assignment_granted

    - `actor: APIActor or UserActor or UnauthenticatedUserActor or 9 more`

      - `APIActor object`

        - `type: optional "api_actor"`

          default: api_actor

        - `api_key_id: string`

        - `ip_address: string`

        - `user_agent: string`

      - `UserActor object`

        - `type: optional "user_actor"`

          default: user_actor

        - `email_address: string`

          format: email

        - `ip_address: string`

        - `user_agent: string`

        - `user_id: string`

      - `UnauthenticatedUserActor object`

        - `type: optional "unauthenticated_user_actor"`

          default: unauthenticated_user_actor

        - `ip_address: string`

        - `user_agent: string`

        - `unauthenticated_email_address: optional string or null`

          format: email

      - `AnthropicActor object`

        - `type: optional "anthropic_actor"`

          default: anthropic_actor

        - `email_address: optional string or null`

          format: email

      - `SystemActor object`

        Automated background processing performed by Anthropic systems, acting
        without a user or customer credential.

        - `type: optional "system_actor"`

          default: system_actor

        - `service: optional string or null`

          Name of the automated process that performed the action, when known.

      - `AgentActor object`

        An agent acting under its own identity rather than a user's.

        - `type: optional "agent_actor"`

          default: agent_actor

        - `agent_id: string`

          The agent's ID, such as "cagt_01HX...".

      - `AdminAPIKeyActor object`

        - `type: optional "admin_api_key_actor"`

          default: admin_api_key_actor

        - `admin_api_key_id: string`

        - `ip_address: string`

        - `user_agent: string`

      - `ServiceAccountActor object`

        - `type: optional "service_account_actor"`

          default: service_account_actor

        - `ip_address: string`

        - `service_account_id: string`

        - `user_agent: string`

      - `ScimDirectorySyncActor object`

        - `type: optional "scim_directory_sync_actor"`

          default: scim_directory_sync_actor

        - `directory_id: string`

        - `workos_event_id: string`

        - `idp_connection_type: optional string or null`

      - `FederatedIdentityActor object`

        A federated external workload authenticated via a verified OIDC token.

        Carries the verified issuer, subject, and audience claims from the
        presented JWT.

        - `type: optional "federated_identity_actor"`

          default: federated_identity_actor

        - `issuer: string`

        - `subject: string`

        - `audience: optional array of string`

        - `ip_address: optional string or null`

        - `user_agent: optional string or null`

      - `FederatedActor object`

        An external identity asserted by a trusted provider — a cloud-provider
        gateway or a customer-registered federation issuer — acting without an
        Anthropic-provisioned account or service account.

        - `type: optional "federated_actor"`

          default: federated_actor

        - `provider: Aws or Azure or Gcp or Oidc`

          - `Aws object`

            Asserting party: the AWS account the organization is bound to.

            - `type: optional "aws"`

              default: aws

            - `account_id: string`

            - `signed_principal: string`

              The AWS-signed ARN of the IAM principal that requested the token.

          - `Azure object`

            Asserting party: the Azure subscription the organization is bound to.

            - `type: optional "azure"`

              default: azure

            - `subscription_id: string`

          - `Gcp object`

            Asserting party: the GCP project the organization is bound to.

            - `type: optional "gcp"`

              default: gcp

            - `project_number: string`

          - `Oidc object`

            Asserting party: a customer-registered OIDC federation issuer.

            - `type: optional "oidc"`

              default: oidc

            - `issuer: optional string or null`

              The federation issuer's URL. Null when the presented credential failed verification.

        - `ip_address: optional string or null`

        - `subject: optional string or null`

          The provider's verified identifier for the caller; its form depends on the provider.

        - `user_agent: optional string or null`

      - `AttestedDeviceActor object`

        An attested mobile device authenticated via Apple App Attest.

        - `type: optional "attested_device_actor"`

          default: attested_device_actor

        - `external_client_id: string`

        - `kid_hash: string`

        - `ip_address: optional string or null`

        - `user_agent: optional string or null`

    - `id: optional string`

      Unique identifier for the activity e.g. 'activity_abcd1234'

    - `basis: optional string or null`

      Why the role was granted automatically rather than by someone sharing the resource. For example, "meeting_invitee" is a person invited to a meeting, where the project holds that meeting's Claude Meetings notes, "meeting_owner" is the member for whom such a project was created, "meeting_sender" is the member whose request or Auto-join setting created such a project for someone else, and "desktop_project_move" is the owner of a local project that Claude Desktop moved to their Claude account as a private project. Absent otherwise, for example on a direct share or for the owner of any other new project. Automatic grants recorded before this field existed (September 2026), and moves recorded before this value existed (November 2026), also omit it.

    - `created_at: optional string`

      When this activity occurred.

      format: date-time

    - `organization_id: optional string or null`

      Organization ID this activity is associated with

    - `organization_uuid: optional string or null`

      Organization UUID where the activity occurred. Null when the activity is not tied to an organization (for example, login and logout events or calls to the Compliance API).

    - `resource_id: optional string or null`

      ID of the resource the role is on.

    - `resource_type: optional string or null`

      What kind of resource the role is on, for example "chat_project", "skill", or "plugin".

    - `role: optional string or null`

      The role that was granted, for example "skill:viewer" or "plugin:viewer".

    - `target_email: optional string or null`

      Email address of the person who received the role when they are an invitee identified by email address or an account outside the organization; absent or null for members and groups.

    - `target_id: optional string or null`

      ID of the grantee: a user ID for a member or for an account outside the organization, a group ID for a group, the organization ID for an organization-wide grant, or an opaque "email:" key for an invitee identified only by email address.

    - `target_type: optional string or null`

      What kind of grantee received the role, for example "organization_member", "group", "organization", "account" (an account outside the organization), or "email" (an invitee identified by email address).

  - `RoleAssignmentRevoked object`

    Role assignment was revoked.

    - `type: optional "role_assignment_revoked"`

      default: role_assignment_revoked

    - `actor: APIActor or UserActor or UnauthenticatedUserActor or 9 more`

      - `APIActor object`

        - `type: optional "api_actor"`

          default: api_actor

        - `api_key_id: string`

        - `ip_address: string`

        - `user_agent: string`

      - `UserActor object`

        - `type: optional "user_actor"`

          default: user_actor

        - `email_address: string`

          format: email

        - `ip_address: string`

        - `user_agent: string`

        - `user_id: string`

      - `UnauthenticatedUserActor object`

        - `type: optional "unauthenticated_user_actor"`

          default: unauthenticated_user_actor

        - `ip_address: string`

        - `user_agent: string`

        - `unauthenticated_email_address: optional string or null`

          format: email

      - `AnthropicActor object`

        - `type: optional "anthropic_actor"`

          default: anthropic_actor

        - `email_address: optional string or null`

          format: email

      - `SystemActor object`

        Automated background processing performed by Anthropic systems, acting
        without a user or customer credential.

        - `type: optional "system_actor"`

          default: system_actor

        - `service: optional string or null`

          Name of the automated process that performed the action, when known.

      - `AgentActor object`

        An agent acting under its own identity rather than a user's.

        - `type: optional "agent_actor"`

          default: agent_actor

        - `agent_id: string`

          The agent's ID, such as "cagt_01HX...".

      - `AdminAPIKeyActor object`

        - `type: optional "admin_api_key_actor"`

          default: admin_api_key_actor

        - `admin_api_key_id: string`

        - `ip_address: string`

        - `user_agent: string`

      - `ServiceAccountActor object`

        - `type: optional "service_account_actor"`

          default: service_account_actor

        - `ip_address: string`

        - `service_account_id: string`

        - `user_agent: string`

      - `ScimDirectorySyncActor object`

        - `type: optional "scim_directory_sync_actor"`

          default: scim_directory_sync_actor

        - `directory_id: string`

        - `workos_event_id: string`

        - `idp_connection_type: optional string or null`

      - `FederatedIdentityActor object`

        A federated external workload authenticated via a verified OIDC token.

        Carries the verified issuer, subject, and audience claims from the
        presented JWT.

        - `type: optional "federated_identity_actor"`

          default: federated_identity_actor

        - `issuer: string`

        - `subject: string`

        - `audience: optional array of string`

        - `ip_address: optional string or null`

        - `user_agent: optional string or null`

      - `FederatedActor object`

        An external identity asserted by a trusted provider — a cloud-provider
        gateway or a customer-registered federation issuer — acting without an
        Anthropic-provisioned account or service account.

        - `type: optional "federated_actor"`

          default: federated_actor

        - `provider: Aws or Azure or Gcp or Oidc`

          - `Aws object`

            Asserting party: the AWS account the organization is bound to.

            - `type: optional "aws"`

              default: aws

            - `account_id: string`

            - `signed_principal: string`

              The AWS-signed ARN of the IAM principal that requested the token.

          - `Azure object`

            Asserting party: the Azure subscription the organization is bound to.

            - `type: optional "azure"`

              default: azure

            - `subscription_id: string`

          - `Gcp object`

            Asserting party: the GCP project the organization is bound to.

            - `type: optional "gcp"`

              default: gcp

            - `project_number: string`

          - `Oidc object`

            Asserting party: a customer-registered OIDC federation issuer.

            - `type: optional "oidc"`

              default: oidc

            - `issuer: optional string or null`

              The federation issuer's URL. Null when the presented credential failed verification.

        - `ip_address: optional string or null`

        - `subject: optional string or null`

          The provider's verified identifier for the caller; its form depends on the provider.

        - `user_agent: optional string or null`

      - `AttestedDeviceActor object`

        An attested mobile device authenticated via Apple App Attest.

        - `type: optional "attested_device_actor"`

          default: attested_device_actor

        - `external_client_id: string`

        - `kid_hash: string`

        - `ip_address: optional string or null`

        - `user_agent: optional string or null`

    - `id: optional string`

      Unique identifier for the activity e.g. 'activity_abcd1234'

    - `created_at: optional string`

      When this activity occurred.

      format: date-time

    - `organization_id: optional string or null`

      Organization ID this activity is associated with

    - `organization_uuid: optional string or null`

      Organization UUID where the activity occurred. Null when the activity is not tied to an organization (for example, login and logout events or calls to the Compliance API).

    - `resource_id: optional string or null`

      ID of the resource the role was on.

    - `resource_type: optional string or null`

      What kind of resource the role was on, for example "chat_project", "skill", or "plugin".

    - `role: optional string or null`

      The role that was revoked, for example "skill:viewer" or "plugin:viewer".

    - `target_email: optional string or null`

      Email address of the person who held the role when they are an invitee identified by email address or an account outside the organization; absent or null for members and groups.

    - `target_id: optional string or null`

      ID of the grantee that held the role: a user ID for a member or for an account outside the organization, a group ID for a group, the organization ID for an organization-wide grant, or an opaque "email:" key for an invitee identified only by email address.

    - `target_type: optional string or null`

      What kind of grantee held the role, for example "organization_member", "group", "organization", "account" (an account outside the organization), or "email" (an invitee identified by email address).

  - `SSOLoginFailed object`

    An SSO sign-in attempt failed.

    - `type: optional "sso_login_failed"`

      default: sso_login_failed

    - `actor: APIActor or UserActor or UnauthenticatedUserActor or 9 more`

      - `APIActor object`

        - `type: optional "api_actor"`

          default: api_actor

        - `api_key_id: string`

        - `ip_address: string`

        - `user_agent: string`

      - `UserActor object`

        - `type: optional "user_actor"`

          default: user_actor

        - `email_address: string`

          format: email

        - `ip_address: string`

        - `user_agent: string`

        - `user_id: string`

      - `UnauthenticatedUserActor object`

        - `type: optional "unauthenticated_user_actor"`

          default: unauthenticated_user_actor

        - `ip_address: string`

        - `user_agent: string`

        - `unauthenticated_email_address: optional string or null`

          format: email

      - `AnthropicActor object`

        - `type: optional "anthropic_actor"`

          default: anthropic_actor

        - `email_address: optional string or null`

          format: email

      - `SystemActor object`

        Automated background processing performed by Anthropic systems, acting
        without a user or customer credential.

        - `type: optional "system_actor"`

          default: system_actor

        - `service: optional string or null`

          Name of the automated process that performed the action, when known.

      - `AgentActor object`

        An agent acting under its own identity rather than a user's.

        - `type: optional "agent_actor"`

          default: agent_actor

        - `agent_id: string`

          The agent's ID, such as "cagt_01HX...".

      - `AdminAPIKeyActor object`

        - `type: optional "admin_api_key_actor"`

          default: admin_api_key_actor

        - `admin_api_key_id: string`

        - `ip_address: string`

        - `user_agent: string`

      - `ServiceAccountActor object`

        - `type: optional "service_account_actor"`

          default: service_account_actor

        - `ip_address: string`

        - `service_account_id: string`

        - `user_agent: string`

      - `ScimDirectorySyncActor object`

        - `type: optional "scim_directory_sync_actor"`

          default: scim_directory_sync_actor

        - `directory_id: string`

        - `workos_event_id: string`

        - `idp_connection_type: optional string or null`

      - `FederatedIdentityActor object`

        A federated external workload authenticated via a verified OIDC token.

        Carries the verified issuer, subject, and audience claims from the
        presented JWT.

        - `type: optional "federated_identity_actor"`

          default: federated_identity_actor

        - `issuer: string`

        - `subject: string`

        - `audience: optional array of string`

        - `ip_address: optional string or null`

        - `user_agent: optional string or null`

      - `FederatedActor object`

        An external identity asserted by a trusted provider — a cloud-provider
        gateway or a customer-registered federation issuer — acting without an
        Anthropic-provisioned account or service account.

        - `type: optional "federated_actor"`

          default: federated_actor

        - `provider: Aws or Azure or Gcp or Oidc`

          - `Aws object`

            Asserting party: the AWS account the organization is bound to.

            - `type: optional "aws"`

              default: aws

            - `account_id: string`

            - `signed_principal: string`

              The AWS-signed ARN of the IAM principal that requested the token.

          - `Azure object`

            Asserting party: the Azure subscription the organization is bound to.

            - `type: optional "azure"`

              default: azure

            - `subscription_id: string`

          - `Gcp object`

            Asserting party: the GCP project the organization is bound to.

            - `type: optional "gcp"`

              default: gcp

            - `project_number: string`

          - `Oidc object`

            Asserting party: a customer-registered OIDC federation issuer.

            - `type: optional "oidc"`

              default: oidc

            - `issuer: optional string or null`

              The federation issuer's URL. Null when the presented credential failed verification.

        - `ip_address: optional string or null`

        - `subject: optional string or null`

          The provider's verified identifier for the caller; its form depends on the provider.

        - `user_agent: optional string or null`

      - `AttestedDeviceActor object`

        An attested mobile device authenticated via Apple App Attest.

        - `type: optional "attested_device_actor"`

          default: attested_device_actor

        - `external_client_id: string`

        - `kid_hash: string`

        - `ip_address: optional string or null`

        - `user_agent: optional string or null`

    - `id: optional string`

      Unique identifier for the activity e.g. 'activity_abcd1234'

    - `created_at: optional string`

      When this activity occurred.

      format: date-time

    - `idp_connection_id: optional string or null`

      Identifies the identity provider connection the sign-in came through. `null` or absent when the sign-in was not matched to one of the parent organization's identity provider connections. Absent on activities recorded before this field was introduced.

    - `organization_id: optional string or null`

      Organization ID this activity is associated with

    - `organization_uuid: optional string or null`

      Organization UUID where the activity occurred. Null when the activity is not tied to an organization (for example, login and logout events or calls to the Compliance API).

  - `SSOLoginInitiated object`

    A user started an SSO sign-in flow.

    - `type: optional "sso_login_initiated"`

      default: sso_login_initiated

    - `actor: APIActor or UserActor or UnauthenticatedUserActor or 9 more`

      - `APIActor object`

        - `type: optional "api_actor"`

          default: api_actor

        - `api_key_id: string`

        - `ip_address: string`

        - `user_agent: string`

      - `UserActor object`

        - `type: optional "user_actor"`

          default: user_actor

        - `email_address: string`

          format: email

        - `ip_address: string`

        - `user_agent: string`

        - `user_id: string`

      - `UnauthenticatedUserActor object`

        - `type: optional "unauthenticated_user_actor"`

          default: unauthenticated_user_actor

        - `ip_address: string`

        - `user_agent: string`

        - `unauthenticated_email_address: optional string or null`

          format: email

      - `AnthropicActor object`

        - `type: optional "anthropic_actor"`

          default: anthropic_actor

        - `email_address: optional string or null`

          format: email

      - `SystemActor object`

        Automated background processing performed by Anthropic systems, acting
        without a user or customer credential.

        - `type: optional "system_actor"`

          default: system_actor

        - `service: optional string or null`

          Name of the automated process that performed the action, when known.

      - `AgentActor object`

        An agent acting under its own identity rather than a user's.

        - `type: optional "agent_actor"`

          default: agent_actor

        - `agent_id: string`

          The agent's ID, such as "cagt_01HX...".

      - `AdminAPIKeyActor object`

        - `type: optional "admin_api_key_actor"`

          default: admin_api_key_actor

        - `admin_api_key_id: string`

        - `ip_address: string`

        - `user_agent: string`

      - `ServiceAccountActor object`

        - `type: optional "service_account_actor"`

          default: service_account_actor

        - `ip_address: string`

        - `service_account_id: string`

        - `user_agent: string`

      - `ScimDirectorySyncActor object`

        - `type: optional "scim_directory_sync_actor"`

          default: scim_directory_sync_actor

        - `directory_id: string`

        - `workos_event_id: string`

        - `idp_connection_type: optional string or null`

      - `FederatedIdentityActor object`

        A federated external workload authenticated via a verified OIDC token.

        Carries the verified issuer, subject, and audience claims from the
        presented JWT.

        - `type: optional "federated_identity_actor"`

          default: federated_identity_actor

        - `issuer: string`

        - `subject: string`

        - `audience: optional array of string`

        - `ip_address: optional string or null`

        - `user_agent: optional string or null`

      - `FederatedActor object`

        An external identity asserted by a trusted provider — a cloud-provider
        gateway or a customer-registered federation issuer — acting without an
        Anthropic-provisioned account or service account.

        - `type: optional "federated_actor"`

          default: federated_actor

        - `provider: Aws or Azure or Gcp or Oidc`

          - `Aws object`

            Asserting party: the AWS account the organization is bound to.

            - `type: optional "aws"`

              default: aws

            - `account_id: string`

            - `signed_principal: string`

              The AWS-signed ARN of the IAM principal that requested the token.

          - `Azure object`

            Asserting party: the Azure subscription the organization is bound to.

            - `type: optional "azure"`

              default: azure

            - `subscription_id: string`

          - `Gcp object`

            Asserting party: the GCP project the organization is bound to.

            - `type: optional "gcp"`

              default: gcp

            - `project_number: string`

          - `Oidc object`

            Asserting party: a customer-registered OIDC federation issuer.

            - `type: optional "oidc"`

              default: oidc

            - `issuer: optional string or null`

              The federation issuer's URL. Null when the presented credential failed verification.

        - `ip_address: optional string or null`

        - `subject: optional string or null`

          The provider's verified identifier for the caller; its form depends on the provider.

        - `user_agent: optional string or null`

      - `AttestedDeviceActor object`

        An attested mobile device authenticated via Apple App Attest.

        - `type: optional "attested_device_actor"`

          default: attested_device_actor

        - `external_client_id: string`

        - `kid_hash: string`

        - `ip_address: optional string or null`

        - `user_agent: optional string or null`

    - `id: optional string`

      Unique identifier for the activity e.g. 'activity_abcd1234'

    - `created_at: optional string`

      When this activity occurred.

      format: date-time

    - `idp_connection_id: optional string or null`

      Identifies the identity provider connection the user was sent to. `null` or absent when the user was not sent to a single connection, for example when they choose one on the next page. Absent on activities recorded before this field was introduced.

    - `organization_id: optional string or null`

      Organization ID this activity is associated with

    - `organization_uuid: optional string or null`

      Organization UUID where the activity occurred. Null when the activity is not tied to an organization (for example, login and logout events or calls to the Compliance API).

  - `SSOLoginSucceeded object`

    A user successfully signed in with SSO.

    - `type: optional "sso_login_succeeded"`

      default: sso_login_succeeded

    - `actor: APIActor or UserActor or UnauthenticatedUserActor or 9 more`

      - `APIActor object`

        - `type: optional "api_actor"`

          default: api_actor

        - `api_key_id: string`

        - `ip_address: string`

        - `user_agent: string`

      - `UserActor object`

        - `type: optional "user_actor"`

          default: user_actor

        - `email_address: string`

          format: email

        - `ip_address: string`

        - `user_agent: string`

        - `user_id: string`

      - `UnauthenticatedUserActor object`

        - `type: optional "unauthenticated_user_actor"`

          default: unauthenticated_user_actor

        - `ip_address: string`

        - `user_agent: string`

        - `unauthenticated_email_address: optional string or null`

          format: email

      - `AnthropicActor object`

        - `type: optional "anthropic_actor"`

          default: anthropic_actor

        - `email_address: optional string or null`

          format: email

      - `SystemActor object`

        Automated background processing performed by Anthropic systems, acting
        without a user or customer credential.

        - `type: optional "system_actor"`

          default: system_actor

        - `service: optional string or null`

          Name of the automated process that performed the action, when known.

      - `AgentActor object`

        An agent acting under its own identity rather than a user's.

        - `type: optional "agent_actor"`

          default: agent_actor

        - `agent_id: string`

          The agent's ID, such as "cagt_01HX...".

      - `AdminAPIKeyActor object`

        - `type: optional "admin_api_key_actor"`

          default: admin_api_key_actor

        - `admin_api_key_id: string`

        - `ip_address: string`

        - `user_agent: string`

      - `ServiceAccountActor object`

        - `type: optional "service_account_actor"`

          default: service_account_actor

        - `ip_address: string`

        - `service_account_id: string`

        - `user_agent: string`

      - `ScimDirectorySyncActor object`

        - `type: optional "scim_directory_sync_actor"`

          default: scim_directory_sync_actor

        - `directory_id: string`

        - `workos_event_id: string`

        - `idp_connection_type: optional string or null`

      - `FederatedIdentityActor object`

        A federated external workload authenticated via a verified OIDC token.

        Carries the verified issuer, subject, and audience claims from the
        presented JWT.

        - `type: optional "federated_identity_actor"`

          default: federated_identity_actor

        - `issuer: string`

        - `subject: string`

        - `audience: optional array of string`

        - `ip_address: optional string or null`

        - `user_agent: optional string or null`

      - `FederatedActor object`

        An external identity asserted by a trusted provider — a cloud-provider
        gateway or a customer-registered federation issuer — acting without an
        Anthropic-provisioned account or service account.

        - `type: optional "federated_actor"`

          default: federated_actor

        - `provider: Aws or Azure or Gcp or Oidc`

          - `Aws object`

            Asserting party: the AWS account the organization is bound to.

            - `type: optional "aws"`

              default: aws

            - `account_id: string`

            - `signed_principal: string`

              The AWS-signed ARN of the IAM principal that requested the token.

          - `Azure object`

            Asserting party: the Azure subscription the organization is bound to.

            - `type: optional "azure"`

              default: azure

            - `subscription_id: string`

          - `Gcp object`

            Asserting party: the GCP project the organization is bound to.

            - `type: optional "gcp"`

              default: gcp

            - `project_number: string`

          - `Oidc object`

            Asserting party: a customer-registered OIDC federation issuer.

            - `type: optional "oidc"`

              default: oidc

            - `issuer: optional string or null`

              The federation issuer's URL. Null when the presented credential failed verification.

        - `ip_address: optional string or null`

        - `subject: optional string or null`

          The provider's verified identifier for the caller; its form depends on the provider.

        - `user_agent: optional string or null`

      - `AttestedDeviceActor object`

        An attested mobile device authenticated via Apple App Attest.

        - `type: optional "attested_device_actor"`

          default: attested_device_actor

        - `external_client_id: string`

        - `kid_hash: string`

        - `ip_address: optional string or null`

        - `user_agent: optional string or null`

    - `id: optional string`

      Unique identifier for the activity e.g. 'activity_abcd1234'

    - `auth_method: optional "sso" or "unspecified" or null`

      The method the user used to authenticate. May be absent on activities recorded before this field was introduced.

      - `"sso"`

      - `"unspecified"`

    - `created_at: optional string`

      When this activity occurred.

      format: date-time

    - `idp_connection_id: optional string or null`

      Identifies the identity provider connection the user signed in through. `null` or absent when the sign-in was not matched to one of the parent organization's identity provider connections. Absent on activities recorded before this field was introduced.

    - `mfa_method: optional "not_used" or "unspecified" or null`

      The second authentication factor performed during this login, if any. `null` when the second-factor status is not recorded on this event — for example, when authentication was delegated to an external identity provider and any second factor is not visible to Anthropic, or when this event is one step of a multistep login whose MFA is reported on another activity. May be absent on activities recorded before this field was introduced.

      - `"not_used"`

      - `"unspecified"`

    - `organization_id: optional string or null`

      Organization ID this activity is associated with

    - `organization_uuid: optional string or null`

      Organization UUID where the activity occurred. Null when the activity is not tied to an organization (for example, login and logout events or calls to the Compliance API).

  - `SSOSecondFactorMagicLink object`

    SSO second factor magic link was used.

    - `type: optional "sso_second_factor_magic_link"`

      default: sso_second_factor_magic_link

    - `actor: APIActor or UserActor or UnauthenticatedUserActor or 9 more`

      - `APIActor object`

        - `type: optional "api_actor"`

          default: api_actor

        - `api_key_id: string`

        - `ip_address: string`

        - `user_agent: string`

      - `UserActor object`

        - `type: optional "user_actor"`

          default: user_actor

        - `email_address: string`

          format: email

        - `ip_address: string`

        - `user_agent: string`

        - `user_id: string`

      - `UnauthenticatedUserActor object`

        - `type: optional "unauthenticated_user_actor"`

          default: unauthenticated_user_actor

        - `ip_address: string`

        - `user_agent: string`

        - `unauthenticated_email_address: optional string or null`

          format: email

      - `AnthropicActor object`

        - `type: optional "anthropic_actor"`

          default: anthropic_actor

        - `email_address: optional string or null`

          format: email

      - `SystemActor object`

        Automated background processing performed by Anthropic systems, acting
        without a user or customer credential.

        - `type: optional "system_actor"`

          default: system_actor

        - `service: optional string or null`

          Name of the automated process that performed the action, when known.

      - `AgentActor object`

        An agent acting under its own identity rather than a user's.

        - `type: optional "agent_actor"`

          default: agent_actor

        - `agent_id: string`

          The agent's ID, such as "cagt_01HX...".

      - `AdminAPIKeyActor object`

        - `type: optional "admin_api_key_actor"`

          default: admin_api_key_actor

        - `admin_api_key_id: string`

        - `ip_address: string`

        - `user_agent: string`

      - `ServiceAccountActor object`

        - `type: optional "service_account_actor"`

          default: service_account_actor

        - `ip_address: string`

        - `service_account_id: string`

        - `user_agent: string`

      - `ScimDirectorySyncActor object`

        - `type: optional "scim_directory_sync_actor"`

          default: scim_directory_sync_actor

        - `directory_id: string`

        - `workos_event_id: string`

        - `idp_connection_type: optional string or null`

      - `FederatedIdentityActor object`

        A federated external workload authenticated via a verified OIDC token.

        Carries the verified issuer, subject, and audience claims from the
        presented JWT.

        - `type: optional "federated_identity_actor"`

          default: federated_identity_actor

        - `issuer: string`

        - `subject: string`

        - `audience: optional array of string`

        - `ip_address: optional string or null`

        - `user_agent: optional string or null`

      - `FederatedActor object`

        An external identity asserted by a trusted provider — a cloud-provider
        gateway or a customer-registered federation issuer — acting without an
        Anthropic-provisioned account or service account.

        - `type: optional "federated_actor"`

          default: federated_actor

        - `provider: Aws or Azure or Gcp or Oidc`

          - `Aws object`

            Asserting party: the AWS account the organization is bound to.

            - `type: optional "aws"`

              default: aws

            - `account_id: string`

            - `signed_principal: string`

              The AWS-signed ARN of the IAM principal that requested the token.

          - `Azure object`

            Asserting party: the Azure subscription the organization is bound to.

            - `type: optional "azure"`

              default: azure

            - `subscription_id: string`

          - `Gcp object`

            Asserting party: the GCP project the organization is bound to.

            - `type: optional "gcp"`

              default: gcp

            - `project_number: string`

          - `Oidc object`

            Asserting party: a customer-registered OIDC federation issuer.

            - `type: optional "oidc"`

              default: oidc

            - `issuer: optional string or null`

              The federation issuer's URL. Null when the presented credential failed verification.

        - `ip_address: optional string or null`

        - `subject: optional string or null`

          The provider's verified identifier for the caller; its form depends on the provider.

        - `user_agent: optional string or null`

      - `AttestedDeviceActor object`

        An attested mobile device authenticated via Apple App Attest.

        - `type: optional "attested_device_actor"`

          default: attested_device_actor

        - `external_client_id: string`

        - `kid_hash: string`

        - `ip_address: optional string or null`

        - `user_agent: optional string or null`

    - `id: optional string`

      Unique identifier for the activity e.g. 'activity_abcd1234'

    - `created_at: optional string`

      When this activity occurred.

      format: date-time

    - `organization_id: optional string or null`

      Organization ID this activity is associated with

    - `organization_uuid: optional string or null`

      Organization UUID where the activity occurred. Null when the activity is not tied to an organization (for example, login and logout events or calls to the Compliance API).

  - `ScimUserCreated object`

    A SCIM user was provisioned.

    - `type: optional "scim_user_created"`

      default: scim_user_created

    - `actor: APIActor or UserActor or UnauthenticatedUserActor or 9 more`

      - `APIActor object`

        - `type: optional "api_actor"`

          default: api_actor

        - `api_key_id: string`

        - `ip_address: string`

        - `user_agent: string`

      - `UserActor object`

        - `type: optional "user_actor"`

          default: user_actor

        - `email_address: string`

          format: email

        - `ip_address: string`

        - `user_agent: string`

        - `user_id: string`

      - `UnauthenticatedUserActor object`

        - `type: optional "unauthenticated_user_actor"`

          default: unauthenticated_user_actor

        - `ip_address: string`

        - `user_agent: string`

        - `unauthenticated_email_address: optional string or null`

          format: email

      - `AnthropicActor object`

        - `type: optional "anthropic_actor"`

          default: anthropic_actor

        - `email_address: optional string or null`

          format: email

      - `SystemActor object`

        Automated background processing performed by Anthropic systems, acting
        without a user or customer credential.

        - `type: optional "system_actor"`

          default: system_actor

        - `service: optional string or null`

          Name of the automated process that performed the action, when known.

      - `AgentActor object`

        An agent acting under its own identity rather than a user's.

        - `type: optional "agent_actor"`

          default: agent_actor

        - `agent_id: string`

          The agent's ID, such as "cagt_01HX...".

      - `AdminAPIKeyActor object`

        - `type: optional "admin_api_key_actor"`

          default: admin_api_key_actor

        - `admin_api_key_id: string`

        - `ip_address: string`

        - `user_agent: string`

      - `ServiceAccountActor object`

        - `type: optional "service_account_actor"`

          default: service_account_actor

        - `ip_address: string`

        - `service_account_id: string`

        - `user_agent: string`

      - `ScimDirectorySyncActor object`

        - `type: optional "scim_directory_sync_actor"`

          default: scim_directory_sync_actor

        - `directory_id: string`

        - `workos_event_id: string`

        - `idp_connection_type: optional string or null`

      - `FederatedIdentityActor object`

        A federated external workload authenticated via a verified OIDC token.

        Carries the verified issuer, subject, and audience claims from the
        presented JWT.

        - `type: optional "federated_identity_actor"`

          default: federated_identity_actor

        - `issuer: string`

        - `subject: string`

        - `audience: optional array of string`

        - `ip_address: optional string or null`

        - `user_agent: optional string or null`

      - `FederatedActor object`

        An external identity asserted by a trusted provider — a cloud-provider
        gateway or a customer-registered federation issuer — acting without an
        Anthropic-provisioned account or service account.

        - `type: optional "federated_actor"`

          default: federated_actor

        - `provider: Aws or Azure or Gcp or Oidc`

          - `Aws object`

            Asserting party: the AWS account the organization is bound to.

            - `type: optional "aws"`

              default: aws

            - `account_id: string`

            - `signed_principal: string`

              The AWS-signed ARN of the IAM principal that requested the token.

          - `Azure object`

            Asserting party: the Azure subscription the organization is bound to.

            - `type: optional "azure"`

              default: azure

            - `subscription_id: string`

          - `Gcp object`

            Asserting party: the GCP project the organization is bound to.

            - `type: optional "gcp"`

              default: gcp

            - `project_number: string`

          - `Oidc object`

            Asserting party: a customer-registered OIDC federation issuer.

            - `type: optional "oidc"`

              default: oidc

            - `issuer: optional string or null`

              The federation issuer's URL. Null when the presented credential failed verification.

        - `ip_address: optional string or null`

        - `subject: optional string or null`

          The provider's verified identifier for the caller; its form depends on the provider.

        - `user_agent: optional string or null`

      - `AttestedDeviceActor object`

        An attested mobile device authenticated via Apple App Attest.

        - `type: optional "attested_device_actor"`

          default: attested_device_actor

        - `external_client_id: string`

        - `kid_hash: string`

        - `ip_address: optional string or null`

        - `user_agent: optional string or null`

    - `user_id: string`

    - `id: optional string`

      Unique identifier for the activity e.g. 'activity_abcd1234'

    - `created_at: optional string`

      When this activity occurred.

      format: date-time

    - `organization_id: optional string or null`

      Organization ID this activity is associated with

    - `organization_uuid: optional string or null`

      Organization UUID where the activity occurred. Null when the activity is not tied to an organization (for example, login and logout events or calls to the Compliance API).

  - `ScimUserDeleted object`

    A SCIM user was deleted.

    - `type: optional "scim_user_deleted"`

      default: scim_user_deleted

    - `actor: APIActor or UserActor or UnauthenticatedUserActor or 9 more`

      - `APIActor object`

        - `type: optional "api_actor"`

          default: api_actor

        - `api_key_id: string`

        - `ip_address: string`

        - `user_agent: string`

      - `UserActor object`

        - `type: optional "user_actor"`

          default: user_actor

        - `email_address: string`

          format: email

        - `ip_address: string`

        - `user_agent: string`

        - `user_id: string`

      - `UnauthenticatedUserActor object`

        - `type: optional "unauthenticated_user_actor"`

          default: unauthenticated_user_actor

        - `ip_address: string`

        - `user_agent: string`

        - `unauthenticated_email_address: optional string or null`

          format: email

      - `AnthropicActor object`

        - `type: optional "anthropic_actor"`

          default: anthropic_actor

        - `email_address: optional string or null`

          format: email

      - `SystemActor object`

        Automated background processing performed by Anthropic systems, acting
        without a user or customer credential.

        - `type: optional "system_actor"`

          default: system_actor

        - `service: optional string or null`

          Name of the automated process that performed the action, when known.

      - `AgentActor object`

        An agent acting under its own identity rather than a user's.

        - `type: optional "agent_actor"`

          default: agent_actor

        - `agent_id: string`

          The agent's ID, such as "cagt_01HX...".

      - `AdminAPIKeyActor object`

        - `type: optional "admin_api_key_actor"`

          default: admin_api_key_actor

        - `admin_api_key_id: string`

        - `ip_address: string`

        - `user_agent: string`

      - `ServiceAccountActor object`

        - `type: optional "service_account_actor"`

          default: service_account_actor

        - `ip_address: string`

        - `service_account_id: string`

        - `user_agent: string`

      - `ScimDirectorySyncActor object`

        - `type: optional "scim_directory_sync_actor"`

          default: scim_directory_sync_actor

        - `directory_id: string`

        - `workos_event_id: string`

        - `idp_connection_type: optional string or null`

      - `FederatedIdentityActor object`

        A federated external workload authenticated via a verified OIDC token.

        Carries the verified issuer, subject, and audience claims from the
        presented JWT.

        - `type: optional "federated_identity_actor"`

          default: federated_identity_actor

        - `issuer: string`

        - `subject: string`

        - `audience: optional array of string`

        - `ip_address: optional string or null`

        - `user_agent: optional string or null`

      - `FederatedActor object`

        An external identity asserted by a trusted provider — a cloud-provider
        gateway or a customer-registered federation issuer — acting without an
        Anthropic-provisioned account or service account.

        - `type: optional "federated_actor"`

          default: federated_actor

        - `provider: Aws or Azure or Gcp or Oidc`

          - `Aws object`

            Asserting party: the AWS account the organization is bound to.

            - `type: optional "aws"`

              default: aws

            - `account_id: string`

            - `signed_principal: string`

              The AWS-signed ARN of the IAM principal that requested the token.

          - `Azure object`

            Asserting party: the Azure subscription the organization is bound to.

            - `type: optional "azure"`

              default: azure

            - `subscription_id: string`

          - `Gcp object`

            Asserting party: the GCP project the organization is bound to.

            - `type: optional "gcp"`

              default: gcp

            - `project_number: string`

          - `Oidc object`

            Asserting party: a customer-registered OIDC federation issuer.

            - `type: optional "oidc"`

              default: oidc

            - `issuer: optional string or null`

              The federation issuer's URL. Null when the presented credential failed verification.

        - `ip_address: optional string or null`

        - `subject: optional string or null`

          The provider's verified identifier for the caller; its form depends on the provider.

        - `user_agent: optional string or null`

      - `AttestedDeviceActor object`

        An attested mobile device authenticated via Apple App Attest.

        - `type: optional "attested_device_actor"`

          default: attested_device_actor

        - `external_client_id: string`

        - `kid_hash: string`

        - `ip_address: optional string or null`

        - `user_agent: optional string or null`

    - `user_id: string`

    - `id: optional string`

      Unique identifier for the activity e.g. 'activity_abcd1234'

    - `created_at: optional string`

      When this activity occurred.

      format: date-time

    - `organization_id: optional string or null`

      Organization ID this activity is associated with

    - `organization_uuid: optional string or null`

      Organization UUID where the activity occurred. Null when the activity is not tied to an organization (for example, login and logout events or calls to the Compliance API).

    - `retained_by_another_directory: optional boolean or null`

      `true` if this deletion did not remove any of the user's organization memberships because another SCIM directory still lists the user. `null` or absent if it removed a membership, the user did not have any to remove, or this was not determined.

    - `retained_by_idp_connection_ids: optional array of string`

      The identity provider connections (e.g. "idpc_01Ab...") whose SCIM directories still list the user. Empty or absent unless `retained_by_another_directory` is `true`.

  - `ScimUserUpdated object`

    A SCIM user was updated.

    - `type: optional "scim_user_updated"`

      default: scim_user_updated

    - `actor: APIActor or UserActor or UnauthenticatedUserActor or 9 more`

      - `APIActor object`

        - `type: optional "api_actor"`

          default: api_actor

        - `api_key_id: string`

        - `ip_address: string`

        - `user_agent: string`

      - `UserActor object`

        - `type: optional "user_actor"`

          default: user_actor

        - `email_address: string`

          format: email

        - `ip_address: string`

        - `user_agent: string`

        - `user_id: string`

      - `UnauthenticatedUserActor object`

        - `type: optional "unauthenticated_user_actor"`

          default: unauthenticated_user_actor

        - `ip_address: string`

        - `user_agent: string`

        - `unauthenticated_email_address: optional string or null`

          format: email

      - `AnthropicActor object`

        - `type: optional "anthropic_actor"`

          default: anthropic_actor

        - `email_address: optional string or null`

          format: email

      - `SystemActor object`

        Automated background processing performed by Anthropic systems, acting
        without a user or customer credential.

        - `type: optional "system_actor"`

          default: system_actor

        - `service: optional string or null`

          Name of the automated process that performed the action, when known.

      - `AgentActor object`

        An agent acting under its own identity rather than a user's.

        - `type: optional "agent_actor"`

          default: agent_actor

        - `agent_id: string`

          The agent's ID, such as "cagt_01HX...".

      - `AdminAPIKeyActor object`

        - `type: optional "admin_api_key_actor"`

          default: admin_api_key_actor

        - `admin_api_key_id: string`

        - `ip_address: string`

        - `user_agent: string`

      - `ServiceAccountActor object`

        - `type: optional "service_account_actor"`

          default: service_account_actor

        - `ip_address: string`

        - `service_account_id: string`

        - `user_agent: string`

      - `ScimDirectorySyncActor object`

        - `type: optional "scim_directory_sync_actor"`

          default: scim_directory_sync_actor

        - `directory_id: string`

        - `workos_event_id: string`

        - `idp_connection_type: optional string or null`

      - `FederatedIdentityActor object`

        A federated external workload authenticated via a verified OIDC token.

        Carries the verified issuer, subject, and audience claims from the
        presented JWT.

        - `type: optional "federated_identity_actor"`

          default: federated_identity_actor

        - `issuer: string`

        - `subject: string`

        - `audience: optional array of string`

        - `ip_address: optional string or null`

        - `user_agent: optional string or null`

      - `FederatedActor object`

        An external identity asserted by a trusted provider — a cloud-provider
        gateway or a customer-registered federation issuer — acting without an
        Anthropic-provisioned account or service account.

        - `type: optional "federated_actor"`

          default: federated_actor

        - `provider: Aws or Azure or Gcp or Oidc`

          - `Aws object`

            Asserting party: the AWS account the organization is bound to.

            - `type: optional "aws"`

              default: aws

            - `account_id: string`

            - `signed_principal: string`

              The AWS-signed ARN of the IAM principal that requested the token.

          - `Azure object`

            Asserting party: the Azure subscription the organization is bound to.

            - `type: optional "azure"`

              default: azure

            - `subscription_id: string`

          - `Gcp object`

            Asserting party: the GCP project the organization is bound to.

            - `type: optional "gcp"`

              default: gcp

            - `project_number: string`

          - `Oidc object`

            Asserting party: a customer-registered OIDC federation issuer.

            - `type: optional "oidc"`

              default: oidc

            - `issuer: optional string or null`

              The federation issuer's URL. Null when the presented credential failed verification.

        - `ip_address: optional string or null`

        - `subject: optional string or null`

          The provider's verified identifier for the caller; its form depends on the provider.

        - `user_agent: optional string or null`

      - `AttestedDeviceActor object`

        An attested mobile device authenticated via Apple App Attest.

        - `type: optional "attested_device_actor"`

          default: attested_device_actor

        - `external_client_id: string`

        - `kid_hash: string`

        - `ip_address: optional string or null`

        - `user_agent: optional string or null`

    - `user_id: string`

    - `id: optional string`

      Unique identifier for the activity e.g. 'activity_abcd1234'

    - `created_at: optional string`

      When this activity occurred.

      format: date-time

    - `organization_id: optional string or null`

      Organization ID this activity is associated with

    - `organization_uuid: optional string or null`

      Organization UUID where the activity occurred. Null when the activity is not tied to an organization (for example, login and logout events or calls to the Compliance API).

  - `ScopedAPIKeyDeleted object`

    A scoped API key was deleted.

    - `type: optional "scoped_api_key_deleted"`

      default: scoped_api_key_deleted

    - `actor: APIActor or UserActor or UnauthenticatedUserActor or 9 more`

      - `APIActor object`

        - `type: optional "api_actor"`

          default: api_actor

        - `api_key_id: string`

        - `ip_address: string`

        - `user_agent: string`

      - `UserActor object`

        - `type: optional "user_actor"`

          default: user_actor

        - `email_address: string`

          format: email

        - `ip_address: string`

        - `user_agent: string`

        - `user_id: string`

      - `UnauthenticatedUserActor object`

        - `type: optional "unauthenticated_user_actor"`

          default: unauthenticated_user_actor

        - `ip_address: string`

        - `user_agent: string`

        - `unauthenticated_email_address: optional string or null`

          format: email

      - `AnthropicActor object`

        - `type: optional "anthropic_actor"`

          default: anthropic_actor

        - `email_address: optional string or null`

          format: email

      - `SystemActor object`

        Automated background processing performed by Anthropic systems, acting
        without a user or customer credential.

        - `type: optional "system_actor"`

          default: system_actor

        - `service: optional string or null`

          Name of the automated process that performed the action, when known.

      - `AgentActor object`

        An agent acting under its own identity rather than a user's.

        - `type: optional "agent_actor"`

          default: agent_actor

        - `agent_id: string`

          The agent's ID, such as "cagt_01HX...".

      - `AdminAPIKeyActor object`

        - `type: optional "admin_api_key_actor"`

          default: admin_api_key_actor

        - `admin_api_key_id: string`

        - `ip_address: string`

        - `user_agent: string`

      - `ServiceAccountActor object`

        - `type: optional "service_account_actor"`

          default: service_account_actor

        - `ip_address: string`

        - `service_account_id: string`

        - `user_agent: string`

      - `ScimDirectorySyncActor object`

        - `type: optional "scim_directory_sync_actor"`

          default: scim_directory_sync_actor

        - `directory_id: string`

        - `workos_event_id: string`

        - `idp_connection_type: optional string or null`

      - `FederatedIdentityActor object`

        A federated external workload authenticated via a verified OIDC token.

        Carries the verified issuer, subject, and audience claims from the
        presented JWT.

        - `type: optional "federated_identity_actor"`

          default: federated_identity_actor

        - `issuer: string`

        - `subject: string`

        - `audience: optional array of string`

        - `ip_address: optional string or null`

        - `user_agent: optional string or null`

      - `FederatedActor object`

        An external identity asserted by a trusted provider — a cloud-provider
        gateway or a customer-registered federation issuer — acting without an
        Anthropic-provisioned account or service account.

        - `type: optional "federated_actor"`

          default: federated_actor

        - `provider: Aws or Azure or Gcp or Oidc`

          - `Aws object`

            Asserting party: the AWS account the organization is bound to.

            - `type: optional "aws"`

              default: aws

            - `account_id: string`

            - `signed_principal: string`

              The AWS-signed ARN of the IAM principal that requested the token.

          - `Azure object`

            Asserting party: the Azure subscription the organization is bound to.

            - `type: optional "azure"`

              default: azure

            - `subscription_id: string`

          - `Gcp object`

            Asserting party: the GCP project the organization is bound to.

            - `type: optional "gcp"`

              default: gcp

            - `project_number: string`

          - `Oidc object`

            Asserting party: a customer-registered OIDC federation issuer.

            - `type: optional "oidc"`

              default: oidc

            - `issuer: optional string or null`

              The federation issuer's URL. Null when the presented credential failed verification.

        - `ip_address: optional string or null`

        - `subject: optional string or null`

          The provider's verified identifier for the caller; its form depends on the provider.

        - `user_agent: optional string or null`

      - `AttestedDeviceActor object`

        An attested mobile device authenticated via Apple App Attest.

        - `type: optional "attested_device_actor"`

          default: attested_device_actor

        - `external_client_id: string`

        - `kid_hash: string`

        - `ip_address: optional string or null`

        - `user_agent: optional string or null`

    - `api_key_id: string`

      Tagged ID of the deleted scoped API key

    - `api_key_name: string`

      Name of the deleted scoped API key

    - `id: optional string`

      Unique identifier for the activity e.g. 'activity_abcd1234'

    - `created_at: optional string`

      When this activity occurred.

      format: date-time

    - `organization_id: optional string or null`

      Organization ID this activity is associated with

    - `organization_uuid: optional string or null`

      Organization UUID where the activity occurred. Null when the activity is not tied to an organization (for example, login and logout events or calls to the Compliance API).

    - `scopes: optional array of string`

      Scopes the deleted key had

  - `ScopedAPIKeyUpdated object`

    A scoped API key was renamed or its activation state changed.

    - `type: optional "scoped_api_key_updated"`

      default: scoped_api_key_updated

    - `actor: APIActor or UserActor or UnauthenticatedUserActor or 9 more`

      - `APIActor object`

        - `type: optional "api_actor"`

          default: api_actor

        - `api_key_id: string`

        - `ip_address: string`

        - `user_agent: string`

      - `UserActor object`

        - `type: optional "user_actor"`

          default: user_actor

        - `email_address: string`

          format: email

        - `ip_address: string`

        - `user_agent: string`

        - `user_id: string`

      - `UnauthenticatedUserActor object`

        - `type: optional "unauthenticated_user_actor"`

          default: unauthenticated_user_actor

        - `ip_address: string`

        - `user_agent: string`

        - `unauthenticated_email_address: optional string or null`

          format: email

      - `AnthropicActor object`

        - `type: optional "anthropic_actor"`

          default: anthropic_actor

        - `email_address: optional string or null`

          format: email

      - `SystemActor object`

        Automated background processing performed by Anthropic systems, acting
        without a user or customer credential.

        - `type: optional "system_actor"`

          default: system_actor

        - `service: optional string or null`

          Name of the automated process that performed the action, when known.

      - `AgentActor object`

        An agent acting under its own identity rather than a user's.

        - `type: optional "agent_actor"`

          default: agent_actor

        - `agent_id: string`

          The agent's ID, such as "cagt_01HX...".

      - `AdminAPIKeyActor object`

        - `type: optional "admin_api_key_actor"`

          default: admin_api_key_actor

        - `admin_api_key_id: string`

        - `ip_address: string`

        - `user_agent: string`

      - `ServiceAccountActor object`

        - `type: optional "service_account_actor"`

          default: service_account_actor

        - `ip_address: string`

        - `service_account_id: string`

        - `user_agent: string`

      - `ScimDirectorySyncActor object`

        - `type: optional "scim_directory_sync_actor"`

          default: scim_directory_sync_actor

        - `directory_id: string`

        - `workos_event_id: string`

        - `idp_connection_type: optional string or null`

      - `FederatedIdentityActor object`

        A federated external workload authenticated via a verified OIDC token.

        Carries the verified issuer, subject, and audience claims from the
        presented JWT.

        - `type: optional "federated_identity_actor"`

          default: federated_identity_actor

        - `issuer: string`

        - `subject: string`

        - `audience: optional array of string`

        - `ip_address: optional string or null`

        - `user_agent: optional string or null`

      - `FederatedActor object`

        An external identity asserted by a trusted provider — a cloud-provider
        gateway or a customer-registered federation issuer — acting without an
        Anthropic-provisioned account or service account.

        - `type: optional "federated_actor"`

          default: federated_actor

        - `provider: Aws or Azure or Gcp or Oidc`

          - `Aws object`

            Asserting party: the AWS account the organization is bound to.

            - `type: optional "aws"`

              default: aws

            - `account_id: string`

            - `signed_principal: string`

              The AWS-signed ARN of the IAM principal that requested the token.

          - `Azure object`

            Asserting party: the Azure subscription the organization is bound to.

            - `type: optional "azure"`

              default: azure

            - `subscription_id: string`

          - `Gcp object`

            Asserting party: the GCP project the organization is bound to.

            - `type: optional "gcp"`

              default: gcp

            - `project_number: string`

          - `Oidc object`

            Asserting party: a customer-registered OIDC federation issuer.

            - `type: optional "oidc"`

              default: oidc

            - `issuer: optional string or null`

              The federation issuer's URL. Null when the presented credential failed verification.

        - `ip_address: optional string or null`

        - `subject: optional string or null`

          The provider's verified identifier for the caller; its form depends on the provider.

        - `user_agent: optional string or null`

      - `AttestedDeviceActor object`

        An attested mobile device authenticated via Apple App Attest.

        - `type: optional "attested_device_actor"`

          default: attested_device_actor

        - `external_client_id: string`

        - `kid_hash: string`

        - `ip_address: optional string or null`

        - `user_agent: optional string or null`

    - `api_key_id: string`

      Tagged ID of the updated scoped API key

    - `id: optional string`

      Unique identifier for the activity e.g. 'activity_abcd1234'

    - `created_at: optional string`

      When this activity occurred.

      format: date-time

    - `organization_id: optional string or null`

      Organization ID this activity is associated with

    - `organization_uuid: optional string or null`

      Organization UUID where the activity occurred. Null when the activity is not tied to an organization (for example, login and logout events or calls to the Compliance API).

    - `updates: optional array of object`

      The field-level changes applied in this update

      - `type: "activation_state" or "name" or "unspecified"`

        The scoped API key field that changed

        - `"activation_state"`

        - `"name"`

        - `"unspecified"`

      - `current_value: string`

        Field value immediately after this change

      - `previous_value: string`

        Field value immediately before this change

  - `SeatTierChangesCancelled object`

    Scheduled seat tier downgrades were cancelled.

    - `type: optional "seat_tier_changes_cancelled"`

      default: seat_tier_changes_cancelled

    - `actor: APIActor or UserActor or UnauthenticatedUserActor or 9 more`

      - `APIActor object`

        - `type: optional "api_actor"`

          default: api_actor

        - `api_key_id: string`

        - `ip_address: string`

        - `user_agent: string`

      - `UserActor object`

        - `type: optional "user_actor"`

          default: user_actor

        - `email_address: string`

          format: email

        - `ip_address: string`

        - `user_agent: string`

        - `user_id: string`

      - `UnauthenticatedUserActor object`

        - `type: optional "unauthenticated_user_actor"`

          default: unauthenticated_user_actor

        - `ip_address: string`

        - `user_agent: string`

        - `unauthenticated_email_address: optional string or null`

          format: email

      - `AnthropicActor object`

        - `type: optional "anthropic_actor"`

          default: anthropic_actor

        - `email_address: optional string or null`

          format: email

      - `SystemActor object`

        Automated background processing performed by Anthropic systems, acting
        without a user or customer credential.

        - `type: optional "system_actor"`

          default: system_actor

        - `service: optional string or null`

          Name of the automated process that performed the action, when known.

      - `AgentActor object`

        An agent acting under its own identity rather than a user's.

        - `type: optional "agent_actor"`

          default: agent_actor

        - `agent_id: string`

          The agent's ID, such as "cagt_01HX...".

      - `AdminAPIKeyActor object`

        - `type: optional "admin_api_key_actor"`

          default: admin_api_key_actor

        - `admin_api_key_id: string`

        - `ip_address: string`

        - `user_agent: string`

      - `ServiceAccountActor object`

        - `type: optional "service_account_actor"`

          default: service_account_actor

        - `ip_address: string`

        - `service_account_id: string`

        - `user_agent: string`

      - `ScimDirectorySyncActor object`

        - `type: optional "scim_directory_sync_actor"`

          default: scim_directory_sync_actor

        - `directory_id: string`

        - `workos_event_id: string`

        - `idp_connection_type: optional string or null`

      - `FederatedIdentityActor object`

        A federated external workload authenticated via a verified OIDC token.

        Carries the verified issuer, subject, and audience claims from the
        presented JWT.

        - `type: optional "federated_identity_actor"`

          default: federated_identity_actor

        - `issuer: string`

        - `subject: string`

        - `audience: optional array of string`

        - `ip_address: optional string or null`

        - `user_agent: optional string or null`

      - `FederatedActor object`

        An external identity asserted by a trusted provider — a cloud-provider
        gateway or a customer-registered federation issuer — acting without an
        Anthropic-provisioned account or service account.

        - `type: optional "federated_actor"`

          default: federated_actor

        - `provider: Aws or Azure or Gcp or Oidc`

          - `Aws object`

            Asserting party: the AWS account the organization is bound to.

            - `type: optional "aws"`

              default: aws

            - `account_id: string`

            - `signed_principal: string`

              The AWS-signed ARN of the IAM principal that requested the token.

          - `Azure object`

            Asserting party: the Azure subscription the organization is bound to.

            - `type: optional "azure"`

              default: azure

            - `subscription_id: string`

          - `Gcp object`

            Asserting party: the GCP project the organization is bound to.

            - `type: optional "gcp"`

              default: gcp

            - `project_number: string`

          - `Oidc object`

            Asserting party: a customer-registered OIDC federation issuer.

            - `type: optional "oidc"`

              default: oidc

            - `issuer: optional string or null`

              The federation issuer's URL. Null when the presented credential failed verification.

        - `ip_address: optional string or null`

        - `subject: optional string or null`

          The provider's verified identifier for the caller; its form depends on the provider.

        - `user_agent: optional string or null`

      - `AttestedDeviceActor object`

        An attested mobile device authenticated via Apple App Attest.

        - `type: optional "attested_device_actor"`

          default: attested_device_actor

        - `external_client_id: string`

        - `kid_hash: string`

        - `ip_address: optional string or null`

        - `user_agent: optional string or null`

    - `id: optional string`

      Unique identifier for the activity e.g. 'activity_abcd1234'

    - `created_at: optional string`

      When this activity occurred.

      format: date-time

    - `organization_id: optional string or null`

      Organization ID this activity is associated with

    - `organization_uuid: optional string or null`

      Organization UUID where the activity occurred. Null when the activity is not tied to an organization (for example, login and logout events or calls to the Compliance API).

  - `SeatTiersPurchased object`

    Seat tiers were purchased or upgraded on a subscription.

    - `type: optional "seat_tiers_purchased"`

      default: seat_tiers_purchased

    - `actor: APIActor or UserActor or UnauthenticatedUserActor or 9 more`

      - `APIActor object`

        - `type: optional "api_actor"`

          default: api_actor

        - `api_key_id: string`

        - `ip_address: string`

        - `user_agent: string`

      - `UserActor object`

        - `type: optional "user_actor"`

          default: user_actor

        - `email_address: string`

          format: email

        - `ip_address: string`

        - `user_agent: string`

        - `user_id: string`

      - `UnauthenticatedUserActor object`

        - `type: optional "unauthenticated_user_actor"`

          default: unauthenticated_user_actor

        - `ip_address: string`

        - `user_agent: string`

        - `unauthenticated_email_address: optional string or null`

          format: email

      - `AnthropicActor object`

        - `type: optional "anthropic_actor"`

          default: anthropic_actor

        - `email_address: optional string or null`

          format: email

      - `SystemActor object`

        Automated background processing performed by Anthropic systems, acting
        without a user or customer credential.

        - `type: optional "system_actor"`

          default: system_actor

        - `service: optional string or null`

          Name of the automated process that performed the action, when known.

      - `AgentActor object`

        An agent acting under its own identity rather than a user's.

        - `type: optional "agent_actor"`

          default: agent_actor

        - `agent_id: string`

          The agent's ID, such as "cagt_01HX...".

      - `AdminAPIKeyActor object`

        - `type: optional "admin_api_key_actor"`

          default: admin_api_key_actor

        - `admin_api_key_id: string`

        - `ip_address: string`

        - `user_agent: string`

      - `ServiceAccountActor object`

        - `type: optional "service_account_actor"`

          default: service_account_actor

        - `ip_address: string`

        - `service_account_id: string`

        - `user_agent: string`

      - `ScimDirectorySyncActor object`

        - `type: optional "scim_directory_sync_actor"`

          default: scim_directory_sync_actor

        - `directory_id: string`

        - `workos_event_id: string`

        - `idp_connection_type: optional string or null`

      - `FederatedIdentityActor object`

        A federated external workload authenticated via a verified OIDC token.

        Carries the verified issuer, subject, and audience claims from the
        presented JWT.

        - `type: optional "federated_identity_actor"`

          default: federated_identity_actor

        - `issuer: string`

        - `subject: string`

        - `audience: optional array of string`

        - `ip_address: optional string or null`

        - `user_agent: optional string or null`

      - `FederatedActor object`

        An external identity asserted by a trusted provider — a cloud-provider
        gateway or a customer-registered federation issuer — acting without an
        Anthropic-provisioned account or service account.

        - `type: optional "federated_actor"`

          default: federated_actor

        - `provider: Aws or Azure or Gcp or Oidc`

          - `Aws object`

            Asserting party: the AWS account the organization is bound to.

            - `type: optional "aws"`

              default: aws

            - `account_id: string`

            - `signed_principal: string`

              The AWS-signed ARN of the IAM principal that requested the token.

          - `Azure object`

            Asserting party: the Azure subscription the organization is bound to.

            - `type: optional "azure"`

              default: azure

            - `subscription_id: string`

          - `Gcp object`

            Asserting party: the GCP project the organization is bound to.

            - `type: optional "gcp"`

              default: gcp

            - `project_number: string`

          - `Oidc object`

            Asserting party: a customer-registered OIDC federation issuer.

            - `type: optional "oidc"`

              default: oidc

            - `issuer: optional string or null`

              The federation issuer's URL. Null when the presented credential failed verification.

        - `ip_address: optional string or null`

        - `subject: optional string or null`

          The provider's verified identifier for the caller; its form depends on the provider.

        - `user_agent: optional string or null`

      - `AttestedDeviceActor object`

        An attested mobile device authenticated via Apple App Attest.

        - `type: optional "attested_device_actor"`

          default: attested_device_actor

        - `external_client_id: string`

        - `kid_hash: string`

        - `ip_address: optional string or null`

        - `user_agent: optional string or null`

    - `id: optional string`

      Unique identifier for the activity e.g. 'activity_abcd1234'

    - `created_at: optional string`

      When this activity occurred.

      format: date-time

    - `item_allocations: optional map[number] or null`

      Desired seat tier allocations (item type to quantity).

    - `organization_id: optional string or null`

      Organization ID this activity is associated with

    - `organization_uuid: optional string or null`

      Organization UUID where the activity occurred. Null when the activity is not tied to an organization (for example, login and logout events or calls to the Compliance API).

  - `ServiceCreated object`

    Activity logged when an org service is explicitly created.

    - `type: optional "service_created"`

      default: service_created

    - `actor: APIActor or UserActor or UnauthenticatedUserActor or 9 more`

      - `APIActor object`

        - `type: optional "api_actor"`

          default: api_actor

        - `api_key_id: string`

        - `ip_address: string`

        - `user_agent: string`

      - `UserActor object`

        - `type: optional "user_actor"`

          default: user_actor

        - `email_address: string`

          format: email

        - `ip_address: string`

        - `user_agent: string`

        - `user_id: string`

      - `UnauthenticatedUserActor object`

        - `type: optional "unauthenticated_user_actor"`

          default: unauthenticated_user_actor

        - `ip_address: string`

        - `user_agent: string`

        - `unauthenticated_email_address: optional string or null`

          format: email

      - `AnthropicActor object`

        - `type: optional "anthropic_actor"`

          default: anthropic_actor

        - `email_address: optional string or null`

          format: email

      - `SystemActor object`

        Automated background processing performed by Anthropic systems, acting
        without a user or customer credential.

        - `type: optional "system_actor"`

          default: system_actor

        - `service: optional string or null`

          Name of the automated process that performed the action, when known.

      - `AgentActor object`

        An agent acting under its own identity rather than a user's.

        - `type: optional "agent_actor"`

          default: agent_actor

        - `agent_id: string`

          The agent's ID, such as "cagt_01HX...".

      - `AdminAPIKeyActor object`

        - `type: optional "admin_api_key_actor"`

          default: admin_api_key_actor

        - `admin_api_key_id: string`

        - `ip_address: string`

        - `user_agent: string`

      - `ServiceAccountActor object`

        - `type: optional "service_account_actor"`

          default: service_account_actor

        - `ip_address: string`

        - `service_account_id: string`

        - `user_agent: string`

      - `ScimDirectorySyncActor object`

        - `type: optional "scim_directory_sync_actor"`

          default: scim_directory_sync_actor

        - `directory_id: string`

        - `workos_event_id: string`

        - `idp_connection_type: optional string or null`

      - `FederatedIdentityActor object`

        A federated external workload authenticated via a verified OIDC token.

        Carries the verified issuer, subject, and audience claims from the
        presented JWT.

        - `type: optional "federated_identity_actor"`

          default: federated_identity_actor

        - `issuer: string`

        - `subject: string`

        - `audience: optional array of string`

        - `ip_address: optional string or null`

        - `user_agent: optional string or null`

      - `FederatedActor object`

        An external identity asserted by a trusted provider — a cloud-provider
        gateway or a customer-registered federation issuer — acting without an
        Anthropic-provisioned account or service account.

        - `type: optional "federated_actor"`

          default: federated_actor

        - `provider: Aws or Azure or Gcp or Oidc`

          - `Aws object`

            Asserting party: the AWS account the organization is bound to.

            - `type: optional "aws"`

              default: aws

            - `account_id: string`

            - `signed_principal: string`

              The AWS-signed ARN of the IAM principal that requested the token.

          - `Azure object`

            Asserting party: the Azure subscription the organization is bound to.

            - `type: optional "azure"`

              default: azure

            - `subscription_id: string`

          - `Gcp object`

            Asserting party: the GCP project the organization is bound to.

            - `type: optional "gcp"`

              default: gcp

            - `project_number: string`

          - `Oidc object`

            Asserting party: a customer-registered OIDC federation issuer.

            - `type: optional "oidc"`

              default: oidc

            - `issuer: optional string or null`

              The federation issuer's URL. Null when the presented credential failed verification.

        - `ip_address: optional string or null`

        - `subject: optional string or null`

          The provider's verified identifier for the caller; its form depends on the provider.

        - `user_agent: optional string or null`

      - `AttestedDeviceActor object`

        An attested mobile device authenticated via Apple App Attest.

        - `type: optional "attested_device_actor"`

          default: attested_device_actor

        - `external_client_id: string`

        - `kid_hash: string`

        - `ip_address: optional string or null`

        - `user_agent: optional string or null`

    - `service_name: string`

      The org service name (e.g., 'external:my-service')

    - `id: optional string`

      Unique identifier for the activity e.g. 'activity_abcd1234'

    - `created_at: optional string`

      When this activity occurred.

      format: date-time

    - `organization_id: optional string or null`

      Organization ID this activity is associated with

    - `organization_uuid: optional string or null`

      Organization UUID where the activity occurred. Null when the activity is not tied to an organization (for example, login and logout events or calls to the Compliance API).

  - `ServiceDeleted object`

    Activity logged when an org service is deleted.

    - `type: optional "service_deleted"`

      default: service_deleted

    - `actor: APIActor or UserActor or UnauthenticatedUserActor or 9 more`

      - `APIActor object`

        - `type: optional "api_actor"`

          default: api_actor

        - `api_key_id: string`

        - `ip_address: string`

        - `user_agent: string`

      - `UserActor object`

        - `type: optional "user_actor"`

          default: user_actor

        - `email_address: string`

          format: email

        - `ip_address: string`

        - `user_agent: string`

        - `user_id: string`

      - `UnauthenticatedUserActor object`

        - `type: optional "unauthenticated_user_actor"`

          default: unauthenticated_user_actor

        - `ip_address: string`

        - `user_agent: string`

        - `unauthenticated_email_address: optional string or null`

          format: email

      - `AnthropicActor object`

        - `type: optional "anthropic_actor"`

          default: anthropic_actor

        - `email_address: optional string or null`

          format: email

      - `SystemActor object`

        Automated background processing performed by Anthropic systems, acting
        without a user or customer credential.

        - `type: optional "system_actor"`

          default: system_actor

        - `service: optional string or null`

          Name of the automated process that performed the action, when known.

      - `AgentActor object`

        An agent acting under its own identity rather than a user's.

        - `type: optional "agent_actor"`

          default: agent_actor

        - `agent_id: string`

          The agent's ID, such as "cagt_01HX...".

      - `AdminAPIKeyActor object`

        - `type: optional "admin_api_key_actor"`

          default: admin_api_key_actor

        - `admin_api_key_id: string`

        - `ip_address: string`

        - `user_agent: string`

      - `ServiceAccountActor object`

        - `type: optional "service_account_actor"`

          default: service_account_actor

        - `ip_address: string`

        - `service_account_id: string`

        - `user_agent: string`

      - `ScimDirectorySyncActor object`

        - `type: optional "scim_directory_sync_actor"`

          default: scim_directory_sync_actor

        - `directory_id: string`

        - `workos_event_id: string`

        - `idp_connection_type: optional string or null`

      - `FederatedIdentityActor object`

        A federated external workload authenticated via a verified OIDC token.

        Carries the verified issuer, subject, and audience claims from the
        presented JWT.

        - `type: optional "federated_identity_actor"`

          default: federated_identity_actor

        - `issuer: string`

        - `subject: string`

        - `audience: optional array of string`

        - `ip_address: optional string or null`

        - `user_agent: optional string or null`

      - `FederatedActor object`

        An external identity asserted by a trusted provider — a cloud-provider
        gateway or a customer-registered federation issuer — acting without an
        Anthropic-provisioned account or service account.

        - `type: optional "federated_actor"`

          default: federated_actor

        - `provider: Aws or Azure or Gcp or Oidc`

          - `Aws object`

            Asserting party: the AWS account the organization is bound to.

            - `type: optional "aws"`

              default: aws

            - `account_id: string`

            - `signed_principal: string`

              The AWS-signed ARN of the IAM principal that requested the token.

          - `Azure object`

            Asserting party: the Azure subscription the organization is bound to.

            - `type: optional "azure"`

              default: azure

            - `subscription_id: string`

          - `Gcp object`

            Asserting party: the GCP project the organization is bound to.

            - `type: optional "gcp"`

              default: gcp

            - `project_number: string`

          - `Oidc object`

            Asserting party: a customer-registered OIDC federation issuer.

            - `type: optional "oidc"`

              default: oidc

            - `issuer: optional string or null`

              The federation issuer's URL. Null when the presented credential failed verification.

        - `ip_address: optional string or null`

        - `subject: optional string or null`

          The provider's verified identifier for the caller; its form depends on the provider.

        - `user_agent: optional string or null`

      - `AttestedDeviceActor object`

        An attested mobile device authenticated via Apple App Attest.

        - `type: optional "attested_device_actor"`

          default: attested_device_actor

        - `external_client_id: string`

        - `kid_hash: string`

        - `ip_address: optional string or null`

        - `user_agent: optional string or null`

    - `service_name: string`

      The org service name (e.g., 'external:my-service')

    - `id: optional string`

      Unique identifier for the activity e.g. 'activity_abcd1234'

    - `created_at: optional string`

      When this activity occurred.

      format: date-time

    - `organization_id: optional string or null`

      Organization ID this activity is associated with

    - `organization_uuid: optional string or null`

      Organization UUID where the activity occurred. Null when the activity is not tied to an organization (for example, login and logout events or calls to the Compliance API).

  - `ServiceKeyCreated object`

    Activity logged when a new org service key is created.

    - `type: optional "service_key_created"`

      default: service_key_created

    - `actor: APIActor or UserActor or UnauthenticatedUserActor or 9 more`

      - `APIActor object`

        - `type: optional "api_actor"`

          default: api_actor

        - `api_key_id: string`

        - `ip_address: string`

        - `user_agent: string`

      - `UserActor object`

        - `type: optional "user_actor"`

          default: user_actor

        - `email_address: string`

          format: email

        - `ip_address: string`

        - `user_agent: string`

        - `user_id: string`

      - `UnauthenticatedUserActor object`

        - `type: optional "unauthenticated_user_actor"`

          default: unauthenticated_user_actor

        - `ip_address: string`

        - `user_agent: string`

        - `unauthenticated_email_address: optional string or null`

          format: email

      - `AnthropicActor object`

        - `type: optional "anthropic_actor"`

          default: anthropic_actor

        - `email_address: optional string or null`

          format: email

      - `SystemActor object`

        Automated background processing performed by Anthropic systems, acting
        without a user or customer credential.

        - `type: optional "system_actor"`

          default: system_actor

        - `service: optional string or null`

          Name of the automated process that performed the action, when known.

      - `AgentActor object`

        An agent acting under its own identity rather than a user's.

        - `type: optional "agent_actor"`

          default: agent_actor

        - `agent_id: string`

          The agent's ID, such as "cagt_01HX...".

      - `AdminAPIKeyActor object`

        - `type: optional "admin_api_key_actor"`

          default: admin_api_key_actor

        - `admin_api_key_id: string`

        - `ip_address: string`

        - `user_agent: string`

      - `ServiceAccountActor object`

        - `type: optional "service_account_actor"`

          default: service_account_actor

        - `ip_address: string`

        - `service_account_id: string`

        - `user_agent: string`

      - `ScimDirectorySyncActor object`

        - `type: optional "scim_directory_sync_actor"`

          default: scim_directory_sync_actor

        - `directory_id: string`

        - `workos_event_id: string`

        - `idp_connection_type: optional string or null`

      - `FederatedIdentityActor object`

        A federated external workload authenticated via a verified OIDC token.

        Carries the verified issuer, subject, and audience claims from the
        presented JWT.

        - `type: optional "federated_identity_actor"`

          default: federated_identity_actor

        - `issuer: string`

        - `subject: string`

        - `audience: optional array of string`

        - `ip_address: optional string or null`

        - `user_agent: optional string or null`

      - `FederatedActor object`

        An external identity asserted by a trusted provider — a cloud-provider
        gateway or a customer-registered federation issuer — acting without an
        Anthropic-provisioned account or service account.

        - `type: optional "federated_actor"`

          default: federated_actor

        - `provider: Aws or Azure or Gcp or Oidc`

          - `Aws object`

            Asserting party: the AWS account the organization is bound to.

            - `type: optional "aws"`

              default: aws

            - `account_id: string`

            - `signed_principal: string`

              The AWS-signed ARN of the IAM principal that requested the token.

          - `Azure object`

            Asserting party: the Azure subscription the organization is bound to.

            - `type: optional "azure"`

              default: azure

            - `subscription_id: string`

          - `Gcp object`

            Asserting party: the GCP project the organization is bound to.

            - `type: optional "gcp"`

              default: gcp

            - `project_number: string`

          - `Oidc object`

            Asserting party: a customer-registered OIDC federation issuer.

            - `type: optional "oidc"`

              default: oidc

            - `issuer: optional string or null`

              The federation issuer's URL. Null when the presented credential failed verification.

        - `ip_address: optional string or null`

        - `subject: optional string or null`

          The provider's verified identifier for the caller; its form depends on the provider.

        - `user_agent: optional string or null`

      - `AttestedDeviceActor object`

        An attested mobile device authenticated via Apple App Attest.

        - `type: optional "attested_device_actor"`

          default: attested_device_actor

        - `external_client_id: string`

        - `kid_hash: string`

        - `ip_address: optional string or null`

        - `user_agent: optional string or null`

    - `is_service_created: boolean`

      Whether the org service was implicitly created in this request

    - `key_name: string`

      The human-readable name of the key

    - `service_name: string`

      The service name this key belongs to

    - `id: optional string`

      Unique identifier for the activity e.g. 'activity_abcd1234'

    - `created_at: optional string`

      When this activity occurred.

      format: date-time

    - `organization_id: optional string or null`

      Organization ID this activity is associated with

    - `organization_uuid: optional string or null`

      Organization UUID where the activity occurred. Null when the activity is not tied to an organization (for example, login and logout events or calls to the Compliance API).

    - `scopes: optional array of string`

      The scopes granted to this service key

    - `service_key_id: optional string or null`

      The ID of the created service key

  - `ServiceKeyRevoked object`

    Activity logged when an org service key is revoked.

    - `type: optional "service_key_revoked"`

      default: service_key_revoked

    - `actor: APIActor or UserActor or UnauthenticatedUserActor or 9 more`

      - `APIActor object`

        - `type: optional "api_actor"`

          default: api_actor

        - `api_key_id: string`

        - `ip_address: string`

        - `user_agent: string`

      - `UserActor object`

        - `type: optional "user_actor"`

          default: user_actor

        - `email_address: string`

          format: email

        - `ip_address: string`

        - `user_agent: string`

        - `user_id: string`

      - `UnauthenticatedUserActor object`

        - `type: optional "unauthenticated_user_actor"`

          default: unauthenticated_user_actor

        - `ip_address: string`

        - `user_agent: string`

        - `unauthenticated_email_address: optional string or null`

          format: email

      - `AnthropicActor object`

        - `type: optional "anthropic_actor"`

          default: anthropic_actor

        - `email_address: optional string or null`

          format: email

      - `SystemActor object`

        Automated background processing performed by Anthropic systems, acting
        without a user or customer credential.

        - `type: optional "system_actor"`

          default: system_actor

        - `service: optional string or null`

          Name of the automated process that performed the action, when known.

      - `AgentActor object`

        An agent acting under its own identity rather than a user's.

        - `type: optional "agent_actor"`

          default: agent_actor

        - `agent_id: string`

          The agent's ID, such as "cagt_01HX...".

      - `AdminAPIKeyActor object`

        - `type: optional "admin_api_key_actor"`

          default: admin_api_key_actor

        - `admin_api_key_id: string`

        - `ip_address: string`

        - `user_agent: string`

      - `ServiceAccountActor object`

        - `type: optional "service_account_actor"`

          default: service_account_actor

        - `ip_address: string`

        - `service_account_id: string`

        - `user_agent: string`

      - `ScimDirectorySyncActor object`

        - `type: optional "scim_directory_sync_actor"`

          default: scim_directory_sync_actor

        - `directory_id: string`

        - `workos_event_id: string`

        - `idp_connection_type: optional string or null`

      - `FederatedIdentityActor object`

        A federated external workload authenticated via a verified OIDC token.

        Carries the verified issuer, subject, and audience claims from the
        presented JWT.

        - `type: optional "federated_identity_actor"`

          default: federated_identity_actor

        - `issuer: string`

        - `subject: string`

        - `audience: optional array of string`

        - `ip_address: optional string or null`

        - `user_agent: optional string or null`

      - `FederatedActor object`

        An external identity asserted by a trusted provider — a cloud-provider
        gateway or a customer-registered federation issuer — acting without an
        Anthropic-provisioned account or service account.

        - `type: optional "federated_actor"`

          default: federated_actor

        - `provider: Aws or Azure or Gcp or Oidc`

          - `Aws object`

            Asserting party: the AWS account the organization is bound to.

            - `type: optional "aws"`

              default: aws

            - `account_id: string`

            - `signed_principal: string`

              The AWS-signed ARN of the IAM principal that requested the token.

          - `Azure object`

            Asserting party: the Azure subscription the organization is bound to.

            - `type: optional "azure"`

              default: azure

            - `subscription_id: string`

          - `Gcp object`

            Asserting party: the GCP project the organization is bound to.

            - `type: optional "gcp"`

              default: gcp

            - `project_number: string`

          - `Oidc object`

            Asserting party: a customer-registered OIDC federation issuer.

            - `type: optional "oidc"`

              default: oidc

            - `issuer: optional string or null`

              The federation issuer's URL. Null when the presented credential failed verification.

        - `ip_address: optional string or null`

        - `subject: optional string or null`

          The provider's verified identifier for the caller; its form depends on the provider.

        - `user_agent: optional string or null`

      - `AttestedDeviceActor object`

        An attested mobile device authenticated via Apple App Attest.

        - `type: optional "attested_device_actor"`

          default: attested_device_actor

        - `external_client_id: string`

        - `kid_hash: string`

        - `ip_address: optional string or null`

        - `user_agent: optional string or null`

    - `service_key_id: string`

      The tagged ID of the revoked service key

    - `service_name: string`

      The service name this key belongs to

    - `id: optional string`

      Unique identifier for the activity e.g. 'activity_abcd1234'

    - `created_at: optional string`

      When this activity occurred.

      format: date-time

    - `organization_id: optional string or null`

      Organization ID this activity is associated with

    - `organization_uuid: optional string or null`

      Organization UUID where the activity occurred. Null when the activity is not tied to an organization (for example, login and logout events or calls to the Compliance API).

  - `SessionRevoked object`

    User revoked a specific session.

    - `type: optional "session_revoked"`

      default: session_revoked

    - `actor: APIActor or UserActor or UnauthenticatedUserActor or 9 more`

      - `APIActor object`

        - `type: optional "api_actor"`

          default: api_actor

        - `api_key_id: string`

        - `ip_address: string`

        - `user_agent: string`

      - `UserActor object`

        - `type: optional "user_actor"`

          default: user_actor

        - `email_address: string`

          format: email

        - `ip_address: string`

        - `user_agent: string`

        - `user_id: string`

      - `UnauthenticatedUserActor object`

        - `type: optional "unauthenticated_user_actor"`

          default: unauthenticated_user_actor

        - `ip_address: string`

        - `user_agent: string`

        - `unauthenticated_email_address: optional string or null`

          format: email

      - `AnthropicActor object`

        - `type: optional "anthropic_actor"`

          default: anthropic_actor

        - `email_address: optional string or null`

          format: email

      - `SystemActor object`

        Automated background processing performed by Anthropic systems, acting
        without a user or customer credential.

        - `type: optional "system_actor"`

          default: system_actor

        - `service: optional string or null`

          Name of the automated process that performed the action, when known.

      - `AgentActor object`

        An agent acting under its own identity rather than a user's.

        - `type: optional "agent_actor"`

          default: agent_actor

        - `agent_id: string`

          The agent's ID, such as "cagt_01HX...".

      - `AdminAPIKeyActor object`

        - `type: optional "admin_api_key_actor"`

          default: admin_api_key_actor

        - `admin_api_key_id: string`

        - `ip_address: string`

        - `user_agent: string`

      - `ServiceAccountActor object`

        - `type: optional "service_account_actor"`

          default: service_account_actor

        - `ip_address: string`

        - `service_account_id: string`

        - `user_agent: string`

      - `ScimDirectorySyncActor object`

        - `type: optional "scim_directory_sync_actor"`

          default: scim_directory_sync_actor

        - `directory_id: string`

        - `workos_event_id: string`

        - `idp_connection_type: optional string or null`

      - `FederatedIdentityActor object`

        A federated external workload authenticated via a verified OIDC token.

        Carries the verified issuer, subject, and audience claims from the
        presented JWT.

        - `type: optional "federated_identity_actor"`

          default: federated_identity_actor

        - `issuer: string`

        - `subject: string`

        - `audience: optional array of string`

        - `ip_address: optional string or null`

        - `user_agent: optional string or null`

      - `FederatedActor object`

        An external identity asserted by a trusted provider — a cloud-provider
        gateway or a customer-registered federation issuer — acting without an
        Anthropic-provisioned account or service account.

        - `type: optional "federated_actor"`

          default: federated_actor

        - `provider: Aws or Azure or Gcp or Oidc`

          - `Aws object`

            Asserting party: the AWS account the organization is bound to.

            - `type: optional "aws"`

              default: aws

            - `account_id: string`

            - `signed_principal: string`

              The AWS-signed ARN of the IAM principal that requested the token.

          - `Azure object`

            Asserting party: the Azure subscription the organization is bound to.

            - `type: optional "azure"`

              default: azure

            - `subscription_id: string`

          - `Gcp object`

            Asserting party: the GCP project the organization is bound to.

            - `type: optional "gcp"`

              default: gcp

            - `project_number: string`

          - `Oidc object`

            Asserting party: a customer-registered OIDC federation issuer.

            - `type: optional "oidc"`

              default: oidc

            - `issuer: optional string or null`

              The federation issuer's URL. Null when the presented credential failed verification.

        - `ip_address: optional string or null`

        - `subject: optional string or null`

          The provider's verified identifier for the caller; its form depends on the provider.

        - `user_agent: optional string or null`

      - `AttestedDeviceActor object`

        An attested mobile device authenticated via Apple App Attest.

        - `type: optional "attested_device_actor"`

          default: attested_device_actor

        - `external_client_id: string`

        - `kid_hash: string`

        - `ip_address: optional string or null`

        - `user_agent: optional string or null`

    - `id: optional string`

      Unique identifier for the activity e.g. 'activity_abcd1234'

    - `created_at: optional string`

      When this activity occurred.

      format: date-time

    - `organization_id: optional string or null`

      Organization ID this activity is associated with

    - `organization_uuid: optional string or null`

      Organization UUID where the activity occurred. Null when the activity is not tied to an organization (for example, login and logout events or calls to the Compliance API).

  - `SessionShareAccessed object`

    Session share was accessed.

    - `type: optional "session_share_accessed"`

      default: session_share_accessed

    - `actor: APIActor or UserActor or UnauthenticatedUserActor or 9 more`

      - `APIActor object`

        - `type: optional "api_actor"`

          default: api_actor

        - `api_key_id: string`

        - `ip_address: string`

        - `user_agent: string`

      - `UserActor object`

        - `type: optional "user_actor"`

          default: user_actor

        - `email_address: string`

          format: email

        - `ip_address: string`

        - `user_agent: string`

        - `user_id: string`

      - `UnauthenticatedUserActor object`

        - `type: optional "unauthenticated_user_actor"`

          default: unauthenticated_user_actor

        - `ip_address: string`

        - `user_agent: string`

        - `unauthenticated_email_address: optional string or null`

          format: email

      - `AnthropicActor object`

        - `type: optional "anthropic_actor"`

          default: anthropic_actor

        - `email_address: optional string or null`

          format: email

      - `SystemActor object`

        Automated background processing performed by Anthropic systems, acting
        without a user or customer credential.

        - `type: optional "system_actor"`

          default: system_actor

        - `service: optional string or null`

          Name of the automated process that performed the action, when known.

      - `AgentActor object`

        An agent acting under its own identity rather than a user's.

        - `type: optional "agent_actor"`

          default: agent_actor

        - `agent_id: string`

          The agent's ID, such as "cagt_01HX...".

      - `AdminAPIKeyActor object`

        - `type: optional "admin_api_key_actor"`

          default: admin_api_key_actor

        - `admin_api_key_id: string`

        - `ip_address: string`

        - `user_agent: string`

      - `ServiceAccountActor object`

        - `type: optional "service_account_actor"`

          default: service_account_actor

        - `ip_address: string`

        - `service_account_id: string`

        - `user_agent: string`

      - `ScimDirectorySyncActor object`

        - `type: optional "scim_directory_sync_actor"`

          default: scim_directory_sync_actor

        - `directory_id: string`

        - `workos_event_id: string`

        - `idp_connection_type: optional string or null`

      - `FederatedIdentityActor object`

        A federated external workload authenticated via a verified OIDC token.

        Carries the verified issuer, subject, and audience claims from the
        presented JWT.

        - `type: optional "federated_identity_actor"`

          default: federated_identity_actor

        - `issuer: string`

        - `subject: string`

        - `audience: optional array of string`

        - `ip_address: optional string or null`

        - `user_agent: optional string or null`

      - `FederatedActor object`

        An external identity asserted by a trusted provider — a cloud-provider
        gateway or a customer-registered federation issuer — acting without an
        Anthropic-provisioned account or service account.

        - `type: optional "federated_actor"`

          default: federated_actor

        - `provider: Aws or Azure or Gcp or Oidc`

          - `Aws object`

            Asserting party: the AWS account the organization is bound to.

            - `type: optional "aws"`

              default: aws

            - `account_id: string`

            - `signed_principal: string`

              The AWS-signed ARN of the IAM principal that requested the token.

          - `Azure object`

            Asserting party: the Azure subscription the organization is bound to.

            - `type: optional "azure"`

              default: azure

            - `subscription_id: string`

          - `Gcp object`

            Asserting party: the GCP project the organization is bound to.

            - `type: optional "gcp"`

              default: gcp

            - `project_number: string`

          - `Oidc object`

            Asserting party: a customer-registered OIDC federation issuer.

            - `type: optional "oidc"`

              default: oidc

            - `issuer: optional string or null`

              The federation issuer's URL. Null when the presented credential failed verification.

        - `ip_address: optional string or null`

        - `subject: optional string or null`

          The provider's verified identifier for the caller; its form depends on the provider.

        - `user_agent: optional string or null`

      - `AttestedDeviceActor object`

        An attested mobile device authenticated via Apple App Attest.

        - `type: optional "attested_device_actor"`

          default: attested_device_actor

        - `external_client_id: string`

        - `kid_hash: string`

        - `ip_address: optional string or null`

        - `user_agent: optional string or null`

    - `id: optional string`

      Unique identifier for the activity e.g. 'activity_abcd1234'

    - `created_at: optional string`

      When this activity occurred.

      format: date-time

    - `organization_id: optional string or null`

      Organization ID this activity is associated with

    - `organization_uuid: optional string or null`

      Organization UUID where the activity occurred. Null when the activity is not tied to an organization (for example, login and logout events or calls to the Compliance API).

    - `share_id: optional string or null`

  - `SessionShareCreated object`

    Session share was created.

    - `type: optional "session_share_created"`

      default: session_share_created

    - `actor: APIActor or UserActor or UnauthenticatedUserActor or 9 more`

      - `APIActor object`

        - `type: optional "api_actor"`

          default: api_actor

        - `api_key_id: string`

        - `ip_address: string`

        - `user_agent: string`

      - `UserActor object`

        - `type: optional "user_actor"`

          default: user_actor

        - `email_address: string`

          format: email

        - `ip_address: string`

        - `user_agent: string`

        - `user_id: string`

      - `UnauthenticatedUserActor object`

        - `type: optional "unauthenticated_user_actor"`

          default: unauthenticated_user_actor

        - `ip_address: string`

        - `user_agent: string`

        - `unauthenticated_email_address: optional string or null`

          format: email

      - `AnthropicActor object`

        - `type: optional "anthropic_actor"`

          default: anthropic_actor

        - `email_address: optional string or null`

          format: email

      - `SystemActor object`

        Automated background processing performed by Anthropic systems, acting
        without a user or customer credential.

        - `type: optional "system_actor"`

          default: system_actor

        - `service: optional string or null`

          Name of the automated process that performed the action, when known.

      - `AgentActor object`

        An agent acting under its own identity rather than a user's.

        - `type: optional "agent_actor"`

          default: agent_actor

        - `agent_id: string`

          The agent's ID, such as "cagt_01HX...".

      - `AdminAPIKeyActor object`

        - `type: optional "admin_api_key_actor"`

          default: admin_api_key_actor

        - `admin_api_key_id: string`

        - `ip_address: string`

        - `user_agent: string`

      - `ServiceAccountActor object`

        - `type: optional "service_account_actor"`

          default: service_account_actor

        - `ip_address: string`

        - `service_account_id: string`

        - `user_agent: string`

      - `ScimDirectorySyncActor object`

        - `type: optional "scim_directory_sync_actor"`

          default: scim_directory_sync_actor

        - `directory_id: string`

        - `workos_event_id: string`

        - `idp_connection_type: optional string or null`

      - `FederatedIdentityActor object`

        A federated external workload authenticated via a verified OIDC token.

        Carries the verified issuer, subject, and audience claims from the
        presented JWT.

        - `type: optional "federated_identity_actor"`

          default: federated_identity_actor

        - `issuer: string`

        - `subject: string`

        - `audience: optional array of string`

        - `ip_address: optional string or null`

        - `user_agent: optional string or null`

      - `FederatedActor object`

        An external identity asserted by a trusted provider — a cloud-provider
        gateway or a customer-registered federation issuer — acting without an
        Anthropic-provisioned account or service account.

        - `type: optional "federated_actor"`

          default: federated_actor

        - `provider: Aws or Azure or Gcp or Oidc`

          - `Aws object`

            Asserting party: the AWS account the organization is bound to.

            - `type: optional "aws"`

              default: aws

            - `account_id: string`

            - `signed_principal: string`

              The AWS-signed ARN of the IAM principal that requested the token.

          - `Azure object`

            Asserting party: the Azure subscription the organization is bound to.

            - `type: optional "azure"`

              default: azure

            - `subscription_id: string`

          - `Gcp object`

            Asserting party: the GCP project the organization is bound to.

            - `type: optional "gcp"`

              default: gcp

            - `project_number: string`

          - `Oidc object`

            Asserting party: a customer-registered OIDC federation issuer.

            - `type: optional "oidc"`

              default: oidc

            - `issuer: optional string or null`

              The federation issuer's URL. Null when the presented credential failed verification.

        - `ip_address: optional string or null`

        - `subject: optional string or null`

          The provider's verified identifier for the caller; its form depends on the provider.

        - `user_agent: optional string or null`

      - `AttestedDeviceActor object`

        An attested mobile device authenticated via Apple App Attest.

        - `type: optional "attested_device_actor"`

          default: attested_device_actor

        - `external_client_id: string`

        - `kid_hash: string`

        - `ip_address: optional string or null`

        - `user_agent: optional string or null`

    - `id: optional string`

      Unique identifier for the activity e.g. 'activity_abcd1234'

    - `access_level: optional string or null`

      Access level granted for the share.

    - `created_at: optional string`

      When this activity occurred.

      format: date-time

    - `organization_id: optional string or null`

      Organization ID this activity is associated with

    - `organization_uuid: optional string or null`

      Organization UUID where the activity occurred. Null when the activity is not tied to an organization (for example, login and logout events or calls to the Compliance API).

    - `share_id: optional string or null`

  - `SessionShareRevoked object`

    Session share was revoked.

    - `type: optional "session_share_revoked"`

      default: session_share_revoked

    - `actor: APIActor or UserActor or UnauthenticatedUserActor or 9 more`

      - `APIActor object`

        - `type: optional "api_actor"`

          default: api_actor

        - `api_key_id: string`

        - `ip_address: string`

        - `user_agent: string`

      - `UserActor object`

        - `type: optional "user_actor"`

          default: user_actor

        - `email_address: string`

          format: email

        - `ip_address: string`

        - `user_agent: string`

        - `user_id: string`

      - `UnauthenticatedUserActor object`

        - `type: optional "unauthenticated_user_actor"`

          default: unauthenticated_user_actor

        - `ip_address: string`

        - `user_agent: string`

        - `unauthenticated_email_address: optional string or null`

          format: email

      - `AnthropicActor object`

        - `type: optional "anthropic_actor"`

          default: anthropic_actor

        - `email_address: optional string or null`

          format: email

      - `SystemActor object`

        Automated background processing performed by Anthropic systems, acting
        without a user or customer credential.

        - `type: optional "system_actor"`

          default: system_actor

        - `service: optional string or null`

          Name of the automated process that performed the action, when known.

      - `AgentActor object`

        An agent acting under its own identity rather than a user's.

        - `type: optional "agent_actor"`

          default: agent_actor

        - `agent_id: string`

          The agent's ID, such as "cagt_01HX...".

      - `AdminAPIKeyActor object`

        - `type: optional "admin_api_key_actor"`

          default: admin_api_key_actor

        - `admin_api_key_id: string`

        - `ip_address: string`

        - `user_agent: string`

      - `ServiceAccountActor object`

        - `type: optional "service_account_actor"`

          default: service_account_actor

        - `ip_address: string`

        - `service_account_id: string`

        - `user_agent: string`

      - `ScimDirectorySyncActor object`

        - `type: optional "scim_directory_sync_actor"`

          default: scim_directory_sync_actor

        - `directory_id: string`

        - `workos_event_id: string`

        - `idp_connection_type: optional string or null`

      - `FederatedIdentityActor object`

        A federated external workload authenticated via a verified OIDC token.

        Carries the verified issuer, subject, and audience claims from the
        presented JWT.

        - `type: optional "federated_identity_actor"`

          default: federated_identity_actor

        - `issuer: string`

        - `subject: string`

        - `audience: optional array of string`

        - `ip_address: optional string or null`

        - `user_agent: optional string or null`

      - `FederatedActor object`

        An external identity asserted by a trusted provider — a cloud-provider
        gateway or a customer-registered federation issuer — acting without an
        Anthropic-provisioned account or service account.

        - `type: optional "federated_actor"`

          default: federated_actor

        - `provider: Aws or Azure or Gcp or Oidc`

          - `Aws object`

            Asserting party: the AWS account the organization is bound to.

            - `type: optional "aws"`

              default: aws

            - `account_id: string`

            - `signed_principal: string`

              The AWS-signed ARN of the IAM principal that requested the token.

          - `Azure object`

            Asserting party: the Azure subscription the organization is bound to.

            - `type: optional "azure"`

              default: azure

            - `subscription_id: string`

          - `Gcp object`

            Asserting party: the GCP project the organization is bound to.

            - `type: optional "gcp"`

              default: gcp

            - `project_number: string`

          - `Oidc object`

            Asserting party: a customer-registered OIDC federation issuer.

            - `type: optional "oidc"`

              default: oidc

            - `issuer: optional string or null`

              The federation issuer's URL. Null when the presented credential failed verification.

        - `ip_address: optional string or null`

        - `subject: optional string or null`

          The provider's verified identifier for the caller; its form depends on the provider.

        - `user_agent: optional string or null`

      - `AttestedDeviceActor object`

        An attested mobile device authenticated via Apple App Attest.

        - `type: optional "attested_device_actor"`

          default: attested_device_actor

        - `external_client_id: string`

        - `kid_hash: string`

        - `ip_address: optional string or null`

        - `user_agent: optional string or null`

    - `id: optional string`

      Unique identifier for the activity e.g. 'activity_abcd1234'

    - `created_at: optional string`

      When this activity occurred.

      format: date-time

    - `organization_id: optional string or null`

      Organization ID this activity is associated with

    - `organization_uuid: optional string or null`

      Organization UUID where the activity occurred. Null when the activity is not tied to an organization (for example, login and logout events or calls to the Compliance API).

    - `reason: optional string or null`

      Why the share was revoked.

    - `share_id: optional string or null`

  - `ClaudeSkillCreated object`

    Skill was created.

    For a skill that works as a plugin, claude_plugin_created is recorded
    instead.

    - `type: optional "claude_skill_created"`

      default: claude_skill_created

    - `actor: APIActor or UserActor or UnauthenticatedUserActor or 9 more`

      - `APIActor object`

        - `type: optional "api_actor"`

          default: api_actor

        - `api_key_id: string`

        - `ip_address: string`

        - `user_agent: string`

      - `UserActor object`

        - `type: optional "user_actor"`

          default: user_actor

        - `email_address: string`

          format: email

        - `ip_address: string`

        - `user_agent: string`

        - `user_id: string`

      - `UnauthenticatedUserActor object`

        - `type: optional "unauthenticated_user_actor"`

          default: unauthenticated_user_actor

        - `ip_address: string`

        - `user_agent: string`

        - `unauthenticated_email_address: optional string or null`

          format: email

      - `AnthropicActor object`

        - `type: optional "anthropic_actor"`

          default: anthropic_actor

        - `email_address: optional string or null`

          format: email

      - `SystemActor object`

        Automated background processing performed by Anthropic systems, acting
        without a user or customer credential.

        - `type: optional "system_actor"`

          default: system_actor

        - `service: optional string or null`

          Name of the automated process that performed the action, when known.

      - `AgentActor object`

        An agent acting under its own identity rather than a user's.

        - `type: optional "agent_actor"`

          default: agent_actor

        - `agent_id: string`

          The agent's ID, such as "cagt_01HX...".

      - `AdminAPIKeyActor object`

        - `type: optional "admin_api_key_actor"`

          default: admin_api_key_actor

        - `admin_api_key_id: string`

        - `ip_address: string`

        - `user_agent: string`

      - `ServiceAccountActor object`

        - `type: optional "service_account_actor"`

          default: service_account_actor

        - `ip_address: string`

        - `service_account_id: string`

        - `user_agent: string`

      - `ScimDirectorySyncActor object`

        - `type: optional "scim_directory_sync_actor"`

          default: scim_directory_sync_actor

        - `directory_id: string`

        - `workos_event_id: string`

        - `idp_connection_type: optional string or null`

      - `FederatedIdentityActor object`

        A federated external workload authenticated via a verified OIDC token.

        Carries the verified issuer, subject, and audience claims from the
        presented JWT.

        - `type: optional "federated_identity_actor"`

          default: federated_identity_actor

        - `issuer: string`

        - `subject: string`

        - `audience: optional array of string`

        - `ip_address: optional string or null`

        - `user_agent: optional string or null`

      - `FederatedActor object`

        An external identity asserted by a trusted provider — a cloud-provider
        gateway or a customer-registered federation issuer — acting without an
        Anthropic-provisioned account or service account.

        - `type: optional "federated_actor"`

          default: federated_actor

        - `provider: Aws or Azure or Gcp or Oidc`

          - `Aws object`

            Asserting party: the AWS account the organization is bound to.

            - `type: optional "aws"`

              default: aws

            - `account_id: string`

            - `signed_principal: string`

              The AWS-signed ARN of the IAM principal that requested the token.

          - `Azure object`

            Asserting party: the Azure subscription the organization is bound to.

            - `type: optional "azure"`

              default: azure

            - `subscription_id: string`

          - `Gcp object`

            Asserting party: the GCP project the organization is bound to.

            - `type: optional "gcp"`

              default: gcp

            - `project_number: string`

          - `Oidc object`

            Asserting party: a customer-registered OIDC federation issuer.

            - `type: optional "oidc"`

              default: oidc

            - `issuer: optional string or null`

              The federation issuer's URL. Null when the presented credential failed verification.

        - `ip_address: optional string or null`

        - `subject: optional string or null`

          The provider's verified identifier for the caller; its form depends on the provider.

        - `user_agent: optional string or null`

      - `AttestedDeviceActor object`

        An attested mobile device authenticated via Apple App Attest.

        - `type: optional "attested_device_actor"`

          default: attested_device_actor

        - `external_client_id: string`

        - `kid_hash: string`

        - `ip_address: optional string or null`

        - `user_agent: optional string or null`

    - `id: optional string`

      Unique identifier for the activity e.g. 'activity_abcd1234'

    - `created_at: optional string`

      When this activity occurred.

      format: date-time

    - `organization_id: optional string or null`

      Organization ID this activity is associated with

    - `organization_uuid: optional string or null`

      Organization UUID where the activity occurred. Null when the activity is not tied to an organization (for example, login and logout events or calls to the Compliance API).

    - `owner_user_id: optional string or null`

      The member who owns the skill; unset for an organization-owned skill.

    - `scope: optional "organization" or "personal" or "unspecified" or null`

      Whether the skill is the member's own or the organization's.

      - `"organization"`

      - `"personal"`

      - `"unspecified"`

    - `skill_id: optional string or null`

    - `skill_name: optional string or null`

    - `skill_version: optional string or null`

      Version of the skill that was created.

  - `ClaudeSkillDeleted object`

    Skill was deleted.

    For a skill that works as a plugin, claude_plugin_deleted is recorded
    instead.

    - `type: optional "claude_skill_deleted"`

      default: claude_skill_deleted

    - `actor: APIActor or UserActor or UnauthenticatedUserActor or 9 more`

      - `APIActor object`

        - `type: optional "api_actor"`

          default: api_actor

        - `api_key_id: string`

        - `ip_address: string`

        - `user_agent: string`

      - `UserActor object`

        - `type: optional "user_actor"`

          default: user_actor

        - `email_address: string`

          format: email

        - `ip_address: string`

        - `user_agent: string`

        - `user_id: string`

      - `UnauthenticatedUserActor object`

        - `type: optional "unauthenticated_user_actor"`

          default: unauthenticated_user_actor

        - `ip_address: string`

        - `user_agent: string`

        - `unauthenticated_email_address: optional string or null`

          format: email

      - `AnthropicActor object`

        - `type: optional "anthropic_actor"`

          default: anthropic_actor

        - `email_address: optional string or null`

          format: email

      - `SystemActor object`

        Automated background processing performed by Anthropic systems, acting
        without a user or customer credential.

        - `type: optional "system_actor"`

          default: system_actor

        - `service: optional string or null`

          Name of the automated process that performed the action, when known.

      - `AgentActor object`

        An agent acting under its own identity rather than a user's.

        - `type: optional "agent_actor"`

          default: agent_actor

        - `agent_id: string`

          The agent's ID, such as "cagt_01HX...".

      - `AdminAPIKeyActor object`

        - `type: optional "admin_api_key_actor"`

          default: admin_api_key_actor

        - `admin_api_key_id: string`

        - `ip_address: string`

        - `user_agent: string`

      - `ServiceAccountActor object`

        - `type: optional "service_account_actor"`

          default: service_account_actor

        - `ip_address: string`

        - `service_account_id: string`

        - `user_agent: string`

      - `ScimDirectorySyncActor object`

        - `type: optional "scim_directory_sync_actor"`

          default: scim_directory_sync_actor

        - `directory_id: string`

        - `workos_event_id: string`

        - `idp_connection_type: optional string or null`

      - `FederatedIdentityActor object`

        A federated external workload authenticated via a verified OIDC token.

        Carries the verified issuer, subject, and audience claims from the
        presented JWT.

        - `type: optional "federated_identity_actor"`

          default: federated_identity_actor

        - `issuer: string`

        - `subject: string`

        - `audience: optional array of string`

        - `ip_address: optional string or null`

        - `user_agent: optional string or null`

      - `FederatedActor object`

        An external identity asserted by a trusted provider — a cloud-provider
        gateway or a customer-registered federation issuer — acting without an
        Anthropic-provisioned account or service account.

        - `type: optional "federated_actor"`

          default: federated_actor

        - `provider: Aws or Azure or Gcp or Oidc`

          - `Aws object`

            Asserting party: the AWS account the organization is bound to.

            - `type: optional "aws"`

              default: aws

            - `account_id: string`

            - `signed_principal: string`

              The AWS-signed ARN of the IAM principal that requested the token.

          - `Azure object`

            Asserting party: the Azure subscription the organization is bound to.

            - `type: optional "azure"`

              default: azure

            - `subscription_id: string`

          - `Gcp object`

            Asserting party: the GCP project the organization is bound to.

            - `type: optional "gcp"`

              default: gcp

            - `project_number: string`

          - `Oidc object`

            Asserting party: a customer-registered OIDC federation issuer.

            - `type: optional "oidc"`

              default: oidc

            - `issuer: optional string or null`

              The federation issuer's URL. Null when the presented credential failed verification.

        - `ip_address: optional string or null`

        - `subject: optional string or null`

          The provider's verified identifier for the caller; its form depends on the provider.

        - `user_agent: optional string or null`

      - `AttestedDeviceActor object`

        An attested mobile device authenticated via Apple App Attest.

        - `type: optional "attested_device_actor"`

          default: attested_device_actor

        - `external_client_id: string`

        - `kid_hash: string`

        - `ip_address: optional string or null`

        - `user_agent: optional string or null`

    - `id: optional string`

      Unique identifier for the activity e.g. 'activity_abcd1234'

    - `created_at: optional string`

      When this activity occurred.

      format: date-time

    - `deleted_version_ids: optional array of string`

    - `organization_id: optional string or null`

      Organization ID this activity is associated with

    - `organization_uuid: optional string or null`

      Organization UUID where the activity occurred. Null when the activity is not tied to an organization (for example, login and logout events or calls to the Compliance API).

    - `owner_user_id: optional string or null`

      The member who owns the skill; unset for an organization-owned skill.

    - `scope: optional "organization" or "personal" or "unspecified" or null`

      Whether the skill is the member's own or the organization's.

      - `"organization"`

      - `"personal"`

      - `"unspecified"`

    - `skill_id: optional string or null`

    - `skill_name: optional string or null`

    - `skill_version: optional string or null`

      Latest version of the skill when it was deleted.

    - `versions_deleted: optional number or null`

      Set when the deletion removed the skill's versions in the same request (the public API's cascading skill delete): one consolidated record of what went with the skill, reconcilable against earlier version-created records, rather than one version-deleted activity per row. versions_deleted is the exact count; deleted_version_ids lists at most the newest 1000 (truncated when versions_deleted exceeds its length).

  - `ClaudeSkillDisabled object`

    User disabled a skill for their account.

    For a skill that works as a plugin, claude_plugin_disabled is recorded
    instead.

    - `type: optional "claude_skill_disabled"`

      default: claude_skill_disabled

    - `actor: APIActor or UserActor or UnauthenticatedUserActor or 9 more`

      - `APIActor object`

        - `type: optional "api_actor"`

          default: api_actor

        - `api_key_id: string`

        - `ip_address: string`

        - `user_agent: string`

      - `UserActor object`

        - `type: optional "user_actor"`

          default: user_actor

        - `email_address: string`

          format: email

        - `ip_address: string`

        - `user_agent: string`

        - `user_id: string`

      - `UnauthenticatedUserActor object`

        - `type: optional "unauthenticated_user_actor"`

          default: unauthenticated_user_actor

        - `ip_address: string`

        - `user_agent: string`

        - `unauthenticated_email_address: optional string or null`

          format: email

      - `AnthropicActor object`

        - `type: optional "anthropic_actor"`

          default: anthropic_actor

        - `email_address: optional string or null`

          format: email

      - `SystemActor object`

        Automated background processing performed by Anthropic systems, acting
        without a user or customer credential.

        - `type: optional "system_actor"`

          default: system_actor

        - `service: optional string or null`

          Name of the automated process that performed the action, when known.

      - `AgentActor object`

        An agent acting under its own identity rather than a user's.

        - `type: optional "agent_actor"`

          default: agent_actor

        - `agent_id: string`

          The agent's ID, such as "cagt_01HX...".

      - `AdminAPIKeyActor object`

        - `type: optional "admin_api_key_actor"`

          default: admin_api_key_actor

        - `admin_api_key_id: string`

        - `ip_address: string`

        - `user_agent: string`

      - `ServiceAccountActor object`

        - `type: optional "service_account_actor"`

          default: service_account_actor

        - `ip_address: string`

        - `service_account_id: string`

        - `user_agent: string`

      - `ScimDirectorySyncActor object`

        - `type: optional "scim_directory_sync_actor"`

          default: scim_directory_sync_actor

        - `directory_id: string`

        - `workos_event_id: string`

        - `idp_connection_type: optional string or null`

      - `FederatedIdentityActor object`

        A federated external workload authenticated via a verified OIDC token.

        Carries the verified issuer, subject, and audience claims from the
        presented JWT.

        - `type: optional "federated_identity_actor"`

          default: federated_identity_actor

        - `issuer: string`

        - `subject: string`

        - `audience: optional array of string`

        - `ip_address: optional string or null`

        - `user_agent: optional string or null`

      - `FederatedActor object`

        An external identity asserted by a trusted provider — a cloud-provider
        gateway or a customer-registered federation issuer — acting without an
        Anthropic-provisioned account or service account.

        - `type: optional "federated_actor"`

          default: federated_actor

        - `provider: Aws or Azure or Gcp or Oidc`

          - `Aws object`

            Asserting party: the AWS account the organization is bound to.

            - `type: optional "aws"`

              default: aws

            - `account_id: string`

            - `signed_principal: string`

              The AWS-signed ARN of the IAM principal that requested the token.

          - `Azure object`

            Asserting party: the Azure subscription the organization is bound to.

            - `type: optional "azure"`

              default: azure

            - `subscription_id: string`

          - `Gcp object`

            Asserting party: the GCP project the organization is bound to.

            - `type: optional "gcp"`

              default: gcp

            - `project_number: string`

          - `Oidc object`

            Asserting party: a customer-registered OIDC federation issuer.

            - `type: optional "oidc"`

              default: oidc

            - `issuer: optional string or null`

              The federation issuer's URL. Null when the presented credential failed verification.

        - `ip_address: optional string or null`

        - `subject: optional string or null`

          The provider's verified identifier for the caller; its form depends on the provider.

        - `user_agent: optional string or null`

      - `AttestedDeviceActor object`

        An attested mobile device authenticated via Apple App Attest.

        - `type: optional "attested_device_actor"`

          default: attested_device_actor

        - `external_client_id: string`

        - `kid_hash: string`

        - `ip_address: optional string or null`

        - `user_agent: optional string or null`

    - `id: optional string`

      Unique identifier for the activity e.g. 'activity_abcd1234'

    - `created_at: optional string`

      When this activity occurred.

      format: date-time

    - `organization_id: optional string or null`

      Organization ID this activity is associated with

    - `organization_uuid: optional string or null`

      Organization UUID where the activity occurred. Null when the activity is not tied to an organization (for example, login and logout events or calls to the Compliance API).

    - `skill_id: optional string or null`

    - `skill_name: optional string or null`

  - `ClaudeSkillEnabled object`

    User enabled a skill for their account.

    For a skill that works as a plugin, claude_plugin_enabled is recorded
    instead.

    - `type: optional "claude_skill_enabled"`

      default: claude_skill_enabled

    - `actor: APIActor or UserActor or UnauthenticatedUserActor or 9 more`

      - `APIActor object`

        - `type: optional "api_actor"`

          default: api_actor

        - `api_key_id: string`

        - `ip_address: string`

        - `user_agent: string`

      - `UserActor object`

        - `type: optional "user_actor"`

          default: user_actor

        - `email_address: string`

          format: email

        - `ip_address: string`

        - `user_agent: string`

        - `user_id: string`

      - `UnauthenticatedUserActor object`

        - `type: optional "unauthenticated_user_actor"`

          default: unauthenticated_user_actor

        - `ip_address: string`

        - `user_agent: string`

        - `unauthenticated_email_address: optional string or null`

          format: email

      - `AnthropicActor object`

        - `type: optional "anthropic_actor"`

          default: anthropic_actor

        - `email_address: optional string or null`

          format: email

      - `SystemActor object`

        Automated background processing performed by Anthropic systems, acting
        without a user or customer credential.

        - `type: optional "system_actor"`

          default: system_actor

        - `service: optional string or null`

          Name of the automated process that performed the action, when known.

      - `AgentActor object`

        An agent acting under its own identity rather than a user's.

        - `type: optional "agent_actor"`

          default: agent_actor

        - `agent_id: string`

          The agent's ID, such as "cagt_01HX...".

      - `AdminAPIKeyActor object`

        - `type: optional "admin_api_key_actor"`

          default: admin_api_key_actor

        - `admin_api_key_id: string`

        - `ip_address: string`

        - `user_agent: string`

      - `ServiceAccountActor object`

        - `type: optional "service_account_actor"`

          default: service_account_actor

        - `ip_address: string`

        - `service_account_id: string`

        - `user_agent: string`

      - `ScimDirectorySyncActor object`

        - `type: optional "scim_directory_sync_actor"`

          default: scim_directory_sync_actor

        - `directory_id: string`

        - `workos_event_id: string`

        - `idp_connection_type: optional string or null`

      - `FederatedIdentityActor object`

        A federated external workload authenticated via a verified OIDC token.

        Carries the verified issuer, subject, and audience claims from the
        presented JWT.

        - `type: optional "federated_identity_actor"`

          default: federated_identity_actor

        - `issuer: string`

        - `subject: string`

        - `audience: optional array of string`

        - `ip_address: optional string or null`

        - `user_agent: optional string or null`

      - `FederatedActor object`

        An external identity asserted by a trusted provider — a cloud-provider
        gateway or a customer-registered federation issuer — acting without an
        Anthropic-provisioned account or service account.

        - `type: optional "federated_actor"`

          default: federated_actor

        - `provider: Aws or Azure or Gcp or Oidc`

          - `Aws object`

            Asserting party: the AWS account the organization is bound to.

            - `type: optional "aws"`

              default: aws

            - `account_id: string`

            - `signed_principal: string`

              The AWS-signed ARN of the IAM principal that requested the token.

          - `Azure object`

            Asserting party: the Azure subscription the organization is bound to.

            - `type: optional "azure"`

              default: azure

            - `subscription_id: string`

          - `Gcp object`

            Asserting party: the GCP project the organization is bound to.

            - `type: optional "gcp"`

              default: gcp

            - `project_number: string`

          - `Oidc object`

            Asserting party: a customer-registered OIDC federation issuer.

            - `type: optional "oidc"`

              default: oidc

            - `issuer: optional string or null`

              The federation issuer's URL. Null when the presented credential failed verification.

        - `ip_address: optional string or null`

        - `subject: optional string or null`

          The provider's verified identifier for the caller; its form depends on the provider.

        - `user_agent: optional string or null`

      - `AttestedDeviceActor object`

        An attested mobile device authenticated via Apple App Attest.

        - `type: optional "attested_device_actor"`

          default: attested_device_actor

        - `external_client_id: string`

        - `kid_hash: string`

        - `ip_address: optional string or null`

        - `user_agent: optional string or null`

    - `id: optional string`

      Unique identifier for the activity e.g. 'activity_abcd1234'

    - `created_at: optional string`

      When this activity occurred.

      format: date-time

    - `organization_id: optional string or null`

      Organization ID this activity is associated with

    - `organization_uuid: optional string or null`

      Organization UUID where the activity occurred. Null when the activity is not tied to an organization (for example, login and logout events or calls to the Compliance API).

    - `skill_id: optional string or null`

    - `skill_name: optional string or null`

  - `ClaudeSkillReplaced object`

    Skill was replaced.

    For a skill that works as a plugin, claude_plugin_version_created is
    recorded instead.

    - `type: optional "claude_skill_replaced"`

      default: claude_skill_replaced

    - `actor: APIActor or UserActor or UnauthenticatedUserActor or 9 more`

      - `APIActor object`

        - `type: optional "api_actor"`

          default: api_actor

        - `api_key_id: string`

        - `ip_address: string`

        - `user_agent: string`

      - `UserActor object`

        - `type: optional "user_actor"`

          default: user_actor

        - `email_address: string`

          format: email

        - `ip_address: string`

        - `user_agent: string`

        - `user_id: string`

      - `UnauthenticatedUserActor object`

        - `type: optional "unauthenticated_user_actor"`

          default: unauthenticated_user_actor

        - `ip_address: string`

        - `user_agent: string`

        - `unauthenticated_email_address: optional string or null`

          format: email

      - `AnthropicActor object`

        - `type: optional "anthropic_actor"`

          default: anthropic_actor

        - `email_address: optional string or null`

          format: email

      - `SystemActor object`

        Automated background processing performed by Anthropic systems, acting
        without a user or customer credential.

        - `type: optional "system_actor"`

          default: system_actor

        - `service: optional string or null`

          Name of the automated process that performed the action, when known.

      - `AgentActor object`

        An agent acting under its own identity rather than a user's.

        - `type: optional "agent_actor"`

          default: agent_actor

        - `agent_id: string`

          The agent's ID, such as "cagt_01HX...".

      - `AdminAPIKeyActor object`

        - `type: optional "admin_api_key_actor"`

          default: admin_api_key_actor

        - `admin_api_key_id: string`

        - `ip_address: string`

        - `user_agent: string`

      - `ServiceAccountActor object`

        - `type: optional "service_account_actor"`

          default: service_account_actor

        - `ip_address: string`

        - `service_account_id: string`

        - `user_agent: string`

      - `ScimDirectorySyncActor object`

        - `type: optional "scim_directory_sync_actor"`

          default: scim_directory_sync_actor

        - `directory_id: string`

        - `workos_event_id: string`

        - `idp_connection_type: optional string or null`

      - `FederatedIdentityActor object`

        A federated external workload authenticated via a verified OIDC token.

        Carries the verified issuer, subject, and audience claims from the
        presented JWT.

        - `type: optional "federated_identity_actor"`

          default: federated_identity_actor

        - `issuer: string`

        - `subject: string`

        - `audience: optional array of string`

        - `ip_address: optional string or null`

        - `user_agent: optional string or null`

      - `FederatedActor object`

        An external identity asserted by a trusted provider — a cloud-provider
        gateway or a customer-registered federation issuer — acting without an
        Anthropic-provisioned account or service account.

        - `type: optional "federated_actor"`

          default: federated_actor

        - `provider: Aws or Azure or Gcp or Oidc`

          - `Aws object`

            Asserting party: the AWS account the organization is bound to.

            - `type: optional "aws"`

              default: aws

            - `account_id: string`

            - `signed_principal: string`

              The AWS-signed ARN of the IAM principal that requested the token.

          - `Azure object`

            Asserting party: the Azure subscription the organization is bound to.

            - `type: optional "azure"`

              default: azure

            - `subscription_id: string`

          - `Gcp object`

            Asserting party: the GCP project the organization is bound to.

            - `type: optional "gcp"`

              default: gcp

            - `project_number: string`

          - `Oidc object`

            Asserting party: a customer-registered OIDC federation issuer.

            - `type: optional "oidc"`

              default: oidc

            - `issuer: optional string or null`

              The federation issuer's URL. Null when the presented credential failed verification.

        - `ip_address: optional string or null`

        - `subject: optional string or null`

          The provider's verified identifier for the caller; its form depends on the provider.

        - `user_agent: optional string or null`

      - `AttestedDeviceActor object`

        An attested mobile device authenticated via Apple App Attest.

        - `type: optional "attested_device_actor"`

          default: attested_device_actor

        - `external_client_id: string`

        - `kid_hash: string`

        - `ip_address: optional string or null`

        - `user_agent: optional string or null`

    - `id: optional string`

      Unique identifier for the activity e.g. 'activity_abcd1234'

    - `created_at: optional string`

      When this activity occurred.

      format: date-time

    - `organization_id: optional string or null`

      Organization ID this activity is associated with

    - `organization_uuid: optional string or null`

      Organization UUID where the activity occurred. Null when the activity is not tied to an organization (for example, login and logout events or calls to the Compliance API).

    - `owner_user_id: optional string or null`

      The member who owns the skill; unset for an organization-owned skill.

    - `scope: optional "organization" or "personal" or "unspecified" or null`

      Whether the skill is the member's own or the organization's.

      - `"organization"`

      - `"personal"`

      - `"unspecified"`

    - `skill_id: optional string or null`

    - `skill_name: optional string or null`

    - `skill_version: optional string or null`

      Version of the skill after it was replaced.

  - `ClaudeSkillSecurityScanCompleted object`

    A security scan of a skill completed and produced a verdict.

    For a skill that works as a plugin, claude_plugin_security_scan_completed
    is recorded instead.

    - `type: optional "claude_skill_security_scan_completed"`

      default: claude_skill_security_scan_completed

    - `actor: APIActor or UserActor or UnauthenticatedUserActor or 9 more`

      - `APIActor object`

        - `type: optional "api_actor"`

          default: api_actor

        - `api_key_id: string`

        - `ip_address: string`

        - `user_agent: string`

      - `UserActor object`

        - `type: optional "user_actor"`

          default: user_actor

        - `email_address: string`

          format: email

        - `ip_address: string`

        - `user_agent: string`

        - `user_id: string`

      - `UnauthenticatedUserActor object`

        - `type: optional "unauthenticated_user_actor"`

          default: unauthenticated_user_actor

        - `ip_address: string`

        - `user_agent: string`

        - `unauthenticated_email_address: optional string or null`

          format: email

      - `AnthropicActor object`

        - `type: optional "anthropic_actor"`

          default: anthropic_actor

        - `email_address: optional string or null`

          format: email

      - `SystemActor object`

        Automated background processing performed by Anthropic systems, acting
        without a user or customer credential.

        - `type: optional "system_actor"`

          default: system_actor

        - `service: optional string or null`

          Name of the automated process that performed the action, when known.

      - `AgentActor object`

        An agent acting under its own identity rather than a user's.

        - `type: optional "agent_actor"`

          default: agent_actor

        - `agent_id: string`

          The agent's ID, such as "cagt_01HX...".

      - `AdminAPIKeyActor object`

        - `type: optional "admin_api_key_actor"`

          default: admin_api_key_actor

        - `admin_api_key_id: string`

        - `ip_address: string`

        - `user_agent: string`

      - `ServiceAccountActor object`

        - `type: optional "service_account_actor"`

          default: service_account_actor

        - `ip_address: string`

        - `service_account_id: string`

        - `user_agent: string`

      - `ScimDirectorySyncActor object`

        - `type: optional "scim_directory_sync_actor"`

          default: scim_directory_sync_actor

        - `directory_id: string`

        - `workos_event_id: string`

        - `idp_connection_type: optional string or null`

      - `FederatedIdentityActor object`

        A federated external workload authenticated via a verified OIDC token.

        Carries the verified issuer, subject, and audience claims from the
        presented JWT.

        - `type: optional "federated_identity_actor"`

          default: federated_identity_actor

        - `issuer: string`

        - `subject: string`

        - `audience: optional array of string`

        - `ip_address: optional string or null`

        - `user_agent: optional string or null`

      - `FederatedActor object`

        An external identity asserted by a trusted provider — a cloud-provider
        gateway or a customer-registered federation issuer — acting without an
        Anthropic-provisioned account or service account.

        - `type: optional "federated_actor"`

          default: federated_actor

        - `provider: Aws or Azure or Gcp or Oidc`

          - `Aws object`

            Asserting party: the AWS account the organization is bound to.

            - `type: optional "aws"`

              default: aws

            - `account_id: string`

            - `signed_principal: string`

              The AWS-signed ARN of the IAM principal that requested the token.

          - `Azure object`

            Asserting party: the Azure subscription the organization is bound to.

            - `type: optional "azure"`

              default: azure

            - `subscription_id: string`

          - `Gcp object`

            Asserting party: the GCP project the organization is bound to.

            - `type: optional "gcp"`

              default: gcp

            - `project_number: string`

          - `Oidc object`

            Asserting party: a customer-registered OIDC federation issuer.

            - `type: optional "oidc"`

              default: oidc

            - `issuer: optional string or null`

              The federation issuer's URL. Null when the presented credential failed verification.

        - `ip_address: optional string or null`

        - `subject: optional string or null`

          The provider's verified identifier for the caller; its form depends on the provider.

        - `user_agent: optional string or null`

      - `AttestedDeviceActor object`

        An attested mobile device authenticated via Apple App Attest.

        - `type: optional "attested_device_actor"`

          default: attested_device_actor

        - `external_client_id: string`

        - `kid_hash: string`

        - `ip_address: optional string or null`

        - `user_agent: optional string or null`

    - `scan_id: string`

      Identifier of the security scan.

    - `verdict: "fail" or "pass" or "unknown" or 2 more`

      Verdict the scan produced.

      - `"fail"`

      - `"pass"`

      - `"unknown"`

      - `"unspecified"`

      - `"warn"`

    - `id: optional string`

      Unique identifier for the activity e.g. 'activity_abcd1234'

    - `created_at: optional string`

      When this activity occurred.

      format: date-time

    - `organization_id: optional string or null`

      Organization ID this activity is associated with

    - `organization_uuid: optional string or null`

      Organization UUID where the activity occurred. Null when the activity is not tied to an organization (for example, login and logout events or calls to the Compliance API).

    - `skill_id: optional string or null`

      Identifier of the skill that was scanned.

    - `skill_name: optional string or null`

      Name of the skill that was scanned.

    - `skill_version: optional string or null`

      Version of the skill that was scanned.

  - `SlackWorkspaceClaimRevoked object`

    A Slack workspace or Enterprise Grid organization was disconnected from the organization for Claude in Slack.

    - `type: optional "slack_workspace_claim_revoked"`

      default: slack_workspace_claim_revoked

    - `actor: APIActor or UserActor or UnauthenticatedUserActor or 9 more`

      - `APIActor object`

        - `type: optional "api_actor"`

          default: api_actor

        - `api_key_id: string`

        - `ip_address: string`

        - `user_agent: string`

      - `UserActor object`

        - `type: optional "user_actor"`

          default: user_actor

        - `email_address: string`

          format: email

        - `ip_address: string`

        - `user_agent: string`

        - `user_id: string`

      - `UnauthenticatedUserActor object`

        - `type: optional "unauthenticated_user_actor"`

          default: unauthenticated_user_actor

        - `ip_address: string`

        - `user_agent: string`

        - `unauthenticated_email_address: optional string or null`

          format: email

      - `AnthropicActor object`

        - `type: optional "anthropic_actor"`

          default: anthropic_actor

        - `email_address: optional string or null`

          format: email

      - `SystemActor object`

        Automated background processing performed by Anthropic systems, acting
        without a user or customer credential.

        - `type: optional "system_actor"`

          default: system_actor

        - `service: optional string or null`

          Name of the automated process that performed the action, when known.

      - `AgentActor object`

        An agent acting under its own identity rather than a user's.

        - `type: optional "agent_actor"`

          default: agent_actor

        - `agent_id: string`

          The agent's ID, such as "cagt_01HX...".

      - `AdminAPIKeyActor object`

        - `type: optional "admin_api_key_actor"`

          default: admin_api_key_actor

        - `admin_api_key_id: string`

        - `ip_address: string`

        - `user_agent: string`

      - `ServiceAccountActor object`

        - `type: optional "service_account_actor"`

          default: service_account_actor

        - `ip_address: string`

        - `service_account_id: string`

        - `user_agent: string`

      - `ScimDirectorySyncActor object`

        - `type: optional "scim_directory_sync_actor"`

          default: scim_directory_sync_actor

        - `directory_id: string`

        - `workos_event_id: string`

        - `idp_connection_type: optional string or null`

      - `FederatedIdentityActor object`

        A federated external workload authenticated via a verified OIDC token.

        Carries the verified issuer, subject, and audience claims from the
        presented JWT.

        - `type: optional "federated_identity_actor"`

          default: federated_identity_actor

        - `issuer: string`

        - `subject: string`

        - `audience: optional array of string`

        - `ip_address: optional string or null`

        - `user_agent: optional string or null`

      - `FederatedActor object`

        An external identity asserted by a trusted provider — a cloud-provider
        gateway or a customer-registered federation issuer — acting without an
        Anthropic-provisioned account or service account.

        - `type: optional "federated_actor"`

          default: federated_actor

        - `provider: Aws or Azure or Gcp or Oidc`

          - `Aws object`

            Asserting party: the AWS account the organization is bound to.

            - `type: optional "aws"`

              default: aws

            - `account_id: string`

            - `signed_principal: string`

              The AWS-signed ARN of the IAM principal that requested the token.

          - `Azure object`

            Asserting party: the Azure subscription the organization is bound to.

            - `type: optional "azure"`

              default: azure

            - `subscription_id: string`

          - `Gcp object`

            Asserting party: the GCP project the organization is bound to.

            - `type: optional "gcp"`

              default: gcp

            - `project_number: string`

          - `Oidc object`

            Asserting party: a customer-registered OIDC federation issuer.

            - `type: optional "oidc"`

              default: oidc

            - `issuer: optional string or null`

              The federation issuer's URL. Null when the presented credential failed verification.

        - `ip_address: optional string or null`

        - `subject: optional string or null`

          The provider's verified identifier for the caller; its form depends on the provider.

        - `user_agent: optional string or null`

      - `AttestedDeviceActor object`

        An attested mobile device authenticated via Apple App Attest.

        - `type: optional "attested_device_actor"`

          default: attested_device_actor

        - `external_client_id: string`

        - `kid_hash: string`

        - `ip_address: optional string or null`

        - `user_agent: optional string or null`

    - `slack_team_id: string`

      Claim subject: a Slack team id for scope 'workspace', or an Enterprise Grid org id for scope 'enterprise_grid'. Use the scope field to tell which — never the value's prefix (legacy workspaces exist with E-prefixed team ids)

    - `id: optional string`

      Unique identifier for the activity e.g. 'activity_abcd1234'

    - `created_at: optional string`

      When this activity occurred.

      format: date-time

    - `organization_id: optional string or null`

      Organization ID this activity is associated with

    - `organization_uuid: optional string or null`

      Organization UUID where the activity occurred. Null when the activity is not tied to an organization (for example, login and logout events or calls to the Compliance API).

    - `scope: optional string or null`

      Blast radius of the revocation: 'workspace' for one Slack workspace, 'enterprise_grid' for every workspace in a Slack Enterprise Grid organization

  - `SlackWorkspaceClaimed object`

    A Slack workspace or Enterprise Grid organization was connected to the organization for Claude in Slack.

    - `type: optional "slack_workspace_claimed"`

      default: slack_workspace_claimed

    - `actor: APIActor or UserActor or UnauthenticatedUserActor or 9 more`

      - `APIActor object`

        - `type: optional "api_actor"`

          default: api_actor

        - `api_key_id: string`

        - `ip_address: string`

        - `user_agent: string`

      - `UserActor object`

        - `type: optional "user_actor"`

          default: user_actor

        - `email_address: string`

          format: email

        - `ip_address: string`

        - `user_agent: string`

        - `user_id: string`

      - `UnauthenticatedUserActor object`

        - `type: optional "unauthenticated_user_actor"`

          default: unauthenticated_user_actor

        - `ip_address: string`

        - `user_agent: string`

        - `unauthenticated_email_address: optional string or null`

          format: email

      - `AnthropicActor object`

        - `type: optional "anthropic_actor"`

          default: anthropic_actor

        - `email_address: optional string or null`

          format: email

      - `SystemActor object`

        Automated background processing performed by Anthropic systems, acting
        without a user or customer credential.

        - `type: optional "system_actor"`

          default: system_actor

        - `service: optional string or null`

          Name of the automated process that performed the action, when known.

      - `AgentActor object`

        An agent acting under its own identity rather than a user's.

        - `type: optional "agent_actor"`

          default: agent_actor

        - `agent_id: string`

          The agent's ID, such as "cagt_01HX...".

      - `AdminAPIKeyActor object`

        - `type: optional "admin_api_key_actor"`

          default: admin_api_key_actor

        - `admin_api_key_id: string`

        - `ip_address: string`

        - `user_agent: string`

      - `ServiceAccountActor object`

        - `type: optional "service_account_actor"`

          default: service_account_actor

        - `ip_address: string`

        - `service_account_id: string`

        - `user_agent: string`

      - `ScimDirectorySyncActor object`

        - `type: optional "scim_directory_sync_actor"`

          default: scim_directory_sync_actor

        - `directory_id: string`

        - `workos_event_id: string`

        - `idp_connection_type: optional string or null`

      - `FederatedIdentityActor object`

        A federated external workload authenticated via a verified OIDC token.

        Carries the verified issuer, subject, and audience claims from the
        presented JWT.

        - `type: optional "federated_identity_actor"`

          default: federated_identity_actor

        - `issuer: string`

        - `subject: string`

        - `audience: optional array of string`

        - `ip_address: optional string or null`

        - `user_agent: optional string or null`

      - `FederatedActor object`

        An external identity asserted by a trusted provider — a cloud-provider
        gateway or a customer-registered federation issuer — acting without an
        Anthropic-provisioned account or service account.

        - `type: optional "federated_actor"`

          default: federated_actor

        - `provider: Aws or Azure or Gcp or Oidc`

          - `Aws object`

            Asserting party: the AWS account the organization is bound to.

            - `type: optional "aws"`

              default: aws

            - `account_id: string`

            - `signed_principal: string`

              The AWS-signed ARN of the IAM principal that requested the token.

          - `Azure object`

            Asserting party: the Azure subscription the organization is bound to.

            - `type: optional "azure"`

              default: azure

            - `subscription_id: string`

          - `Gcp object`

            Asserting party: the GCP project the organization is bound to.

            - `type: optional "gcp"`

              default: gcp

            - `project_number: string`

          - `Oidc object`

            Asserting party: a customer-registered OIDC federation issuer.

            - `type: optional "oidc"`

              default: oidc

            - `issuer: optional string or null`

              The federation issuer's URL. Null when the presented credential failed verification.

        - `ip_address: optional string or null`

        - `subject: optional string or null`

          The provider's verified identifier for the caller; its form depends on the provider.

        - `user_agent: optional string or null`

      - `AttestedDeviceActor object`

        An attested mobile device authenticated via Apple App Attest.

        - `type: optional "attested_device_actor"`

          default: attested_device_actor

        - `external_client_id: string`

        - `kid_hash: string`

        - `ip_address: optional string or null`

        - `user_agent: optional string or null`

    - `slack_team_id: string`

      Claim subject: a Slack team id for scope 'workspace', or an Enterprise Grid org id for scope 'enterprise_grid'. Use the scope field to tell which — never the value's prefix (legacy workspaces exist with E-prefixed team ids)

    - `id: optional string`

      Unique identifier for the activity e.g. 'activity_abcd1234'

    - `created_at: optional string`

      When this activity occurred.

      format: date-time

    - `organization_id: optional string or null`

      Organization ID this activity is associated with

    - `organization_uuid: optional string or null`

      Organization UUID where the activity occurred. Null when the activity is not tied to an organization (for example, login and logout events or calls to the Compliance API).

    - `scope: optional string or null`

      Blast radius of the claim: 'workspace' for one Slack workspace, 'enterprise_grid' for every workspace in a Slack Enterprise Grid organization

  - `SocialLoginSucceeded object`

    A user successfully signed in with a social identity provider (Google, Apple, or Microsoft).

    - `type: optional "social_login_succeeded"`

      default: social_login_succeeded

    - `actor: APIActor or UserActor or UnauthenticatedUserActor or 9 more`

      - `APIActor object`

        - `type: optional "api_actor"`

          default: api_actor

        - `api_key_id: string`

        - `ip_address: string`

        - `user_agent: string`

      - `UserActor object`

        - `type: optional "user_actor"`

          default: user_actor

        - `email_address: string`

          format: email

        - `ip_address: string`

        - `user_agent: string`

        - `user_id: string`

      - `UnauthenticatedUserActor object`

        - `type: optional "unauthenticated_user_actor"`

          default: unauthenticated_user_actor

        - `ip_address: string`

        - `user_agent: string`

        - `unauthenticated_email_address: optional string or null`

          format: email

      - `AnthropicActor object`

        - `type: optional "anthropic_actor"`

          default: anthropic_actor

        - `email_address: optional string or null`

          format: email

      - `SystemActor object`

        Automated background processing performed by Anthropic systems, acting
        without a user or customer credential.

        - `type: optional "system_actor"`

          default: system_actor

        - `service: optional string or null`

          Name of the automated process that performed the action, when known.

      - `AgentActor object`

        An agent acting under its own identity rather than a user's.

        - `type: optional "agent_actor"`

          default: agent_actor

        - `agent_id: string`

          The agent's ID, such as "cagt_01HX...".

      - `AdminAPIKeyActor object`

        - `type: optional "admin_api_key_actor"`

          default: admin_api_key_actor

        - `admin_api_key_id: string`

        - `ip_address: string`

        - `user_agent: string`

      - `ServiceAccountActor object`

        - `type: optional "service_account_actor"`

          default: service_account_actor

        - `ip_address: string`

        - `service_account_id: string`

        - `user_agent: string`

      - `ScimDirectorySyncActor object`

        - `type: optional "scim_directory_sync_actor"`

          default: scim_directory_sync_actor

        - `directory_id: string`

        - `workos_event_id: string`

        - `idp_connection_type: optional string or null`

      - `FederatedIdentityActor object`

        A federated external workload authenticated via a verified OIDC token.

        Carries the verified issuer, subject, and audience claims from the
        presented JWT.

        - `type: optional "federated_identity_actor"`

          default: federated_identity_actor

        - `issuer: string`

        - `subject: string`

        - `audience: optional array of string`

        - `ip_address: optional string or null`

        - `user_agent: optional string or null`

      - `FederatedActor object`

        An external identity asserted by a trusted provider — a cloud-provider
        gateway or a customer-registered federation issuer — acting without an
        Anthropic-provisioned account or service account.

        - `type: optional "federated_actor"`

          default: federated_actor

        - `provider: Aws or Azure or Gcp or Oidc`

          - `Aws object`

            Asserting party: the AWS account the organization is bound to.

            - `type: optional "aws"`

              default: aws

            - `account_id: string`

            - `signed_principal: string`

              The AWS-signed ARN of the IAM principal that requested the token.

          - `Azure object`

            Asserting party: the Azure subscription the organization is bound to.

            - `type: optional "azure"`

              default: azure

            - `subscription_id: string`

          - `Gcp object`

            Asserting party: the GCP project the organization is bound to.

            - `type: optional "gcp"`

              default: gcp

            - `project_number: string`

          - `Oidc object`

            Asserting party: a customer-registered OIDC federation issuer.

            - `type: optional "oidc"`

              default: oidc

            - `issuer: optional string or null`

              The federation issuer's URL. Null when the presented credential failed verification.

        - `ip_address: optional string or null`

        - `subject: optional string or null`

          The provider's verified identifier for the caller; its form depends on the provider.

        - `user_agent: optional string or null`

      - `AttestedDeviceActor object`

        An attested mobile device authenticated via Apple App Attest.

        - `type: optional "attested_device_actor"`

          default: attested_device_actor

        - `external_client_id: string`

        - `kid_hash: string`

        - `ip_address: optional string or null`

        - `user_agent: optional string or null`

    - `provider: "apple" or "google" or "microsoft" or "unspecified"`

      The social identity provider the user signed in with: "google", "apple", or "microsoft".

      - `"apple"`

      - `"google"`

      - `"microsoft"`

      - `"unspecified"`

    - `id: optional string`

      Unique identifier for the activity e.g. 'activity_abcd1234'

    - `auth_method: optional "social" or "unspecified" or null`

      The method the user used to authenticate. May be absent on activities recorded before this field was introduced.

      - `"social"`

      - `"unspecified"`

    - `created_at: optional string`

      When this activity occurred.

      format: date-time

    - `mfa_method: optional "not_used" or "unspecified" or null`

      The second authentication factor performed during this login, if any. `null` when the second-factor status is not recorded on this event — for example, when authentication was delegated to an external identity provider and any second factor is not visible to Anthropic, or when this event is one step of a multistep login whose MFA is reported on another activity. May be absent on activities recorded before this field was introduced.

      - `"not_used"`

      - `"unspecified"`

    - `organization_id: optional string or null`

      Organization ID this activity is associated with

    - `organization_uuid: optional string or null`

      Organization UUID where the activity occurred. Null when the activity is not tied to an organization (for example, login and logout events or calls to the Compliance API).

  - `StepUpAuthenticationFailed object`

    An additional identity check failed.

    - `type: optional "step_up_authentication_failed"`

      default: step_up_authentication_failed

    - `actor: APIActor or UserActor or UnauthenticatedUserActor or 9 more`

      - `APIActor object`

        - `type: optional "api_actor"`

          default: api_actor

        - `api_key_id: string`

        - `ip_address: string`

        - `user_agent: string`

      - `UserActor object`

        - `type: optional "user_actor"`

          default: user_actor

        - `email_address: string`

          format: email

        - `ip_address: string`

        - `user_agent: string`

        - `user_id: string`

      - `UnauthenticatedUserActor object`

        - `type: optional "unauthenticated_user_actor"`

          default: unauthenticated_user_actor

        - `ip_address: string`

        - `user_agent: string`

        - `unauthenticated_email_address: optional string or null`

          format: email

      - `AnthropicActor object`

        - `type: optional "anthropic_actor"`

          default: anthropic_actor

        - `email_address: optional string or null`

          format: email

      - `SystemActor object`

        Automated background processing performed by Anthropic systems, acting
        without a user or customer credential.

        - `type: optional "system_actor"`

          default: system_actor

        - `service: optional string or null`

          Name of the automated process that performed the action, when known.

      - `AgentActor object`

        An agent acting under its own identity rather than a user's.

        - `type: optional "agent_actor"`

          default: agent_actor

        - `agent_id: string`

          The agent's ID, such as "cagt_01HX...".

      - `AdminAPIKeyActor object`

        - `type: optional "admin_api_key_actor"`

          default: admin_api_key_actor

        - `admin_api_key_id: string`

        - `ip_address: string`

        - `user_agent: string`

      - `ServiceAccountActor object`

        - `type: optional "service_account_actor"`

          default: service_account_actor

        - `ip_address: string`

        - `service_account_id: string`

        - `user_agent: string`

      - `ScimDirectorySyncActor object`

        - `type: optional "scim_directory_sync_actor"`

          default: scim_directory_sync_actor

        - `directory_id: string`

        - `workos_event_id: string`

        - `idp_connection_type: optional string or null`

      - `FederatedIdentityActor object`

        A federated external workload authenticated via a verified OIDC token.

        Carries the verified issuer, subject, and audience claims from the
        presented JWT.

        - `type: optional "federated_identity_actor"`

          default: federated_identity_actor

        - `issuer: string`

        - `subject: string`

        - `audience: optional array of string`

        - `ip_address: optional string or null`

        - `user_agent: optional string or null`

      - `FederatedActor object`

        An external identity asserted by a trusted provider — a cloud-provider
        gateway or a customer-registered federation issuer — acting without an
        Anthropic-provisioned account or service account.

        - `type: optional "federated_actor"`

          default: federated_actor

        - `provider: Aws or Azure or Gcp or Oidc`

          - `Aws object`

            Asserting party: the AWS account the organization is bound to.

            - `type: optional "aws"`

              default: aws

            - `account_id: string`

            - `signed_principal: string`

              The AWS-signed ARN of the IAM principal that requested the token.

          - `Azure object`

            Asserting party: the Azure subscription the organization is bound to.

            - `type: optional "azure"`

              default: azure

            - `subscription_id: string`

          - `Gcp object`

            Asserting party: the GCP project the organization is bound to.

            - `type: optional "gcp"`

              default: gcp

            - `project_number: string`

          - `Oidc object`

            Asserting party: a customer-registered OIDC federation issuer.

            - `type: optional "oidc"`

              default: oidc

            - `issuer: optional string or null`

              The federation issuer's URL. Null when the presented credential failed verification.

        - `ip_address: optional string or null`

        - `subject: optional string or null`

          The provider's verified identifier for the caller; its form depends on the provider.

        - `user_agent: optional string or null`

      - `AttestedDeviceActor object`

        An attested mobile device authenticated via Apple App Attest.

        - `type: optional "attested_device_actor"`

          default: attested_device_actor

        - `external_client_id: string`

        - `kid_hash: string`

        - `ip_address: optional string or null`

        - `user_agent: optional string or null`

    - `method: "device_key" or "unspecified" or "webauthn"`

      The verification method the user attempted.

      - `"device_key"`

      - `"unspecified"`

      - `"webauthn"`

    - `reason: "challenge_rejected" or "unspecified" or "verification_failed"`

      Why the attempt failed.

      - `"challenge_rejected"`

      - `"unspecified"`

      - `"verification_failed"`

    - `id: optional string`

      Unique identifier for the activity e.g. 'activity_abcd1234'

    - `created_at: optional string`

      When this activity occurred.

      format: date-time

    - `organization_id: optional string or null`

      Organization ID this activity is associated with

    - `organization_uuid: optional string or null`

      Organization UUID where the activity occurred. Null when the activity is not tied to an organization (for example, login and logout events or calls to the Compliance API).

    - `trusted_device_id: optional string or null`

      Identifier of the trusted device the attempt referenced, e.g. "tdev_...". Present only for the device key method.

  - `StepUpAuthenticationSucceeded object`

    The user completed an additional identity check to confirm a sensitive action.

    - `type: optional "step_up_authentication_succeeded"`

      default: step_up_authentication_succeeded

    - `actor: APIActor or UserActor or UnauthenticatedUserActor or 9 more`

      - `APIActor object`

        - `type: optional "api_actor"`

          default: api_actor

        - `api_key_id: string`

        - `ip_address: string`

        - `user_agent: string`

      - `UserActor object`

        - `type: optional "user_actor"`

          default: user_actor

        - `email_address: string`

          format: email

        - `ip_address: string`

        - `user_agent: string`

        - `user_id: string`

      - `UnauthenticatedUserActor object`

        - `type: optional "unauthenticated_user_actor"`

          default: unauthenticated_user_actor

        - `ip_address: string`

        - `user_agent: string`

        - `unauthenticated_email_address: optional string or null`

          format: email

      - `AnthropicActor object`

        - `type: optional "anthropic_actor"`

          default: anthropic_actor

        - `email_address: optional string or null`

          format: email

      - `SystemActor object`

        Automated background processing performed by Anthropic systems, acting
        without a user or customer credential.

        - `type: optional "system_actor"`

          default: system_actor

        - `service: optional string or null`

          Name of the automated process that performed the action, when known.

      - `AgentActor object`

        An agent acting under its own identity rather than a user's.

        - `type: optional "agent_actor"`

          default: agent_actor

        - `agent_id: string`

          The agent's ID, such as "cagt_01HX...".

      - `AdminAPIKeyActor object`

        - `type: optional "admin_api_key_actor"`

          default: admin_api_key_actor

        - `admin_api_key_id: string`

        - `ip_address: string`

        - `user_agent: string`

      - `ServiceAccountActor object`

        - `type: optional "service_account_actor"`

          default: service_account_actor

        - `ip_address: string`

        - `service_account_id: string`

        - `user_agent: string`

      - `ScimDirectorySyncActor object`

        - `type: optional "scim_directory_sync_actor"`

          default: scim_directory_sync_actor

        - `directory_id: string`

        - `workos_event_id: string`

        - `idp_connection_type: optional string or null`

      - `FederatedIdentityActor object`

        A federated external workload authenticated via a verified OIDC token.

        Carries the verified issuer, subject, and audience claims from the
        presented JWT.

        - `type: optional "federated_identity_actor"`

          default: federated_identity_actor

        - `issuer: string`

        - `subject: string`

        - `audience: optional array of string`

        - `ip_address: optional string or null`

        - `user_agent: optional string or null`

      - `FederatedActor object`

        An external identity asserted by a trusted provider — a cloud-provider
        gateway or a customer-registered federation issuer — acting without an
        Anthropic-provisioned account or service account.

        - `type: optional "federated_actor"`

          default: federated_actor

        - `provider: Aws or Azure or Gcp or Oidc`

          - `Aws object`

            Asserting party: the AWS account the organization is bound to.

            - `type: optional "aws"`

              default: aws

            - `account_id: string`

            - `signed_principal: string`

              The AWS-signed ARN of the IAM principal that requested the token.

          - `Azure object`

            Asserting party: the Azure subscription the organization is bound to.

            - `type: optional "azure"`

              default: azure

            - `subscription_id: string`

          - `Gcp object`

            Asserting party: the GCP project the organization is bound to.

            - `type: optional "gcp"`

              default: gcp

            - `project_number: string`

          - `Oidc object`

            Asserting party: a customer-registered OIDC federation issuer.

            - `type: optional "oidc"`

              default: oidc

            - `issuer: optional string or null`

              The federation issuer's URL. Null when the presented credential failed verification.

        - `ip_address: optional string or null`

        - `subject: optional string or null`

          The provider's verified identifier for the caller; its form depends on the provider.

        - `user_agent: optional string or null`

      - `AttestedDeviceActor object`

        An attested mobile device authenticated via Apple App Attest.

        - `type: optional "attested_device_actor"`

          default: attested_device_actor

        - `external_client_id: string`

        - `kid_hash: string`

        - `ip_address: optional string or null`

        - `user_agent: optional string or null`

    - `method: "device_key" or "unspecified" or "webauthn"`

      The verification method the user completed.

      - `"device_key"`

      - `"unspecified"`

      - `"webauthn"`

    - `id: optional string`

      Unique identifier for the activity e.g. 'activity_abcd1234'

    - `created_at: optional string`

      When this activity occurred.

      format: date-time

    - `organization_id: optional string or null`

      Organization ID this activity is associated with

    - `organization_uuid: optional string or null`

      Organization UUID where the activity occurred. Null when the activity is not tied to an organization (for example, login and logout events or calls to the Compliance API).

    - `trusted_device_id: optional string or null`

      Identifier of the trusted device used, e.g. "tdev_...". Present only for the device key method.

  - `StepUpCredentialEnrolled object`

    A user enrolled a passkey for confirming sensitive actions on their account.

    - `type: optional "step_up_credential_enrolled"`

      default: step_up_credential_enrolled

    - `actor: APIActor or UserActor or UnauthenticatedUserActor or 9 more`

      - `APIActor object`

        - `type: optional "api_actor"`

          default: api_actor

        - `api_key_id: string`

        - `ip_address: string`

        - `user_agent: string`

      - `UserActor object`

        - `type: optional "user_actor"`

          default: user_actor

        - `email_address: string`

          format: email

        - `ip_address: string`

        - `user_agent: string`

        - `user_id: string`

      - `UnauthenticatedUserActor object`

        - `type: optional "unauthenticated_user_actor"`

          default: unauthenticated_user_actor

        - `ip_address: string`

        - `user_agent: string`

        - `unauthenticated_email_address: optional string or null`

          format: email

      - `AnthropicActor object`

        - `type: optional "anthropic_actor"`

          default: anthropic_actor

        - `email_address: optional string or null`

          format: email

      - `SystemActor object`

        Automated background processing performed by Anthropic systems, acting
        without a user or customer credential.

        - `type: optional "system_actor"`

          default: system_actor

        - `service: optional string or null`

          Name of the automated process that performed the action, when known.

      - `AgentActor object`

        An agent acting under its own identity rather than a user's.

        - `type: optional "agent_actor"`

          default: agent_actor

        - `agent_id: string`

          The agent's ID, such as "cagt_01HX...".

      - `AdminAPIKeyActor object`

        - `type: optional "admin_api_key_actor"`

          default: admin_api_key_actor

        - `admin_api_key_id: string`

        - `ip_address: string`

        - `user_agent: string`

      - `ServiceAccountActor object`

        - `type: optional "service_account_actor"`

          default: service_account_actor

        - `ip_address: string`

        - `service_account_id: string`

        - `user_agent: string`

      - `ScimDirectorySyncActor object`

        - `type: optional "scim_directory_sync_actor"`

          default: scim_directory_sync_actor

        - `directory_id: string`

        - `workos_event_id: string`

        - `idp_connection_type: optional string or null`

      - `FederatedIdentityActor object`

        A federated external workload authenticated via a verified OIDC token.

        Carries the verified issuer, subject, and audience claims from the
        presented JWT.

        - `type: optional "federated_identity_actor"`

          default: federated_identity_actor

        - `issuer: string`

        - `subject: string`

        - `audience: optional array of string`

        - `ip_address: optional string or null`

        - `user_agent: optional string or null`

      - `FederatedActor object`

        An external identity asserted by a trusted provider — a cloud-provider
        gateway or a customer-registered federation issuer — acting without an
        Anthropic-provisioned account or service account.

        - `type: optional "federated_actor"`

          default: federated_actor

        - `provider: Aws or Azure or Gcp or Oidc`

          - `Aws object`

            Asserting party: the AWS account the organization is bound to.

            - `type: optional "aws"`

              default: aws

            - `account_id: string`

            - `signed_principal: string`

              The AWS-signed ARN of the IAM principal that requested the token.

          - `Azure object`

            Asserting party: the Azure subscription the organization is bound to.

            - `type: optional "azure"`

              default: azure

            - `subscription_id: string`

          - `Gcp object`

            Asserting party: the GCP project the organization is bound to.

            - `type: optional "gcp"`

              default: gcp

            - `project_number: string`

          - `Oidc object`

            Asserting party: a customer-registered OIDC federation issuer.

            - `type: optional "oidc"`

              default: oidc

            - `issuer: optional string or null`

              The federation issuer's URL. Null when the presented credential failed verification.

        - `ip_address: optional string or null`

        - `subject: optional string or null`

          The provider's verified identifier for the caller; its form depends on the provider.

        - `user_agent: optional string or null`

      - `AttestedDeviceActor object`

        An attested mobile device authenticated via Apple App Attest.

        - `type: optional "attested_device_actor"`

          default: attested_device_actor

        - `external_client_id: string`

        - `kid_hash: string`

        - `ip_address: optional string or null`

        - `user_agent: optional string or null`

    - `credential_id: string`

      Identifier of the enrolled credential, e.g. "sucr_...".

    - `id: optional string`

      Unique identifier for the activity e.g. 'activity_abcd1234'

    - `created_at: optional string`

      When this activity occurred.

      format: date-time

    - `organization_id: optional string or null`

      Organization ID this activity is associated with

    - `organization_uuid: optional string or null`

      Organization UUID where the activity occurred. Null when the activity is not tied to an organization (for example, login and logout events or calls to the Compliance API).

  - `StepUpCredentialRevoked object`

    A passkey for confirming sensitive actions was removed from a user's account.

    - `type: optional "step_up_credential_revoked"`

      default: step_up_credential_revoked

    - `actor: APIActor or UserActor or UnauthenticatedUserActor or 9 more`

      - `APIActor object`

        - `type: optional "api_actor"`

          default: api_actor

        - `api_key_id: string`

        - `ip_address: string`

        - `user_agent: string`

      - `UserActor object`

        - `type: optional "user_actor"`

          default: user_actor

        - `email_address: string`

          format: email

        - `ip_address: string`

        - `user_agent: string`

        - `user_id: string`

      - `UnauthenticatedUserActor object`

        - `type: optional "unauthenticated_user_actor"`

          default: unauthenticated_user_actor

        - `ip_address: string`

        - `user_agent: string`

        - `unauthenticated_email_address: optional string or null`

          format: email

      - `AnthropicActor object`

        - `type: optional "anthropic_actor"`

          default: anthropic_actor

        - `email_address: optional string or null`

          format: email

      - `SystemActor object`

        Automated background processing performed by Anthropic systems, acting
        without a user or customer credential.

        - `type: optional "system_actor"`

          default: system_actor

        - `service: optional string or null`

          Name of the automated process that performed the action, when known.

      - `AgentActor object`

        An agent acting under its own identity rather than a user's.

        - `type: optional "agent_actor"`

          default: agent_actor

        - `agent_id: string`

          The agent's ID, such as "cagt_01HX...".

      - `AdminAPIKeyActor object`

        - `type: optional "admin_api_key_actor"`

          default: admin_api_key_actor

        - `admin_api_key_id: string`

        - `ip_address: string`

        - `user_agent: string`

      - `ServiceAccountActor object`

        - `type: optional "service_account_actor"`

          default: service_account_actor

        - `ip_address: string`

        - `service_account_id: string`

        - `user_agent: string`

      - `ScimDirectorySyncActor object`

        - `type: optional "scim_directory_sync_actor"`

          default: scim_directory_sync_actor

        - `directory_id: string`

        - `workos_event_id: string`

        - `idp_connection_type: optional string or null`

      - `FederatedIdentityActor object`

        A federated external workload authenticated via a verified OIDC token.

        Carries the verified issuer, subject, and audience claims from the
        presented JWT.

        - `type: optional "federated_identity_actor"`

          default: federated_identity_actor

        - `issuer: string`

        - `subject: string`

        - `audience: optional array of string`

        - `ip_address: optional string or null`

        - `user_agent: optional string or null`

      - `FederatedActor object`

        An external identity asserted by a trusted provider — a cloud-provider
        gateway or a customer-registered federation issuer — acting without an
        Anthropic-provisioned account or service account.

        - `type: optional "federated_actor"`

          default: federated_actor

        - `provider: Aws or Azure or Gcp or Oidc`

          - `Aws object`

            Asserting party: the AWS account the organization is bound to.

            - `type: optional "aws"`

              default: aws

            - `account_id: string`

            - `signed_principal: string`

              The AWS-signed ARN of the IAM principal that requested the token.

          - `Azure object`

            Asserting party: the Azure subscription the organization is bound to.

            - `type: optional "azure"`

              default: azure

            - `subscription_id: string`

          - `Gcp object`

            Asserting party: the GCP project the organization is bound to.

            - `type: optional "gcp"`

              default: gcp

            - `project_number: string`

          - `Oidc object`

            Asserting party: a customer-registered OIDC federation issuer.

            - `type: optional "oidc"`

              default: oidc

            - `issuer: optional string or null`

              The federation issuer's URL. Null when the presented credential failed verification.

        - `ip_address: optional string or null`

        - `subject: optional string or null`

          The provider's verified identifier for the caller; its form depends on the provider.

        - `user_agent: optional string or null`

      - `AttestedDeviceActor object`

        An attested mobile device authenticated via Apple App Attest.

        - `type: optional "attested_device_actor"`

          default: attested_device_actor

        - `external_client_id: string`

        - `kid_hash: string`

        - `ip_address: optional string or null`

        - `user_agent: optional string or null`

    - `credential_id: string`

      Identifier of the removed credential, e.g. "sucr_...".

    - `id: optional string`

      Unique identifier for the activity e.g. 'activity_abcd1234'

    - `created_at: optional string`

      When this activity occurred.

      format: date-time

    - `organization_id: optional string or null`

      Organization ID this activity is associated with

    - `organization_uuid: optional string or null`

      Organization UUID where the activity occurred. Null when the activity is not tied to an organization (for example, login and logout events or calls to the Compliance API).

  - `SubscriptionCancellationScheduled object`

    Subscription cancellation was scheduled at end of billing period.

    - `type: optional "subscription_cancellation_scheduled"`

      default: subscription_cancellation_scheduled

    - `actor: APIActor or UserActor or UnauthenticatedUserActor or 9 more`

      - `APIActor object`

        - `type: optional "api_actor"`

          default: api_actor

        - `api_key_id: string`

        - `ip_address: string`

        - `user_agent: string`

      - `UserActor object`

        - `type: optional "user_actor"`

          default: user_actor

        - `email_address: string`

          format: email

        - `ip_address: string`

        - `user_agent: string`

        - `user_id: string`

      - `UnauthenticatedUserActor object`

        - `type: optional "unauthenticated_user_actor"`

          default: unauthenticated_user_actor

        - `ip_address: string`

        - `user_agent: string`

        - `unauthenticated_email_address: optional string or null`

          format: email

      - `AnthropicActor object`

        - `type: optional "anthropic_actor"`

          default: anthropic_actor

        - `email_address: optional string or null`

          format: email

      - `SystemActor object`

        Automated background processing performed by Anthropic systems, acting
        without a user or customer credential.

        - `type: optional "system_actor"`

          default: system_actor

        - `service: optional string or null`

          Name of the automated process that performed the action, when known.

      - `AgentActor object`

        An agent acting under its own identity rather than a user's.

        - `type: optional "agent_actor"`

          default: agent_actor

        - `agent_id: string`

          The agent's ID, such as "cagt_01HX...".

      - `AdminAPIKeyActor object`

        - `type: optional "admin_api_key_actor"`

          default: admin_api_key_actor

        - `admin_api_key_id: string`

        - `ip_address: string`

        - `user_agent: string`

      - `ServiceAccountActor object`

        - `type: optional "service_account_actor"`

          default: service_account_actor

        - `ip_address: string`

        - `service_account_id: string`

        - `user_agent: string`

      - `ScimDirectorySyncActor object`

        - `type: optional "scim_directory_sync_actor"`

          default: scim_directory_sync_actor

        - `directory_id: string`

        - `workos_event_id: string`

        - `idp_connection_type: optional string or null`

      - `FederatedIdentityActor object`

        A federated external workload authenticated via a verified OIDC token.

        Carries the verified issuer, subject, and audience claims from the
        presented JWT.

        - `type: optional "federated_identity_actor"`

          default: federated_identity_actor

        - `issuer: string`

        - `subject: string`

        - `audience: optional array of string`

        - `ip_address: optional string or null`

        - `user_agent: optional string or null`

      - `FederatedActor object`

        An external identity asserted by a trusted provider — a cloud-provider
        gateway or a customer-registered federation issuer — acting without an
        Anthropic-provisioned account or service account.

        - `type: optional "federated_actor"`

          default: federated_actor

        - `provider: Aws or Azure or Gcp or Oidc`

          - `Aws object`

            Asserting party: the AWS account the organization is bound to.

            - `type: optional "aws"`

              default: aws

            - `account_id: string`

            - `signed_principal: string`

              The AWS-signed ARN of the IAM principal that requested the token.

          - `Azure object`

            Asserting party: the Azure subscription the organization is bound to.

            - `type: optional "azure"`

              default: azure

            - `subscription_id: string`

          - `Gcp object`

            Asserting party: the GCP project the organization is bound to.

            - `type: optional "gcp"`

              default: gcp

            - `project_number: string`

          - `Oidc object`

            Asserting party: a customer-registered OIDC federation issuer.

            - `type: optional "oidc"`

              default: oidc

            - `issuer: optional string or null`

              The federation issuer's URL. Null when the presented credential failed verification.

        - `ip_address: optional string or null`

        - `subject: optional string or null`

          The provider's verified identifier for the caller; its form depends on the provider.

        - `user_agent: optional string or null`

      - `AttestedDeviceActor object`

        An attested mobile device authenticated via Apple App Attest.

        - `type: optional "attested_device_actor"`

          default: attested_device_actor

        - `external_client_id: string`

        - `kid_hash: string`

        - `ip_address: optional string or null`

        - `user_agent: optional string or null`

    - `id: optional string`

      Unique identifier for the activity e.g. 'activity_abcd1234'

    - `created_at: optional string`

      When this activity occurred.

      format: date-time

    - `organization_id: optional string or null`

      Organization ID this activity is associated with

    - `organization_uuid: optional string or null`

      Organization UUID where the activity occurred. Null when the activity is not tied to an organization (for example, login and logout events or calls to the Compliance API).

  - `SubscriptionQuantityUpdated object`

    Contracted subscription seat quantity was updated.

    - `type: optional "subscription_quantity_updated"`

      default: subscription_quantity_updated

    - `actor: APIActor or UserActor or UnauthenticatedUserActor or 9 more`

      - `APIActor object`

        - `type: optional "api_actor"`

          default: api_actor

        - `api_key_id: string`

        - `ip_address: string`

        - `user_agent: string`

      - `UserActor object`

        - `type: optional "user_actor"`

          default: user_actor

        - `email_address: string`

          format: email

        - `ip_address: string`

        - `user_agent: string`

        - `user_id: string`

      - `UnauthenticatedUserActor object`

        - `type: optional "unauthenticated_user_actor"`

          default: unauthenticated_user_actor

        - `ip_address: string`

        - `user_agent: string`

        - `unauthenticated_email_address: optional string or null`

          format: email

      - `AnthropicActor object`

        - `type: optional "anthropic_actor"`

          default: anthropic_actor

        - `email_address: optional string or null`

          format: email

      - `SystemActor object`

        Automated background processing performed by Anthropic systems, acting
        without a user or customer credential.

        - `type: optional "system_actor"`

          default: system_actor

        - `service: optional string or null`

          Name of the automated process that performed the action, when known.

      - `AgentActor object`

        An agent acting under its own identity rather than a user's.

        - `type: optional "agent_actor"`

          default: agent_actor

        - `agent_id: string`

          The agent's ID, such as "cagt_01HX...".

      - `AdminAPIKeyActor object`

        - `type: optional "admin_api_key_actor"`

          default: admin_api_key_actor

        - `admin_api_key_id: string`

        - `ip_address: string`

        - `user_agent: string`

      - `ServiceAccountActor object`

        - `type: optional "service_account_actor"`

          default: service_account_actor

        - `ip_address: string`

        - `service_account_id: string`

        - `user_agent: string`

      - `ScimDirectorySyncActor object`

        - `type: optional "scim_directory_sync_actor"`

          default: scim_directory_sync_actor

        - `directory_id: string`

        - `workos_event_id: string`

        - `idp_connection_type: optional string or null`

      - `FederatedIdentityActor object`

        A federated external workload authenticated via a verified OIDC token.

        Carries the verified issuer, subject, and audience claims from the
        presented JWT.

        - `type: optional "federated_identity_actor"`

          default: federated_identity_actor

        - `issuer: string`

        - `subject: string`

        - `audience: optional array of string`

        - `ip_address: optional string or null`

        - `user_agent: optional string or null`

      - `FederatedActor object`

        An external identity asserted by a trusted provider — a cloud-provider
        gateway or a customer-registered federation issuer — acting without an
        Anthropic-provisioned account or service account.

        - `type: optional "federated_actor"`

          default: federated_actor

        - `provider: Aws or Azure or Gcp or Oidc`

          - `Aws object`

            Asserting party: the AWS account the organization is bound to.

            - `type: optional "aws"`

              default: aws

            - `account_id: string`

            - `signed_principal: string`

              The AWS-signed ARN of the IAM principal that requested the token.

          - `Azure object`

            Asserting party: the Azure subscription the organization is bound to.

            - `type: optional "azure"`

              default: azure

            - `subscription_id: string`

          - `Gcp object`

            Asserting party: the GCP project the organization is bound to.

            - `type: optional "gcp"`

              default: gcp

            - `project_number: string`

          - `Oidc object`

            Asserting party: a customer-registered OIDC federation issuer.

            - `type: optional "oidc"`

              default: oidc

            - `issuer: optional string or null`

              The federation issuer's URL. Null when the presented credential failed verification.

        - `ip_address: optional string or null`

        - `subject: optional string or null`

          The provider's verified identifier for the caller; its form depends on the provider.

        - `user_agent: optional string or null`

      - `AttestedDeviceActor object`

        An attested mobile device authenticated via Apple App Attest.

        - `type: optional "attested_device_actor"`

          default: attested_device_actor

        - `external_client_id: string`

        - `kid_hash: string`

        - `ip_address: optional string or null`

        - `user_agent: optional string or null`

    - `added_seats: number`

      The number of seats added by this change.

    - `new_quantity: number`

      The contracted seat quantity after this change.

    - `id: optional string`

      Unique identifier for the activity e.g. 'activity_abcd1234'

    - `created_at: optional string`

      When this activity occurred.

      format: date-time

    - `organization_id: optional string or null`

      Organization ID this activity is associated with

    - `organization_uuid: optional string or null`

      Organization UUID where the activity occurred. Null when the activity is not tied to an organization (for example, login and logout events or calls to the Compliance API).

    - `previous_quantity: optional number or null`

      The contracted seat quantity before this change.

  - `SubscriptionRenewed object`

    A subscription was renewed.

    - `type: optional "subscription_renewed"`

      default: subscription_renewed

    - `actor: APIActor or UserActor or UnauthenticatedUserActor or 9 more`

      - `APIActor object`

        - `type: optional "api_actor"`

          default: api_actor

        - `api_key_id: string`

        - `ip_address: string`

        - `user_agent: string`

      - `UserActor object`

        - `type: optional "user_actor"`

          default: user_actor

        - `email_address: string`

          format: email

        - `ip_address: string`

        - `user_agent: string`

        - `user_id: string`

      - `UnauthenticatedUserActor object`

        - `type: optional "unauthenticated_user_actor"`

          default: unauthenticated_user_actor

        - `ip_address: string`

        - `user_agent: string`

        - `unauthenticated_email_address: optional string or null`

          format: email

      - `AnthropicActor object`

        - `type: optional "anthropic_actor"`

          default: anthropic_actor

        - `email_address: optional string or null`

          format: email

      - `SystemActor object`

        Automated background processing performed by Anthropic systems, acting
        without a user or customer credential.

        - `type: optional "system_actor"`

          default: system_actor

        - `service: optional string or null`

          Name of the automated process that performed the action, when known.

      - `AgentActor object`

        An agent acting under its own identity rather than a user's.

        - `type: optional "agent_actor"`

          default: agent_actor

        - `agent_id: string`

          The agent's ID, such as "cagt_01HX...".

      - `AdminAPIKeyActor object`

        - `type: optional "admin_api_key_actor"`

          default: admin_api_key_actor

        - `admin_api_key_id: string`

        - `ip_address: string`

        - `user_agent: string`

      - `ServiceAccountActor object`

        - `type: optional "service_account_actor"`

          default: service_account_actor

        - `ip_address: string`

        - `service_account_id: string`

        - `user_agent: string`

      - `ScimDirectorySyncActor object`

        - `type: optional "scim_directory_sync_actor"`

          default: scim_directory_sync_actor

        - `directory_id: string`

        - `workos_event_id: string`

        - `idp_connection_type: optional string or null`

      - `FederatedIdentityActor object`

        A federated external workload authenticated via a verified OIDC token.

        Carries the verified issuer, subject, and audience claims from the
        presented JWT.

        - `type: optional "federated_identity_actor"`

          default: federated_identity_actor

        - `issuer: string`

        - `subject: string`

        - `audience: optional array of string`

        - `ip_address: optional string or null`

        - `user_agent: optional string or null`

      - `FederatedActor object`

        An external identity asserted by a trusted provider — a cloud-provider
        gateway or a customer-registered federation issuer — acting without an
        Anthropic-provisioned account or service account.

        - `type: optional "federated_actor"`

          default: federated_actor

        - `provider: Aws or Azure or Gcp or Oidc`

          - `Aws object`

            Asserting party: the AWS account the organization is bound to.

            - `type: optional "aws"`

              default: aws

            - `account_id: string`

            - `signed_principal: string`

              The AWS-signed ARN of the IAM principal that requested the token.

          - `Azure object`

            Asserting party: the Azure subscription the organization is bound to.

            - `type: optional "azure"`

              default: azure

            - `subscription_id: string`

          - `Gcp object`

            Asserting party: the GCP project the organization is bound to.

            - `type: optional "gcp"`

              default: gcp

            - `project_number: string`

          - `Oidc object`

            Asserting party: a customer-registered OIDC federation issuer.

            - `type: optional "oidc"`

              default: oidc

            - `issuer: optional string or null`

              The federation issuer's URL. Null when the presented credential failed verification.

        - `ip_address: optional string or null`

        - `subject: optional string or null`

          The provider's verified identifier for the caller; its form depends on the provider.

        - `user_agent: optional string or null`

      - `AttestedDeviceActor object`

        An attested mobile device authenticated via Apple App Attest.

        - `type: optional "attested_device_actor"`

          default: attested_device_actor

        - `external_client_id: string`

        - `kid_hash: string`

        - `ip_address: optional string or null`

        - `user_agent: optional string or null`

    - `id: optional string`

      Unique identifier for the activity e.g. 'activity_abcd1234'

    - `billing_interval: optional string or null`

      Billing interval (e.g. monthly, annual).

    - `created_at: optional string`

      When this activity occurred.

      format: date-time

    - `organization_id: optional string or null`

      Organization ID this activity is associated with

    - `organization_uuid: optional string or null`

      Organization UUID where the activity occurred. Null when the activity is not tied to an organization (for example, login and logout events or calls to the Compliance API).

    - `plan_type: optional string or null`

      Plan type being renewed into (e.g. team).

  - `SubscriptionResumed object`

    A scheduled subscription cancellation was reversed.

    - `type: optional "subscription_resumed"`

      default: subscription_resumed

    - `actor: APIActor or UserActor or UnauthenticatedUserActor or 9 more`

      - `APIActor object`

        - `type: optional "api_actor"`

          default: api_actor

        - `api_key_id: string`

        - `ip_address: string`

        - `user_agent: string`

      - `UserActor object`

        - `type: optional "user_actor"`

          default: user_actor

        - `email_address: string`

          format: email

        - `ip_address: string`

        - `user_agent: string`

        - `user_id: string`

      - `UnauthenticatedUserActor object`

        - `type: optional "unauthenticated_user_actor"`

          default: unauthenticated_user_actor

        - `ip_address: string`

        - `user_agent: string`

        - `unauthenticated_email_address: optional string or null`

          format: email

      - `AnthropicActor object`

        - `type: optional "anthropic_actor"`

          default: anthropic_actor

        - `email_address: optional string or null`

          format: email

      - `SystemActor object`

        Automated background processing performed by Anthropic systems, acting
        without a user or customer credential.

        - `type: optional "system_actor"`

          default: system_actor

        - `service: optional string or null`

          Name of the automated process that performed the action, when known.

      - `AgentActor object`

        An agent acting under its own identity rather than a user's.

        - `type: optional "agent_actor"`

          default: agent_actor

        - `agent_id: string`

          The agent's ID, such as "cagt_01HX...".

      - `AdminAPIKeyActor object`

        - `type: optional "admin_api_key_actor"`

          default: admin_api_key_actor

        - `admin_api_key_id: string`

        - `ip_address: string`

        - `user_agent: string`

      - `ServiceAccountActor object`

        - `type: optional "service_account_actor"`

          default: service_account_actor

        - `ip_address: string`

        - `service_account_id: string`

        - `user_agent: string`

      - `ScimDirectorySyncActor object`

        - `type: optional "scim_directory_sync_actor"`

          default: scim_directory_sync_actor

        - `directory_id: string`

        - `workos_event_id: string`

        - `idp_connection_type: optional string or null`

      - `FederatedIdentityActor object`

        A federated external workload authenticated via a verified OIDC token.

        Carries the verified issuer, subject, and audience claims from the
        presented JWT.

        - `type: optional "federated_identity_actor"`

          default: federated_identity_actor

        - `issuer: string`

        - `subject: string`

        - `audience: optional array of string`

        - `ip_address: optional string or null`

        - `user_agent: optional string or null`

      - `FederatedActor object`

        An external identity asserted by a trusted provider — a cloud-provider
        gateway or a customer-registered federation issuer — acting without an
        Anthropic-provisioned account or service account.

        - `type: optional "federated_actor"`

          default: federated_actor

        - `provider: Aws or Azure or Gcp or Oidc`

          - `Aws object`

            Asserting party: the AWS account the organization is bound to.

            - `type: optional "aws"`

              default: aws

            - `account_id: string`

            - `signed_principal: string`

              The AWS-signed ARN of the IAM principal that requested the token.

          - `Azure object`

            Asserting party: the Azure subscription the organization is bound to.

            - `type: optional "azure"`

              default: azure

            - `subscription_id: string`

          - `Gcp object`

            Asserting party: the GCP project the organization is bound to.

            - `type: optional "gcp"`

              default: gcp

            - `project_number: string`

          - `Oidc object`

            Asserting party: a customer-registered OIDC federation issuer.

            - `type: optional "oidc"`

              default: oidc

            - `issuer: optional string or null`

              The federation issuer's URL. Null when the presented credential failed verification.

        - `ip_address: optional string or null`

        - `subject: optional string or null`

          The provider's verified identifier for the caller; its form depends on the provider.

        - `user_agent: optional string or null`

      - `AttestedDeviceActor object`

        An attested mobile device authenticated via Apple App Attest.

        - `type: optional "attested_device_actor"`

          default: attested_device_actor

        - `external_client_id: string`

        - `kid_hash: string`

        - `ip_address: optional string or null`

        - `user_agent: optional string or null`

    - `id: optional string`

      Unique identifier for the activity e.g. 'activity_abcd1234'

    - `created_at: optional string`

      When this activity occurred.

      format: date-time

    - `organization_id: optional string or null`

      Organization ID this activity is associated with

    - `organization_uuid: optional string or null`

      Organization UUID where the activity occurred. Null when the activity is not tied to an organization (for example, login and logout events or calls to the Compliance API).

  - `SubscriptionStarted object`

    A new subscription was created (Team or Enterprise).

    - `type: optional "subscription_started"`

      default: subscription_started

    - `actor: APIActor or UserActor or UnauthenticatedUserActor or 9 more`

      - `APIActor object`

        - `type: optional "api_actor"`

          default: api_actor

        - `api_key_id: string`

        - `ip_address: string`

        - `user_agent: string`

      - `UserActor object`

        - `type: optional "user_actor"`

          default: user_actor

        - `email_address: string`

          format: email

        - `ip_address: string`

        - `user_agent: string`

        - `user_id: string`

      - `UnauthenticatedUserActor object`

        - `type: optional "unauthenticated_user_actor"`

          default: unauthenticated_user_actor

        - `ip_address: string`

        - `user_agent: string`

        - `unauthenticated_email_address: optional string or null`

          format: email

      - `AnthropicActor object`

        - `type: optional "anthropic_actor"`

          default: anthropic_actor

        - `email_address: optional string or null`

          format: email

      - `SystemActor object`

        Automated background processing performed by Anthropic systems, acting
        without a user or customer credential.

        - `type: optional "system_actor"`

          default: system_actor

        - `service: optional string or null`

          Name of the automated process that performed the action, when known.

      - `AgentActor object`

        An agent acting under its own identity rather than a user's.

        - `type: optional "agent_actor"`

          default: agent_actor

        - `agent_id: string`

          The agent's ID, such as "cagt_01HX...".

      - `AdminAPIKeyActor object`

        - `type: optional "admin_api_key_actor"`

          default: admin_api_key_actor

        - `admin_api_key_id: string`

        - `ip_address: string`

        - `user_agent: string`

      - `ServiceAccountActor object`

        - `type: optional "service_account_actor"`

          default: service_account_actor

        - `ip_address: string`

        - `service_account_id: string`

        - `user_agent: string`

      - `ScimDirectorySyncActor object`

        - `type: optional "scim_directory_sync_actor"`

          default: scim_directory_sync_actor

        - `directory_id: string`

        - `workos_event_id: string`

        - `idp_connection_type: optional string or null`

      - `FederatedIdentityActor object`

        A federated external workload authenticated via a verified OIDC token.

        Carries the verified issuer, subject, and audience claims from the
        presented JWT.

        - `type: optional "federated_identity_actor"`

          default: federated_identity_actor

        - `issuer: string`

        - `subject: string`

        - `audience: optional array of string`

        - `ip_address: optional string or null`

        - `user_agent: optional string or null`

      - `FederatedActor object`

        An external identity asserted by a trusted provider — a cloud-provider
        gateway or a customer-registered federation issuer — acting without an
        Anthropic-provisioned account or service account.

        - `type: optional "federated_actor"`

          default: federated_actor

        - `provider: Aws or Azure or Gcp or Oidc`

          - `Aws object`

            Asserting party: the AWS account the organization is bound to.

            - `type: optional "aws"`

              default: aws

            - `account_id: string`

            - `signed_principal: string`

              The AWS-signed ARN of the IAM principal that requested the token.

          - `Azure object`

            Asserting party: the Azure subscription the organization is bound to.

            - `type: optional "azure"`

              default: azure

            - `subscription_id: string`

          - `Gcp object`

            Asserting party: the GCP project the organization is bound to.

            - `type: optional "gcp"`

              default: gcp

            - `project_number: string`

          - `Oidc object`

            Asserting party: a customer-registered OIDC federation issuer.

            - `type: optional "oidc"`

              default: oidc

            - `issuer: optional string or null`

              The federation issuer's URL. Null when the presented credential failed verification.

        - `ip_address: optional string or null`

        - `subject: optional string or null`

          The provider's verified identifier for the caller; its form depends on the provider.

        - `user_agent: optional string or null`

      - `AttestedDeviceActor object`

        An attested mobile device authenticated via Apple App Attest.

        - `type: optional "attested_device_actor"`

          default: attested_device_actor

        - `external_client_id: string`

        - `kid_hash: string`

        - `ip_address: optional string or null`

        - `user_agent: optional string or null`

    - `id: optional string`

      Unique identifier for the activity e.g. 'activity_abcd1234'

    - `billing_interval: optional string or null`

      Billing interval (e.g. monthly, annual).

    - `created_at: optional string`

      When this activity occurred.

      format: date-time

    - `organization_id: optional string or null`

      Organization ID this activity is associated with

    - `organization_uuid: optional string or null`

      Organization UUID where the activity occurred. Null when the activity is not tied to an organization (for example, login and logout events or calls to the Compliance API).

    - `plan_type: optional string or null`

      Type of subscription started (e.g. team, enterprise).

    - `seat_count: optional number or null`

      Number of seats purchased.

  - `SubscriptionUpgraded object`

    Subscription plan was upgraded (e.g. Team to Enterprise).

    - `type: optional "subscription_upgraded"`

      default: subscription_upgraded

    - `actor: APIActor or UserActor or UnauthenticatedUserActor or 9 more`

      - `APIActor object`

        - `type: optional "api_actor"`

          default: api_actor

        - `api_key_id: string`

        - `ip_address: string`

        - `user_agent: string`

      - `UserActor object`

        - `type: optional "user_actor"`

          default: user_actor

        - `email_address: string`

          format: email

        - `ip_address: string`

        - `user_agent: string`

        - `user_id: string`

      - `UnauthenticatedUserActor object`

        - `type: optional "unauthenticated_user_actor"`

          default: unauthenticated_user_actor

        - `ip_address: string`

        - `user_agent: string`

        - `unauthenticated_email_address: optional string or null`

          format: email

      - `AnthropicActor object`

        - `type: optional "anthropic_actor"`

          default: anthropic_actor

        - `email_address: optional string or null`

          format: email

      - `SystemActor object`

        Automated background processing performed by Anthropic systems, acting
        without a user or customer credential.

        - `type: optional "system_actor"`

          default: system_actor

        - `service: optional string or null`

          Name of the automated process that performed the action, when known.

      - `AgentActor object`

        An agent acting under its own identity rather than a user's.

        - `type: optional "agent_actor"`

          default: agent_actor

        - `agent_id: string`

          The agent's ID, such as "cagt_01HX...".

      - `AdminAPIKeyActor object`

        - `type: optional "admin_api_key_actor"`

          default: admin_api_key_actor

        - `admin_api_key_id: string`

        - `ip_address: string`

        - `user_agent: string`

      - `ServiceAccountActor object`

        - `type: optional "service_account_actor"`

          default: service_account_actor

        - `ip_address: string`

        - `service_account_id: string`

        - `user_agent: string`

      - `ScimDirectorySyncActor object`

        - `type: optional "scim_directory_sync_actor"`

          default: scim_directory_sync_actor

        - `directory_id: string`

        - `workos_event_id: string`

        - `idp_connection_type: optional string or null`

      - `FederatedIdentityActor object`

        A federated external workload authenticated via a verified OIDC token.

        Carries the verified issuer, subject, and audience claims from the
        presented JWT.

        - `type: optional "federated_identity_actor"`

          default: federated_identity_actor

        - `issuer: string`

        - `subject: string`

        - `audience: optional array of string`

        - `ip_address: optional string or null`

        - `user_agent: optional string or null`

      - `FederatedActor object`

        An external identity asserted by a trusted provider — a cloud-provider
        gateway or a customer-registered federation issuer — acting without an
        Anthropic-provisioned account or service account.

        - `type: optional "federated_actor"`

          default: federated_actor

        - `provider: Aws or Azure or Gcp or Oidc`

          - `Aws object`

            Asserting party: the AWS account the organization is bound to.

            - `type: optional "aws"`

              default: aws

            - `account_id: string`

            - `signed_principal: string`

              The AWS-signed ARN of the IAM principal that requested the token.

          - `Azure object`

            Asserting party: the Azure subscription the organization is bound to.

            - `type: optional "azure"`

              default: azure

            - `subscription_id: string`

          - `Gcp object`

            Asserting party: the GCP project the organization is bound to.

            - `type: optional "gcp"`

              default: gcp

            - `project_number: string`

          - `Oidc object`

            Asserting party: a customer-registered OIDC federation issuer.

            - `type: optional "oidc"`

              default: oidc

            - `issuer: optional string or null`

              The federation issuer's URL. Null when the presented credential failed verification.

        - `ip_address: optional string or null`

        - `subject: optional string or null`

          The provider's verified identifier for the caller; its form depends on the provider.

        - `user_agent: optional string or null`

      - `AttestedDeviceActor object`

        An attested mobile device authenticated via Apple App Attest.

        - `type: optional "attested_device_actor"`

          default: attested_device_actor

        - `external_client_id: string`

        - `kid_hash: string`

        - `ip_address: optional string or null`

        - `user_agent: optional string or null`

    - `id: optional string`

      Unique identifier for the activity e.g. 'activity_abcd1234'

    - `created_at: optional string`

      When this activity occurred.

      format: date-time

    - `new_plan: optional string or null`

      New plan type after upgrade.

    - `old_plan: optional string or null`

      Previous plan type.

    - `organization_id: optional string or null`

      Organization ID this activity is associated with

    - `organization_uuid: optional string or null`

      Organization UUID where the activity occurred. Null when the activity is not tied to an organization (for example, login and logout events or calls to the Compliance API).

  - `TrustedDeviceCredentialRotated object`

    The identity-verification credential of a trusted device was rotated to a new key.

    - `type: optional "trusted_device_credential_rotated"`

      default: trusted_device_credential_rotated

    - `actor: APIActor or UserActor or UnauthenticatedUserActor or 9 more`

      - `APIActor object`

        - `type: optional "api_actor"`

          default: api_actor

        - `api_key_id: string`

        - `ip_address: string`

        - `user_agent: string`

      - `UserActor object`

        - `type: optional "user_actor"`

          default: user_actor

        - `email_address: string`

          format: email

        - `ip_address: string`

        - `user_agent: string`

        - `user_id: string`

      - `UnauthenticatedUserActor object`

        - `type: optional "unauthenticated_user_actor"`

          default: unauthenticated_user_actor

        - `ip_address: string`

        - `user_agent: string`

        - `unauthenticated_email_address: optional string or null`

          format: email

      - `AnthropicActor object`

        - `type: optional "anthropic_actor"`

          default: anthropic_actor

        - `email_address: optional string or null`

          format: email

      - `SystemActor object`

        Automated background processing performed by Anthropic systems, acting
        without a user or customer credential.

        - `type: optional "system_actor"`

          default: system_actor

        - `service: optional string or null`

          Name of the automated process that performed the action, when known.

      - `AgentActor object`

        An agent acting under its own identity rather than a user's.

        - `type: optional "agent_actor"`

          default: agent_actor

        - `agent_id: string`

          The agent's ID, such as "cagt_01HX...".

      - `AdminAPIKeyActor object`

        - `type: optional "admin_api_key_actor"`

          default: admin_api_key_actor

        - `admin_api_key_id: string`

        - `ip_address: string`

        - `user_agent: string`

      - `ServiceAccountActor object`

        - `type: optional "service_account_actor"`

          default: service_account_actor

        - `ip_address: string`

        - `service_account_id: string`

        - `user_agent: string`

      - `ScimDirectorySyncActor object`

        - `type: optional "scim_directory_sync_actor"`

          default: scim_directory_sync_actor

        - `directory_id: string`

        - `workos_event_id: string`

        - `idp_connection_type: optional string or null`

      - `FederatedIdentityActor object`

        A federated external workload authenticated via a verified OIDC token.

        Carries the verified issuer, subject, and audience claims from the
        presented JWT.

        - `type: optional "federated_identity_actor"`

          default: federated_identity_actor

        - `issuer: string`

        - `subject: string`

        - `audience: optional array of string`

        - `ip_address: optional string or null`

        - `user_agent: optional string or null`

      - `FederatedActor object`

        An external identity asserted by a trusted provider — a cloud-provider
        gateway or a customer-registered federation issuer — acting without an
        Anthropic-provisioned account or service account.

        - `type: optional "federated_actor"`

          default: federated_actor

        - `provider: Aws or Azure or Gcp or Oidc`

          - `Aws object`

            Asserting party: the AWS account the organization is bound to.

            - `type: optional "aws"`

              default: aws

            - `account_id: string`

            - `signed_principal: string`

              The AWS-signed ARN of the IAM principal that requested the token.

          - `Azure object`

            Asserting party: the Azure subscription the organization is bound to.

            - `type: optional "azure"`

              default: azure

            - `subscription_id: string`

          - `Gcp object`

            Asserting party: the GCP project the organization is bound to.

            - `type: optional "gcp"`

              default: gcp

            - `project_number: string`

          - `Oidc object`

            Asserting party: a customer-registered OIDC federation issuer.

            - `type: optional "oidc"`

              default: oidc

            - `issuer: optional string or null`

              The federation issuer's URL. Null when the presented credential failed verification.

        - `ip_address: optional string or null`

        - `subject: optional string or null`

          The provider's verified identifier for the caller; its form depends on the provider.

        - `user_agent: optional string or null`

      - `AttestedDeviceActor object`

        An attested mobile device authenticated via Apple App Attest.

        - `type: optional "attested_device_actor"`

          default: attested_device_actor

        - `external_client_id: string`

        - `kid_hash: string`

        - `ip_address: optional string or null`

        - `user_agent: optional string or null`

    - `trusted_device_id: string`

      Identifier of the device whose credential was rotated, e.g. "tdev_...".

    - `id: optional string`

      Unique identifier for the activity e.g. 'activity_abcd1234'

    - `created_at: optional string`

      When this activity occurred.

      format: date-time

    - `organization_id: optional string or null`

      Organization ID this activity is associated with

    - `organization_uuid: optional string or null`

      Organization UUID where the activity occurred. Null when the activity is not tied to an organization (for example, login and logout events or calls to the Compliance API).

  - `TrustedDeviceEnrolled object`

    A device was enrolled as a trusted device for the user's account. Trusted devices can be used to confirm the user's identity for sensitive actions.

    - `type: optional "trusted_device_enrolled"`

      default: trusted_device_enrolled

    - `actor: APIActor or UserActor or UnauthenticatedUserActor or 9 more`

      - `APIActor object`

        - `type: optional "api_actor"`

          default: api_actor

        - `api_key_id: string`

        - `ip_address: string`

        - `user_agent: string`

      - `UserActor object`

        - `type: optional "user_actor"`

          default: user_actor

        - `email_address: string`

          format: email

        - `ip_address: string`

        - `user_agent: string`

        - `user_id: string`

      - `UnauthenticatedUserActor object`

        - `type: optional "unauthenticated_user_actor"`

          default: unauthenticated_user_actor

        - `ip_address: string`

        - `user_agent: string`

        - `unauthenticated_email_address: optional string or null`

          format: email

      - `AnthropicActor object`

        - `type: optional "anthropic_actor"`

          default: anthropic_actor

        - `email_address: optional string or null`

          format: email

      - `SystemActor object`

        Automated background processing performed by Anthropic systems, acting
        without a user or customer credential.

        - `type: optional "system_actor"`

          default: system_actor

        - `service: optional string or null`

          Name of the automated process that performed the action, when known.

      - `AgentActor object`

        An agent acting under its own identity rather than a user's.

        - `type: optional "agent_actor"`

          default: agent_actor

        - `agent_id: string`

          The agent's ID, such as "cagt_01HX...".

      - `AdminAPIKeyActor object`

        - `type: optional "admin_api_key_actor"`

          default: admin_api_key_actor

        - `admin_api_key_id: string`

        - `ip_address: string`

        - `user_agent: string`

      - `ServiceAccountActor object`

        - `type: optional "service_account_actor"`

          default: service_account_actor

        - `ip_address: string`

        - `service_account_id: string`

        - `user_agent: string`

      - `ScimDirectorySyncActor object`

        - `type: optional "scim_directory_sync_actor"`

          default: scim_directory_sync_actor

        - `directory_id: string`

        - `workos_event_id: string`

        - `idp_connection_type: optional string or null`

      - `FederatedIdentityActor object`

        A federated external workload authenticated via a verified OIDC token.

        Carries the verified issuer, subject, and audience claims from the
        presented JWT.

        - `type: optional "federated_identity_actor"`

          default: federated_identity_actor

        - `issuer: string`

        - `subject: string`

        - `audience: optional array of string`

        - `ip_address: optional string or null`

        - `user_agent: optional string or null`

      - `FederatedActor object`

        An external identity asserted by a trusted provider — a cloud-provider
        gateway or a customer-registered federation issuer — acting without an
        Anthropic-provisioned account or service account.

        - `type: optional "federated_actor"`

          default: federated_actor

        - `provider: Aws or Azure or Gcp or Oidc`

          - `Aws object`

            Asserting party: the AWS account the organization is bound to.

            - `type: optional "aws"`

              default: aws

            - `account_id: string`

            - `signed_principal: string`

              The AWS-signed ARN of the IAM principal that requested the token.

          - `Azure object`

            Asserting party: the Azure subscription the organization is bound to.

            - `type: optional "azure"`

              default: azure

            - `subscription_id: string`

          - `Gcp object`

            Asserting party: the GCP project the organization is bound to.

            - `type: optional "gcp"`

              default: gcp

            - `project_number: string`

          - `Oidc object`

            Asserting party: a customer-registered OIDC federation issuer.

            - `type: optional "oidc"`

              default: oidc

            - `issuer: optional string or null`

              The federation issuer's URL. Null when the presented credential failed verification.

        - `ip_address: optional string or null`

        - `subject: optional string or null`

          The provider's verified identifier for the caller; its form depends on the provider.

        - `user_agent: optional string or null`

      - `AttestedDeviceActor object`

        An attested mobile device authenticated via Apple App Attest.

        - `type: optional "attested_device_actor"`

          default: attested_device_actor

        - `external_client_id: string`

        - `kid_hash: string`

        - `ip_address: optional string or null`

        - `user_agent: optional string or null`

    - `enrollment_method: "oauth" or "session" or "unspecified"`

      How the user confirmed their identity when enrolling the device.

      - `"oauth"`

      - `"session"`

      - `"unspecified"`

    - `platform: "android" or "claude_in_slack" or "desktop_app" or 4 more`

      The kind of client the enrollment request came from.

      - `"android"`

      - `"claude_in_slack"`

      - `"desktop_app"`

      - `"ios"`

      - `"unspecified"`

      - `"web_claude_ai"`

      - `"web_console"`

    - `trusted_device_id: string`

      Identifier of the device that was enrolled, e.g. "tdev_...".

    - `id: optional string`

      Unique identifier for the activity e.g. 'activity_abcd1234'

    - `created_at: optional string`

      When this activity occurred.

      format: date-time

    - `organization_id: optional string or null`

      Organization ID this activity is associated with

    - `organization_uuid: optional string or null`

      Organization UUID where the activity occurred. Null when the activity is not tied to an organization (for example, login and logout events or calls to the Compliance API).

  - `TrustedDeviceRevoked object`

    A trusted device was removed from the user's account.

    - `type: optional "trusted_device_revoked"`

      default: trusted_device_revoked

    - `actor: APIActor or UserActor or UnauthenticatedUserActor or 9 more`

      - `APIActor object`

        - `type: optional "api_actor"`

          default: api_actor

        - `api_key_id: string`

        - `ip_address: string`

        - `user_agent: string`

      - `UserActor object`

        - `type: optional "user_actor"`

          default: user_actor

        - `email_address: string`

          format: email

        - `ip_address: string`

        - `user_agent: string`

        - `user_id: string`

      - `UnauthenticatedUserActor object`

        - `type: optional "unauthenticated_user_actor"`

          default: unauthenticated_user_actor

        - `ip_address: string`

        - `user_agent: string`

        - `unauthenticated_email_address: optional string or null`

          format: email

      - `AnthropicActor object`

        - `type: optional "anthropic_actor"`

          default: anthropic_actor

        - `email_address: optional string or null`

          format: email

      - `SystemActor object`

        Automated background processing performed by Anthropic systems, acting
        without a user or customer credential.

        - `type: optional "system_actor"`

          default: system_actor

        - `service: optional string or null`

          Name of the automated process that performed the action, when known.

      - `AgentActor object`

        An agent acting under its own identity rather than a user's.

        - `type: optional "agent_actor"`

          default: agent_actor

        - `agent_id: string`

          The agent's ID, such as "cagt_01HX...".

      - `AdminAPIKeyActor object`

        - `type: optional "admin_api_key_actor"`

          default: admin_api_key_actor

        - `admin_api_key_id: string`

        - `ip_address: string`

        - `user_agent: string`

      - `ServiceAccountActor object`

        - `type: optional "service_account_actor"`

          default: service_account_actor

        - `ip_address: string`

        - `service_account_id: string`

        - `user_agent: string`

      - `ScimDirectorySyncActor object`

        - `type: optional "scim_directory_sync_actor"`

          default: scim_directory_sync_actor

        - `directory_id: string`

        - `workos_event_id: string`

        - `idp_connection_type: optional string or null`

      - `FederatedIdentityActor object`

        A federated external workload authenticated via a verified OIDC token.

        Carries the verified issuer, subject, and audience claims from the
        presented JWT.

        - `type: optional "federated_identity_actor"`

          default: federated_identity_actor

        - `issuer: string`

        - `subject: string`

        - `audience: optional array of string`

        - `ip_address: optional string or null`

        - `user_agent: optional string or null`

      - `FederatedActor object`

        An external identity asserted by a trusted provider — a cloud-provider
        gateway or a customer-registered federation issuer — acting without an
        Anthropic-provisioned account or service account.

        - `type: optional "federated_actor"`

          default: federated_actor

        - `provider: Aws or Azure or Gcp or Oidc`

          - `Aws object`

            Asserting party: the AWS account the organization is bound to.

            - `type: optional "aws"`

              default: aws

            - `account_id: string`

            - `signed_principal: string`

              The AWS-signed ARN of the IAM principal that requested the token.

          - `Azure object`

            Asserting party: the Azure subscription the organization is bound to.

            - `type: optional "azure"`

              default: azure

            - `subscription_id: string`

          - `Gcp object`

            Asserting party: the GCP project the organization is bound to.

            - `type: optional "gcp"`

              default: gcp

            - `project_number: string`

          - `Oidc object`

            Asserting party: a customer-registered OIDC federation issuer.

            - `type: optional "oidc"`

              default: oidc

            - `issuer: optional string or null`

              The federation issuer's URL. Null when the presented credential failed verification.

        - `ip_address: optional string or null`

        - `subject: optional string or null`

          The provider's verified identifier for the caller; its form depends on the provider.

        - `user_agent: optional string or null`

      - `AttestedDeviceActor object`

        An attested mobile device authenticated via Apple App Attest.

        - `type: optional "attested_device_actor"`

          default: attested_device_actor

        - `external_client_id: string`

        - `kid_hash: string`

        - `ip_address: optional string or null`

        - `user_agent: optional string or null`

    - `reason: "org_member_removed" or "superseded" or "unspecified" or "user_revoked"`

      Why the device trust was removed.

      - `"org_member_removed"`

      - `"superseded"`

      - `"unspecified"`

      - `"user_revoked"`

    - `id: optional string`

      Unique identifier for the activity e.g. 'activity_abcd1234'

    - `created_at: optional string`

      When this activity occurred.

      format: date-time

    - `organization_id: optional string or null`

      Organization ID this activity is associated with

    - `organization_uuid: optional string or null`

      Organization UUID where the activity occurred. Null when the activity is not tied to an organization (for example, login and logout events or calls to the Compliance API).

    - `revoked_count: optional number or null`

      Number of devices removed. Set when a security action removed all of the user's trusted devices at once; absent when a single device was removed (see trusted_device_id).

    - `trusted_device_id: optional string or null`

      Identifier of the device that was removed, e.g. "tdev_...". Set when a single device was removed; absent when several devices were removed at once (see revoked_count).

  - `TunnelArchived object`

    An MCP tunnel was archived.

    - `type: optional "tunnel_archived"`

      default: tunnel_archived

    - `actor: APIActor or UserActor or UnauthenticatedUserActor or 9 more`

      - `APIActor object`

        - `type: optional "api_actor"`

          default: api_actor

        - `api_key_id: string`

        - `ip_address: string`

        - `user_agent: string`

      - `UserActor object`

        - `type: optional "user_actor"`

          default: user_actor

        - `email_address: string`

          format: email

        - `ip_address: string`

        - `user_agent: string`

        - `user_id: string`

      - `UnauthenticatedUserActor object`

        - `type: optional "unauthenticated_user_actor"`

          default: unauthenticated_user_actor

        - `ip_address: string`

        - `user_agent: string`

        - `unauthenticated_email_address: optional string or null`

          format: email

      - `AnthropicActor object`

        - `type: optional "anthropic_actor"`

          default: anthropic_actor

        - `email_address: optional string or null`

          format: email

      - `SystemActor object`

        Automated background processing performed by Anthropic systems, acting
        without a user or customer credential.

        - `type: optional "system_actor"`

          default: system_actor

        - `service: optional string or null`

          Name of the automated process that performed the action, when known.

      - `AgentActor object`

        An agent acting under its own identity rather than a user's.

        - `type: optional "agent_actor"`

          default: agent_actor

        - `agent_id: string`

          The agent's ID, such as "cagt_01HX...".

      - `AdminAPIKeyActor object`

        - `type: optional "admin_api_key_actor"`

          default: admin_api_key_actor

        - `admin_api_key_id: string`

        - `ip_address: string`

        - `user_agent: string`

      - `ServiceAccountActor object`

        - `type: optional "service_account_actor"`

          default: service_account_actor

        - `ip_address: string`

        - `service_account_id: string`

        - `user_agent: string`

      - `ScimDirectorySyncActor object`

        - `type: optional "scim_directory_sync_actor"`

          default: scim_directory_sync_actor

        - `directory_id: string`

        - `workos_event_id: string`

        - `idp_connection_type: optional string or null`

      - `FederatedIdentityActor object`

        A federated external workload authenticated via a verified OIDC token.

        Carries the verified issuer, subject, and audience claims from the
        presented JWT.

        - `type: optional "federated_identity_actor"`

          default: federated_identity_actor

        - `issuer: string`

        - `subject: string`

        - `audience: optional array of string`

        - `ip_address: optional string or null`

        - `user_agent: optional string or null`

      - `FederatedActor object`

        An external identity asserted by a trusted provider — a cloud-provider
        gateway or a customer-registered federation issuer — acting without an
        Anthropic-provisioned account or service account.

        - `type: optional "federated_actor"`

          default: federated_actor

        - `provider: Aws or Azure or Gcp or Oidc`

          - `Aws object`

            Asserting party: the AWS account the organization is bound to.

            - `type: optional "aws"`

              default: aws

            - `account_id: string`

            - `signed_principal: string`

              The AWS-signed ARN of the IAM principal that requested the token.

          - `Azure object`

            Asserting party: the Azure subscription the organization is bound to.

            - `type: optional "azure"`

              default: azure

            - `subscription_id: string`

          - `Gcp object`

            Asserting party: the GCP project the organization is bound to.

            - `type: optional "gcp"`

              default: gcp

            - `project_number: string`

          - `Oidc object`

            Asserting party: a customer-registered OIDC federation issuer.

            - `type: optional "oidc"`

              default: oidc

            - `issuer: optional string or null`

              The federation issuer's URL. Null when the presented credential failed verification.

        - `ip_address: optional string or null`

        - `subject: optional string or null`

          The provider's verified identifier for the caller; its form depends on the provider.

        - `user_agent: optional string or null`

      - `AttestedDeviceActor object`

        An attested mobile device authenticated via Apple App Attest.

        - `type: optional "attested_device_actor"`

          default: attested_device_actor

        - `external_client_id: string`

        - `kid_hash: string`

        - `ip_address: optional string or null`

        - `user_agent: optional string or null`

    - `tunnel_id: string`

    - `id: optional string`

      Unique identifier for the activity e.g. 'activity_abcd1234'

    - `created_at: optional string`

      When this activity occurred.

      format: date-time

    - `organization_id: optional string or null`

      Organization ID this activity is associated with

    - `organization_uuid: optional string or null`

      Organization UUID where the activity occurred. Null when the activity is not tied to an organization (for example, login and logout events or calls to the Compliance API).

  - `TunnelCertificateAdded object`

    An inner-TLS CA certificate was added to a tunnel.

    - `type: optional "tunnel_certificate_added"`

      default: tunnel_certificate_added

    - `actor: APIActor or UserActor or UnauthenticatedUserActor or 9 more`

      - `APIActor object`

        - `type: optional "api_actor"`

          default: api_actor

        - `api_key_id: string`

        - `ip_address: string`

        - `user_agent: string`

      - `UserActor object`

        - `type: optional "user_actor"`

          default: user_actor

        - `email_address: string`

          format: email

        - `ip_address: string`

        - `user_agent: string`

        - `user_id: string`

      - `UnauthenticatedUserActor object`

        - `type: optional "unauthenticated_user_actor"`

          default: unauthenticated_user_actor

        - `ip_address: string`

        - `user_agent: string`

        - `unauthenticated_email_address: optional string or null`

          format: email

      - `AnthropicActor object`

        - `type: optional "anthropic_actor"`

          default: anthropic_actor

        - `email_address: optional string or null`

          format: email

      - `SystemActor object`

        Automated background processing performed by Anthropic systems, acting
        without a user or customer credential.

        - `type: optional "system_actor"`

          default: system_actor

        - `service: optional string or null`

          Name of the automated process that performed the action, when known.

      - `AgentActor object`

        An agent acting under its own identity rather than a user's.

        - `type: optional "agent_actor"`

          default: agent_actor

        - `agent_id: string`

          The agent's ID, such as "cagt_01HX...".

      - `AdminAPIKeyActor object`

        - `type: optional "admin_api_key_actor"`

          default: admin_api_key_actor

        - `admin_api_key_id: string`

        - `ip_address: string`

        - `user_agent: string`

      - `ServiceAccountActor object`

        - `type: optional "service_account_actor"`

          default: service_account_actor

        - `ip_address: string`

        - `service_account_id: string`

        - `user_agent: string`

      - `ScimDirectorySyncActor object`

        - `type: optional "scim_directory_sync_actor"`

          default: scim_directory_sync_actor

        - `directory_id: string`

        - `workos_event_id: string`

        - `idp_connection_type: optional string or null`

      - `FederatedIdentityActor object`

        A federated external workload authenticated via a verified OIDC token.

        Carries the verified issuer, subject, and audience claims from the
        presented JWT.

        - `type: optional "federated_identity_actor"`

          default: federated_identity_actor

        - `issuer: string`

        - `subject: string`

        - `audience: optional array of string`

        - `ip_address: optional string or null`

        - `user_agent: optional string or null`

      - `FederatedActor object`

        An external identity asserted by a trusted provider — a cloud-provider
        gateway or a customer-registered federation issuer — acting without an
        Anthropic-provisioned account or service account.

        - `type: optional "federated_actor"`

          default: federated_actor

        - `provider: Aws or Azure or Gcp or Oidc`

          - `Aws object`

            Asserting party: the AWS account the organization is bound to.

            - `type: optional "aws"`

              default: aws

            - `account_id: string`

            - `signed_principal: string`

              The AWS-signed ARN of the IAM principal that requested the token.

          - `Azure object`

            Asserting party: the Azure subscription the organization is bound to.

            - `type: optional "azure"`

              default: azure

            - `subscription_id: string`

          - `Gcp object`

            Asserting party: the GCP project the organization is bound to.

            - `type: optional "gcp"`

              default: gcp

            - `project_number: string`

          - `Oidc object`

            Asserting party: a customer-registered OIDC federation issuer.

            - `type: optional "oidc"`

              default: oidc

            - `issuer: optional string or null`

              The federation issuer's URL. Null when the presented credential failed verification.

        - `ip_address: optional string or null`

        - `subject: optional string or null`

          The provider's verified identifier for the caller; its form depends on the provider.

        - `user_agent: optional string or null`

      - `AttestedDeviceActor object`

        An attested mobile device authenticated via Apple App Attest.

        - `type: optional "attested_device_actor"`

          default: attested_device_actor

        - `external_client_id: string`

        - `kid_hash: string`

        - `ip_address: optional string or null`

        - `user_agent: optional string or null`

    - `certificate_id: string`

    - `tunnel_id: string`

    - `id: optional string`

      Unique identifier for the activity e.g. 'activity_abcd1234'

    - `certificate_fingerprint: optional string or null`

    - `created_at: optional string`

      When this activity occurred.

      format: date-time

    - `organization_id: optional string or null`

      Organization ID this activity is associated with

    - `organization_uuid: optional string or null`

      Organization UUID where the activity occurred. Null when the activity is not tied to an organization (for example, login and logout events or calls to the Compliance API).

  - `TunnelCertificateRevoked object`

    An inner-TLS CA certificate was revoked from a tunnel.

    - `type: optional "tunnel_certificate_revoked"`

      default: tunnel_certificate_revoked

    - `actor: APIActor or UserActor or UnauthenticatedUserActor or 9 more`

      - `APIActor object`

        - `type: optional "api_actor"`

          default: api_actor

        - `api_key_id: string`

        - `ip_address: string`

        - `user_agent: string`

      - `UserActor object`

        - `type: optional "user_actor"`

          default: user_actor

        - `email_address: string`

          format: email

        - `ip_address: string`

        - `user_agent: string`

        - `user_id: string`

      - `UnauthenticatedUserActor object`

        - `type: optional "unauthenticated_user_actor"`

          default: unauthenticated_user_actor

        - `ip_address: string`

        - `user_agent: string`

        - `unauthenticated_email_address: optional string or null`

          format: email

      - `AnthropicActor object`

        - `type: optional "anthropic_actor"`

          default: anthropic_actor

        - `email_address: optional string or null`

          format: email

      - `SystemActor object`

        Automated background processing performed by Anthropic systems, acting
        without a user or customer credential.

        - `type: optional "system_actor"`

          default: system_actor

        - `service: optional string or null`

          Name of the automated process that performed the action, when known.

      - `AgentActor object`

        An agent acting under its own identity rather than a user's.

        - `type: optional "agent_actor"`

          default: agent_actor

        - `agent_id: string`

          The agent's ID, such as "cagt_01HX...".

      - `AdminAPIKeyActor object`

        - `type: optional "admin_api_key_actor"`

          default: admin_api_key_actor

        - `admin_api_key_id: string`

        - `ip_address: string`

        - `user_agent: string`

      - `ServiceAccountActor object`

        - `type: optional "service_account_actor"`

          default: service_account_actor

        - `ip_address: string`

        - `service_account_id: string`

        - `user_agent: string`

      - `ScimDirectorySyncActor object`

        - `type: optional "scim_directory_sync_actor"`

          default: scim_directory_sync_actor

        - `directory_id: string`

        - `workos_event_id: string`

        - `idp_connection_type: optional string or null`

      - `FederatedIdentityActor object`

        A federated external workload authenticated via a verified OIDC token.

        Carries the verified issuer, subject, and audience claims from the
        presented JWT.

        - `type: optional "federated_identity_actor"`

          default: federated_identity_actor

        - `issuer: string`

        - `subject: string`

        - `audience: optional array of string`

        - `ip_address: optional string or null`

        - `user_agent: optional string or null`

      - `FederatedActor object`

        An external identity asserted by a trusted provider — a cloud-provider
        gateway or a customer-registered federation issuer — acting without an
        Anthropic-provisioned account or service account.

        - `type: optional "federated_actor"`

          default: federated_actor

        - `provider: Aws or Azure or Gcp or Oidc`

          - `Aws object`

            Asserting party: the AWS account the organization is bound to.

            - `type: optional "aws"`

              default: aws

            - `account_id: string`

            - `signed_principal: string`

              The AWS-signed ARN of the IAM principal that requested the token.

          - `Azure object`

            Asserting party: the Azure subscription the organization is bound to.

            - `type: optional "azure"`

              default: azure

            - `subscription_id: string`

          - `Gcp object`

            Asserting party: the GCP project the organization is bound to.

            - `type: optional "gcp"`

              default: gcp

            - `project_number: string`

          - `Oidc object`

            Asserting party: a customer-registered OIDC federation issuer.

            - `type: optional "oidc"`

              default: oidc

            - `issuer: optional string or null`

              The federation issuer's URL. Null when the presented credential failed verification.

        - `ip_address: optional string or null`

        - `subject: optional string or null`

          The provider's verified identifier for the caller; its form depends on the provider.

        - `user_agent: optional string or null`

      - `AttestedDeviceActor object`

        An attested mobile device authenticated via Apple App Attest.

        - `type: optional "attested_device_actor"`

          default: attested_device_actor

        - `external_client_id: string`

        - `kid_hash: string`

        - `ip_address: optional string or null`

        - `user_agent: optional string or null`

    - `certificate_id: string`

    - `tunnel_id: string`

    - `id: optional string`

      Unique identifier for the activity e.g. 'activity_abcd1234'

    - `certificate_fingerprint: optional string or null`

    - `created_at: optional string`

      When this activity occurred.

      format: date-time

    - `organization_id: optional string or null`

      Organization ID this activity is associated with

    - `organization_uuid: optional string or null`

      Organization UUID where the activity occurred. Null when the activity is not tied to an organization (for example, login and logout events or calls to the Compliance API).

  - `TunnelCreated object`

    An MCP tunnel was created.

    - `type: optional "tunnel_created"`

      default: tunnel_created

    - `actor: APIActor or UserActor or UnauthenticatedUserActor or 9 more`

      - `APIActor object`

        - `type: optional "api_actor"`

          default: api_actor

        - `api_key_id: string`

        - `ip_address: string`

        - `user_agent: string`

      - `UserActor object`

        - `type: optional "user_actor"`

          default: user_actor

        - `email_address: string`

          format: email

        - `ip_address: string`

        - `user_agent: string`

        - `user_id: string`

      - `UnauthenticatedUserActor object`

        - `type: optional "unauthenticated_user_actor"`

          default: unauthenticated_user_actor

        - `ip_address: string`

        - `user_agent: string`

        - `unauthenticated_email_address: optional string or null`

          format: email

      - `AnthropicActor object`

        - `type: optional "anthropic_actor"`

          default: anthropic_actor

        - `email_address: optional string or null`

          format: email

      - `SystemActor object`

        Automated background processing performed by Anthropic systems, acting
        without a user or customer credential.

        - `type: optional "system_actor"`

          default: system_actor

        - `service: optional string or null`

          Name of the automated process that performed the action, when known.

      - `AgentActor object`

        An agent acting under its own identity rather than a user's.

        - `type: optional "agent_actor"`

          default: agent_actor

        - `agent_id: string`

          The agent's ID, such as "cagt_01HX...".

      - `AdminAPIKeyActor object`

        - `type: optional "admin_api_key_actor"`

          default: admin_api_key_actor

        - `admin_api_key_id: string`

        - `ip_address: string`

        - `user_agent: string`

      - `ServiceAccountActor object`

        - `type: optional "service_account_actor"`

          default: service_account_actor

        - `ip_address: string`

        - `service_account_id: string`

        - `user_agent: string`

      - `ScimDirectorySyncActor object`

        - `type: optional "scim_directory_sync_actor"`

          default: scim_directory_sync_actor

        - `directory_id: string`

        - `workos_event_id: string`

        - `idp_connection_type: optional string or null`

      - `FederatedIdentityActor object`

        A federated external workload authenticated via a verified OIDC token.

        Carries the verified issuer, subject, and audience claims from the
        presented JWT.

        - `type: optional "federated_identity_actor"`

          default: federated_identity_actor

        - `issuer: string`

        - `subject: string`

        - `audience: optional array of string`

        - `ip_address: optional string or null`

        - `user_agent: optional string or null`

      - `FederatedActor object`

        An external identity asserted by a trusted provider — a cloud-provider
        gateway or a customer-registered federation issuer — acting without an
        Anthropic-provisioned account or service account.

        - `type: optional "federated_actor"`

          default: federated_actor

        - `provider: Aws or Azure or Gcp or Oidc`

          - `Aws object`

            Asserting party: the AWS account the organization is bound to.

            - `type: optional "aws"`

              default: aws

            - `account_id: string`

            - `signed_principal: string`

              The AWS-signed ARN of the IAM principal that requested the token.

          - `Azure object`

            Asserting party: the Azure subscription the organization is bound to.

            - `type: optional "azure"`

              default: azure

            - `subscription_id: string`

          - `Gcp object`

            Asserting party: the GCP project the organization is bound to.

            - `type: optional "gcp"`

              default: gcp

            - `project_number: string`

          - `Oidc object`

            Asserting party: a customer-registered OIDC federation issuer.

            - `type: optional "oidc"`

              default: oidc

            - `issuer: optional string or null`

              The federation issuer's URL. Null when the presented credential failed verification.

        - `ip_address: optional string or null`

        - `subject: optional string or null`

          The provider's verified identifier for the caller; its form depends on the provider.

        - `user_agent: optional string or null`

      - `AttestedDeviceActor object`

        An attested mobile device authenticated via Apple App Attest.

        - `type: optional "attested_device_actor"`

          default: attested_device_actor

        - `external_client_id: string`

        - `kid_hash: string`

        - `ip_address: optional string or null`

        - `user_agent: optional string or null`

    - `tunnel_id: string`

    - `id: optional string`

      Unique identifier for the activity e.g. 'activity_abcd1234'

    - `created_at: optional string`

      When this activity occurred.

      format: date-time

    - `organization_id: optional string or null`

      Organization ID this activity is associated with

    - `organization_uuid: optional string or null`

      Organization UUID where the activity occurred. Null when the activity is not tied to an organization (for example, login and logout events or calls to the Compliance API).

    - `tunnel_token_id: optional string or null`

      Id of the tunnel token issued with the tunnel and returned once in the create response; set only when creating the tunnel also issued its token, and absent for a tunnel whose token is revealed separately

  - `TunnelTokenMinted object`

    An access token for MCP tunnels was created.

    - `type: optional "tunnel_token_minted"`

      default: tunnel_token_minted

    - `actor: APIActor or UserActor or UnauthenticatedUserActor or 9 more`

      - `APIActor object`

        - `type: optional "api_actor"`

          default: api_actor

        - `api_key_id: string`

        - `ip_address: string`

        - `user_agent: string`

      - `UserActor object`

        - `type: optional "user_actor"`

          default: user_actor

        - `email_address: string`

          format: email

        - `ip_address: string`

        - `user_agent: string`

        - `user_id: string`

      - `UnauthenticatedUserActor object`

        - `type: optional "unauthenticated_user_actor"`

          default: unauthenticated_user_actor

        - `ip_address: string`

        - `user_agent: string`

        - `unauthenticated_email_address: optional string or null`

          format: email

      - `AnthropicActor object`

        - `type: optional "anthropic_actor"`

          default: anthropic_actor

        - `email_address: optional string or null`

          format: email

      - `SystemActor object`

        Automated background processing performed by Anthropic systems, acting
        without a user or customer credential.

        - `type: optional "system_actor"`

          default: system_actor

        - `service: optional string or null`

          Name of the automated process that performed the action, when known.

      - `AgentActor object`

        An agent acting under its own identity rather than a user's.

        - `type: optional "agent_actor"`

          default: agent_actor

        - `agent_id: string`

          The agent's ID, such as "cagt_01HX...".

      - `AdminAPIKeyActor object`

        - `type: optional "admin_api_key_actor"`

          default: admin_api_key_actor

        - `admin_api_key_id: string`

        - `ip_address: string`

        - `user_agent: string`

      - `ServiceAccountActor object`

        - `type: optional "service_account_actor"`

          default: service_account_actor

        - `ip_address: string`

        - `service_account_id: string`

        - `user_agent: string`

      - `ScimDirectorySyncActor object`

        - `type: optional "scim_directory_sync_actor"`

          default: scim_directory_sync_actor

        - `directory_id: string`

        - `workos_event_id: string`

        - `idp_connection_type: optional string or null`

      - `FederatedIdentityActor object`

        A federated external workload authenticated via a verified OIDC token.

        Carries the verified issuer, subject, and audience claims from the
        presented JWT.

        - `type: optional "federated_identity_actor"`

          default: federated_identity_actor

        - `issuer: string`

        - `subject: string`

        - `audience: optional array of string`

        - `ip_address: optional string or null`

        - `user_agent: optional string or null`

      - `FederatedActor object`

        An external identity asserted by a trusted provider — a cloud-provider
        gateway or a customer-registered federation issuer — acting without an
        Anthropic-provisioned account or service account.

        - `type: optional "federated_actor"`

          default: federated_actor

        - `provider: Aws or Azure or Gcp or Oidc`

          - `Aws object`

            Asserting party: the AWS account the organization is bound to.

            - `type: optional "aws"`

              default: aws

            - `account_id: string`

            - `signed_principal: string`

              The AWS-signed ARN of the IAM principal that requested the token.

          - `Azure object`

            Asserting party: the Azure subscription the organization is bound to.

            - `type: optional "azure"`

              default: azure

            - `subscription_id: string`

          - `Gcp object`

            Asserting party: the GCP project the organization is bound to.

            - `type: optional "gcp"`

              default: gcp

            - `project_number: string`

          - `Oidc object`

            Asserting party: a customer-registered OIDC federation issuer.

            - `type: optional "oidc"`

              default: oidc

            - `issuer: optional string or null`

              The federation issuer's URL. Null when the presented credential failed verification.

        - `ip_address: optional string or null`

        - `subject: optional string or null`

          The provider's verified identifier for the caller; its form depends on the provider.

        - `user_agent: optional string or null`

      - `AttestedDeviceActor object`

        An attested mobile device authenticated via Apple App Attest.

        - `type: optional "attested_device_actor"`

          default: attested_device_actor

        - `external_client_id: string`

        - `kid_hash: string`

        - `ip_address: optional string or null`

        - `user_agent: optional string or null`

    - `token_id: string`

    - `id: optional string`

      Unique identifier for the activity e.g. 'activity_abcd1234'

    - `created_at: optional string`

      When this activity occurred.

      format: date-time

    - `organization_id: optional string or null`

      Organization ID this activity is associated with

    - `organization_uuid: optional string or null`

      Organization UUID where the activity occurred. Null when the activity is not tied to an organization (for example, login and logout events or calls to the Compliance API).

    - `token_name: optional string or null`

    - `tunnel_id: optional string or null`

      Id of the one tunnel that the token is limited to; absent for a token that is not limited to one tunnel

  - `TunnelTokenRevealed object`

    The Cloudflare connector secret for a tunnel was revealed to the caller.

    - `type: optional "tunnel_token_revealed"`

      default: tunnel_token_revealed

    - `actor: APIActor or UserActor or UnauthenticatedUserActor or 9 more`

      - `APIActor object`

        - `type: optional "api_actor"`

          default: api_actor

        - `api_key_id: string`

        - `ip_address: string`

        - `user_agent: string`

      - `UserActor object`

        - `type: optional "user_actor"`

          default: user_actor

        - `email_address: string`

          format: email

        - `ip_address: string`

        - `user_agent: string`

        - `user_id: string`

      - `UnauthenticatedUserActor object`

        - `type: optional "unauthenticated_user_actor"`

          default: unauthenticated_user_actor

        - `ip_address: string`

        - `user_agent: string`

        - `unauthenticated_email_address: optional string or null`

          format: email

      - `AnthropicActor object`

        - `type: optional "anthropic_actor"`

          default: anthropic_actor

        - `email_address: optional string or null`

          format: email

      - `SystemActor object`

        Automated background processing performed by Anthropic systems, acting
        without a user or customer credential.

        - `type: optional "system_actor"`

          default: system_actor

        - `service: optional string or null`

          Name of the automated process that performed the action, when known.

      - `AgentActor object`

        An agent acting under its own identity rather than a user's.

        - `type: optional "agent_actor"`

          default: agent_actor

        - `agent_id: string`

          The agent's ID, such as "cagt_01HX...".

      - `AdminAPIKeyActor object`

        - `type: optional "admin_api_key_actor"`

          default: admin_api_key_actor

        - `admin_api_key_id: string`

        - `ip_address: string`

        - `user_agent: string`

      - `ServiceAccountActor object`

        - `type: optional "service_account_actor"`

          default: service_account_actor

        - `ip_address: string`

        - `service_account_id: string`

        - `user_agent: string`

      - `ScimDirectorySyncActor object`

        - `type: optional "scim_directory_sync_actor"`

          default: scim_directory_sync_actor

        - `directory_id: string`

        - `workos_event_id: string`

        - `idp_connection_type: optional string or null`

      - `FederatedIdentityActor object`

        A federated external workload authenticated via a verified OIDC token.

        Carries the verified issuer, subject, and audience claims from the
        presented JWT.

        - `type: optional "federated_identity_actor"`

          default: federated_identity_actor

        - `issuer: string`

        - `subject: string`

        - `audience: optional array of string`

        - `ip_address: optional string or null`

        - `user_agent: optional string or null`

      - `FederatedActor object`

        An external identity asserted by a trusted provider — a cloud-provider
        gateway or a customer-registered federation issuer — acting without an
        Anthropic-provisioned account or service account.

        - `type: optional "federated_actor"`

          default: federated_actor

        - `provider: Aws or Azure or Gcp or Oidc`

          - `Aws object`

            Asserting party: the AWS account the organization is bound to.

            - `type: optional "aws"`

              default: aws

            - `account_id: string`

            - `signed_principal: string`

              The AWS-signed ARN of the IAM principal that requested the token.

          - `Azure object`

            Asserting party: the Azure subscription the organization is bound to.

            - `type: optional "azure"`

              default: azure

            - `subscription_id: string`

          - `Gcp object`

            Asserting party: the GCP project the organization is bound to.

            - `type: optional "gcp"`

              default: gcp

            - `project_number: string`

          - `Oidc object`

            Asserting party: a customer-registered OIDC federation issuer.

            - `type: optional "oidc"`

              default: oidc

            - `issuer: optional string or null`

              The federation issuer's URL. Null when the presented credential failed verification.

        - `ip_address: optional string or null`

        - `subject: optional string or null`

          The provider's verified identifier for the caller; its form depends on the provider.

        - `user_agent: optional string or null`

      - `AttestedDeviceActor object`

        An attested mobile device authenticated via Apple App Attest.

        - `type: optional "attested_device_actor"`

          default: attested_device_actor

        - `external_client_id: string`

        - `kid_hash: string`

        - `ip_address: optional string or null`

        - `user_agent: optional string or null`

    - `tunnel_id: string`

    - `tunnel_token_id: string`

    - `id: optional string`

      Unique identifier for the activity e.g. 'activity_abcd1234'

    - `created_at: optional string`

      When this activity occurred.

      format: date-time

    - `organization_id: optional string or null`

      Organization ID this activity is associated with

    - `organization_uuid: optional string or null`

      Organization UUID where the activity occurred. Null when the activity is not tied to an organization (for example, login and logout events or calls to the Compliance API).

  - `TunnelTokenRevoked object`

    An access token for MCP tunnels was revoked.

    - `type: optional "tunnel_token_revoked"`

      default: tunnel_token_revoked

    - `actor: APIActor or UserActor or UnauthenticatedUserActor or 9 more`

      - `APIActor object`

        - `type: optional "api_actor"`

          default: api_actor

        - `api_key_id: string`

        - `ip_address: string`

        - `user_agent: string`

      - `UserActor object`

        - `type: optional "user_actor"`

          default: user_actor

        - `email_address: string`

          format: email

        - `ip_address: string`

        - `user_agent: string`

        - `user_id: string`

      - `UnauthenticatedUserActor object`

        - `type: optional "unauthenticated_user_actor"`

          default: unauthenticated_user_actor

        - `ip_address: string`

        - `user_agent: string`

        - `unauthenticated_email_address: optional string or null`

          format: email

      - `AnthropicActor object`

        - `type: optional "anthropic_actor"`

          default: anthropic_actor

        - `email_address: optional string or null`

          format: email

      - `SystemActor object`

        Automated background processing performed by Anthropic systems, acting
        without a user or customer credential.

        - `type: optional "system_actor"`

          default: system_actor

        - `service: optional string or null`

          Name of the automated process that performed the action, when known.

      - `AgentActor object`

        An agent acting under its own identity rather than a user's.

        - `type: optional "agent_actor"`

          default: agent_actor

        - `agent_id: string`

          The agent's ID, such as "cagt_01HX...".

      - `AdminAPIKeyActor object`

        - `type: optional "admin_api_key_actor"`

          default: admin_api_key_actor

        - `admin_api_key_id: string`

        - `ip_address: string`

        - `user_agent: string`

      - `ServiceAccountActor object`

        - `type: optional "service_account_actor"`

          default: service_account_actor

        - `ip_address: string`

        - `service_account_id: string`

        - `user_agent: string`

      - `ScimDirectorySyncActor object`

        - `type: optional "scim_directory_sync_actor"`

          default: scim_directory_sync_actor

        - `directory_id: string`

        - `workos_event_id: string`

        - `idp_connection_type: optional string or null`

      - `FederatedIdentityActor object`

        A federated external workload authenticated via a verified OIDC token.

        Carries the verified issuer, subject, and audience claims from the
        presented JWT.

        - `type: optional "federated_identity_actor"`

          default: federated_identity_actor

        - `issuer: string`

        - `subject: string`

        - `audience: optional array of string`

        - `ip_address: optional string or null`

        - `user_agent: optional string or null`

      - `FederatedActor object`

        An external identity asserted by a trusted provider — a cloud-provider
        gateway or a customer-registered federation issuer — acting without an
        Anthropic-provisioned account or service account.

        - `type: optional "federated_actor"`

          default: federated_actor

        - `provider: Aws or Azure or Gcp or Oidc`

          - `Aws object`

            Asserting party: the AWS account the organization is bound to.

            - `type: optional "aws"`

              default: aws

            - `account_id: string`

            - `signed_principal: string`

              The AWS-signed ARN of the IAM principal that requested the token.

          - `Azure object`

            Asserting party: the Azure subscription the organization is bound to.

            - `type: optional "azure"`

              default: azure

            - `subscription_id: string`

          - `Gcp object`

            Asserting party: the GCP project the organization is bound to.

            - `type: optional "gcp"`

              default: gcp

            - `project_number: string`

          - `Oidc object`

            Asserting party: a customer-registered OIDC federation issuer.

            - `type: optional "oidc"`

              default: oidc

            - `issuer: optional string or null`

              The federation issuer's URL. Null when the presented credential failed verification.

        - `ip_address: optional string or null`

        - `subject: optional string or null`

          The provider's verified identifier for the caller; its form depends on the provider.

        - `user_agent: optional string or null`

      - `AttestedDeviceActor object`

        An attested mobile device authenticated via Apple App Attest.

        - `type: optional "attested_device_actor"`

          default: attested_device_actor

        - `external_client_id: string`

        - `kid_hash: string`

        - `ip_address: optional string or null`

        - `user_agent: optional string or null`

    - `token_id: string`

    - `id: optional string`

      Unique identifier for the activity e.g. 'activity_abcd1234'

    - `created_at: optional string`

      When this activity occurred.

      format: date-time

    - `organization_id: optional string or null`

      Organization ID this activity is associated with

    - `organization_uuid: optional string or null`

      Organization UUID where the activity occurred. Null when the activity is not tied to an organization (for example, login and logout events or calls to the Compliance API).

    - `token_name: optional string or null`

      Name the administrator gave the token when it was created, if any

  - `TunnelTokenRotated object`

    The Cloudflare connector secret for a tunnel was rotated.

    `tunnel_token_id` is the id of the *newly-issued* token. The previous
    token is invalidated by the rotation and its id is not recorded here.

    - `type: optional "tunnel_token_rotated"`

      default: tunnel_token_rotated

    - `actor: APIActor or UserActor or UnauthenticatedUserActor or 9 more`

      - `APIActor object`

        - `type: optional "api_actor"`

          default: api_actor

        - `api_key_id: string`

        - `ip_address: string`

        - `user_agent: string`

      - `UserActor object`

        - `type: optional "user_actor"`

          default: user_actor

        - `email_address: string`

          format: email

        - `ip_address: string`

        - `user_agent: string`

        - `user_id: string`

      - `UnauthenticatedUserActor object`

        - `type: optional "unauthenticated_user_actor"`

          default: unauthenticated_user_actor

        - `ip_address: string`

        - `user_agent: string`

        - `unauthenticated_email_address: optional string or null`

          format: email

      - `AnthropicActor object`

        - `type: optional "anthropic_actor"`

          default: anthropic_actor

        - `email_address: optional string or null`

          format: email

      - `SystemActor object`

        Automated background processing performed by Anthropic systems, acting
        without a user or customer credential.

        - `type: optional "system_actor"`

          default: system_actor

        - `service: optional string or null`

          Name of the automated process that performed the action, when known.

      - `AgentActor object`

        An agent acting under its own identity rather than a user's.

        - `type: optional "agent_actor"`

          default: agent_actor

        - `agent_id: string`

          The agent's ID, such as "cagt_01HX...".

      - `AdminAPIKeyActor object`

        - `type: optional "admin_api_key_actor"`

          default: admin_api_key_actor

        - `admin_api_key_id: string`

        - `ip_address: string`

        - `user_agent: string`

      - `ServiceAccountActor object`

        - `type: optional "service_account_actor"`

          default: service_account_actor

        - `ip_address: string`

        - `service_account_id: string`

        - `user_agent: string`

      - `ScimDirectorySyncActor object`

        - `type: optional "scim_directory_sync_actor"`

          default: scim_directory_sync_actor

        - `directory_id: string`

        - `workos_event_id: string`

        - `idp_connection_type: optional string or null`

      - `FederatedIdentityActor object`

        A federated external workload authenticated via a verified OIDC token.

        Carries the verified issuer, subject, and audience claims from the
        presented JWT.

        - `type: optional "federated_identity_actor"`

          default: federated_identity_actor

        - `issuer: string`

        - `subject: string`

        - `audience: optional array of string`

        - `ip_address: optional string or null`

        - `user_agent: optional string or null`

      - `FederatedActor object`

        An external identity asserted by a trusted provider — a cloud-provider
        gateway or a customer-registered federation issuer — acting without an
        Anthropic-provisioned account or service account.

        - `type: optional "federated_actor"`

          default: federated_actor

        - `provider: Aws or Azure or Gcp or Oidc`

          - `Aws object`

            Asserting party: the AWS account the organization is bound to.

            - `type: optional "aws"`

              default: aws

            - `account_id: string`

            - `signed_principal: string`

              The AWS-signed ARN of the IAM principal that requested the token.

          - `Azure object`

            Asserting party: the Azure subscription the organization is bound to.

            - `type: optional "azure"`

              default: azure

            - `subscription_id: string`

          - `Gcp object`

            Asserting party: the GCP project the organization is bound to.

            - `type: optional "gcp"`

              default: gcp

            - `project_number: string`

          - `Oidc object`

            Asserting party: a customer-registered OIDC federation issuer.

            - `type: optional "oidc"`

              default: oidc

            - `issuer: optional string or null`

              The federation issuer's URL. Null when the presented credential failed verification.

        - `ip_address: optional string or null`

        - `subject: optional string or null`

          The provider's verified identifier for the caller; its form depends on the provider.

        - `user_agent: optional string or null`

      - `AttestedDeviceActor object`

        An attested mobile device authenticated via Apple App Attest.

        - `type: optional "attested_device_actor"`

          default: attested_device_actor

        - `external_client_id: string`

        - `kid_hash: string`

        - `ip_address: optional string or null`

        - `user_agent: optional string or null`

    - `tunnel_id: string`

    - `tunnel_token_id: string`

    - `id: optional string`

      Unique identifier for the activity e.g. 'activity_abcd1234'

    - `created_at: optional string`

      When this activity occurred.

      format: date-time

    - `organization_id: optional string or null`

      Organization ID this activity is associated with

    - `organization_uuid: optional string or null`

      Organization UUID where the activity occurred. Null when the activity is not tied to an organization (for example, login and logout events or calls to the Compliance API).

    - `reason: optional string or null`

  - `TwoStepVerificationMethodAdded object`

    A two-step verification method was added to a user's account.

    - `type: optional "two_step_verification_method_added"`

      default: two_step_verification_method_added

    - `actor: APIActor or UserActor or UnauthenticatedUserActor or 9 more`

      - `APIActor object`

        - `type: optional "api_actor"`

          default: api_actor

        - `api_key_id: string`

        - `ip_address: string`

        - `user_agent: string`

      - `UserActor object`

        - `type: optional "user_actor"`

          default: user_actor

        - `email_address: string`

          format: email

        - `ip_address: string`

        - `user_agent: string`

        - `user_id: string`

      - `UnauthenticatedUserActor object`

        - `type: optional "unauthenticated_user_actor"`

          default: unauthenticated_user_actor

        - `ip_address: string`

        - `user_agent: string`

        - `unauthenticated_email_address: optional string or null`

          format: email

      - `AnthropicActor object`

        - `type: optional "anthropic_actor"`

          default: anthropic_actor

        - `email_address: optional string or null`

          format: email

      - `SystemActor object`

        Automated background processing performed by Anthropic systems, acting
        without a user or customer credential.

        - `type: optional "system_actor"`

          default: system_actor

        - `service: optional string or null`

          Name of the automated process that performed the action, when known.

      - `AgentActor object`

        An agent acting under its own identity rather than a user's.

        - `type: optional "agent_actor"`

          default: agent_actor

        - `agent_id: string`

          The agent's ID, such as "cagt_01HX...".

      - `AdminAPIKeyActor object`

        - `type: optional "admin_api_key_actor"`

          default: admin_api_key_actor

        - `admin_api_key_id: string`

        - `ip_address: string`

        - `user_agent: string`

      - `ServiceAccountActor object`

        - `type: optional "service_account_actor"`

          default: service_account_actor

        - `ip_address: string`

        - `service_account_id: string`

        - `user_agent: string`

      - `ScimDirectorySyncActor object`

        - `type: optional "scim_directory_sync_actor"`

          default: scim_directory_sync_actor

        - `directory_id: string`

        - `workos_event_id: string`

        - `idp_connection_type: optional string or null`

      - `FederatedIdentityActor object`

        A federated external workload authenticated via a verified OIDC token.

        Carries the verified issuer, subject, and audience claims from the
        presented JWT.

        - `type: optional "federated_identity_actor"`

          default: federated_identity_actor

        - `issuer: string`

        - `subject: string`

        - `audience: optional array of string`

        - `ip_address: optional string or null`

        - `user_agent: optional string or null`

      - `FederatedActor object`

        An external identity asserted by a trusted provider — a cloud-provider
        gateway or a customer-registered federation issuer — acting without an
        Anthropic-provisioned account or service account.

        - `type: optional "federated_actor"`

          default: federated_actor

        - `provider: Aws or Azure or Gcp or Oidc`

          - `Aws object`

            Asserting party: the AWS account the organization is bound to.

            - `type: optional "aws"`

              default: aws

            - `account_id: string`

            - `signed_principal: string`

              The AWS-signed ARN of the IAM principal that requested the token.

          - `Azure object`

            Asserting party: the Azure subscription the organization is bound to.

            - `type: optional "azure"`

              default: azure

            - `subscription_id: string`

          - `Gcp object`

            Asserting party: the GCP project the organization is bound to.

            - `type: optional "gcp"`

              default: gcp

            - `project_number: string`

          - `Oidc object`

            Asserting party: a customer-registered OIDC federation issuer.

            - `type: optional "oidc"`

              default: oidc

            - `issuer: optional string or null`

              The federation issuer's URL. Null when the presented credential failed verification.

        - `ip_address: optional string or null`

        - `subject: optional string or null`

          The provider's verified identifier for the caller; its form depends on the provider.

        - `user_agent: optional string or null`

      - `AttestedDeviceActor object`

        An attested mobile device authenticated via Apple App Attest.

        - `type: optional "attested_device_actor"`

          default: attested_device_actor

        - `external_client_id: string`

        - `kid_hash: string`

        - `ip_address: optional string or null`

        - `user_agent: optional string or null`

    - `method_id: string`

      Tagged ID of the two-step verification method that was added, e.g. "tsvm_...".

    - `method_type: "sms" or "unspecified"`

      The kind of two-step verification method that was added, where `sms` means codes sent by text message (values may be added over time).

      - `"sms"`

      - `"unspecified"`

    - `user_id: string`

      Tagged ID of the user whose two-step verification method was added, e.g. "user_01HX...".

    - `id: optional string`

      Unique identifier for the activity e.g. 'activity_abcd1234'

    - `created_at: optional string`

      When this activity occurred.

      format: date-time

    - `organization_id: optional string or null`

      Organization ID this activity is associated with

    - `organization_uuid: optional string or null`

      Organization UUID where the activity occurred. Null when the activity is not tied to an organization (for example, login and logout events or calls to the Compliance API).

  - `TwoStepVerificationMethodRemoved object`

    A two-step verification method was removed from a user's account.

    - `type: optional "two_step_verification_method_removed"`

      default: two_step_verification_method_removed

    - `actor: APIActor or UserActor or UnauthenticatedUserActor or 9 more`

      - `APIActor object`

        - `type: optional "api_actor"`

          default: api_actor

        - `api_key_id: string`

        - `ip_address: string`

        - `user_agent: string`

      - `UserActor object`

        - `type: optional "user_actor"`

          default: user_actor

        - `email_address: string`

          format: email

        - `ip_address: string`

        - `user_agent: string`

        - `user_id: string`

      - `UnauthenticatedUserActor object`

        - `type: optional "unauthenticated_user_actor"`

          default: unauthenticated_user_actor

        - `ip_address: string`

        - `user_agent: string`

        - `unauthenticated_email_address: optional string or null`

          format: email

      - `AnthropicActor object`

        - `type: optional "anthropic_actor"`

          default: anthropic_actor

        - `email_address: optional string or null`

          format: email

      - `SystemActor object`

        Automated background processing performed by Anthropic systems, acting
        without a user or customer credential.

        - `type: optional "system_actor"`

          default: system_actor

        - `service: optional string or null`

          Name of the automated process that performed the action, when known.

      - `AgentActor object`

        An agent acting under its own identity rather than a user's.

        - `type: optional "agent_actor"`

          default: agent_actor

        - `agent_id: string`

          The agent's ID, such as "cagt_01HX...".

      - `AdminAPIKeyActor object`

        - `type: optional "admin_api_key_actor"`

          default: admin_api_key_actor

        - `admin_api_key_id: string`

        - `ip_address: string`

        - `user_agent: string`

      - `ServiceAccountActor object`

        - `type: optional "service_account_actor"`

          default: service_account_actor

        - `ip_address: string`

        - `service_account_id: string`

        - `user_agent: string`

      - `ScimDirectorySyncActor object`

        - `type: optional "scim_directory_sync_actor"`

          default: scim_directory_sync_actor

        - `directory_id: string`

        - `workos_event_id: string`

        - `idp_connection_type: optional string or null`

      - `FederatedIdentityActor object`

        A federated external workload authenticated via a verified OIDC token.

        Carries the verified issuer, subject, and audience claims from the
        presented JWT.

        - `type: optional "federated_identity_actor"`

          default: federated_identity_actor

        - `issuer: string`

        - `subject: string`

        - `audience: optional array of string`

        - `ip_address: optional string or null`

        - `user_agent: optional string or null`

      - `FederatedActor object`

        An external identity asserted by a trusted provider — a cloud-provider
        gateway or a customer-registered federation issuer — acting without an
        Anthropic-provisioned account or service account.

        - `type: optional "federated_actor"`

          default: federated_actor

        - `provider: Aws or Azure or Gcp or Oidc`

          - `Aws object`

            Asserting party: the AWS account the organization is bound to.

            - `type: optional "aws"`

              default: aws

            - `account_id: string`

            - `signed_principal: string`

              The AWS-signed ARN of the IAM principal that requested the token.

          - `Azure object`

            Asserting party: the Azure subscription the organization is bound to.

            - `type: optional "azure"`

              default: azure

            - `subscription_id: string`

          - `Gcp object`

            Asserting party: the GCP project the organization is bound to.

            - `type: optional "gcp"`

              default: gcp

            - `project_number: string`

          - `Oidc object`

            Asserting party: a customer-registered OIDC federation issuer.

            - `type: optional "oidc"`

              default: oidc

            - `issuer: optional string or null`

              The federation issuer's URL. Null when the presented credential failed verification.

        - `ip_address: optional string or null`

        - `subject: optional string or null`

          The provider's verified identifier for the caller; its form depends on the provider.

        - `user_agent: optional string or null`

      - `AttestedDeviceActor object`

        An attested mobile device authenticated via Apple App Attest.

        - `type: optional "attested_device_actor"`

          default: attested_device_actor

        - `external_client_id: string`

        - `kid_hash: string`

        - `ip_address: optional string or null`

        - `user_agent: optional string or null`

    - `method_id: string`

      Tagged ID of the two-step verification method that was removed, e.g. "tsvm_...".

    - `method_type: "sms" or "unspecified"`

      The kind of two-step verification method that was removed, where `sms` means codes sent by text message (values may be added over time).

      - `"sms"`

      - `"unspecified"`

    - `user_id: string`

      Tagged ID of the user whose two-step verification method was removed, e.g. "user_01HX...".

    - `id: optional string`

      Unique identifier for the activity e.g. 'activity_abcd1234'

    - `created_at: optional string`

      When this activity occurred.

      format: date-time

    - `organization_id: optional string or null`

      Organization ID this activity is associated with

    - `organization_uuid: optional string or null`

      Organization UUID where the activity occurred. Null when the activity is not tied to an organization (for example, login and logout events or calls to the Compliance API).

  - `UserConsentRecorded object`

    User granted a consent for a specific entity (e.g. consumer health consent for an MCP server).

    - `type: optional "user_consent_recorded"`

      default: user_consent_recorded

    - `actor: APIActor or UserActor or UnauthenticatedUserActor or 9 more`

      - `APIActor object`

        - `type: optional "api_actor"`

          default: api_actor

        - `api_key_id: string`

        - `ip_address: string`

        - `user_agent: string`

      - `UserActor object`

        - `type: optional "user_actor"`

          default: user_actor

        - `email_address: string`

          format: email

        - `ip_address: string`

        - `user_agent: string`

        - `user_id: string`

      - `UnauthenticatedUserActor object`

        - `type: optional "unauthenticated_user_actor"`

          default: unauthenticated_user_actor

        - `ip_address: string`

        - `user_agent: string`

        - `unauthenticated_email_address: optional string or null`

          format: email

      - `AnthropicActor object`

        - `type: optional "anthropic_actor"`

          default: anthropic_actor

        - `email_address: optional string or null`

          format: email

      - `SystemActor object`

        Automated background processing performed by Anthropic systems, acting
        without a user or customer credential.

        - `type: optional "system_actor"`

          default: system_actor

        - `service: optional string or null`

          Name of the automated process that performed the action, when known.

      - `AgentActor object`

        An agent acting under its own identity rather than a user's.

        - `type: optional "agent_actor"`

          default: agent_actor

        - `agent_id: string`

          The agent's ID, such as "cagt_01HX...".

      - `AdminAPIKeyActor object`

        - `type: optional "admin_api_key_actor"`

          default: admin_api_key_actor

        - `admin_api_key_id: string`

        - `ip_address: string`

        - `user_agent: string`

      - `ServiceAccountActor object`

        - `type: optional "service_account_actor"`

          default: service_account_actor

        - `ip_address: string`

        - `service_account_id: string`

        - `user_agent: string`

      - `ScimDirectorySyncActor object`

        - `type: optional "scim_directory_sync_actor"`

          default: scim_directory_sync_actor

        - `directory_id: string`

        - `workos_event_id: string`

        - `idp_connection_type: optional string or null`

      - `FederatedIdentityActor object`

        A federated external workload authenticated via a verified OIDC token.

        Carries the verified issuer, subject, and audience claims from the
        presented JWT.

        - `type: optional "federated_identity_actor"`

          default: federated_identity_actor

        - `issuer: string`

        - `subject: string`

        - `audience: optional array of string`

        - `ip_address: optional string or null`

        - `user_agent: optional string or null`

      - `FederatedActor object`

        An external identity asserted by a trusted provider — a cloud-provider
        gateway or a customer-registered federation issuer — acting without an
        Anthropic-provisioned account or service account.

        - `type: optional "federated_actor"`

          default: federated_actor

        - `provider: Aws or Azure or Gcp or Oidc`

          - `Aws object`

            Asserting party: the AWS account the organization is bound to.

            - `type: optional "aws"`

              default: aws

            - `account_id: string`

            - `signed_principal: string`

              The AWS-signed ARN of the IAM principal that requested the token.

          - `Azure object`

            Asserting party: the Azure subscription the organization is bound to.

            - `type: optional "azure"`

              default: azure

            - `subscription_id: string`

          - `Gcp object`

            Asserting party: the GCP project the organization is bound to.

            - `type: optional "gcp"`

              default: gcp

            - `project_number: string`

          - `Oidc object`

            Asserting party: a customer-registered OIDC federation issuer.

            - `type: optional "oidc"`

              default: oidc

            - `issuer: optional string or null`

              The federation issuer's URL. Null when the presented credential failed verification.

        - `ip_address: optional string or null`

        - `subject: optional string or null`

          The provider's verified identifier for the caller; its form depends on the provider.

        - `user_agent: optional string or null`

      - `AttestedDeviceActor object`

        An attested mobile device authenticated via Apple App Attest.

        - `type: optional "attested_device_actor"`

          default: attested_device_actor

        - `external_client_id: string`

        - `kid_hash: string`

        - `ip_address: optional string or null`

        - `user_agent: optional string or null`

    - `consent_type: string`

      What was consented to, e.g. `commercial_terms` when the organization's primary owner accepted the Commercial Terms

    - `entity_id: string`

    - `entity_type: string`

    - `id: optional string`

      Unique identifier for the activity e.g. 'activity_abcd1234'

    - `created_at: optional string`

      When this activity occurred.

      format: date-time

    - `organization_id: optional string or null`

      Organization ID this activity is associated with

    - `organization_uuid: optional string or null`

      Organization UUID where the activity occurred. Null when the activity is not tied to an organization (for example, login and logout events or calls to the Compliance API).

  - `UserConsentRevoked object`

    User revoked a previously granted consent for a specific entity.

    - `type: optional "user_consent_revoked"`

      default: user_consent_revoked

    - `actor: APIActor or UserActor or UnauthenticatedUserActor or 9 more`

      - `APIActor object`

        - `type: optional "api_actor"`

          default: api_actor

        - `api_key_id: string`

        - `ip_address: string`

        - `user_agent: string`

      - `UserActor object`

        - `type: optional "user_actor"`

          default: user_actor

        - `email_address: string`

          format: email

        - `ip_address: string`

        - `user_agent: string`

        - `user_id: string`

      - `UnauthenticatedUserActor object`

        - `type: optional "unauthenticated_user_actor"`

          default: unauthenticated_user_actor

        - `ip_address: string`

        - `user_agent: string`

        - `unauthenticated_email_address: optional string or null`

          format: email

      - `AnthropicActor object`

        - `type: optional "anthropic_actor"`

          default: anthropic_actor

        - `email_address: optional string or null`

          format: email

      - `SystemActor object`

        Automated background processing performed by Anthropic systems, acting
        without a user or customer credential.

        - `type: optional "system_actor"`

          default: system_actor

        - `service: optional string or null`

          Name of the automated process that performed the action, when known.

      - `AgentActor object`

        An agent acting under its own identity rather than a user's.

        - `type: optional "agent_actor"`

          default: agent_actor

        - `agent_id: string`

          The agent's ID, such as "cagt_01HX...".

      - `AdminAPIKeyActor object`

        - `type: optional "admin_api_key_actor"`

          default: admin_api_key_actor

        - `admin_api_key_id: string`

        - `ip_address: string`

        - `user_agent: string`

      - `ServiceAccountActor object`

        - `type: optional "service_account_actor"`

          default: service_account_actor

        - `ip_address: string`

        - `service_account_id: string`

        - `user_agent: string`

      - `ScimDirectorySyncActor object`

        - `type: optional "scim_directory_sync_actor"`

          default: scim_directory_sync_actor

        - `directory_id: string`

        - `workos_event_id: string`

        - `idp_connection_type: optional string or null`

      - `FederatedIdentityActor object`

        A federated external workload authenticated via a verified OIDC token.

        Carries the verified issuer, subject, and audience claims from the
        presented JWT.

        - `type: optional "federated_identity_actor"`

          default: federated_identity_actor

        - `issuer: string`

        - `subject: string`

        - `audience: optional array of string`

        - `ip_address: optional string or null`

        - `user_agent: optional string or null`

      - `FederatedActor object`

        An external identity asserted by a trusted provider — a cloud-provider
        gateway or a customer-registered federation issuer — acting without an
        Anthropic-provisioned account or service account.

        - `type: optional "federated_actor"`

          default: federated_actor

        - `provider: Aws or Azure or Gcp or Oidc`

          - `Aws object`

            Asserting party: the AWS account the organization is bound to.

            - `type: optional "aws"`

              default: aws

            - `account_id: string`

            - `signed_principal: string`

              The AWS-signed ARN of the IAM principal that requested the token.

          - `Azure object`

            Asserting party: the Azure subscription the organization is bound to.

            - `type: optional "azure"`

              default: azure

            - `subscription_id: string`

          - `Gcp object`

            Asserting party: the GCP project the organization is bound to.

            - `type: optional "gcp"`

              default: gcp

            - `project_number: string`

          - `Oidc object`

            Asserting party: a customer-registered OIDC federation issuer.

            - `type: optional "oidc"`

              default: oidc

            - `issuer: optional string or null`

              The federation issuer's URL. Null when the presented credential failed verification.

        - `ip_address: optional string or null`

        - `subject: optional string or null`

          The provider's verified identifier for the caller; its form depends on the provider.

        - `user_agent: optional string or null`

      - `AttestedDeviceActor object`

        An attested mobile device authenticated via Apple App Attest.

        - `type: optional "attested_device_actor"`

          default: attested_device_actor

        - `external_client_id: string`

        - `kid_hash: string`

        - `ip_address: optional string or null`

        - `user_agent: optional string or null`

    - `id: optional string`

      Unique identifier for the activity e.g. 'activity_abcd1234'

    - `consent_id: optional string or null`

    - `consent_type: optional string or null`

    - `created_at: optional string`

      When this activity occurred.

      format: date-time

    - `entity_id: optional string or null`

    - `entity_type: optional string or null`

    - `organization_id: optional string or null`

      Organization ID this activity is associated with

    - `organization_uuid: optional string or null`

      Organization UUID where the activity occurred. Null when the activity is not tied to an organization (for example, login and logout events or calls to the Compliance API).

  - `ClaudeUserRoleUpdated object`

    A user's role within the organization was changed, or the user was added to or removed from the organization.

    - `type: optional "claude_user_role_updated"`

      default: claude_user_role_updated

    - `actor: APIActor or UserActor or UnauthenticatedUserActor or 9 more`

      - `APIActor object`

        - `type: optional "api_actor"`

          default: api_actor

        - `api_key_id: string`

        - `ip_address: string`

        - `user_agent: string`

      - `UserActor object`

        - `type: optional "user_actor"`

          default: user_actor

        - `email_address: string`

          format: email

        - `ip_address: string`

        - `user_agent: string`

        - `user_id: string`

      - `UnauthenticatedUserActor object`

        - `type: optional "unauthenticated_user_actor"`

          default: unauthenticated_user_actor

        - `ip_address: string`

        - `user_agent: string`

        - `unauthenticated_email_address: optional string or null`

          format: email

      - `AnthropicActor object`

        - `type: optional "anthropic_actor"`

          default: anthropic_actor

        - `email_address: optional string or null`

          format: email

      - `SystemActor object`

        Automated background processing performed by Anthropic systems, acting
        without a user or customer credential.

        - `type: optional "system_actor"`

          default: system_actor

        - `service: optional string or null`

          Name of the automated process that performed the action, when known.

      - `AgentActor object`

        An agent acting under its own identity rather than a user's.

        - `type: optional "agent_actor"`

          default: agent_actor

        - `agent_id: string`

          The agent's ID, such as "cagt_01HX...".

      - `AdminAPIKeyActor object`

        - `type: optional "admin_api_key_actor"`

          default: admin_api_key_actor

        - `admin_api_key_id: string`

        - `ip_address: string`

        - `user_agent: string`

      - `ServiceAccountActor object`

        - `type: optional "service_account_actor"`

          default: service_account_actor

        - `ip_address: string`

        - `service_account_id: string`

        - `user_agent: string`

      - `ScimDirectorySyncActor object`

        - `type: optional "scim_directory_sync_actor"`

          default: scim_directory_sync_actor

        - `directory_id: string`

        - `workos_event_id: string`

        - `idp_connection_type: optional string or null`

      - `FederatedIdentityActor object`

        A federated external workload authenticated via a verified OIDC token.

        Carries the verified issuer, subject, and audience claims from the
        presented JWT.

        - `type: optional "federated_identity_actor"`

          default: federated_identity_actor

        - `issuer: string`

        - `subject: string`

        - `audience: optional array of string`

        - `ip_address: optional string or null`

        - `user_agent: optional string or null`

      - `FederatedActor object`

        An external identity asserted by a trusted provider — a cloud-provider
        gateway or a customer-registered federation issuer — acting without an
        Anthropic-provisioned account or service account.

        - `type: optional "federated_actor"`

          default: federated_actor

        - `provider: Aws or Azure or Gcp or Oidc`

          - `Aws object`

            Asserting party: the AWS account the organization is bound to.

            - `type: optional "aws"`

              default: aws

            - `account_id: string`

            - `signed_principal: string`

              The AWS-signed ARN of the IAM principal that requested the token.

          - `Azure object`

            Asserting party: the Azure subscription the organization is bound to.

            - `type: optional "azure"`

              default: azure

            - `subscription_id: string`

          - `Gcp object`

            Asserting party: the GCP project the organization is bound to.

            - `type: optional "gcp"`

              default: gcp

            - `project_number: string`

          - `Oidc object`

            Asserting party: a customer-registered OIDC federation issuer.

            - `type: optional "oidc"`

              default: oidc

            - `issuer: optional string or null`

              The federation issuer's URL. Null when the presented credential failed verification.

        - `ip_address: optional string or null`

        - `subject: optional string or null`

          The provider's verified identifier for the caller; its form depends on the provider.

        - `user_agent: optional string or null`

      - `AttestedDeviceActor object`

        An attested mobile device authenticated via Apple App Attest.

        - `type: optional "attested_device_actor"`

          default: attested_device_actor

        - `external_client_id: string`

        - `kid_hash: string`

        - `ip_address: optional string or null`

        - `user_agent: optional string or null`

    - `user_email: string`

      Email of the user whose role was changed

    - `user_id: string`

      ID of the user whose role was changed

    - `id: optional string`

      Unique identifier for the activity e.g. 'activity_abcd1234'

    - `created_at: optional string`

      When this activity occurred.

      format: date-time

    - `current_role: optional string or null`

      If null, then user was removed from the Organization

    - `organization_id: optional string or null`

      Organization ID this activity is associated with

    - `organization_uuid: optional string or null`

      Organization UUID where the activity occurred. Null when the activity is not tied to an organization (for example, login and logout events or calls to the Compliance API).

    - `previous_role: optional string or null`

      If null, then user was added to the Organization

  - `ClaudeUserSettingsUpdated object`

    User updated their personal settings. Only changes to `account_advisor_memory_enabled`, `analysis_tool_enabled`, `artifacts_enabled`, `claude_code_pr_steward_enabled`, `claude_code_pr_steward_instructions`, `claude_code_workflows_enabled`, `cli_op_permissions_enabled`, `conversation_preferences`, `cowork_global_instructions`, `enabled_saffron` (memory, when saved for one organization), `google_calendar_integration_enabled`, `mcp_tools_enabled`, `past_chat_search_enabled` (when saved for one organization) and `web_search_enabled` are recorded; older events may also list other settings. The `previous_value` and `current_value` of `mcp_tools_enabled` can be null or absent, and are always null when `organization_id` is null.

    - `type: optional "claude_user_settings_updated"`

      default: claude_user_settings_updated

    - `actor: APIActor or UserActor or UnauthenticatedUserActor or 9 more`

      - `APIActor object`

        - `type: optional "api_actor"`

          default: api_actor

        - `api_key_id: string`

        - `ip_address: string`

        - `user_agent: string`

      - `UserActor object`

        - `type: optional "user_actor"`

          default: user_actor

        - `email_address: string`

          format: email

        - `ip_address: string`

        - `user_agent: string`

        - `user_id: string`

      - `UnauthenticatedUserActor object`

        - `type: optional "unauthenticated_user_actor"`

          default: unauthenticated_user_actor

        - `ip_address: string`

        - `user_agent: string`

        - `unauthenticated_email_address: optional string or null`

          format: email

      - `AnthropicActor object`

        - `type: optional "anthropic_actor"`

          default: anthropic_actor

        - `email_address: optional string or null`

          format: email

      - `SystemActor object`

        Automated background processing performed by Anthropic systems, acting
        without a user or customer credential.

        - `type: optional "system_actor"`

          default: system_actor

        - `service: optional string or null`

          Name of the automated process that performed the action, when known.

      - `AgentActor object`

        An agent acting under its own identity rather than a user's.

        - `type: optional "agent_actor"`

          default: agent_actor

        - `agent_id: string`

          The agent's ID, such as "cagt_01HX...".

      - `AdminAPIKeyActor object`

        - `type: optional "admin_api_key_actor"`

          default: admin_api_key_actor

        - `admin_api_key_id: string`

        - `ip_address: string`

        - `user_agent: string`

      - `ServiceAccountActor object`

        - `type: optional "service_account_actor"`

          default: service_account_actor

        - `ip_address: string`

        - `service_account_id: string`

        - `user_agent: string`

      - `ScimDirectorySyncActor object`

        - `type: optional "scim_directory_sync_actor"`

          default: scim_directory_sync_actor

        - `directory_id: string`

        - `workos_event_id: string`

        - `idp_connection_type: optional string or null`

      - `FederatedIdentityActor object`

        A federated external workload authenticated via a verified OIDC token.

        Carries the verified issuer, subject, and audience claims from the
        presented JWT.

        - `type: optional "federated_identity_actor"`

          default: federated_identity_actor

        - `issuer: string`

        - `subject: string`

        - `audience: optional array of string`

        - `ip_address: optional string or null`

        - `user_agent: optional string or null`

      - `FederatedActor object`

        An external identity asserted by a trusted provider — a cloud-provider
        gateway or a customer-registered federation issuer — acting without an
        Anthropic-provisioned account or service account.

        - `type: optional "federated_actor"`

          default: federated_actor

        - `provider: Aws or Azure or Gcp or Oidc`

          - `Aws object`

            Asserting party: the AWS account the organization is bound to.

            - `type: optional "aws"`

              default: aws

            - `account_id: string`

            - `signed_principal: string`

              The AWS-signed ARN of the IAM principal that requested the token.

          - `Azure object`

            Asserting party: the Azure subscription the organization is bound to.

            - `type: optional "azure"`

              default: azure

            - `subscription_id: string`

          - `Gcp object`

            Asserting party: the GCP project the organization is bound to.

            - `type: optional "gcp"`

              default: gcp

            - `project_number: string`

          - `Oidc object`

            Asserting party: a customer-registered OIDC federation issuer.

            - `type: optional "oidc"`

              default: oidc

            - `issuer: optional string or null`

              The federation issuer's URL. Null when the presented credential failed verification.

        - `ip_address: optional string or null`

        - `subject: optional string or null`

          The provider's verified identifier for the caller; its form depends on the provider.

        - `user_agent: optional string or null`

      - `AttestedDeviceActor object`

        An attested mobile device authenticated via Apple App Attest.

        - `type: optional "attested_device_actor"`

          default: attested_device_actor

        - `external_client_id: string`

        - `kid_hash: string`

        - `ip_address: optional string or null`

        - `user_agent: optional string or null`

    - `updates: array of FullName or DisplayName or ArtifactsEnabled or 24 more`

      - `FullName object`

        The full name setting was changed.

        - `type: optional "full_name"`

          default: full_name

        - `current_value: optional string or null`

          Setting value immediately after this change

        - `previous_value: optional string or null`

          Setting value immediately before this change

      - `DisplayName object`

        The display name setting was changed.

        - `type: optional "display_name"`

          default: display_name

        - `current_value: optional string or null`

          Setting value immediately after this change

        - `previous_value: optional string or null`

          Setting value immediately before this change

      - `ArtifactsEnabled object`

        The artifacts setting was changed.

        - `type: optional "artifacts_enabled"`

          default: artifacts_enabled

        - `current_value: optional boolean or null`

          Setting value immediately after this change

        - `previous_value: optional boolean or null`

          Setting value immediately before this change

      - `LatexEnabled object`

        The LaTeX setting was changed.

        - `type: optional "latex_enabled"`

          default: latex_enabled

        - `current_value: optional boolean or null`

          Setting value immediately after this change

        - `previous_value: optional boolean or null`

          Setting value immediately before this change

      - `AnalysisToolEnabled object`

        The analysis tool setting was changed.

        - `type: optional "analysis_tool_enabled"`

          default: analysis_tool_enabled

        - `current_value: optional boolean or null`

          Setting value immediately after this change

        - `previous_value: optional boolean or null`

          Setting value immediately before this change

      - `ChatSuggestionsEnabled object`

        The chat suggestions setting was changed.

        - `type: optional "chat_suggestions_enabled"`

          default: chat_suggestions_enabled

        - `current_value: optional boolean or null`

          Setting value immediately after this change

        - `previous_value: optional boolean or null`

          Setting value immediately before this change

      - `MultimodalPdfsEnabled object`

        The multimodal PDFs setting was changed.

        - `type: optional "multimodal_pdfs_enabled"`

          default: multimodal_pdfs_enabled

        - `current_value: optional boolean or null`

          Setting value immediately after this change

        - `previous_value: optional boolean or null`

          Setting value immediately before this change

      - `GdriveEnabled object`

        The Google Drive setting was changed.

        - `type: optional "gdrive_enabled"`

          default: gdrive_enabled

        - `current_value: optional boolean or null`

          Setting value immediately after this change

        - `previous_value: optional boolean or null`

          Setting value immediately before this change

      - `WebSearchEnabled object`

        The web search setting was changed.

        - `type: optional "web_search_enabled"`

          default: web_search_enabled

        - `current_value: optional boolean or null`

          Setting value immediately after this change

        - `previous_value: optional boolean or null`

          Setting value immediately before this change

      - `GeolocationEnabled object`

        The geolocation setting was changed.

        - `type: optional "geolocation_enabled"`

          default: geolocation_enabled

        - `current_value: optional boolean or null`

          Setting value immediately after this change

        - `previous_value: optional boolean or null`

          Setting value immediately before this change

      - `EnabledSaffron object`

        The user's own memory setting changed in the organization that the event names; a missing or null value means that the user's stored settings don't decide it, so the default applies, and the organization's settings can keep memory off regardless.

        - `type: optional "enabled_saffron"`

          default: enabled_saffron

        - `current_value: optional boolean or null`

          Setting value immediately after this change

        - `previous_value: optional boolean or null`

          Setting value immediately before this change

      - `AccountAdvisorMemoryEnabled object`

        The user changed their own setting that turns the account advisor's memory on or off, in the organization named in the event.

        - `type: optional "account_advisor_memory_enabled"`

          default: account_advisor_memory_enabled

        - `current_value: optional boolean or null`

          Setting value immediately after this change

        - `previous_value: optional boolean or null`

          Setting value immediately before this change

      - `McpToolsEnabled object`

        The MCP tools setting was changed.

        When the activity's `organization_id` is null, `previous_value` and
        `current_value` are always null: the change is recorded, but its values are
        not returned. When `organization_id` is set, they may list only the tools
        that changed, or be null or absent: this setting covers all of the user's
        organizations, so some changes are recorded without their values.

        - `type: optional "mcp_tools_enabled"`

          default: mcp_tools_enabled

        - `current_value: optional map[boolean] or null`

          Setting value immediately after this change

        - `previous_value: optional map[boolean] or null`

          Setting value immediately before this change

      - `CliOpPermissionsEnabled object`

        The CLI operation permissions setting was changed.

        - `type: optional "cli_op_permissions_enabled"`

          default: cli_op_permissions_enabled

        - `current_value: optional map[string] or null`

          Setting value immediately after this change

        - `previous_value: optional map[string] or null`

          Setting value immediately before this change

      - `GoogleDriveSearchEnabled object`

        The Google Drive search setting was changed.

        - `type: optional "google_drive_search_enabled"`

          default: google_drive_search_enabled

        - `current_value: optional boolean or null`

          Setting value immediately after this change

        - `previous_value: optional boolean or null`

          Setting value immediately before this change

      - `GmailIntegrationEnabled object`

        The Gmail integration setting was changed.

        - `type: optional "gmail_integration_enabled"`

          default: gmail_integration_enabled

        - `current_value: optional boolean or null`

          Setting value immediately after this change

        - `previous_value: optional boolean or null`

          Setting value immediately before this change

      - `GoogleCalendarIntegrationEnabled object`

        The Google Calendar integration setting was changed.

        - `type: optional "google_calendar_integration_enabled"`

          default: google_calendar_integration_enabled

        - `current_value: optional boolean or null`

          Setting value immediately after this change

        - `previous_value: optional boolean or null`

          Setting value immediately before this change

      - `ThinkingModeEnabled object`

        The thinking mode setting was changed.

        - `type: optional "thinking_mode_enabled"`

          default: thinking_mode_enabled

        - `current_value: optional "adaptive" or "extended" or "off" or "unspecified" or null`

          Setting value immediately after this change

          - `"adaptive"`

          - `"extended"`

          - `"off"`

          - `"unspecified"`

        - `previous_value: optional "adaptive" or "extended" or "off" or "unspecified" or null`

          Setting value immediately before this change

          - `"adaptive"`

          - `"extended"`

          - `"off"`

          - `"unspecified"`

      - `ResearchModeEnabled object`

        The research mode setting was changed.

        - `type: optional "research_mode_enabled"`

          default: research_mode_enabled

        - `current_value: optional boolean or null`

          Setting value immediately after this change

        - `previous_value: optional boolean or null`

          Setting value immediately before this change

      - `ComputerUseEnabled object`

        The computer use setting was changed.

        - `type: optional "computer_use_enabled"`

          default: computer_use_enabled

        - `current_value: optional boolean or null`

          Setting value immediately after this change

        - `previous_value: optional boolean or null`

          Setting value immediately before this change

      - `ClaudeAPIInArtifactsEnabled object`

        The Claude API in Artifacts setting was changed.

        - `type: optional "claude_api_in_artifacts_enabled"`

          default: claude_api_in_artifacts_enabled

        - `current_value: optional boolean or null`

          Setting value immediately after this change

        - `previous_value: optional boolean or null`

          Setting value immediately before this change

      - `ConversationPreferences object`

        The 'conversation_preferences' for the user were updated. Values omitted.

        - `type: optional "conversation_preferences"`

          default: conversation_preferences

      - `CoworkGlobalInstructions object`

        The Cowork global instructions were updated. Values omitted.

        - `type: optional "cowork_global_instructions"`

          default: cowork_global_instructions

      - `PastChatSearchEnabled object`

        The user's own past-chat search setting, which lets Claude search and reference their past chats, changed in the organization that the event names; a missing or null value means that the user has no on or off stored for that organization, so a default applies, and the feature can stay unavailable there regardless.

        - `type: optional "past_chat_search_enabled"`

          default: past_chat_search_enabled

        - `current_value: optional boolean or null`

          Setting value immediately after this change

        - `previous_value: optional boolean or null`

          Setting value immediately before this change

      - `ClaudeCodeWorkflowsEnabled object`

        The Claude Code Workflows setting for cloud sessions was changed for the user.

        - `type: optional "claude_code_workflows_enabled"`

          default: claude_code_workflows_enabled

        - `current_value: optional boolean or null`

          Setting value immediately after this change

        - `previous_value: optional boolean or null`

          Setting value immediately before this change

      - `ClaudeCodePrStewardEnabled object`

        The user's own PR Steward setting, which lets Claude look after their pull requests, was changed.

        - `type: optional "claude_code_pr_steward_enabled"`

          default: claude_code_pr_steward_enabled

        - `current_value: optional boolean or null`

          Setting value immediately after this change

        - `previous_value: optional boolean or null`

          Setting value immediately before this change; missing or null means that the user had saved no setting, so the organization's applied.

      - `ClaudeCodePrStewardInstructions object`

        The user's own instructions for PR Steward were updated. Values omitted.

        - `type: optional "claude_code_pr_steward_instructions"`

          default: claude_code_pr_steward_instructions

    - `id: optional string`

      Unique identifier for the activity e.g. 'activity_abcd1234'

    - `created_at: optional string`

      When this activity occurred.

      format: date-time

    - `organization_id: optional string or null`

      Organization ID this activity is associated with

    - `organization_uuid: optional string or null`

      Organization UUID where the activity occurred. Null when the activity is not tied to an organization (for example, login and logout events or calls to the Compliance API).

  - `VerificationEvidenceSubmitted object`

    Verification evidence was submitted for an organization's verification.

    - `type: optional "verification_evidence_submitted"`

      default: verification_evidence_submitted

    - `actor: APIActor or UserActor or UnauthenticatedUserActor or 9 more`

      - `APIActor object`

        - `type: optional "api_actor"`

          default: api_actor

        - `api_key_id: string`

        - `ip_address: string`

        - `user_agent: string`

      - `UserActor object`

        - `type: optional "user_actor"`

          default: user_actor

        - `email_address: string`

          format: email

        - `ip_address: string`

        - `user_agent: string`

        - `user_id: string`

      - `UnauthenticatedUserActor object`

        - `type: optional "unauthenticated_user_actor"`

          default: unauthenticated_user_actor

        - `ip_address: string`

        - `user_agent: string`

        - `unauthenticated_email_address: optional string or null`

          format: email

      - `AnthropicActor object`

        - `type: optional "anthropic_actor"`

          default: anthropic_actor

        - `email_address: optional string or null`

          format: email

      - `SystemActor object`

        Automated background processing performed by Anthropic systems, acting
        without a user or customer credential.

        - `type: optional "system_actor"`

          default: system_actor

        - `service: optional string or null`

          Name of the automated process that performed the action, when known.

      - `AgentActor object`

        An agent acting under its own identity rather than a user's.

        - `type: optional "agent_actor"`

          default: agent_actor

        - `agent_id: string`

          The agent's ID, such as "cagt_01HX...".

      - `AdminAPIKeyActor object`

        - `type: optional "admin_api_key_actor"`

          default: admin_api_key_actor

        - `admin_api_key_id: string`

        - `ip_address: string`

        - `user_agent: string`

      - `ServiceAccountActor object`

        - `type: optional "service_account_actor"`

          default: service_account_actor

        - `ip_address: string`

        - `service_account_id: string`

        - `user_agent: string`

      - `ScimDirectorySyncActor object`

        - `type: optional "scim_directory_sync_actor"`

          default: scim_directory_sync_actor

        - `directory_id: string`

        - `workos_event_id: string`

        - `idp_connection_type: optional string or null`

      - `FederatedIdentityActor object`

        A federated external workload authenticated via a verified OIDC token.

        Carries the verified issuer, subject, and audience claims from the
        presented JWT.

        - `type: optional "federated_identity_actor"`

          default: federated_identity_actor

        - `issuer: string`

        - `subject: string`

        - `audience: optional array of string`

        - `ip_address: optional string or null`

        - `user_agent: optional string or null`

      - `FederatedActor object`

        An external identity asserted by a trusted provider — a cloud-provider
        gateway or a customer-registered federation issuer — acting without an
        Anthropic-provisioned account or service account.

        - `type: optional "federated_actor"`

          default: federated_actor

        - `provider: Aws or Azure or Gcp or Oidc`

          - `Aws object`

            Asserting party: the AWS account the organization is bound to.

            - `type: optional "aws"`

              default: aws

            - `account_id: string`

            - `signed_principal: string`

              The AWS-signed ARN of the IAM principal that requested the token.

          - `Azure object`

            Asserting party: the Azure subscription the organization is bound to.

            - `type: optional "azure"`

              default: azure

            - `subscription_id: string`

          - `Gcp object`

            Asserting party: the GCP project the organization is bound to.

            - `type: optional "gcp"`

              default: gcp

            - `project_number: string`

          - `Oidc object`

            Asserting party: a customer-registered OIDC federation issuer.

            - `type: optional "oidc"`

              default: oidc

            - `issuer: optional string or null`

              The federation issuer's URL. Null when the presented credential failed verification.

        - `ip_address: optional string or null`

        - `subject: optional string or null`

          The provider's verified identifier for the caller; its form depends on the provider.

        - `user_agent: optional string or null`

      - `AttestedDeviceActor object`

        An attested mobile device authenticated via Apple App Attest.

        - `type: optional "attested_device_actor"`

          default: attested_device_actor

        - `external_client_id: string`

        - `kid_hash: string`

        - `ip_address: optional string or null`

        - `user_agent: optional string or null`

    - `verification_id: string`

      Tagged ID of the verification the evidence was submitted for.

    - `verification_type: string`

      The type of verification the evidence was submitted for.

    - `id: optional string`

      Unique identifier for the activity e.g. 'activity_abcd1234'

    - `created_at: optional string`

      When this activity occurred.

      format: date-time

    - `organization_id: optional string or null`

      Organization ID this activity is associated with

    - `organization_uuid: optional string or null`

      Organization UUID where the activity occurred. Null when the activity is not tied to an organization (for example, login and logout events or calls to the Compliance API).

  - `VerificationPortalAccountLinked object`

    An account was linked to the organization in the Verification Portal.

    - `type: optional "verification_portal_account_linked"`

      default: verification_portal_account_linked

    - `account_id: string`

      The account that was linked: an AWS account ID, a Google Cloud project number, or a user profile ID, e.g. "uprof_01HX...".

    - `account_type: "aws_account" or "google_cloud_project" or "unspecified" or "user_profile"`

      The kind of account that was linked (values may be added over time).

      - `"aws_account"`

      - `"google_cloud_project"`

      - `"unspecified"`

      - `"user_profile"`

    - `actor: APIActor or UserActor or UnauthenticatedUserActor or 9 more`

      - `APIActor object`

        - `type: optional "api_actor"`

          default: api_actor

        - `api_key_id: string`

        - `ip_address: string`

        - `user_agent: string`

      - `UserActor object`

        - `type: optional "user_actor"`

          default: user_actor

        - `email_address: string`

          format: email

        - `ip_address: string`

        - `user_agent: string`

        - `user_id: string`

      - `UnauthenticatedUserActor object`

        - `type: optional "unauthenticated_user_actor"`

          default: unauthenticated_user_actor

        - `ip_address: string`

        - `user_agent: string`

        - `unauthenticated_email_address: optional string or null`

          format: email

      - `AnthropicActor object`

        - `type: optional "anthropic_actor"`

          default: anthropic_actor

        - `email_address: optional string or null`

          format: email

      - `SystemActor object`

        Automated background processing performed by Anthropic systems, acting
        without a user or customer credential.

        - `type: optional "system_actor"`

          default: system_actor

        - `service: optional string or null`

          Name of the automated process that performed the action, when known.

      - `AgentActor object`

        An agent acting under its own identity rather than a user's.

        - `type: optional "agent_actor"`

          default: agent_actor

        - `agent_id: string`

          The agent's ID, such as "cagt_01HX...".

      - `AdminAPIKeyActor object`

        - `type: optional "admin_api_key_actor"`

          default: admin_api_key_actor

        - `admin_api_key_id: string`

        - `ip_address: string`

        - `user_agent: string`

      - `ServiceAccountActor object`

        - `type: optional "service_account_actor"`

          default: service_account_actor

        - `ip_address: string`

        - `service_account_id: string`

        - `user_agent: string`

      - `ScimDirectorySyncActor object`

        - `type: optional "scim_directory_sync_actor"`

          default: scim_directory_sync_actor

        - `directory_id: string`

        - `workos_event_id: string`

        - `idp_connection_type: optional string or null`

      - `FederatedIdentityActor object`

        A federated external workload authenticated via a verified OIDC token.

        Carries the verified issuer, subject, and audience claims from the
        presented JWT.

        - `type: optional "federated_identity_actor"`

          default: federated_identity_actor

        - `issuer: string`

        - `subject: string`

        - `audience: optional array of string`

        - `ip_address: optional string or null`

        - `user_agent: optional string or null`

      - `FederatedActor object`

        An external identity asserted by a trusted provider — a cloud-provider
        gateway or a customer-registered federation issuer — acting without an
        Anthropic-provisioned account or service account.

        - `type: optional "federated_actor"`

          default: federated_actor

        - `provider: Aws or Azure or Gcp or Oidc`

          - `Aws object`

            Asserting party: the AWS account the organization is bound to.

            - `type: optional "aws"`

              default: aws

            - `account_id: string`

            - `signed_principal: string`

              The AWS-signed ARN of the IAM principal that requested the token.

          - `Azure object`

            Asserting party: the Azure subscription the organization is bound to.

            - `type: optional "azure"`

              default: azure

            - `subscription_id: string`

          - `Gcp object`

            Asserting party: the GCP project the organization is bound to.

            - `type: optional "gcp"`

              default: gcp

            - `project_number: string`

          - `Oidc object`

            Asserting party: a customer-registered OIDC federation issuer.

            - `type: optional "oidc"`

              default: oidc

            - `issuer: optional string or null`

              The federation issuer's URL. Null when the presented credential failed verification.

        - `ip_address: optional string or null`

        - `subject: optional string or null`

          The provider's verified identifier for the caller; its form depends on the provider.

        - `user_agent: optional string or null`

      - `AttestedDeviceActor object`

        An attested mobile device authenticated via Apple App Attest.

        - `type: optional "attested_device_actor"`

          default: attested_device_actor

        - `external_client_id: string`

        - `kid_hash: string`

        - `ip_address: optional string or null`

        - `user_agent: optional string or null`

    - `id: optional string`

      Unique identifier for the activity e.g. 'activity_abcd1234'

    - `created_at: optional string`

      When this activity occurred.

      format: date-time

    - `organization_id: optional string or null`

      Organization ID this activity is associated with

    - `organization_uuid: optional string or null`

      Organization UUID where the activity occurred. Null when the activity is not tied to an organization (for example, login and logout events or calls to the Compliance API).

  - `VerificationPortalAccountUnlinked object`

    An account that had been linked in the Verification Portal was unlinked from the organization.

    - `type: optional "verification_portal_account_unlinked"`

      default: verification_portal_account_unlinked

    - `account_id: string`

      The account that was unlinked: an AWS account ID, a Google Cloud project number, or a user profile ID, e.g. "uprof_01HX...".

    - `account_type: "aws_account" or "google_cloud_project" or "unspecified" or "user_profile"`

      The kind of account that was unlinked (values may be added over time).

      - `"aws_account"`

      - `"google_cloud_project"`

      - `"unspecified"`

      - `"user_profile"`

    - `actor: APIActor or UserActor or UnauthenticatedUserActor or 9 more`

      - `APIActor object`

        - `type: optional "api_actor"`

          default: api_actor

        - `api_key_id: string`

        - `ip_address: string`

        - `user_agent: string`

      - `UserActor object`

        - `type: optional "user_actor"`

          default: user_actor

        - `email_address: string`

          format: email

        - `ip_address: string`

        - `user_agent: string`

        - `user_id: string`

      - `UnauthenticatedUserActor object`

        - `type: optional "unauthenticated_user_actor"`

          default: unauthenticated_user_actor

        - `ip_address: string`

        - `user_agent: string`

        - `unauthenticated_email_address: optional string or null`

          format: email

      - `AnthropicActor object`

        - `type: optional "anthropic_actor"`

          default: anthropic_actor

        - `email_address: optional string or null`

          format: email

      - `SystemActor object`

        Automated background processing performed by Anthropic systems, acting
        without a user or customer credential.

        - `type: optional "system_actor"`

          default: system_actor

        - `service: optional string or null`

          Name of the automated process that performed the action, when known.

      - `AgentActor object`

        An agent acting under its own identity rather than a user's.

        - `type: optional "agent_actor"`

          default: agent_actor

        - `agent_id: string`

          The agent's ID, such as "cagt_01HX...".

      - `AdminAPIKeyActor object`

        - `type: optional "admin_api_key_actor"`

          default: admin_api_key_actor

        - `admin_api_key_id: string`

        - `ip_address: string`

        - `user_agent: string`

      - `ServiceAccountActor object`

        - `type: optional "service_account_actor"`

          default: service_account_actor

        - `ip_address: string`

        - `service_account_id: string`

        - `user_agent: string`

      - `ScimDirectorySyncActor object`

        - `type: optional "scim_directory_sync_actor"`

          default: scim_directory_sync_actor

        - `directory_id: string`

        - `workos_event_id: string`

        - `idp_connection_type: optional string or null`

      - `FederatedIdentityActor object`

        A federated external workload authenticated via a verified OIDC token.

        Carries the verified issuer, subject, and audience claims from the
        presented JWT.

        - `type: optional "federated_identity_actor"`

          default: federated_identity_actor

        - `issuer: string`

        - `subject: string`

        - `audience: optional array of string`

        - `ip_address: optional string or null`

        - `user_agent: optional string or null`

      - `FederatedActor object`

        An external identity asserted by a trusted provider — a cloud-provider
        gateway or a customer-registered federation issuer — acting without an
        Anthropic-provisioned account or service account.

        - `type: optional "federated_actor"`

          default: federated_actor

        - `provider: Aws or Azure or Gcp or Oidc`

          - `Aws object`

            Asserting party: the AWS account the organization is bound to.

            - `type: optional "aws"`

              default: aws

            - `account_id: string`

            - `signed_principal: string`

              The AWS-signed ARN of the IAM principal that requested the token.

          - `Azure object`

            Asserting party: the Azure subscription the organization is bound to.

            - `type: optional "azure"`

              default: azure

            - `subscription_id: string`

          - `Gcp object`

            Asserting party: the GCP project the organization is bound to.

            - `type: optional "gcp"`

              default: gcp

            - `project_number: string`

          - `Oidc object`

            Asserting party: a customer-registered OIDC federation issuer.

            - `type: optional "oidc"`

              default: oidc

            - `issuer: optional string or null`

              The federation issuer's URL. Null when the presented credential failed verification.

        - `ip_address: optional string or null`

        - `subject: optional string or null`

          The provider's verified identifier for the caller; its form depends on the provider.

        - `user_agent: optional string or null`

      - `AttestedDeviceActor object`

        An attested mobile device authenticated via Apple App Attest.

        - `type: optional "attested_device_actor"`

          default: attested_device_actor

        - `external_client_id: string`

        - `kid_hash: string`

        - `ip_address: optional string or null`

        - `user_agent: optional string or null`

    - `id: optional string`

      Unique identifier for the activity e.g. 'activity_abcd1234'

    - `created_at: optional string`

      When this activity occurred.

      format: date-time

    - `organization_id: optional string or null`

      Organization ID this activity is associated with

    - `organization_uuid: optional string or null`

      Organization UUID where the activity occurred. Null when the activity is not tied to an organization (for example, login and logout events or calls to the Compliance API).

  - `VerificationProgramApplicationCreated object`

    An organization applied to a verification program.

    - `type: optional "verification_program_application_created"`

      default: verification_program_application_created

    - `actor: APIActor or UserActor or UnauthenticatedUserActor or 9 more`

      - `APIActor object`

        - `type: optional "api_actor"`

          default: api_actor

        - `api_key_id: string`

        - `ip_address: string`

        - `user_agent: string`

      - `UserActor object`

        - `type: optional "user_actor"`

          default: user_actor

        - `email_address: string`

          format: email

        - `ip_address: string`

        - `user_agent: string`

        - `user_id: string`

      - `UnauthenticatedUserActor object`

        - `type: optional "unauthenticated_user_actor"`

          default: unauthenticated_user_actor

        - `ip_address: string`

        - `user_agent: string`

        - `unauthenticated_email_address: optional string or null`

          format: email

      - `AnthropicActor object`

        - `type: optional "anthropic_actor"`

          default: anthropic_actor

        - `email_address: optional string or null`

          format: email

      - `SystemActor object`

        Automated background processing performed by Anthropic systems, acting
        without a user or customer credential.

        - `type: optional "system_actor"`

          default: system_actor

        - `service: optional string or null`

          Name of the automated process that performed the action, when known.

      - `AgentActor object`

        An agent acting under its own identity rather than a user's.

        - `type: optional "agent_actor"`

          default: agent_actor

        - `agent_id: string`

          The agent's ID, such as "cagt_01HX...".

      - `AdminAPIKeyActor object`

        - `type: optional "admin_api_key_actor"`

          default: admin_api_key_actor

        - `admin_api_key_id: string`

        - `ip_address: string`

        - `user_agent: string`

      - `ServiceAccountActor object`

        - `type: optional "service_account_actor"`

          default: service_account_actor

        - `ip_address: string`

        - `service_account_id: string`

        - `user_agent: string`

      - `ScimDirectorySyncActor object`

        - `type: optional "scim_directory_sync_actor"`

          default: scim_directory_sync_actor

        - `directory_id: string`

        - `workos_event_id: string`

        - `idp_connection_type: optional string or null`

      - `FederatedIdentityActor object`

        A federated external workload authenticated via a verified OIDC token.

        Carries the verified issuer, subject, and audience claims from the
        presented JWT.

        - `type: optional "federated_identity_actor"`

          default: federated_identity_actor

        - `issuer: string`

        - `subject: string`

        - `audience: optional array of string`

        - `ip_address: optional string or null`

        - `user_agent: optional string or null`

      - `FederatedActor object`

        An external identity asserted by a trusted provider — a cloud-provider
        gateway or a customer-registered federation issuer — acting without an
        Anthropic-provisioned account or service account.

        - `type: optional "federated_actor"`

          default: federated_actor

        - `provider: Aws or Azure or Gcp or Oidc`

          - `Aws object`

            Asserting party: the AWS account the organization is bound to.

            - `type: optional "aws"`

              default: aws

            - `account_id: string`

            - `signed_principal: string`

              The AWS-signed ARN of the IAM principal that requested the token.

          - `Azure object`

            Asserting party: the Azure subscription the organization is bound to.

            - `type: optional "azure"`

              default: azure

            - `subscription_id: string`

          - `Gcp object`

            Asserting party: the GCP project the organization is bound to.

            - `type: optional "gcp"`

              default: gcp

            - `project_number: string`

          - `Oidc object`

            Asserting party: a customer-registered OIDC federation issuer.

            - `type: optional "oidc"`

              default: oidc

            - `issuer: optional string or null`

              The federation issuer's URL. Null when the presented credential failed verification.

        - `ip_address: optional string or null`

        - `subject: optional string or null`

          The provider's verified identifier for the caller; its form depends on the provider.

        - `user_agent: optional string or null`

      - `AttestedDeviceActor object`

        An attested mobile device authenticated via Apple App Attest.

        - `type: optional "attested_device_actor"`

          default: attested_device_actor

        - `external_client_id: string`

        - `kid_hash: string`

        - `ip_address: optional string or null`

        - `user_agent: optional string or null`

    - `program_slug: string`

      The verification program the organization applied to.

    - `id: optional string`

      Unique identifier for the activity e.g. 'activity_abcd1234'

    - `created_at: optional string`

      When this activity occurred.

      format: date-time

    - `organization_id: optional string or null`

      Organization ID this activity is associated with

    - `organization_uuid: optional string or null`

      Organization UUID where the activity occurred. Null when the activity is not tied to an organization (for example, login and logout events or calls to the Compliance API).

  - `VerificationProgramRoleInviteSent object`

    A person was invited by email to hold a role in the organization's verification program.

    - `type: optional "verification_program_role_invite_sent"`

      default: verification_program_role_invite_sent

    - `actor: APIActor or UserActor or UnauthenticatedUserActor or 9 more`

      - `APIActor object`

        - `type: optional "api_actor"`

          default: api_actor

        - `api_key_id: string`

        - `ip_address: string`

        - `user_agent: string`

      - `UserActor object`

        - `type: optional "user_actor"`

          default: user_actor

        - `email_address: string`

          format: email

        - `ip_address: string`

        - `user_agent: string`

        - `user_id: string`

      - `UnauthenticatedUserActor object`

        - `type: optional "unauthenticated_user_actor"`

          default: unauthenticated_user_actor

        - `ip_address: string`

        - `user_agent: string`

        - `unauthenticated_email_address: optional string or null`

          format: email

      - `AnthropicActor object`

        - `type: optional "anthropic_actor"`

          default: anthropic_actor

        - `email_address: optional string or null`

          format: email

      - `SystemActor object`

        Automated background processing performed by Anthropic systems, acting
        without a user or customer credential.

        - `type: optional "system_actor"`

          default: system_actor

        - `service: optional string or null`

          Name of the automated process that performed the action, when known.

      - `AgentActor object`

        An agent acting under its own identity rather than a user's.

        - `type: optional "agent_actor"`

          default: agent_actor

        - `agent_id: string`

          The agent's ID, such as "cagt_01HX...".

      - `AdminAPIKeyActor object`

        - `type: optional "admin_api_key_actor"`

          default: admin_api_key_actor

        - `admin_api_key_id: string`

        - `ip_address: string`

        - `user_agent: string`

      - `ServiceAccountActor object`

        - `type: optional "service_account_actor"`

          default: service_account_actor

        - `ip_address: string`

        - `service_account_id: string`

        - `user_agent: string`

      - `ScimDirectorySyncActor object`

        - `type: optional "scim_directory_sync_actor"`

          default: scim_directory_sync_actor

        - `directory_id: string`

        - `workos_event_id: string`

        - `idp_connection_type: optional string or null`

      - `FederatedIdentityActor object`

        A federated external workload authenticated via a verified OIDC token.

        Carries the verified issuer, subject, and audience claims from the
        presented JWT.

        - `type: optional "federated_identity_actor"`

          default: federated_identity_actor

        - `issuer: string`

        - `subject: string`

        - `audience: optional array of string`

        - `ip_address: optional string or null`

        - `user_agent: optional string or null`

      - `FederatedActor object`

        An external identity asserted by a trusted provider — a cloud-provider
        gateway or a customer-registered federation issuer — acting without an
        Anthropic-provisioned account or service account.

        - `type: optional "federated_actor"`

          default: federated_actor

        - `provider: Aws or Azure or Gcp or Oidc`

          - `Aws object`

            Asserting party: the AWS account the organization is bound to.

            - `type: optional "aws"`

              default: aws

            - `account_id: string`

            - `signed_principal: string`

              The AWS-signed ARN of the IAM principal that requested the token.

          - `Azure object`

            Asserting party: the Azure subscription the organization is bound to.

            - `type: optional "azure"`

              default: azure

            - `subscription_id: string`

          - `Gcp object`

            Asserting party: the GCP project the organization is bound to.

            - `type: optional "gcp"`

              default: gcp

            - `project_number: string`

          - `Oidc object`

            Asserting party: a customer-registered OIDC federation issuer.

            - `type: optional "oidc"`

              default: oidc

            - `issuer: optional string or null`

              The federation issuer's URL. Null when the presented credential failed verification.

        - `ip_address: optional string or null`

        - `subject: optional string or null`

          The provider's verified identifier for the caller; its form depends on the provider.

        - `user_agent: optional string or null`

      - `AttestedDeviceActor object`

        An attested mobile device authenticated via Apple App Attest.

        - `type: optional "attested_device_actor"`

          default: attested_device_actor

        - `external_client_id: string`

        - `kid_hash: string`

        - `ip_address: optional string or null`

        - `user_agent: optional string or null`

    - `program_slug: string`

      The verification program the role belongs to.

    - `role: "accountable_officer" or "unspecified"`

      The role the person was invited to hold (values may be added over time): `accountable_officer`.

      - `"accountable_officer"`

      - `"unspecified"`

    - `id: optional string`

      Unique identifier for the activity e.g. 'activity_abcd1234'

    - `created_at: optional string`

      When this activity occurred.

      format: date-time

    - `organization_id: optional string or null`

      Organization ID this activity is associated with

    - `organization_uuid: optional string or null`

      Organization UUID where the activity occurred. Null when the activity is not tied to an organization (for example, login and logout events or calls to the Compliance API).

  - `WorkspaceMemberSpendLimitCreated object`

    A per-member or workspace-default Claude Code spend limit was created.

    - `type: optional "workspace_member_spend_limit_created"`

      default: workspace_member_spend_limit_created

    - `actor: APIActor or UserActor or UnauthenticatedUserActor or 9 more`

      - `APIActor object`

        - `type: optional "api_actor"`

          default: api_actor

        - `api_key_id: string`

        - `ip_address: string`

        - `user_agent: string`

      - `UserActor object`

        - `type: optional "user_actor"`

          default: user_actor

        - `email_address: string`

          format: email

        - `ip_address: string`

        - `user_agent: string`

        - `user_id: string`

      - `UnauthenticatedUserActor object`

        - `type: optional "unauthenticated_user_actor"`

          default: unauthenticated_user_actor

        - `ip_address: string`

        - `user_agent: string`

        - `unauthenticated_email_address: optional string or null`

          format: email

      - `AnthropicActor object`

        - `type: optional "anthropic_actor"`

          default: anthropic_actor

        - `email_address: optional string or null`

          format: email

      - `SystemActor object`

        Automated background processing performed by Anthropic systems, acting
        without a user or customer credential.

        - `type: optional "system_actor"`

          default: system_actor

        - `service: optional string or null`

          Name of the automated process that performed the action, when known.

      - `AgentActor object`

        An agent acting under its own identity rather than a user's.

        - `type: optional "agent_actor"`

          default: agent_actor

        - `agent_id: string`

          The agent's ID, such as "cagt_01HX...".

      - `AdminAPIKeyActor object`

        - `type: optional "admin_api_key_actor"`

          default: admin_api_key_actor

        - `admin_api_key_id: string`

        - `ip_address: string`

        - `user_agent: string`

      - `ServiceAccountActor object`

        - `type: optional "service_account_actor"`

          default: service_account_actor

        - `ip_address: string`

        - `service_account_id: string`

        - `user_agent: string`

      - `ScimDirectorySyncActor object`

        - `type: optional "scim_directory_sync_actor"`

          default: scim_directory_sync_actor

        - `directory_id: string`

        - `workos_event_id: string`

        - `idp_connection_type: optional string or null`

      - `FederatedIdentityActor object`

        A federated external workload authenticated via a verified OIDC token.

        Carries the verified issuer, subject, and audience claims from the
        presented JWT.

        - `type: optional "federated_identity_actor"`

          default: federated_identity_actor

        - `issuer: string`

        - `subject: string`

        - `audience: optional array of string`

        - `ip_address: optional string or null`

        - `user_agent: optional string or null`

      - `FederatedActor object`

        An external identity asserted by a trusted provider — a cloud-provider
        gateway or a customer-registered federation issuer — acting without an
        Anthropic-provisioned account or service account.

        - `type: optional "federated_actor"`

          default: federated_actor

        - `provider: Aws or Azure or Gcp or Oidc`

          - `Aws object`

            Asserting party: the AWS account the organization is bound to.

            - `type: optional "aws"`

              default: aws

            - `account_id: string`

            - `signed_principal: string`

              The AWS-signed ARN of the IAM principal that requested the token.

          - `Azure object`

            Asserting party: the Azure subscription the organization is bound to.

            - `type: optional "azure"`

              default: azure

            - `subscription_id: string`

          - `Gcp object`

            Asserting party: the GCP project the organization is bound to.

            - `type: optional "gcp"`

              default: gcp

            - `project_number: string`

          - `Oidc object`

            Asserting party: a customer-registered OIDC federation issuer.

            - `type: optional "oidc"`

              default: oidc

            - `issuer: optional string or null`

              The federation issuer's URL. Null when the presented credential failed verification.

        - `ip_address: optional string or null`

        - `subject: optional string or null`

          The provider's verified identifier for the caller; its form depends on the provider.

        - `user_agent: optional string or null`

      - `AttestedDeviceActor object`

        An attested mobile device authenticated via Apple App Attest.

        - `type: optional "attested_device_actor"`

          default: attested_device_actor

        - `external_client_id: string`

        - `kid_hash: string`

        - `ip_address: optional string or null`

        - `user_agent: optional string or null`

    - `id: optional string`

      Unique identifier for the activity e.g. 'activity_abcd1234'

    - `account_id: optional string or null`

      Tagged ID of the user (null for workspace-wide default).

    - `created_at: optional string`

      When this activity occurred.

      format: date-time

    - `limit_action: optional string or null`

      The action taken when the limit is reached.

    - `limit_usd: optional number or null`

      The spend limit threshold in USD cents.

    - `organization_id: optional string or null`

      Organization ID this activity is associated with

    - `organization_uuid: optional string or null`

      Organization UUID where the activity occurred. Null when the activity is not tied to an organization (for example, login and logout events or calls to the Compliance API).

    - `workspace_id: optional string or null`

      Tagged ID of the workspace.

  - `WorkspaceMemberSpendLimitDeleted object`

    A per-member or workspace-default Claude Code spend limit was deleted.

    - `type: optional "workspace_member_spend_limit_deleted"`

      default: workspace_member_spend_limit_deleted

    - `actor: APIActor or UserActor or UnauthenticatedUserActor or 9 more`

      - `APIActor object`

        - `type: optional "api_actor"`

          default: api_actor

        - `api_key_id: string`

        - `ip_address: string`

        - `user_agent: string`

      - `UserActor object`

        - `type: optional "user_actor"`

          default: user_actor

        - `email_address: string`

          format: email

        - `ip_address: string`

        - `user_agent: string`

        - `user_id: string`

      - `UnauthenticatedUserActor object`

        - `type: optional "unauthenticated_user_actor"`

          default: unauthenticated_user_actor

        - `ip_address: string`

        - `user_agent: string`

        - `unauthenticated_email_address: optional string or null`

          format: email

      - `AnthropicActor object`

        - `type: optional "anthropic_actor"`

          default: anthropic_actor

        - `email_address: optional string or null`

          format: email

      - `SystemActor object`

        Automated background processing performed by Anthropic systems, acting
        without a user or customer credential.

        - `type: optional "system_actor"`

          default: system_actor

        - `service: optional string or null`

          Name of the automated process that performed the action, when known.

      - `AgentActor object`

        An agent acting under its own identity rather than a user's.

        - `type: optional "agent_actor"`

          default: agent_actor

        - `agent_id: string`

          The agent's ID, such as "cagt_01HX...".

      - `AdminAPIKeyActor object`

        - `type: optional "admin_api_key_actor"`

          default: admin_api_key_actor

        - `admin_api_key_id: string`

        - `ip_address: string`

        - `user_agent: string`

      - `ServiceAccountActor object`

        - `type: optional "service_account_actor"`

          default: service_account_actor

        - `ip_address: string`

        - `service_account_id: string`

        - `user_agent: string`

      - `ScimDirectorySyncActor object`

        - `type: optional "scim_directory_sync_actor"`

          default: scim_directory_sync_actor

        - `directory_id: string`

        - `workos_event_id: string`

        - `idp_connection_type: optional string or null`

      - `FederatedIdentityActor object`

        A federated external workload authenticated via a verified OIDC token.

        Carries the verified issuer, subject, and audience claims from the
        presented JWT.

        - `type: optional "federated_identity_actor"`

          default: federated_identity_actor

        - `issuer: string`

        - `subject: string`

        - `audience: optional array of string`

        - `ip_address: optional string or null`

        - `user_agent: optional string or null`

      - `FederatedActor object`

        An external identity asserted by a trusted provider — a cloud-provider
        gateway or a customer-registered federation issuer — acting without an
        Anthropic-provisioned account or service account.

        - `type: optional "federated_actor"`

          default: federated_actor

        - `provider: Aws or Azure or Gcp or Oidc`

          - `Aws object`

            Asserting party: the AWS account the organization is bound to.

            - `type: optional "aws"`

              default: aws

            - `account_id: string`

            - `signed_principal: string`

              The AWS-signed ARN of the IAM principal that requested the token.

          - `Azure object`

            Asserting party: the Azure subscription the organization is bound to.

            - `type: optional "azure"`

              default: azure

            - `subscription_id: string`

          - `Gcp object`

            Asserting party: the GCP project the organization is bound to.

            - `type: optional "gcp"`

              default: gcp

            - `project_number: string`

          - `Oidc object`

            Asserting party: a customer-registered OIDC federation issuer.

            - `type: optional "oidc"`

              default: oidc

            - `issuer: optional string or null`

              The federation issuer's URL. Null when the presented credential failed verification.

        - `ip_address: optional string or null`

        - `subject: optional string or null`

          The provider's verified identifier for the caller; its form depends on the provider.

        - `user_agent: optional string or null`

      - `AttestedDeviceActor object`

        An attested mobile device authenticated via Apple App Attest.

        - `type: optional "attested_device_actor"`

          default: attested_device_actor

        - `external_client_id: string`

        - `kid_hash: string`

        - `ip_address: optional string or null`

        - `user_agent: optional string or null`

    - `id: optional string`

      Unique identifier for the activity e.g. 'activity_abcd1234'

    - `account_id: optional string or null`

      Tagged ID of the user (null for workspace-wide default).

    - `created_at: optional string`

      When this activity occurred.

      format: date-time

    - `organization_id: optional string or null`

      Organization ID this activity is associated with

    - `organization_uuid: optional string or null`

      Organization UUID where the activity occurred. Null when the activity is not tied to an organization (for example, login and logout events or calls to the Compliance API).

    - `spend_limit_id: optional string or null`

      UUID of the deleted spend limit.

    - `workspace_id: optional string or null`

      Tagged ID of the workspace.

  - `WorkspaceMemberSpendLimitUpdated object`

    A per-member Claude Code spend limit amount was updated.

    - `type: optional "workspace_member_spend_limit_updated"`

      default: workspace_member_spend_limit_updated

    - `actor: APIActor or UserActor or UnauthenticatedUserActor or 9 more`

      - `APIActor object`

        - `type: optional "api_actor"`

          default: api_actor

        - `api_key_id: string`

        - `ip_address: string`

        - `user_agent: string`

      - `UserActor object`

        - `type: optional "user_actor"`

          default: user_actor

        - `email_address: string`

          format: email

        - `ip_address: string`

        - `user_agent: string`

        - `user_id: string`

      - `UnauthenticatedUserActor object`

        - `type: optional "unauthenticated_user_actor"`

          default: unauthenticated_user_actor

        - `ip_address: string`

        - `user_agent: string`

        - `unauthenticated_email_address: optional string or null`

          format: email

      - `AnthropicActor object`

        - `type: optional "anthropic_actor"`

          default: anthropic_actor

        - `email_address: optional string or null`

          format: email

      - `SystemActor object`

        Automated background processing performed by Anthropic systems, acting
        without a user or customer credential.

        - `type: optional "system_actor"`

          default: system_actor

        - `service: optional string or null`

          Name of the automated process that performed the action, when known.

      - `AgentActor object`

        An agent acting under its own identity rather than a user's.

        - `type: optional "agent_actor"`

          default: agent_actor

        - `agent_id: string`

          The agent's ID, such as "cagt_01HX...".

      - `AdminAPIKeyActor object`

        - `type: optional "admin_api_key_actor"`

          default: admin_api_key_actor

        - `admin_api_key_id: string`

        - `ip_address: string`

        - `user_agent: string`

      - `ServiceAccountActor object`

        - `type: optional "service_account_actor"`

          default: service_account_actor

        - `ip_address: string`

        - `service_account_id: string`

        - `user_agent: string`

      - `ScimDirectorySyncActor object`

        - `type: optional "scim_directory_sync_actor"`

          default: scim_directory_sync_actor

        - `directory_id: string`

        - `workos_event_id: string`

        - `idp_connection_type: optional string or null`

      - `FederatedIdentityActor object`

        A federated external workload authenticated via a verified OIDC token.

        Carries the verified issuer, subject, and audience claims from the
        presented JWT.

        - `type: optional "federated_identity_actor"`

          default: federated_identity_actor

        - `issuer: string`

        - `subject: string`

        - `audience: optional array of string`

        - `ip_address: optional string or null`

        - `user_agent: optional string or null`

      - `FederatedActor object`

        An external identity asserted by a trusted provider — a cloud-provider
        gateway or a customer-registered federation issuer — acting without an
        Anthropic-provisioned account or service account.

        - `type: optional "federated_actor"`

          default: federated_actor

        - `provider: Aws or Azure or Gcp or Oidc`

          - `Aws object`

            Asserting party: the AWS account the organization is bound to.

            - `type: optional "aws"`

              default: aws

            - `account_id: string`

            - `signed_principal: string`

              The AWS-signed ARN of the IAM principal that requested the token.

          - `Azure object`

            Asserting party: the Azure subscription the organization is bound to.

            - `type: optional "azure"`

              default: azure

            - `subscription_id: string`

          - `Gcp object`

            Asserting party: the GCP project the organization is bound to.

            - `type: optional "gcp"`

              default: gcp

            - `project_number: string`

          - `Oidc object`

            Asserting party: a customer-registered OIDC federation issuer.

            - `type: optional "oidc"`

              default: oidc

            - `issuer: optional string or null`

              The federation issuer's URL. Null when the presented credential failed verification.

        - `ip_address: optional string or null`

        - `subject: optional string or null`

          The provider's verified identifier for the caller; its form depends on the provider.

        - `user_agent: optional string or null`

      - `AttestedDeviceActor object`

        An attested mobile device authenticated via Apple App Attest.

        - `type: optional "attested_device_actor"`

          default: attested_device_actor

        - `external_client_id: string`

        - `kid_hash: string`

        - `ip_address: optional string or null`

        - `user_agent: optional string or null`

    - `id: optional string`

      Unique identifier for the activity e.g. 'activity_abcd1234'

    - `account_id: optional string or null`

      Tagged ID of the user (null for workspace-wide default).

    - `created_at: optional string`

      When this activity occurred.

      format: date-time

    - `new_limit_usd: optional number or null`

      The new spend limit threshold in USD cents.

    - `organization_id: optional string or null`

      Organization ID this activity is associated with

    - `organization_uuid: optional string or null`

      Organization UUID where the activity occurred. Null when the activity is not tied to an organization (for example, login and logout events or calls to the Compliance API).

    - `spend_limit_id: optional string or null`

      UUID of the spend limit.

    - `workspace_id: optional string or null`

      Tagged ID of the workspace.

  - `WorkspaceSpendLimitAlertEmailsUpdated object`

    Spend limit alert email recipients were updated for a workspace.

    - `type: optional "workspace_spend_limit_alert_emails_updated"`

      default: workspace_spend_limit_alert_emails_updated

    - `actor: APIActor or UserActor or UnauthenticatedUserActor or 9 more`

      - `APIActor object`

        - `type: optional "api_actor"`

          default: api_actor

        - `api_key_id: string`

        - `ip_address: string`

        - `user_agent: string`

      - `UserActor object`

        - `type: optional "user_actor"`

          default: user_actor

        - `email_address: string`

          format: email

        - `ip_address: string`

        - `user_agent: string`

        - `user_id: string`

      - `UnauthenticatedUserActor object`

        - `type: optional "unauthenticated_user_actor"`

          default: unauthenticated_user_actor

        - `ip_address: string`

        - `user_agent: string`

        - `unauthenticated_email_address: optional string or null`

          format: email

      - `AnthropicActor object`

        - `type: optional "anthropic_actor"`

          default: anthropic_actor

        - `email_address: optional string or null`

          format: email

      - `SystemActor object`

        Automated background processing performed by Anthropic systems, acting
        without a user or customer credential.

        - `type: optional "system_actor"`

          default: system_actor

        - `service: optional string or null`

          Name of the automated process that performed the action, when known.

      - `AgentActor object`

        An agent acting under its own identity rather than a user's.

        - `type: optional "agent_actor"`

          default: agent_actor

        - `agent_id: string`

          The agent's ID, such as "cagt_01HX...".

      - `AdminAPIKeyActor object`

        - `type: optional "admin_api_key_actor"`

          default: admin_api_key_actor

        - `admin_api_key_id: string`

        - `ip_address: string`

        - `user_agent: string`

      - `ServiceAccountActor object`

        - `type: optional "service_account_actor"`

          default: service_account_actor

        - `ip_address: string`

        - `service_account_id: string`

        - `user_agent: string`

      - `ScimDirectorySyncActor object`

        - `type: optional "scim_directory_sync_actor"`

          default: scim_directory_sync_actor

        - `directory_id: string`

        - `workos_event_id: string`

        - `idp_connection_type: optional string or null`

      - `FederatedIdentityActor object`

        A federated external workload authenticated via a verified OIDC token.

        Carries the verified issuer, subject, and audience claims from the
        presented JWT.

        - `type: optional "federated_identity_actor"`

          default: federated_identity_actor

        - `issuer: string`

        - `subject: string`

        - `audience: optional array of string`

        - `ip_address: optional string or null`

        - `user_agent: optional string or null`

      - `FederatedActor object`

        An external identity asserted by a trusted provider — a cloud-provider
        gateway or a customer-registered federation issuer — acting without an
        Anthropic-provisioned account or service account.

        - `type: optional "federated_actor"`

          default: federated_actor

        - `provider: Aws or Azure or Gcp or Oidc`

          - `Aws object`

            Asserting party: the AWS account the organization is bound to.

            - `type: optional "aws"`

              default: aws

            - `account_id: string`

            - `signed_principal: string`

              The AWS-signed ARN of the IAM principal that requested the token.

          - `Azure object`

            Asserting party: the Azure subscription the organization is bound to.

            - `type: optional "azure"`

              default: azure

            - `subscription_id: string`

          - `Gcp object`

            Asserting party: the GCP project the organization is bound to.

            - `type: optional "gcp"`

              default: gcp

            - `project_number: string`

          - `Oidc object`

            Asserting party: a customer-registered OIDC federation issuer.

            - `type: optional "oidc"`

              default: oidc

            - `issuer: optional string or null`

              The federation issuer's URL. Null when the presented credential failed verification.

        - `ip_address: optional string or null`

        - `subject: optional string or null`

          The provider's verified identifier for the caller; its form depends on the provider.

        - `user_agent: optional string or null`

      - `AttestedDeviceActor object`

        An attested mobile device authenticated via Apple App Attest.

        - `type: optional "attested_device_actor"`

          default: attested_device_actor

        - `external_client_id: string`

        - `kid_hash: string`

        - `ip_address: optional string or null`

        - `user_agent: optional string or null`

    - `id: optional string`

      Unique identifier for the activity e.g. 'activity_abcd1234'

    - `alert_emails: optional array of string or null`

      Updated list of alert email addresses.

    - `created_at: optional string`

      When this activity occurred.

      format: date-time

    - `organization_id: optional string or null`

      Organization ID this activity is associated with

    - `organization_uuid: optional string or null`

      Organization UUID where the activity occurred. Null when the activity is not tied to an organization (for example, login and logout events or calls to the Compliance API).

    - `workspace_id: optional string or null`

      Tagged ID of the workspace.

  - `WorkspaceSpendLimitCreated object`

    A workspace-level API spend limit was created.

    - `type: optional "workspace_spend_limit_created"`

      default: workspace_spend_limit_created

    - `actor: APIActor or UserActor or UnauthenticatedUserActor or 9 more`

      - `APIActor object`

        - `type: optional "api_actor"`

          default: api_actor

        - `api_key_id: string`

        - `ip_address: string`

        - `user_agent: string`

      - `UserActor object`

        - `type: optional "user_actor"`

          default: user_actor

        - `email_address: string`

          format: email

        - `ip_address: string`

        - `user_agent: string`

        - `user_id: string`

      - `UnauthenticatedUserActor object`

        - `type: optional "unauthenticated_user_actor"`

          default: unauthenticated_user_actor

        - `ip_address: string`

        - `user_agent: string`

        - `unauthenticated_email_address: optional string or null`

          format: email

      - `AnthropicActor object`

        - `type: optional "anthropic_actor"`

          default: anthropic_actor

        - `email_address: optional string or null`

          format: email

      - `SystemActor object`

        Automated background processing performed by Anthropic systems, acting
        without a user or customer credential.

        - `type: optional "system_actor"`

          default: system_actor

        - `service: optional string or null`

          Name of the automated process that performed the action, when known.

      - `AgentActor object`

        An agent acting under its own identity rather than a user's.

        - `type: optional "agent_actor"`

          default: agent_actor

        - `agent_id: string`

          The agent's ID, such as "cagt_01HX...".

      - `AdminAPIKeyActor object`

        - `type: optional "admin_api_key_actor"`

          default: admin_api_key_actor

        - `admin_api_key_id: string`

        - `ip_address: string`

        - `user_agent: string`

      - `ServiceAccountActor object`

        - `type: optional "service_account_actor"`

          default: service_account_actor

        - `ip_address: string`

        - `service_account_id: string`

        - `user_agent: string`

      - `ScimDirectorySyncActor object`

        - `type: optional "scim_directory_sync_actor"`

          default: scim_directory_sync_actor

        - `directory_id: string`

        - `workos_event_id: string`

        - `idp_connection_type: optional string or null`

      - `FederatedIdentityActor object`

        A federated external workload authenticated via a verified OIDC token.

        Carries the verified issuer, subject, and audience claims from the
        presented JWT.

        - `type: optional "federated_identity_actor"`

          default: federated_identity_actor

        - `issuer: string`

        - `subject: string`

        - `audience: optional array of string`

        - `ip_address: optional string or null`

        - `user_agent: optional string or null`

      - `FederatedActor object`

        An external identity asserted by a trusted provider — a cloud-provider
        gateway or a customer-registered federation issuer — acting without an
        Anthropic-provisioned account or service account.

        - `type: optional "federated_actor"`

          default: federated_actor

        - `provider: Aws or Azure or Gcp or Oidc`

          - `Aws object`

            Asserting party: the AWS account the organization is bound to.

            - `type: optional "aws"`

              default: aws

            - `account_id: string`

            - `signed_principal: string`

              The AWS-signed ARN of the IAM principal that requested the token.

          - `Azure object`

            Asserting party: the Azure subscription the organization is bound to.

            - `type: optional "azure"`

              default: azure

            - `subscription_id: string`

          - `Gcp object`

            Asserting party: the GCP project the organization is bound to.

            - `type: optional "gcp"`

              default: gcp

            - `project_number: string`

          - `Oidc object`

            Asserting party: a customer-registered OIDC federation issuer.

            - `type: optional "oidc"`

              default: oidc

            - `issuer: optional string or null`

              The federation issuer's URL. Null when the presented credential failed verification.

        - `ip_address: optional string or null`

        - `subject: optional string or null`

          The provider's verified identifier for the caller; its form depends on the provider.

        - `user_agent: optional string or null`

      - `AttestedDeviceActor object`

        An attested mobile device authenticated via Apple App Attest.

        - `type: optional "attested_device_actor"`

          default: attested_device_actor

        - `external_client_id: string`

        - `kid_hash: string`

        - `ip_address: optional string or null`

        - `user_agent: optional string or null`

    - `id: optional string`

      Unique identifier for the activity e.g. 'activity_abcd1234'

    - `created_at: optional string`

      When this activity occurred.

      format: date-time

    - `limit_action: optional string or null`

      The action taken when the limit is reached (notify_only or notify_and_pause).

    - `limit_usd: optional number or null`

      The spend limit threshold in USD cents.

    - `organization_id: optional string or null`

      Organization ID this activity is associated with

    - `organization_uuid: optional string or null`

      Organization UUID where the activity occurred. Null when the activity is not tied to an organization (for example, login and logout events or calls to the Compliance API).

    - `request_source: optional "admin_api" or "console" or "unspecified" or null`

      Where the change was made: "console" (in the Claude Console) or "admin_api" (through the Admin API).

      - `"admin_api"`

      - `"console"`

      - `"unspecified"`

    - `tagged_spend_limit_id: optional string or null`

      Tagged ID of the spend limit (for example "spl_01..."), as the Admin API returns it.

    - `workspace_id: optional string or null`

      Tagged ID of the workspace.

  - `WorkspaceSpendLimitDeleted object`

    A workspace-level API spend limit was deleted.

    - `type: optional "workspace_spend_limit_deleted"`

      default: workspace_spend_limit_deleted

    - `actor: APIActor or UserActor or UnauthenticatedUserActor or 9 more`

      - `APIActor object`

        - `type: optional "api_actor"`

          default: api_actor

        - `api_key_id: string`

        - `ip_address: string`

        - `user_agent: string`

      - `UserActor object`

        - `type: optional "user_actor"`

          default: user_actor

        - `email_address: string`

          format: email

        - `ip_address: string`

        - `user_agent: string`

        - `user_id: string`

      - `UnauthenticatedUserActor object`

        - `type: optional "unauthenticated_user_actor"`

          default: unauthenticated_user_actor

        - `ip_address: string`

        - `user_agent: string`

        - `unauthenticated_email_address: optional string or null`

          format: email

      - `AnthropicActor object`

        - `type: optional "anthropic_actor"`

          default: anthropic_actor

        - `email_address: optional string or null`

          format: email

      - `SystemActor object`

        Automated background processing performed by Anthropic systems, acting
        without a user or customer credential.

        - `type: optional "system_actor"`

          default: system_actor

        - `service: optional string or null`

          Name of the automated process that performed the action, when known.

      - `AgentActor object`

        An agent acting under its own identity rather than a user's.

        - `type: optional "agent_actor"`

          default: agent_actor

        - `agent_id: string`

          The agent's ID, such as "cagt_01HX...".

      - `AdminAPIKeyActor object`

        - `type: optional "admin_api_key_actor"`

          default: admin_api_key_actor

        - `admin_api_key_id: string`

        - `ip_address: string`

        - `user_agent: string`

      - `ServiceAccountActor object`

        - `type: optional "service_account_actor"`

          default: service_account_actor

        - `ip_address: string`

        - `service_account_id: string`

        - `user_agent: string`

      - `ScimDirectorySyncActor object`

        - `type: optional "scim_directory_sync_actor"`

          default: scim_directory_sync_actor

        - `directory_id: string`

        - `workos_event_id: string`

        - `idp_connection_type: optional string or null`

      - `FederatedIdentityActor object`

        A federated external workload authenticated via a verified OIDC token.

        Carries the verified issuer, subject, and audience claims from the
        presented JWT.

        - `type: optional "federated_identity_actor"`

          default: federated_identity_actor

        - `issuer: string`

        - `subject: string`

        - `audience: optional array of string`

        - `ip_address: optional string or null`

        - `user_agent: optional string or null`

      - `FederatedActor object`

        An external identity asserted by a trusted provider — a cloud-provider
        gateway or a customer-registered federation issuer — acting without an
        Anthropic-provisioned account or service account.

        - `type: optional "federated_actor"`

          default: federated_actor

        - `provider: Aws or Azure or Gcp or Oidc`

          - `Aws object`

            Asserting party: the AWS account the organization is bound to.

            - `type: optional "aws"`

              default: aws

            - `account_id: string`

            - `signed_principal: string`

              The AWS-signed ARN of the IAM principal that requested the token.

          - `Azure object`

            Asserting party: the Azure subscription the organization is bound to.

            - `type: optional "azure"`

              default: azure

            - `subscription_id: string`

          - `Gcp object`

            Asserting party: the GCP project the organization is bound to.

            - `type: optional "gcp"`

              default: gcp

            - `project_number: string`

          - `Oidc object`

            Asserting party: a customer-registered OIDC federation issuer.

            - `type: optional "oidc"`

              default: oidc

            - `issuer: optional string or null`

              The federation issuer's URL. Null when the presented credential failed verification.

        - `ip_address: optional string or null`

        - `subject: optional string or null`

          The provider's verified identifier for the caller; its form depends on the provider.

        - `user_agent: optional string or null`

      - `AttestedDeviceActor object`

        An attested mobile device authenticated via Apple App Attest.

        - `type: optional "attested_device_actor"`

          default: attested_device_actor

        - `external_client_id: string`

        - `kid_hash: string`

        - `ip_address: optional string or null`

        - `user_agent: optional string or null`

    - `id: optional string`

      Unique identifier for the activity e.g. 'activity_abcd1234'

    - `created_at: optional string`

      When this activity occurred.

      format: date-time

    - `organization_id: optional string or null`

      Organization ID this activity is associated with

    - `organization_uuid: optional string or null`

      Organization UUID where the activity occurred. Null when the activity is not tied to an organization (for example, login and logout events or calls to the Compliance API).

    - `request_source: optional "admin_api" or "console" or "unspecified" or null`

      Where the change was made: "console" (in the Claude Console) or "admin_api" (through the Admin API).

      - `"admin_api"`

      - `"console"`

      - `"unspecified"`

    - `spend_limit_id: optional string or null`

      UUID of the deleted spend limit.

    - `tagged_spend_limit_id: optional string or null`

      Tagged ID of the spend limit (for example "spl_01..."), as the Admin API returns it.

    - `workspace_id: optional string or null`

      Tagged ID of the workspace.

  - `WorkspaceSpendLimitUpdated object`

    The amount of a workspace-level API spend limit was changed.

    - `type: optional "workspace_spend_limit_updated"`

      default: workspace_spend_limit_updated

    - `actor: APIActor or UserActor or UnauthenticatedUserActor or 9 more`

      - `APIActor object`

        - `type: optional "api_actor"`

          default: api_actor

        - `api_key_id: string`

        - `ip_address: string`

        - `user_agent: string`

      - `UserActor object`

        - `type: optional "user_actor"`

          default: user_actor

        - `email_address: string`

          format: email

        - `ip_address: string`

        - `user_agent: string`

        - `user_id: string`

      - `UnauthenticatedUserActor object`

        - `type: optional "unauthenticated_user_actor"`

          default: unauthenticated_user_actor

        - `ip_address: string`

        - `user_agent: string`

        - `unauthenticated_email_address: optional string or null`

          format: email

      - `AnthropicActor object`

        - `type: optional "anthropic_actor"`

          default: anthropic_actor

        - `email_address: optional string or null`

          format: email

      - `SystemActor object`

        Automated background processing performed by Anthropic systems, acting
        without a user or customer credential.

        - `type: optional "system_actor"`

          default: system_actor

        - `service: optional string or null`

          Name of the automated process that performed the action, when known.

      - `AgentActor object`

        An agent acting under its own identity rather than a user's.

        - `type: optional "agent_actor"`

          default: agent_actor

        - `agent_id: string`

          The agent's ID, such as "cagt_01HX...".

      - `AdminAPIKeyActor object`

        - `type: optional "admin_api_key_actor"`

          default: admin_api_key_actor

        - `admin_api_key_id: string`

        - `ip_address: string`

        - `user_agent: string`

      - `ServiceAccountActor object`

        - `type: optional "service_account_actor"`

          default: service_account_actor

        - `ip_address: string`

        - `service_account_id: string`

        - `user_agent: string`

      - `ScimDirectorySyncActor object`

        - `type: optional "scim_directory_sync_actor"`

          default: scim_directory_sync_actor

        - `directory_id: string`

        - `workos_event_id: string`

        - `idp_connection_type: optional string or null`

      - `FederatedIdentityActor object`

        A federated external workload authenticated via a verified OIDC token.

        Carries the verified issuer, subject, and audience claims from the
        presented JWT.

        - `type: optional "federated_identity_actor"`

          default: federated_identity_actor

        - `issuer: string`

        - `subject: string`

        - `audience: optional array of string`

        - `ip_address: optional string or null`

        - `user_agent: optional string or null`

      - `FederatedActor object`

        An external identity asserted by a trusted provider — a cloud-provider
        gateway or a customer-registered federation issuer — acting without an
        Anthropic-provisioned account or service account.

        - `type: optional "federated_actor"`

          default: federated_actor

        - `provider: Aws or Azure or Gcp or Oidc`

          - `Aws object`

            Asserting party: the AWS account the organization is bound to.

            - `type: optional "aws"`

              default: aws

            - `account_id: string`

            - `signed_principal: string`

              The AWS-signed ARN of the IAM principal that requested the token.

          - `Azure object`

            Asserting party: the Azure subscription the organization is bound to.

            - `type: optional "azure"`

              default: azure

            - `subscription_id: string`

          - `Gcp object`

            Asserting party: the GCP project the organization is bound to.

            - `type: optional "gcp"`

              default: gcp

            - `project_number: string`

          - `Oidc object`

            Asserting party: a customer-registered OIDC federation issuer.

            - `type: optional "oidc"`

              default: oidc

            - `issuer: optional string or null`

              The federation issuer's URL. Null when the presented credential failed verification.

        - `ip_address: optional string or null`

        - `subject: optional string or null`

          The provider's verified identifier for the caller; its form depends on the provider.

        - `user_agent: optional string or null`

      - `AttestedDeviceActor object`

        An attested mobile device authenticated via Apple App Attest.

        - `type: optional "attested_device_actor"`

          default: attested_device_actor

        - `external_client_id: string`

        - `kid_hash: string`

        - `ip_address: optional string or null`

        - `user_agent: optional string or null`

    - `id: optional string`

      Unique identifier for the activity e.g. 'activity_abcd1234'

    - `created_at: optional string`

      When this activity occurred.

      format: date-time

    - `limit_action: optional string or null`

      The action taken when the limit is reached (notify_only or notify_and_pause).

    - `limit_usd: optional number or null`

      The spend limit threshold in USD cents after the change.

    - `organization_id: optional string or null`

      Organization ID this activity is associated with

    - `organization_uuid: optional string or null`

      Organization UUID where the activity occurred. Null when the activity is not tied to an organization (for example, login and logout events or calls to the Compliance API).

    - `previous_limit_usd: optional number or null`

      The spend limit threshold in USD cents before the change.

    - `request_source: optional "admin_api" or "console" or "unspecified" or null`

      Where the change was made: "console" (in the Claude Console) or "admin_api" (through the Admin API).

      - `"admin_api"`

      - `"console"`

      - `"unspecified"`

    - `tagged_spend_limit_id: optional string or null`

      Tagged ID of the spend limit (for example "spl_01..."), as the Admin API returns it.

    - `workspace_id: optional string or null`

      Tagged ID of the workspace.

- `first_id: optional string or null`

- `has_more: optional boolean`

  default: false

- `last_id: optional string or null`

#### Example

```bash
curl https://api.anthropic.com/v1/compliance/activities \
    -H 'anthropic-version: 2026-10-21' \
    -H "Authorization: Bearer $ANTHROPIC_COMPLIANCE_API_KEY"
```

##### Response (200)

```json
{
  "data": [
    {
      "actor": {
        "api_key_id": "api_key_id",
        "ip_address": "ip_address",
        "user_agent": "user_agent",
        "type": "api_actor"
      },
      "decision": "blocked",
      "id": "id",
      "abuse_session_id": "abuse_session_id",
      "created_at": "2019-12-27T18:11:19.117Z",
      "organization_id": "organization_id",
      "organization_uuid": "organization_uuid",
      "type": "abuse_decision_received"
    }
  ],
  "first_id": "first_id",
  "has_more": true,
  "last_id": "last_id"
}
```

## Compliance API › Organizations

### List organizations

**GET** `/v1/compliance/organizations`

List organizations under the parent organization.

Returns organizations sorted by creation date in ascending order. Use
`limit` and `page` to paginate: each response includes `has_more` and a
`next_page` token to pass on the next request.

#### Query parameters

- `limit: optional number`

  Maximum results (default: 1000, max: 1000)

  default: 1000, minimum: 1, maximum: 1000

- `page: optional string`

  Opaque pagination token from a previous response's `next_page` field. Pass this to retrieve the next page of results. Clients should treat this value as an opaque string and not attempt to parse or interpret its contents, as the format may change without notice.

#### Headers

- `"anthropic-version": string`

  The version of the Claude API to use. Send an available version on every request. A request that sends any other value, including an empty one, returns a 400 error. This endpoint treats a request that omits this header as version `2023-06-01`; some other Compliance API endpoints return a 400 error instead.

  See [API versions](https://platform.claude.com/docs/en/api/versioning?sdk=http) for the available versions.

- `"x-api-key": optional string`

#### Returns

- `data: array of object`

  List of organizations sorted by creation date, ascending

  - `created_at: string`

    Organization creation time (RFC 3339 format)

  - `name: string`

    Organization name

  - `uuid: string`

    Unique identifier for the organization (UUID format)

  - `organization_type: optional "claude_enterprise" or "claude_platform" or "claude_team" or null`

    The kind of organization: `claude_enterprise` for a claude.ai organization on the Enterprise plan, `claude_team` for a claude.ai organization on the Team plan, or `claude_platform` for a Claude Console organization. Null for an organization of any other kind. More values can be added; treat a value you don't recognize as you would null.

    - `"claude_enterprise"`

    - `"claude_platform"`

    - `"claude_team"`

- `has_more: boolean`

  Whether more records exist beyond the current result set

- `next_page: optional string or null`

  Token to retrieve the next page. Use this as the 'page' parameter in your next request

#### Example

```bash
curl https://api.anthropic.com/v1/compliance/organizations \
    -H 'anthropic-version: 2026-10-21' \
    -H "Authorization: Bearer $ANTHROPIC_COMPLIANCE_API_KEY"
```

##### Response (200)

```json
{
  "data": [
    {
      "created_at": "2025-03-12T18:22:41.123456+00:00",
      "name": "Acme Corp",
      "uuid": "a1b2c3d4-e5f6-4789-a012-3456789abcde",
      "organization_type": "claude_enterprise"
    }
  ],
  "has_more": true,
  "next_page": "cGFnZV90b2tlbl9leGFtcGxlXzE3MzQ1Njc4OTA="
}
```

## Compliance API › Organizations › Users

### List organization users

**GET** `/v1/compliance/organizations/{org_uuid}/users`

List current user members of an organization.

#### Path parameters

- `org_uuid: string`

  The organization UUID

#### Query parameters

- `limit: optional number`

  Maximum results (default: 500, max: 1000)

  default: 500, minimum: 1, maximum: 1000

- `page: optional string`

  Opaque pagination token from a previous response's `next_page` field. Pass this to retrieve the next page of results. Clients should treat this value as an opaque string and not attempt to parse or interpret its contents, as the format may change without notice.

#### Headers

- `"anthropic-version": string`

  The version of the Claude API to use. Send an available version on every request. A request that sends any other value, including an empty one, returns a 400 error. This endpoint treats a request that omits this header as version `2023-06-01`; some other Compliance API endpoints return a 400 error instead.

  See [API versions](https://platform.claude.com/docs/en/api/versioning?sdk=http) for the available versions.

- `"x-api-key": optional string`

#### Returns

- `data: array of object`

  List of current organization members sorted by organization join date ascending

  - `id: string`

    User identifier (tagged ID)

  - `created_at: string`

    User account creation timestamp

    format: date-time

  - `email: string`

    User's current email address

  - `full_name: string`

    User's current full name

  - `organization_role: "admin" or "billing" or "claude_code_user" or 8 more`

    User's built-in role within the organization. This is distinct from any custom RBAC roles that may also be assigned.

    - `"admin"`

    - `"billing"`

    - `"claude_code_user"`

    - `"developer"`

    - `"managed"`

    - `"membership_admin"`

    - `"owner"`

    - `"parent_org_admin"`

    - `"parent_org_owner"`

    - `"primary_owner"`

    - `"user"`

- `has_more: boolean`

  Whether more records exist beyond the current result set

- `next_page: string or null`

  Token to retrieve the next page. Use this as the 'page' parameter in your next request

#### Example

```bash
curl https://api.anthropic.com/v1/compliance/organizations/$ORG_UUID/users \
    -H 'anthropic-version: 2026-10-21' \
    -H "Authorization: Bearer $ANTHROPIC_COMPLIANCE_API_KEY"
```

##### Response (200)

```json
{
  "data": [
    {
      "id": "user_01WxYzAbCdEfGhJkMnPqRsTu",
      "created_at": "2025-03-12T18:22:41.123456Z",
      "email": "jane.doe@example.com",
      "full_name": "Jane Doe",
      "organization_role": "admin"
    }
  ],
  "has_more": true,
  "next_page": "cGFnZV90b2tlbl9leGFtcGxlXzE3MzQ1Njc4OTA="
}
```

## Compliance API › Organizations › User Preferences

### List organization members' personal preferences

**GET** `/v1/compliance/organizations/{org_uuid}/user_preferences`

This endpoint is in beta.

List the personal preferences of an organization's current members.

Returns each member's "Instructions for Claude" and Cowork "Global
instructions" text. Both are account-level settings: the same text is
returned under every Enterprise organization the member belongs to.
Any other organization, such as a Console organization or one on the
Team plan, returns a 404. Members are
listed in the order they joined the organization, oldest first; use
`limit` and `page` to paginate. A page may hold fewer than `limit`
rows, or none at all, without being the last page: the server bounds
the work it does per request. Follow `next_page` until it is `null`.

Both values are withheld for a member whose personal account was subject
to a domain claim and who chose to start fresh or did not respond to the
claim by its deadline. This includes text they saved later. The member is
treated as having set neither value. The same applies to a member who
started moving their account's data into an organization before
September 1, 2026 (UTC), even if the move didn't finish.

#### Path parameters

- `org_uuid: string`

  The organization's UUID

#### Query parameters

- `include_unset: optional boolean`

  When true, list every current member, with `null` for each value they have not set. By default only members with at least one value set are listed.

  default: false

- `limit: optional number`

  Maximum results (default: 20, max: 100)

  default: 20, minimum: 1, maximum: 100

- `page: optional string`

  Opaque pagination token from a previous response's `next_page` field. Pass this to retrieve the next page of results. Clients should treat this value as an opaque string and not attempt to parse or interpret its contents, as the format may change without notice.

- `"user_ids[]": optional array of string`

  Restrict the list to these users (max 10 per request). An entry that does not name a current member of the organization matches nothing. Omit to list every eligible member. Enumerate IDs via `GET /v1/compliance/organizations/{org_uuid}/users`.

  maxItems: 10

#### Headers

- `"anthropic-version": string`

  The version of the Claude API to use. Send an available version on every request. A request that sends any other value, including an empty one, returns a 400 error. This endpoint treats a request that omits this header as version `2023-06-01`; some other Compliance API endpoints return a 400 error instead.

  See [API versions](https://platform.claude.com/docs/en/api/versioning?sdk=http) for the available versions.

- `"x-api-key": optional string`

#### Returns

- `data: array of object`

  Current organization members in the order they joined the organization, oldest first. By default only members with at least one value set are listed; with `include_unset=true` every member is.

  - `conversation_preferences: string or null`

    The member's "Instructions for Claude" text from their personal settings, with leading and trailing whitespace removed. This field is `null` if the member hasn't set the text or has cleared it. The field is also `null` if the API withholds the text after a domain claim or an account move.

  - `cowork_global_instructions: string or null`

    The member's "Global instructions" text for Cowork, Claude's desktop agent, with leading and trailing whitespace removed. This field is `null` if the member hasn't set the text or has cleared it. The field is also `null` if the API withholds the text after a domain claim or an account move.

  - `user: object`

    The organization member.

    - `id: string`

      User identifier

    - `email_address: string`

      User's current email address

- `has_more: boolean`

  Whether there is a further page to request. A page can hold fewer records than `limit`, or none, and still have more: the server bounds the work it does per request.

- `next_page: string or null`

  Token to retrieve the next page. Use this as the 'page' parameter in your next request; `null` on the last page.

#### Example

```bash
curl https://api.anthropic.com/v1/compliance/organizations/$ORG_UUID/user_preferences \
    -H 'anthropic-version: 2026-10-21' \
    -H "Authorization: Bearer $ANTHROPIC_COMPLIANCE_API_KEY"
```

##### Response (200)

```json
{
  "data": [
    {
      "conversation_preferences": "Always answer in British English.",
      "cowork_global_instructions": "Prefer short status updates.",
      "user": {
        "id": "user_01WxYzAbCdEfGhJkMnPqRsTu",
        "email_address": "jane.doe@example.com"
      }
    }
  ],
  "has_more": true,
  "next_page": "cGFnZV90b2tlbl9leGFtcGxlXzE3MzQ1Njc4OTA="
}
```

## Compliance API › Organizations › Roles

### List Compliance Roles

**GET** `/v1/compliance/organizations/{org_uuid}/roles`

List Compliance Roles

#### Path parameters

- `org_uuid: string`

  The organization UUID

#### Query parameters

- `limit: optional number`

  Maximum results (default: 500, max: 1000)

  default: 500, minimum: 1, maximum: 1000

- `page: optional string`

  Opaque pagination token from a previous response's `next_page` field. Pass this to retrieve the next page of results. Clients should treat this value as an opaque string and not attempt to parse or interpret its contents, as the format may change without notice.

#### Headers

- `"anthropic-version": string`

  The version of the Claude API to use. Send an available version on every request. A request that sends any other value, including an empty one, returns a 400 error. This endpoint treats a request that omits this header as version `2023-06-01`; some other Compliance API endpoints return a 400 error instead.

  See [API versions](https://platform.claude.com/docs/en/api/versioning?sdk=http) for the available versions.

- `"x-api-key": optional string`

#### Returns

- `data: array of object`

  List of roles

  - `id: string`

    Role identifier (tagged ID)

  - `created_at: string or null`

    Role creation timestamp (RFC 3339)

    format: date-time

  - `description: string`

    Role description

  - `name: string`

    Role name

  - `updated_at: string or null`

    Role last-updated timestamp (RFC 3339)

    format: date-time

- `has_more: boolean`

  Whether more records exist beyond the current result set

- `next_page: string or null`

  Token to retrieve the next page. Use this as the 'page' parameter in your next request

#### Example

```bash
curl https://api.anthropic.com/v1/compliance/organizations/$ORG_UUID/roles \
    -H 'anthropic-version: 2026-10-21' \
    -H "Authorization: Bearer $ANTHROPIC_COMPLIANCE_API_KEY"
```

##### Response (200)

```json
{
  "data": [
    {
      "id": "rbac_role_01SGBg3kEnZrdsVR2QmyJbvD",
      "created_at": "2025-03-12T18:22:41.123456Z",
      "description": "Full administrative access to organization settings and members",
      "name": "Organization Admin",
      "updated_at": "2025-03-14T09:05:17.456789Z"
    }
  ],
  "has_more": true,
  "next_page": "cGFnZV90b2tlbl9leGFtcGxlXzE3MzQ1Njc4OTA="
}
```

### Get Compliance Role

**GET** `/v1/compliance/organizations/{org_uuid}/roles/{role_id}`

Get Compliance Role

#### Path parameters

- `org_uuid: string`

  The organization UUID

- `role_id: string`

  The role ID (tagged ID, e.g., rbac_role_abc123)

#### Headers

- `"anthropic-version": string`

  The version of the Claude API to use. Send an available version on every request. A request that sends any other value, including an empty one, returns a 400 error. This endpoint treats a request that omits this header as version `2023-06-01`; some other Compliance API endpoints return a 400 error instead.

  See [API versions](https://platform.claude.com/docs/en/api/versioning?sdk=http) for the available versions.

- `"x-api-key": optional string`

#### Returns

- `id: string`

  Role identifier (tagged ID)

- `created_at: string or null`

  Role creation timestamp (RFC 3339)

  format: date-time

- `description: string`

  Role description

- `name: string`

  Role name

- `updated_at: string or null`

  Role last-updated timestamp (RFC 3339)

  format: date-time

#### Example

```bash
curl https://api.anthropic.com/v1/compliance/organizations/$ORG_UUID/roles/$ROLE_ID \
    -H 'anthropic-version: 2026-10-21' \
    -H "Authorization: Bearer $ANTHROPIC_COMPLIANCE_API_KEY"
```

##### Response (200)

```json
{
  "id": "rbac_role_01SGBg3kEnZrdsVR2QmyJbvD",
  "created_at": "2025-03-12T18:22:41.123456Z",
  "description": "Full administrative access to organization settings and members",
  "name": "Organization Admin",
  "updated_at": "2025-03-14T09:05:17.456789Z"
}
```

## Compliance API › Organizations › Roles › Permissions

### List Compliance Role Permissions

**GET** `/v1/compliance/organizations/{org_uuid}/roles/{role_id}/permissions`

List Compliance Role Permissions

#### Path parameters

- `org_uuid: string`

  The organization UUID

- `role_id: string`

  The role ID (tagged ID, e.g., rbac_role_abc123)

#### Query parameters

- `limit: optional number`

  Maximum results (default: 500, max: 1000)

  default: 500, minimum: 1, maximum: 1000

- `page: optional string`

  Opaque pagination token from a previous response's `next_page` field. Pass this to retrieve the next page of results. Clients should treat this value as an opaque string and not attempt to parse or interpret its contents, as the format may change without notice.

#### Headers

- `"anthropic-version": string`

  The version of the Claude API to use. Send an available version on every request. A request that sends any other value, including an empty one, returns a 400 error. This endpoint treats a request that omits this header as version `2023-06-01`; some other Compliance API endpoints return a 400 error instead.

  See [API versions](https://platform.claude.com/docs/en/api/versioning?sdk=http) for the available versions.

- `"x-api-key": optional string`

#### Returns

- `data: array of object`

  List of permissions

  - `action: string`

    Action permitted on the resource

  - `resource_id: string`

    Identifier of the resource the permission applies to

  - `resource_type: string`

    Type of resource the permission applies to

- `has_more: boolean`

  Whether more records exist beyond the current result set

- `next_page: string or null`

  Token to retrieve the next page. Use this as the 'page' parameter in your next request

#### Example

```bash
curl https://api.anthropic.com/v1/compliance/organizations/$ORG_UUID/roles/$ROLE_ID/permissions \
    -H 'anthropic-version: 2026-10-21' \
    -H "Authorization: Bearer $ANTHROPIC_COMPLIANCE_API_KEY"
```

##### Response (200)

```json
{
  "data": [
    {
      "action": "claude_code",
      "resource_id": "a1b2c3d4-e5f6-4789-a012-3456789abcde",
      "resource_type": "organization"
    }
  ],
  "has_more": true,
  "next_page": "cGFnZV90b2tlbl9leGFtcGxlXzE3MzQ1Njc4OTA="
}
```

## Compliance API › Organizations › Settings

### Get effective organization settings

**GET** `/v1/compliance/organizations/{organization_id}/settings`

Retrieve the effective settings for an organization.

Returns the settings currently in force for the given organization — the
enforced state after all policies are applied, which may differ from what
is configured in the admin console. Limits from a member's role are not
reflected. Settings an organization's
administrators cannot change (for example, ones controlled by Anthropic
policy or not available to the organization) are omitted from the list.
Settings that report a compliance arrangement with Anthropic are the
exception. The HIPAA compliance and Access Transparency settings are always
included. The API zero data retention setting is reported for Claude Console
organizations. The Claude Code zero data retention, customer-managed
encryption keys (CMEK) and US-only inference settings are reported for
Claude Enterprise organizations, as are the HIPAA configuration for Claude
Code and Cowork and the unified HIPAA configuration
(hipaa_full_configuration_enabled).
Each reports whether the arrangement is in place at the
organization level; a retention setting on an individual workspace is not
reflected.

The organization must belong to the API key's organization hierarchy;
unknown organizations and organizations outside the hierarchy return 404.
The verified_domains, identity_providers, organization_creation_blocked,
connector_domain_guard_enabled and centralized_management_enabled settings
describe the whole parent organization and are returned only to API keys
that are not restricted to a single organization. The
organization_creation_blocked and connector_domain_guard_enabled settings are
true only while the parent organization has a verified domain. The
compliance_api_logging_enabled setting reports whether compliance logging is
on for this organization, and is omitted on plans without the Compliance API.
The smart_reports_attribution_enabled setting can be omitted when the API key
was not created in the requested organization; its absence does not mean it is off.

#### Path parameters

- `organization_id: string`

  The organization's UUID

#### Headers

- `"anthropic-version": string`

  The version of the Claude API to use. Send an available version on every request. A request that sends any other value, including an empty one, returns a 400 error. This endpoint treats a request that omits this header as version `2023-06-01`; some other Compliance API endpoints return a 400 error instead.

  See [API versions](https://platform.claude.com/docs/en/api/versioning?sdk=http) for the available versions.

- `"x-api-key": optional string`

#### Returns

- `type: optional "effective_organization_settings"`

  default: effective_organization_settings

- `api_keys: array of object`

  Compliance API keys configured for the organization hierarchy, ordered by creation time ascending. Key secret values are never included.

  - `type: optional "compliance_api_key"`

    default: compliance_api_key

  - `id: string`

    Unique identifier for the API key.

  - `created_at: string`

    When the key was created.

    format: date-time

  - `created_by_id: string or null`

    Identifier of the user who created the key, or null when the key was created by automation or its creator's account no longer exists.

  - `is_active: boolean`

    Whether the key is currently active. A deactivated key is listed for audit visibility but cannot authenticate requests.

  - `name: string`

    The name given to the API key when it was created.

  - `scopes: array of string`

    The permission scopes granted to the key.

  - `expires_at: optional string or null`

    When the key will stop authenticating, or null when the key does not expire.

    format: date-time

- `organization_id: string`

- `settings: array of Boolean or Integer or String or 11 more`

  - `Boolean object`

    A setting whose enforced value is a single true/false flag.

    The words in quotes after "Admin setting" are the setting's label in organization
    settings. Labels can change, and can differ between organizations.

    - `type: optional "boolean"`

      default: boolean

    - `name: "access_transparency_enabled" or "ai_powered_artifacts_enabled" or "analytics_api_enabled" or 134 more`

      - `"access_transparency_enabled"`

        Whether Access Transparency is on for the whole organization. When false, it can still be on for individual workspaces.

      - `"ai_powered_artifacts_enabled"`

        Whether artifacts can use Claude. Admin setting: "AI-powered artifacts".

      - `"analytics_api_enabled"`

        Whether the Analytics API is on. Admin setting: "Analytics API".

      - `"api_workbench_feedback_collection_enabled"`

        Whether members of a Claude Console organization can rate responses in the Workbench and share that feedback with Anthropic.

      - `"api_zero_data_retention_enabled"`

        Whether Anthropic has turned on zero data retention for the Claude Console organization. This value might not apply to workspaces that have their own retention setting.

      - `"artifact_app_full_access_enabled"`

        Whether artifacts installed as apps can ask members for full access to their computer.

      - `"artifact_app_permissions_enabled"`

        Whether artifacts installed as apps can ask members for permission to use desktop features, such as notifications and keyboard shortcuts.

      - `"artifact_connectors_enabled"`

        Whether artifacts can use connectors. Admin setting: "Enable artifact connectors".

      - `"artifact_external_sharing_enabled"`

        Whether members can share artifacts by public link. When false, an admin can still allow a public link for a single artifact. Admin setting: "External sharing".

      - `"artifact_install_as_app_enabled"`

        Whether members can install artifacts as apps in Claude Desktop.

      - `"artifact_motion_record_enabled"`

        Whether members can record their screen, camera, and microphone and add the recording to a Motion artifact. Admin setting: "Record in Motion".

      - `"artifact_organization_wide_sharing_enabled"`

        Whether members can share artifacts with the whole organization. Admin setting: "Organization-wide sharing".

      - `"artifact_outside_organization_invites_enabled"`

        Whether members can invite people outside the organization to an artifact by email. A separate setting controls invitations within the parent organization. Admin setting: "Email invitations outside your organization".

      - `"artifact_presence_enabled"`

        Whether people can see who is viewing an artifact. Admin setting: "Viewer activity".

      - `"artifact_publishing_enabled"`

        Whether members can create, edit, and share artifacts. When false, some existing artifacts and links still work. Admin setting: "Artifacts".

      - `"artifact_type_dashboards_enabled"`

        Whether members can create artifacts of Anthropic's built-in Data type, such as dashboards. Admin setting: "Data", under "Artifact types".

      - `"artifact_type_design_enabled"`

        Whether members can create artifacts of Anthropic's built-in Design type. For standalone Claude Design, see `claude_design_enabled`. Admin setting: "Design", under "Artifact types".

      - `"artifact_type_docs_enabled"`

        Whether members can create artifacts of Anthropic's built-in Docs type. Admin setting: "Docs", under "Artifact types".

      - `"artifact_type_motion_enabled"`

        Whether members can create artifacts of Anthropic's built-in Motion type. Admin setting: "Motion", under "Artifact types".

      - `"artifact_type_sheets_enabled"`

        Whether members can create artifacts of Anthropic's built-in Sheets type. Admin setting: "Sheets", under "Artifact types".

      - `"artifact_type_slides_enabled"`

        Whether members can create artifacts of Anthropic's built-in Slides type. Admin setting: "Slides", under "Artifact types".

      - `"artifact_type_whiteboard_enabled"`

        Whether members can create artifacts of Anthropic's built-in Whiteboard type. Admin setting: "Whiteboard", under "Artifact types".

      - `"ask_your_org_enabled"`

        Whether members can search across the organization's connected sources. Admin setting: "Ask your org", or the organization's own name for it.

      - `"browser_captcha_attempts_enabled"`

        Whether members can have Claude try to solve CAPTCHAs and other human verification challenges when it works in a browser.

      - `"browser_sign_in_code_lookup_enabled"`

        Whether members can have Claude find and use one-time sign-in codes when it works in a browser.

      - `"built_in_browser_data_import_enabled"`

        Whether members can import cookies and site data from other browsers into the built-in browser. Admin setting: "Import cookies from other browsers".

      - `"built_in_browser_enabled"`

        Whether Claude can use the built-in browser of the Claude desktop app to open websites. Admin setting: "Built-in browser".

      - `"centralized_management_enabled"`

        Whether the parent organization is enrolled in Centralized Management.

      - `"chat_cowork_unified_enabled"`

        Whether unified Chat and Cowork is on. Admin setting: "Chat and Cowork unified".

      - `"chat_enabled"`

        Whether members can use chat. This setting also controls whether they can use projects outside Cowork. Admin setting: "Chat".

      - `"claude_academy_inference_enabled"`

        Whether members can use Claude in Claude Academy. Admin setting: "Claude in Academy".

      - `"claude_ai_ccr_support_sharing_enabled"`

        Whether the Anthropic support access setting for Claude Code sessions is on.

      - `"claude_ai_chat_external_sharing_enabled"`

        Whether members can share chats with people outside the organization.

      - `"claude_ai_chat_org_sharing_enabled"`

        Whether members can share a chat with everyone in the organization, unless another restriction prevents it. Admin setting: "Share chats with everyone in your organization".

      - `"claude_ai_chat_sharing_enabled"`

        Whether members can share chats. Admin setting: "Share chats".

      - `"claude_ai_feedback_collection_enabled"`

        Whether members can rate Claude's responses and share that feedback with Anthropic. Admin setting: "Rate chats".

      - `"claude_ai_integration_sharing_enabled"`

        Whether members can share chats that use connectors. Admin setting: "Share chats that use connectors".

      - `"claude_ai_skill_plugins_scanning_enabled"`

        Whether skills and plugins are scanned for security concerns when they are uploaded. A member's own uploads are not scanned if their custom role does not include scanning.

      - `"claude_code_desktop_bypass_permissions_enabled"`

        A former admin setting for Claude Code's bypass permissions mode. False does not mean that the mode is blocked. To block it, set `permissions.disableBypassPermissionsMode` to `disable` in Claude Code's managed settings.

      - `"claude_code_desktop_enabled"`

        Whether members can use Claude Code in the Claude desktop app. Admin setting: "Desktop", for Claude Code.

      - `"claude_code_fast_mode_enabled"`

        Whether members can use fast mode in Claude Code. Admin setting: "Fast mode".

      - `"claude_code_managed_settings_group_based"`

        Whether groups of members have their own Claude Code managed settings, in place of one configuration for the organization.

      - `"claude_code_metrics_logging_enabled"`

        Whether Claude Code sends usage metrics for the organization's analytics. Admin setting: "Claude Code analytics".

      - `"claude_code_personal_environments_disabled"`

        Whether members are blocked from creating personal Anthropic-hosted environments for Claude Code and from starting cloud sessions or scheduled tasks in them. Admin setting: "Allow members to create personal environments". The value is true when that setting is off.

      - `"claude_code_remote_control_enabled"`

        Whether members can use claude.ai or the Claude mobile app to continue Claude Code sessions that run on their computer. Admin setting: "Remote Control".

      - `"claude_code_review_enabled"`

        Whether Claude can review the organization's pull requests through Code Review. When false, members can still start reviews from Claude Code. Admin setting: "Allow code review".

      - `"claude_code_review_tips_enabled"`

        Whether Claude adds tips about Code Review to pull requests. Admin setting: "Show tips on pull requests".

      - `"claude_code_routines_enabled"`

        Whether members can create scheduled and webhook-triggered tasks that run Claude Code in the cloud. Turning this setting off also turns off Cowork's scheduled tasks in the cloud. Claude Tag's scheduled tasks can still run. Admin setting: "Scheduled tasks".

      - `"claude_code_security_enabled"`

        Whether Claude Security is on. Admin setting: "Turn on for your organization", for Claude Security.

      - `"claude_code_trusted_devices_required"`

        Whether members must verify each new device before it can connect remotely to Claude on their computer. Admin setting: "Require trusted devices".

      - `"claude_code_web_enabled"`

        Whether members can use Claude Code in cloud sessions. Admin setting: "Cloud sessions".

      - `"claude_code_workflows_enabled"`

        Whether members can run dynamic workflows in Claude Code. Admin setting: "Dynamic workflows".

      - `"claude_data_certified_queries_enabled"`

        Whether the organization can certify Claude Data queries and artifacts as trusted. Before queries can be certified, an admin must also choose a plugin to store them. Claude can read the stored queries wherever that plugin is installed, even when this setting is false. Admin setting: "Certified queries", under "Data".

      - `"claude_data_live_sharing_enabled"`

        Whether an editor can let viewers in the organization run a Data artifact's queries with the editor's connector access. Those viewers can see the results without their own access to the data source. Access Transparency or organization-wide zero data retention might block this feature even when the setting is true. Admin setting: "Live sharing", under "Data".

      - `"claude_design_enabled"`

        Whether members can access the projects that they have in standalone Claude Design. For designs that are artifacts, see `artifact_type_design_enabled`. Admin setting: "Enable for your organization", for Claude Design.

      - `"claude_desktop_organization_required"`

        Whether members who also belong to another organization must switch to this one when they sign in to Claude Desktop. Device management or another organization's settings can prevent the switch. This setting does not stop people from signing in with another account. Admin setting: "Require this organization in Claude Desktop".

      - `"claude_enterprise_claude_code_zero_data_retention_enabled"`

        Whether zero data retention applies to Claude Code.

      - `"claude_for_apple_watch_enabled"`

        Whether members can use Claude for Apple Watch. Admin setting: "Claude for Apple Watch".

      - `"claude_in_chrome_enabled"`

        Whether members can use Claude in Chrome. Admin setting: "Claude in Chrome".

      - `"claude_in_slack_direct_messages_enabled"`

        Whether members can send direct messages to Claude Tag. Admin setting: "Allow direct messages", for Claude Tag.

      - `"claude_in_slack_enabled"`

        Whether members can use Claude Tag. Admin setting: "Claude Tag".

      - `"claude_in_slack_verified_domain_required"`

        Whether a member's Slack email address must be on a verified domain before they can connect Slack to their Claude account in this organization. Admin setting: "Restrict to your verified domains", for Claude Tag.

      - `"claude_science_auto_mode_enabled"`

        Whether members can use auto mode in the standalone Claude Science desktop app. In auto mode, Claude approves its own actions.

      - `"claude_science_custom_connectors_enabled"`

        Whether members can add custom connectors in the standalone Claude Science desktop app.

      - `"claude_science_custom_skills_enabled"`

        Whether members can add custom skills in the standalone Claude Science desktop app.

      - `"claude_science_enabled"`

        Whether the standalone Claude Science desktop app is on. Even when false, members might be able to use Claude Science in Claude.

      - `"claude_science_local_work_import_enabled"`

        Whether members can import Claude Science work into their account in the organization. This setting applies to work saved on their computer under another sign-in.

      - `"claude_science_managed_network_allowlist_enabled"`

        Whether the organization manages the network allowlist for the standalone Claude Science desktop app. If false, each member manages their own allowlist.

      - `"claude_science_memory_enabled"`

        Whether memory is on in the standalone Claude Science desktop app.

      - `"claude_science_modal_enabled"`

        Whether members can connect Modal cloud compute in the standalone Claude Science desktop app.

      - `"claude_science_scientific_model_endpoints_enabled"`

        Whether members can use scientific model endpoints in the standalone Claude Science desktop app.

      - `"claude_science_ssh_hosts_enabled"`

        Whether members can use SSH hosts with Claude Science.

      - `"cmek_enabled"`

        Whether the organization uses a customer-managed encryption key (CMEK). Admin setting: "Encryption keys".

      - `"code_execution_enabled"`

        Whether Claude can run code in the cloud and create files in chats. Cowork and Claude Code have their own settings. Admin setting: "Cloud code execution and file creation".

      - `"code_execution_network_egress_enabled"`

        Whether code that Claude runs in chats has network access. The value is false when code execution is off for chats, even if Cowork has network access. Admin setting: "Network access".

      - `"compliance_api_logging_enabled"`

        Whether the organization's activities are recorded for the Compliance API. Admin setting: "Compliance API".

      - `"computer_access_enabled"`

        Whether members can let Claude access their computer's files, apps, and browser from scheduled tasks, Claude on the web, or the Claude mobile apps. For Claude Code Remote Control, see `claude_code_remote_control_enabled`. Admin setting: "Computer access".

      - `"connector_domain_guard_enabled"`

        Whether only the enterprise's Claude accounts can connect a service by signing in to it with an email address on a verified domain. This restriction applies to supported connectors. Admin setting: "Restrict verified-domain connectors to your enterprise".

      - `"connector_file_downloads_enabled"`

        Whether members can get files from connectors.

      - `"connector_file_uploads_enabled"`

        Whether members can send files to connectors.

      - `"connector_requests_enabled"`

        Whether members can ask for connectors that the organization does not have. Admin setting: "Let members request connectors".

      - `"connector_tools_default_always_allow"`

        Whether members can choose "Always allow" for a connector tool. Even when false, connector tools can run without approval in some places, such as scheduled tasks. Some organizations do not have an admin switch for this setting. For Cowork and cloud sessions, see also `cowork_mcp_always_allow_enabled`.

      - `"content_redaction_enabled"`

        Whether content redaction applies to the organization. This does not mean that Claude removes sensitive data from conversations. Admins cannot change this setting directly. It depends on arrangements with Anthropic, such as the HIPAA configuration or organization-wide zero data retention.

      - `"cowork_act_without_asking_mode_enabled"`

        Whether members can let Claude act without asking for approval in Cowork. In unified Chat and Cowork, this setting applies to scheduled tasks and the built-in browser. Admin setting: "Allow 'Skip all approvals' mode".

      - `"cowork_auto_mode_enabled"`

        Whether members can let Claude approve its own actions after a safety check. This setting applies to Cowork and to unified Chat and Cowork. Admin setting: "Allow Auto mode".

      - `"cowork_enabled"`

        Whether members can use Cowork as a separate product. For unified Chat and Cowork, see `chat_cowork_unified_enabled`. Admin setting: "Enable for your organization", for Cowork.

      - `"cowork_live_artifacts_enabled"`

        Whether members can use and share Live Artifacts, which are pages that Cowork saves on a member's computer. Admin setting: "Live Artifacts in Cowork".

      - `"cowork_mcp_always_allow_enabled"`

        Whether members can choose "Always allow" for connector tools that can make changes. This setting applies to Cowork, cloud sessions, and unified Chat and Cowork. Even when false, scheduled tasks can run these tools without approval. Admin setting: "Allow 'Always allow' for connector tools".

      - `"cowork_otlp_export_configured"`

        Whether an OpenTelemetry endpoint is set for Cowork monitoring.

      - `"desktop_extension_allowlist_enabled"`

        Whether members can install only the desktop extensions on the organization's allowlist. Admin setting: "Desktop extension allowlist".

      - `"directory_sync_enabled"`

        Whether directory sync (SCIM) is on.

      - `"discoverability_enabled"`

        Whether people can find the organization by their email domain and either join or ask to join. `discoverable_domains` lists the eligible domains. Admin setting: "Discoverable", in the list of domains.

      - `"efficient_mode_enabled"`

        Whether efficient mode is on for unified Chat and Cowork.

      - `"email_updates_from_anthropic_enabled"`

        Whether the organization allows Anthropic to email its members about new features, tips, and offers. This setting does not apply to Owners and Primary Owners, or to other email, such as account notices and event invitations. The value does not reflect a member's own choice to unsubscribe. Admin setting: "Email updates from Anthropic".

      - `"frontier_data_use_enabled"`

        Whether the frontier services data use setting is on.

      - `"group_skill_sharing_enabled"`

        Whether members can share skills and plugins with groups.

      - `"hipaa_claude_code_cowork_restrictions_enabled"`

        Whether the HIPAA configuration also applies to Claude Code and Cowork in local mode.

      - `"hipaa_compliance_enabled"`

        Whether the organization has the HIPAA configuration. Admin setting: "HIPAA configuration".

      - `"hipaa_full_configuration_enabled"`

        Whether the HIPAA configuration also applies to unified Claude, Claude Code cloud sessions, and other cloud features. The value is false while zero data retention applies to Claude Code. Admin setting: "Unified HIPAA configuration".

      - `"inference_hooks_enabled"`

        Whether Inference hooks are allowed for the organization. To see whether prompts are inspected, check `inference_hooks_configuration`. Admin setting: "Allow for your organization", under "Inference hooks".

      - `"inline_visualizations_enabled"`

        Whether Claude can show interactive charts and diagrams in a conversation. Admin setting: "Inline visualizations".

      - `"invite_link_enabled"`

        Whether people can join with an invite link. Admin setting: "Invite link".

      - `"ip_allowlist_enabled"`

        Whether access is limited to the addresses in `ip_allowlist_ip_ranges`. Admin setting: "IP allowlist".

      - `"join_request_auto_approval_enabled"`

        Whether people can join without an admin's approval when a member invites them or when they find the organization. Admin setting: "New member approval".

      - `"location_metadata_enabled"`

        Whether Claude can use members' approximate location (city or region). Admin setting: "Location metadata".

      - `"managed_mobile_apps_enabled"`

        Whether the organization allows Claude for Intune. True does not mean that the app is set up. Admin setting: "Mobile app restriction".

      - `"member_invites_enabled"`

        Whether members can invite people by email. Admin setting: "Member invites".

      - `"member_usage_dashboard_visible"`

        Whether members can see their own spend by product, model, and skill. Admin setting: "Member analytics".

      - `"member_usage_ring_enabled"`

        Whether members see a ring in the chat and Cowork message box when they're close to their own usage or spend limit. The ring shows how much of that limit they've used. This setting doesn't apply to the mobile apps. Admin setting: "Usage ring in the message box".

      - `"memory_enabled"`

        Whether Claude remembers context from each member's own past chats. This setting does not apply to searching past chats. Admin setting: "Enable memory for your team".

      - `"office_agents_otlp_export_configured"`

        Whether an OpenTelemetry endpoint is set for Office agents monitoring.

      - `"org_wide_skill_sharing_enabled"`

        Whether members can share skills with the whole organization. If the response has `claude_ai_skill_publish_policy`, use that setting instead.

      - `"organization_creation_blocked"`

        Whether people with an email address on a verified domain are blocked from creating organizations, including personal accounts. Admin setting: "Restrict organization creation".

      - `"organization_instructions_configured"`

        Whether the organization has saved instructions for Claude that apply to every member. The response does not include the instructions. Admin setting: "Organization instructions".

      - `"product_feedback_enabled"`

        Whether the organization allows members to share product feedback with Anthropic and receive user research invitations. Even when true, feedback can be blocked for other reasons, such as a customer-managed encryption key. Admin setting: "Product feedback and research" in Claude Team and Enterprise, and "Product feedback" in the Claude Console. To see whether members can rate Claude's responses, check `claude_ai_feedback_collection_enabled`.

      - `"project_sharing_enabled"`

        Whether members can share projects. Admin setting: "Share projects".

      - `"public_mobile_apps_enabled"`

        Whether the organization allows Claude's mobile apps, such as Claude for iOS and Claude for Android. This value does not apply to Claude for Intune. Admin setting: "Mobile app restriction".

      - `"public_projects_enabled"`

        Whether members can share projects with everyone in the organization. Admin setting: "Public projects".

      - `"scim_welcome_email_enabled"`

        Whether members get a welcome email when directory sync adds them. Admin setting: "Send a welcome email to new members".

      - `"security_posture_page_enabled"`

        Whether the Security Center page in organization settings is on.

      - `"skill_sharing_enabled"`

        Whether members can share skills and plugins with specific people.

      - `"skills_enabled"`

        Whether members can use skills in Claude, and whether Claude Code can sync skills and plugins from Claude. When false, Claude Code can still use skills and plugins on a member's computer, and plugins can still work in some organizations.

      - `"skills_over_mcp_enabled"`

        Whether members can use the skills that connectors serve.

      - `"smart_reports_attribution_enabled"`

        Whether Smart Reports can show which member ran a session. Even when false, a name can appear in a report. The value can be true while Smart Reports are off, because it also applies to earlier reports. Admin setting: "Allow attribution to individual org members".

      - `"smart_reports_enabled"`

        Whether Smart Reports are on. These reports show how the organization uses Claude.

      - `"sso_claude_ai_enforced"`

        Whether single sign-on is required for Claude on every verified domain. Admin setting: "Require SSO for Claude".

      - `"sso_console_enforced"`

        Whether single sign-on is required for the Claude Console on every verified domain. Admin setting: "Require SSO for Console".

      - `"sso_enabled"`

        Whether single sign-on (SSO) is on. Admin setting: "Single sign-on (SSO)".

      - `"sso_seat_tier_assignment_enabled"`

        Whether members get their seat tier from their identity provider groups. Admin setting: "Assign seat tiers to IdP groups".

      - `"support_contact_always_include_admins_owners"`

        Whether admins and owners are automatically included among the members who can contact Anthropic's support team. Admin setting: "Always include admins and owners".

      - `"support_contacts_enabled"`

        Whether designated members can contact Anthropic's support team when the AI support agent cannot help. Admin setting: "Message the Anthropic team".

      - `"third_party_interactive_content_enabled"`

        Whether Claude can show maps, images, and other visual content from third-party services. Admin setting: "Interactive content".

      - `"us_only_inference_enabled"`

        Whether inference runs only in the United States. Admin setting: "US-only inference".

      - `"user_skill_creation_enabled"`

        Whether members can upload or create their own skills and plugins in Claude. This setting does not apply to Claude Code skills and plugins stored on a member's computer. Admin setting: "User-created skills".

      - `"voice_mode_enabled"`

        Whether the organization's setting for voice mode is on.

      - `"web_search_enabled"`

        Whether Claude can search the web in chat and Cowork. This setting does not apply to Claude Code. Admin setting: "Web search".

      - `"work_across_apps_enabled"`

        Whether Claude can share context between apps such as Excel and PowerPoint. Admin setting: "Let Claude work across apps".

    - `value: boolean`

  - `Integer object`

    A setting whose enforced value is a whole number; null means no limit
    or value is in force.

    - `type: optional "integer"`

      default: integer

    - `name: "account_session_duration_seconds" or "claude_code_managed_settings_version" or "claude_in_slack_session_retention_days" or "security_posture_comparison_window_days"`

      - `"account_session_duration_seconds"`

        The number of seconds after which members must sign in again. Admin setting: "Shortened session length".

      - `"claude_code_managed_settings_version"`

        The version number of the organization's Claude Code managed settings. The response does not include the managed settings themselves. Admin setting: "Managed settings".

      - `"claude_in_slack_session_retention_days"`

        The number of days without activity after which Claude Tag sessions can be deleted, even while Claude Tag is off. Some sessions are kept longer. The value is null while this setting is off. Admin setting: "Retention policy", for Claude Tag.

      - `"security_posture_comparison_window_days"`

        How many days of changes Security Center is set to show (7 or 30).

    - `value: number or null`

  - `String object`

    A setting whose enforced value is a single string; null means no value
    is configured.

    - `type: optional "string"`

      default: string

    - `name: "claude_code_default_worker_environment_id" or "claude_code_default_worker_pool_id" or "claude_code_review_level" or 4 more`

      - `"claude_code_default_worker_environment_id"`

        The ID of the default environment for Claude Code cloud sessions. Admin setting: "Default environment".

      - `"claude_code_default_worker_pool_id"`

        The ID of the default pool of self-hosted runners for Claude Code cloud sessions. Admin setting: "Default environment".

      - `"claude_code_review_level"`

        The default level for Claude's code reviews (`low`, `medium`, or `high`). It applies to repositories that do not have their own review level.

      - `"claude_data_certified_queries_plugin_id"`

        The ID of the plugin chosen to store the organization's Claude Data certified queries. The ID is returned even when certified queries are turned off or the plugin has been deleted. The value is null if no plugin is chosen or its ID was not recorded.

      - `"claude_in_chrome_default_site_policy"`

        Whether sites are allowed or blocked by default when Claude uses a browser. With `allow`, Claude can use all sites except those in `claude_in_chrome_blocked_sites`. With `block`, Claude can use only the sites in `claude_in_chrome_allowed_sites`. Admin setting: "Default for all sites".

      - `"claude_in_slack_access_mode"`

        Who can use Claude Tag: anyone in a connected workspace, such as Slack (`open`), members who linked their Claude account (`require_linked`), or members whose role allows it (`require_permission`).

      - `"code_execution_domain_allowlist_template"`

        Which domains code execution can reach in chats and Cowork. `custom` allows the domains in `code_execution_domain_allowlist`. `package_managers` allows those domains and package managers. `full_egress` allows all domains. The value is null while network access is off. Admin setting: "Domain allowlist".

    - `value: string or null`

  - `StringList object`

    A setting whose enforced value is a list of strings.

    - `type: optional "string_list"`

      default: string_list

    - `name: "allowed_invite_domains" or "claude_in_chrome_allowed_sites" or "claude_in_chrome_blocked_sites" or 5 more`

      - `"allowed_invite_domains"`

        The email domains allowed for invitations. Some Claude Console organizations can also invite people from other domains. Admin setting in Claude Team and Enterprise: "Allowed email domains".

      - `"claude_in_chrome_allowed_sites"`

        The sites that Claude's browsers can use while `claude_in_chrome_default_site_policy` is `block`. Admin setting: "Allowed sites".

      - `"claude_in_chrome_blocked_sites"`

        The sites that Claude's browsers cannot use. `claude_in_chrome_default_site_policy` can block other sites too. Admin setting: "Blocked sites".

      - `"code_execution_domain_allowlist"`

        The domains that admins added to the allowlist for code execution in chats and Cowork. This list is empty while network access is off. Admin setting: "Additional allowed domains".

      - `"disabled_admin_request_types"`

        The kinds of request that members cannot send to their admins, such as `enable_connector`.

      - `"discoverable_domains"`

        The email domains whose users can find the organization. These users can join or ask to join. Admin setting: "Discoverable", in the list of domains.

      - `"ip_allowlist_ip_ranges"`

        The IP addresses and ranges that can access the organization. Empty while the allowlist is off. Admin setting: "IP allowlist".

      - `"support_contact_designated_groups"`

        The IDs of the groups whose members can contact Anthropic's support team. Admin setting: "Message the Anthropic team".

    - `value: array of string`

  - `ProvisioningMode object`

    How organization members are provisioned, resolved to the enforced mode.

    A configured mode is reported only while the mechanism that enforces it is
    active: just-in-time modes require single sign-on to be enabled, and SCIM
    modes require directory sync to be enabled. Otherwise `login_only` is
    reported, regardless of any stored configuration.

    - `type: optional "provisioning_mode"`

      default: provisioning_mode

    - `value: "jit_advanced" or "jit_permissive" or "login_only" or 2 more`

      How organization members are provisioned under SSO.

      - `"jit_advanced"`

      - `"jit_permissive"`

      - `"login_only"`

      - `"scim_advanced"`

      - `"scim_permissive"`

    - `name: optional "sso_provisioning_mode"`

      default: sso_provisioning_mode

  - `SkillPublishPolicy object`

    What happens when a member publishes a skill or plugin to the organization:
    `open` publishes it without review, `review` holds it for an administrator's
    approval, and `off` refuses it. A member's role can limit this further. Admin
    setting: "Publishing".

    - `type: optional "skill_publish_policy"`

      default: skill_publish_policy

    - `value: "off" or "open" or "review"`

      - `"off"`

      - `"open"`

      - `"review"`

    - `name: optional "claude_ai_skill_publish_policy"`

      default: claude_ai_skill_publish_policy

  - `CoworkOtlpContentCapture object`

    The kinds of content that Cowork's OpenTelemetry export may include. An empty
    list means none. Null means the organization has not saved a list, so each device's
    own configuration decides, or Cowork's default where a device has none.
    `assistantResponses` is always listed when `userPrompts` is.

    - `type: optional "cowork_otlp_content_capture"`

      default: cowork_otlp_content_capture

    - `value: array of "assistantResponses" or "rawApiBodies" or "toolContent" or 2 more or null`

      - `"assistantResponses"`

      - `"rawApiBodies"`

      - `"toolContent"`

      - `"toolDetails"`

      - `"userPrompts"`

    - `name: optional "cowork_otlp_content_capture"`

      default: cowork_otlp_content_capture

  - `DataRetention object`

    The data retention periods in force, keyed by the type of data they
    apply to.

    A key of `all` covers every data type and is exclusive: when present it
    is the only key. A missing key means no organization-level
    administrator-configured retention period is in force for that data type;
    Anthropic's service defaults may still apply.

    - `type: optional "data_retention"`

      default: data_retention

    - `value: map[Fixed or Indefinite]`

      - `Fixed object`

        A fixed retention window measured from each item's last activity.

        - `type: optional "fixed"`

          default: fixed

        - `duration: number`

        - `timescale: "day" or "month"`

          - `"day"`

          - `"month"`

      - `Indefinite object`

        An indefinite retention period: data is kept with no time limit.

        - `type: optional "indefinite"`

          default: indefinite

    - `name: optional "data_retention_periods"`

      default: data_retention_periods

  - `InferenceHooksConfiguration object`

    The organization's Inference hooks configuration. Present only while
    `inference_hooks_enabled` is true and an endpoint has been saved. When it is
    absent, no prompt is inspected.

    - `type: optional "inference_hooks_configuration"`

      default: inference_hooks_configuration

    - `value: object`

      How Inference hooks inspect the organization's prompts. Roles excluded from
      inspection are not reflected here. The endpoint address, request headers,
      signing secret and blocked prompt message are never included.

      - `circuit_breaker_tripped: boolean`

        Whether repeated endpoint failures have paused calls to the endpoint. While true, each prompt that would be inspected is handled as one that got no verdict.

      - `deny_message_enabled: boolean`

        Whether the blocked prompt message is turned on. When on, the administrator's message, or a default when none is configured, is added to the error shown for a denied request.

      - `enabled: boolean`

        Whether the organization's endpoint is asked for verdicts. Prompts are inspected only while `validate_prompts` is also true. False while the circuit breaker is tripped.

      - `fail_mode: "fail_closed" or "fail_open"`

        Whether a request that gets no verdict is allowed (`fail_open`) or blocked (`fail_closed`).

        - `"fail_closed"`

        - `"fail_open"`

      - `prompt_verdict_timeout_ms: number`

        The longest wait for a verdict on a prompt, in milliseconds.

      - `rbac_inclusion_enabled: boolean`

        Whether only members of selected custom roles are inspected. While true, requests not tied to a member, such as those made with an API key, are not inspected.

      - `rollout_percentage: number`

        The percentage of requests that are inspected, from 0 to 100.

      - `shadow_mode: boolean`

        Whether verdicts are only recorded. While true, requests are never blocked, whatever `fail_mode` says.

      - `validate_prompts: boolean`

        Whether prompts are inspected while `enabled` is true.

      - `validate_tool_calls: boolean`

        Whether the tool calls of an inspected request also wait for a verdict before they run. False while `validate_prompts` is false.

    - `name: optional "inference_hooks_configuration"`

      default: inference_hooks_configuration

  - `PurviewBlockedSensitivityLabels object`

    The organization's own list of blocked Microsoft Purview sensitivity labels.
    Labels blocked for the same tenant in another way, such as by another organization,
    are not included. Where label blocking is not available, listed labels may not be
    blocked.

    - `type: optional "purview_blocked_sensitivity_labels"`

      default: purview_blocked_sensitivity_labels

    - `value: array of object`

      - `entra_tenant_id: string`

        The ID of the Microsoft Entra tenant that the label belongs to.

      - `label_id: string`

        The label's ID in Microsoft Purview.

    - `name: optional "purview_blocked_sensitivity_labels"`

      default: purview_blocked_sensitivity_labels

  - `VerifiedDomains object`

    The domains verified for the organization's parent organization. The
    same for every organization under that parent, and returned only to API
    keys that are not restricted to a single organization.

    - `type: optional "verified_domains"`

      default: verified_domains

    - `value: array of object`

      - `domain: string`

        The verified domain name.

      - `idp_connection_ids: array of string`

        IDs of the IdP connections this domain routes single sign-on to, in the order they were added to the domain. Each matches an `id` in the identity_providers setting, and can be used only while its single sign-on is enabled. Empty if the domain routes to none.

      - `sso_claude_ai_enforced: boolean`

        Whether single sign-on is required to sign in to Claude.ai with an email address on this domain.

      - `sso_console_enforced: boolean`

        Whether single sign-on is required to sign in to the Claude Console with an email address on this domain.

    - `name: optional "verified_domains"`

      default: verified_domains

  - `IdentityProviders object`

    The IdP connections of the organization's parent organization, oldest
    first. The same for every organization under that parent, and returned
    only to API keys that are not restricted to a single organization.

    - `type: optional "identity_providers"`

      default: identity_providers

    - `value: array of object`

      - `id: string`

        Unique identifier for the IdP connection.

      - `directory_sync_enabled: boolean`

        Whether directory sync through this IdP connection is enabled.

      - `shown_at_sign_in: boolean`

        Whether the sign-in page lists this IdP connection while its single sign-on is enabled. When false, people can still sign in by starting from the identity provider.

      - `sso_enabled: boolean`

        Whether single sign-on through this IdP connection is enabled.

      - `sso_restricted_to_scim_directory_members: boolean`

        Whether sign-in with this IdP connection is limited to the people its SCIM directory lists as active, apart from primary owners and parent organization owners.

    - `name: optional "identity_providers"`

      default: identity_providers

  - `DefaultModel object`

    The organization-wide default model. A custom role's own default replaces it for
    that role's members, and efficient mode or the model router replaces it in unified
    Chat and Cowork. Even when the default is enforced, the model and effort level that
    a member starts with can also depend on the product and on other settings. Omitted
    when there is no single organization-wide default or it is not a publicly available
    model.

    - `type: optional "default_model"`

      default: default_model

    - `value: object`

      The model and effort level that new conversations start with.

      - `api_name: string or null`

        The default model, or null when the organization uses the model Anthropic recommends.

      - `effort_level: "high" or "low" or "max" or 2 more or null`

        The effort level set for the default model, or null when the model's own default applies.

        - `"high"`

        - `"low"`

        - `"max"`

        - `"medium"`

        - `"xhigh"`

      - `effort_level_enforced: boolean`

        Whether `effort_level` applies to new conversations that use the default model, even if the member previously chose a different level.

      - `enforced: boolean`

        Whether the default model applies to new conversations even for members who chose another model before.

    - `name: optional "default_model"`

      default: default_model

  - `ModelAccess object`

    The organization-wide access setting for each model that is publicly available
    without separate approval. What a member can use also depends on their custom
    roles, on offers the organization redeemed, and on efficient mode and the model
    router in unified Chat and Cowork. Members who have the model router turned on can
    use some models in Chat and Cowork at any effort level, even if this setting turns
    those models off or limits their effort. Other products and features can have
    similar exceptions.

    - `type: optional "model_access"`

      default: model_access

    - `value: array of object`

      - `api_name: string`

        The model.

      - `enabled: boolean`

        Whether the model is turned on for the organization.

      - `max_effort_level: "high" or "low" or "max" or 2 more or null`

        The organization-wide limit on the effort level for the model, or null when none is set.

        - `"high"`

        - `"low"`

        - `"max"`

        - `"medium"`

        - `"xhigh"`

    - `name: optional "model_access"`

      default: model_access

#### Example

```bash
curl https://api.anthropic.com/v1/compliance/organizations/$ORGANIZATION_ID/settings \
    -H 'anthropic-version: 2026-10-21' \
    -H "Authorization: Bearer $ANTHROPIC_COMPLIANCE_API_KEY"
```

##### Response (200)

```json
{
  "api_keys": [
    {
      "id": "id",
      "created_at": "2019-12-27T18:11:19.117Z",
      "created_by_id": "created_by_id",
      "is_active": true,
      "name": "name",
      "scopes": [
        "string"
      ],
      "expires_at": "2019-12-27T18:11:19.117Z",
      "type": "compliance_api_key"
    }
  ],
  "organization_id": "organization_id",
  "settings": [
    {
      "name": "access_transparency_enabled",
      "value": true,
      "type": "boolean"
    }
  ],
  "type": "effective_organization_settings"
}
```

## Compliance API › Organizations › Security Posture

### Get an organization's security posture

**GET** `/v1/compliance/organizations/{organization_id}/security_posture`

Get an organization's security controls and their current results.

Returns the organization's security controls, evaluated at the time of the
request, each with its attestation when this endpoint returns one. The controls come
in one `controls` list, which is not paginated. A control can have no entry, for
example when it is about a feature that the organization cannot have, so a missing
control is not a pass.

The `anthropic-version` header is required: a request without it, or with a value
that is not an available version, returns 400.
The endpoint takes no query parameters, so there is no filter, and a request with
any query parameter also returns 400. A request also returns 400 when the Compliance
API is not enabled for the API key's parent organization.
The request returns 404 when `organization_id` names no organization, names one
that the API key cannot read, or names one whose security controls are not
available. A request over a rate limit returns 429.

One error has an `error_code` in `error.details`. A 503 with
`posture_evaluation_failed` means that the evaluation could not be completed.
Wait for the time in the `Retry-After` header before trying again. A 504 means
that the evaluation did not finish in time, and the request can be tried again.

#### Path parameters

- `organization_id: string`

  The organization's UUID

#### Headers

- `"anthropic-version": string`

  The version of the Claude API to use. A request that omits this header, or sends a value that is not an available version, returns a 400 error.

  See [API versions](https://platform.claude.com/docs/en/api/versioning?sdk=http) for the available versions.

- `"x-api-key": optional string`

#### Returns

- `type: "security_posture"`

  Always `security_posture`.

- `comments_status: "available" or "not_enabled" or "not_permitted" or 2 more`

  Whether attestation comments were read. More values can be added; read an unknown one as `unavailable`.

  - `"available"`

    Comments were read, so a null `comment` means that there is none, or that the attestation was saved moments ago.

  - `"not_enabled"`

    This endpoint does not return comments for the organization, so every `comment` is null.

  - `"not_permitted"`

    The API key holds neither `read:compliance_user_data` nor `read:org_audit`, so every `comment` and every `attested_by` is null.

  - `"requires_organization_key"`

    The API key was not created in the organization, for example because it was created for the parent organization, so no comment is read and every `comment` is null. `attested_by` is returned as it is to a key created in the organization. This value does not say whether this endpoint returns comments for the organization. Retrying does not help: only a key created in the organization can read its comments.

  - `"unavailable"`

    Comments could not be read for this response. A later request may succeed, but some causes persist, for example when the organization's customer-managed encryption key cannot be used.

- `controls: array of object`

  The organization's controls, never empty. A control can have no entry, for example when it is about a feature that the organization cannot have, so a missing control is not a pass.

  - `id: string`

    The control's identifier, which is the same for every organization and never changes.

  - `attestation: object or null`

    The attestation of this control. It is still returned after it stops being in effect; see its `state`. Null when nobody has attested, when attestations of this kind are not enabled for the organization, and while the status is `descriptive`, `not_applicable` or `not_evaluated`. It is also null when the attestation stored for the control is of a kind that this endpoint does not return, so null does not prove that nobody has attested.

    - `attested_at: string`

      When the attestation was made.

      format: date-time

    - `attested_by: object or null`

      Who made the attestation. Null when the response's `comments_status` is `not_permitted`, when showing who attested is not enabled for the organization, when the person's account has been deleted, or while Anthropic holds back who attested for every organization.

      - `type: "user_actor"`

        Always `user_actor`.

      - `user_id: string`

        User identifier (tagged ID, prefixed `user_`).

    - `comment: string or null`

      The comment saved with the attestation, of at most 2,000 characters. It is the text of the last save, which can keep words that an earlier administrator wrote. Null if there is none, or if the response's `comments_status` is not `available`.

    - `state: "check_passing" or "in_force" or "review_due" or "setting_changed" or null`

      Whether the attestation is still in effect. The API does not send null. More values can be added; read an unknown one as not in effect.

      - `"check_passing"`

        Not in effect: the automatic check passes.

      - `"in_force"`

        The attestation is in effect.

      - `"review_due"`

        Not in effect: the attestation's end date, also called its review date, has come, so it is due for review.

      - `"setting_changed"`

        Not in effect: the automatic check fails, either on a different value from the one whose risk was accepted, or after the accepted risk was recorded as ended.

  - `current_value: string or null`

    The value read for the control, as display text whose wording can change. It is in English, apart from values taken from the organization's settings, such as its allowed email domains. A list names only the entries that this endpoint recognizes, followed by the number of other entries, if any. Null on a manual control, while the status is `not_evaluated`, and while the status is `not_applicable` because the control applies only when another setting has a certain value.

  - `desired_state: string or null`

    The recommended value, as display text whose wording can change. It is in English, apart from values such as the organization's ID. Null when there is none for this organization.

  - `display_name: string`

    The control's display name, in English.

  - `rating: "descriptive" or "failed" or "not_attested" or "passed"`

    The control's overall result, which follows from `status`. More values can be added; read an unknown one as not passed.

    - `"descriptive"`

      Descriptive: not rated, which includes controls that do not apply or could not be read.

    - `"failed"`

      Failed. Because of an attestation that this endpoint does not return, a control can have this rating while the Security posture page shows it as Passed.

    - `"not_attested"`

      Not attested: a manual control with no attestation in effect.

    - `"passed"`

      Passed. This includes a control with an accepted risk in effect, whether automatic or manual.

  - `section: "capabilities" or "chats_desktop_mdm" or "claude_code_admin_console" or 7 more`

    The section that this control belongs to. More values can be added; treat an unknown one as a section of its own.

    - `"capabilities"`

      Capabilities

    - `"chats_desktop_mdm"`

      Chats: desktop device management

    - `"claude_code_admin_console"`

      Claude Code: admin console

    - `"claude_code_managed_settings"`

      Claude Code: managed settings

    - `"connectors_integrations"`

      Connectors and integrations

    - `"cowork_admin_console"`

      Cowork: admin console

    - `"cowork_desktop_mdm"`

      Cowork: desktop device management

    - `"data_privacy"`

      Data and privacy

    - `"healthy_adoption"`

      Healthy adoption

    - `"identity_access"`

      Identity and access

  - `setting_name: string or null`

    The `name` of the entry in the organization's effective settings that this control reads. Null when it reads no such entry.

  - `status: "attestation_not_enabled" or "attested_accepted_risk" or "attested_completed" or 10 more`

    Why the control has its rating. A manual control is one that only a person can check. An automatic control reads a value from the organization, usually one of its settings, and some are checked against a recommended value. The recommended values are those of the standard profile, which every organization is rated under. More values can be added; count a control with an unknown one by its `rating`.

    - `"attestation_not_enabled"`

      A manual control that nobody in the organization can attest to.

    - `"attested_accepted_risk"`

      A manual control attested as Accepted risk, with the attestation in effect.

    - `"attested_completed"`

      A manual control attested as Completed, with the attestation in effect.

    - `"descriptive"`

      The control is reported for information only.

    - `"exceeds_baseline"`

      The current value is stricter than the recommended value.

    - `"failed"`

      The current value does not meet the recommended value. An attestation that this endpoint does not return can also give a control this status.

    - `"failed_check_accepted_risk"`

      The automatic check fails, and an accepted risk is in effect.

    - `"matches_profile"`

      The current value equals the recommended value.

    - `"not_applicable"`

      The control does not apply to the organization.

    - `"not_attested"`

      A manual control that can be attested to, with no attestation in effect.

    - `"not_evaluated"`

      The setting behind the control, or another setting that decides whether the control applies, could not be read.

    - `"passed"`

      The current value meets the recommended value.

    - `"review"`

      The current value is looser than the recommended value.

- `evaluated_at: string`

  The time at which every control was evaluated.

  format: date-time

- `organization_id: string`

  The organization's UUID.

#### Example

```bash
curl https://api.anthropic.com/v1/compliance/organizations/$ORGANIZATION_ID/security_posture \
    -H 'anthropic-version: 2026-10-21' \
    -H "Authorization: Bearer $ANTHROPIC_COMPLIANCE_API_KEY"
```

##### Response (200)

```json
{
  "comments_status": "not_enabled",
  "controls": [
    {
      "id": "sso_enabled",
      "attestation": {
        "attested_at": "2025-03-12T18:22:41.123456Z",
        "attested_by": {
          "type": "user_actor",
          "user_id": "user_01WxYzAbCdEfGhJkMnPqRsTu"
        },
        "comment": null,
        "state": "in_force"
      },
      "current_value": "On",
      "desired_state": "On",
      "display_name": "Single sign-on (SSO)",
      "rating": "passed",
      "section": "identity_access",
      "setting_name": "sso_enabled",
      "status": "passed"
    }
  ],
  "evaluated_at": "2025-03-12T18:22:41.123456Z",
  "organization_id": "a1b2c3d4-e5f6-4789-a012-3456789abcde",
  "type": "security_posture"
}
```

## Compliance API › Groups

### List Compliance Groups

**GET** `/v1/compliance/groups`

List Compliance Groups

#### Query parameters

- `limit: optional number`

  Maximum results (default: 500, max: 1000)

  default: 500, minimum: 1, maximum: 1000

- `name_prefix: optional string`

  Filter groups by name prefix

  default: ""

- `page: optional string`

  Opaque pagination token from a previous response's `next_page` field. Pass this to retrieve the next page of results. Clients should treat this value as an opaque string and not attempt to parse or interpret its contents, as the format may change without notice.

#### Headers

- `"anthropic-version": string`

  The version of the Claude API to use. Send an available version on every request. A request that sends any other value, including an empty one, returns a 400 error. This endpoint treats a request that omits this header as version `2023-06-01`; some other Compliance API endpoints return a 400 error instead.

  See [API versions](https://platform.claude.com/docs/en/api/versioning?sdk=http) for the available versions.

- `"x-api-key": optional string`

#### Returns

- `data: array of object`

  List of groups

  - `id: string`

    Group identifier (tagged ID)

  - `created_at: string or null`

    Group creation timestamp (RFC 3339)

    format: date-time

  - `description: string`

    Group description

  - `name: string`

    Group name

  - `roles: array of string or null`

    Role IDs assigned to this group.

  - `source_type: string`

    How the group was created ('direct' or 'scim')

  - `updated_at: string or null`

    Group last-updated timestamp (RFC 3339)

    format: date-time

- `has_more: boolean`

  Whether more records exist beyond the current result set

- `next_page: string or null`

  Token to retrieve the next page. Use this as the 'page' parameter in your next request

#### Example

```bash
curl https://api.anthropic.com/v1/compliance/groups \
    -H 'anthropic-version: 2026-10-21' \
    -H "Authorization: Bearer $ANTHROPIC_COMPLIANCE_API_KEY"
```

##### Response (200)

```json
{
  "data": [
    {
      "id": "rbac_group_012rppKaSVsmTo6NqRDXQXNF",
      "created_at": "2025-03-12T18:22:41.123456Z",
      "description": "All members of the engineering organization",
      "name": "Engineering Team",
      "roles": [
        "rbac_role_01SGBg3kEnZrdsVR2QmyJbvD",
        "rbac_role_01HtCd4mFoAseWS3RnzKcwE7"
      ],
      "source_type": "scim",
      "updated_at": "2025-03-14T09:05:17.456789Z"
    }
  ],
  "has_more": true,
  "next_page": "cGFnZV90b2tlbl9leGFtcGxlXzE3MzQ1Njc4OTA="
}
```

### Get Compliance Group

**GET** `/v1/compliance/groups/{group_id}`

Get Compliance Group

#### Path parameters

- `group_id: string`

  The group ID (tagged ID, e.g., rbac_group_abc123)

#### Headers

- `"anthropic-version": string`

  The version of the Claude API to use. Send an available version on every request. A request that sends any other value, including an empty one, returns a 400 error. This endpoint treats a request that omits this header as version `2023-06-01`; some other Compliance API endpoints return a 400 error instead.

  See [API versions](https://platform.claude.com/docs/en/api/versioning?sdk=http) for the available versions.

- `"x-api-key": optional string`

#### Returns

- `id: string`

  Group identifier (tagged ID)

- `created_at: string or null`

  Group creation timestamp (RFC 3339)

  format: date-time

- `description: string`

  Group description

- `name: string`

  Group name

- `roles: array of string or null`

  Role IDs assigned to this group.

- `source_type: string`

  How the group was created ('direct' or 'scim')

- `updated_at: string or null`

  Group last-updated timestamp (RFC 3339)

  format: date-time

#### Example

```bash
curl https://api.anthropic.com/v1/compliance/groups/$GROUP_ID \
    -H 'anthropic-version: 2026-10-21' \
    -H "Authorization: Bearer $ANTHROPIC_COMPLIANCE_API_KEY"
```

##### Response (200)

```json
{
  "id": "rbac_group_012rppKaSVsmTo6NqRDXQXNF",
  "created_at": "2025-03-12T18:22:41.123456Z",
  "description": "All members of the engineering organization",
  "name": "Engineering Team",
  "roles": [
    "rbac_role_01SGBg3kEnZrdsVR2QmyJbvD",
    "rbac_role_01HtCd4mFoAseWS3RnzKcwE7"
  ],
  "source_type": "scim",
  "updated_at": "2025-03-14T09:05:17.456789Z"
}
```

## Compliance API › Groups › Members

### List Compliance Group Members

**GET** `/v1/compliance/groups/{group_id}/members`

List Compliance Group Members

#### Path parameters

- `group_id: string`

  The group ID (tagged ID, e.g., rbac_group_abc123)

#### Query parameters

- `limit: optional number`

  Maximum results (default: 500, max: 1000)

  default: 500, minimum: 1, maximum: 1000

- `page: optional string`

  Opaque pagination token from a previous response's `next_page` field. Pass this to retrieve the next page of results. Clients should treat this value as an opaque string and not attempt to parse or interpret its contents, as the format may change without notice.

#### Headers

- `"anthropic-version": string`

  The version of the Claude API to use. Send an available version on every request. A request that sends any other value, including an empty one, returns a 400 error. This endpoint treats a request that omits this header as version `2023-06-01`; some other Compliance API endpoints return a 400 error instead.

  See [API versions](https://platform.claude.com/docs/en/api/versioning?sdk=http) for the available versions.

- `"x-api-key": optional string`

#### Returns

- `data: array of object`

  List of group members

  - `created_at: string or null`

    Membership creation timestamp (RFC 3339)

    format: date-time

  - `email: string`

    Member email address

  - `updated_at: string or null`

    Membership last-updated timestamp (RFC 3339)

    format: date-time

  - `user_id: string`

    Member user identifier (tagged ID)

- `has_more: boolean`

  Whether more records exist beyond the current result set

- `next_page: string or null`

  Token to retrieve the next page. Use this as the 'page' parameter in your next request

#### Example

```bash
curl https://api.anthropic.com/v1/compliance/groups/$GROUP_ID/members \
    -H 'anthropic-version: 2026-10-21' \
    -H "Authorization: Bearer $ANTHROPIC_COMPLIANCE_API_KEY"
```

##### Response (200)

```json
{
  "data": [
    {
      "created_at": "2025-03-12T18:22:41.123456Z",
      "email": "jane.doe@example.com",
      "updated_at": "2025-03-14T09:05:17.456789Z",
      "user_id": "user_01WxYzAbCdEfGhJkMnPqRsTu"
    }
  ],
  "has_more": true,
  "next_page": "cGFnZV90b2tlbl9leGFtcGxlXzE3MzQ1Njc4OTA="
}
```

## Compliance API › Apps › Chats

### List chats

**GET** `/v1/compliance/apps/chats`

Lists chat metadata with filtering capabilities for targeted
compliance review. Results are sorted chronologically (time ascending)
by the `order_by` key, with ties broken by id.

Incremental polling with `order_by=updated_at` returns a chat again
after it receives a new message, is moved into or out of a project, or
is deleted in claude.ai. A chat is not guaranteed to be returned again
after other edits, such as a rename.

**Deprecation notice:** Combining `user_ids[]` with any `updated_at.*`
filter is deprecated and will be rejected with HTTP 400 after
2026-09-22. For incremental polling by update time, omit `user_ids[]`
and set `order_by=updated_at` with `after_id` cursor pagination —
this returns the same chats across the whole organization in a single
request stream. For per-user listing, use `created_at.*` filters (or
no time filter) with the default `order_by`. `user_ids[]` with
`order_by=updated_at` is already rejected.

#### Query parameters

- `after_id: optional string`

  Pagination cursor for retrieving the next page of results. To paginate, pass the `last_id` value from the most recent response. Clients should treat this value as an opaque string and not attempt to parse or interpret its contents, as the format may change without notice.

- `before_id: optional string`

  Pagination cursor for retrieving the previous page of results. To paginate, pass the `first_id` value from the most recent response. Clients should treat this value as an opaque string and not attempt to parse or interpret its contents, as the format may change without notice.

- `created_at: optional object`

  - `gt: optional string`

    Filter chats created after this time (RFC 3339 format)

    format: date-time

  - `gte: optional string`

    Filter chats created at or after this time (RFC 3339 format)

    format: date-time

  - `lt: optional string`

    Filter chats created before this time (RFC 3339 format)

    format: date-time

  - `lte: optional string`

    Filter chats created at or before this time (RFC 3339 format)

    format: date-time

- `limit: optional number`

  Maximum results (default: 100, max: 1000)

  default: 100, minimum: 1, maximum: 1000

- `order_by: optional "created_at" or "updated_at"`

  Sort key for results. `created_at` (default) sorts by chat creation time. `updated_at` sorts by last update time and is only supported for org-wide queries (omit user_ids[]). For org-wide queries, any time filter must match the sort key: `created_at.*` filters require `order_by=created_at`, and `updated_at.*` filters require `order_by=updated_at`.

  default: created_at

  - `"created_at"`

  - `"updated_at"`

- `"organization_ids[]": optional array of string`

  Filter by organization IDs (accepts `org_...` or organization UUID). Enumerate IDs via `GET /v1/compliance/organizations`.

- `"project_ids[]": optional array of string`

  Filter by project IDs. Enumerate IDs via `GET /v1/compliance/apps/projects`. A project whose `is_coordinated` is true holds no chats, so its ID adds none. Requires user_ids[]; not supported for org-wide queries.

- `updated_at: optional object`

  - `gt: optional string`

    Filter chats updated after this time (RFC 3339 format). Combining updated_at filters with `user_ids[]` is deprecated and will be rejected after 2026-09-22; for updated_at-windowed polling, omit `user_ids[]` and use `order_by=updated_at` with `after_id` pagination.

    format: date-time

  - `gte: optional string`

    Filter chats updated at or after this time (RFC 3339 format). Combining updated_at filters with `user_ids[]` is deprecated and will be rejected after 2026-09-22; for updated_at-windowed polling, omit `user_ids[]` and use `order_by=updated_at` with `after_id` pagination.

    format: date-time

  - `lt: optional string`

    Filter chats updated before this time (RFC 3339 format). Combining updated_at filters with `user_ids[]` is deprecated and will be rejected after 2026-09-22; for updated_at-windowed polling, omit `user_ids[]` and use `order_by=updated_at` with `after_id` pagination.

    format: date-time

  - `lte: optional string`

    Filter chats updated at or before this time (RFC 3339 format). Combining updated_at filters with `user_ids[]` is deprecated and will be rejected after 2026-09-22; for updated_at-windowed polling, omit `user_ids[]` and use `order_by=updated_at` with `after_id` pagination.

    format: date-time

- `"user_ids[]": optional array of string`

  Filter to chats created by specific users (max 10 per request). Omit for an org-wide query. Enumerate IDs via `GET /v1/compliance/organizations/{org_uuid}/users`. Deprecated combination: passing `user_ids[]` together with any `updated_at.*` filter is deprecated and will be rejected after 2026-09-22. For `updated_at`-windowed polling, omit `user_ids[]` and use `order_by=updated_at` with `after_id` pagination.

  maxItems: 10

#### Headers

- `"anthropic-version": string`

  The version of the Claude API to use. Send an available version on every request. A request that sends any other value, including an empty one, returns a 400 error. This endpoint treats a request that omits this header as version `2023-06-01`; some other Compliance API endpoints return a 400 error instead.

  See [API versions](https://platform.claude.com/docs/en/api/versioning?sdk=http) for the available versions.

- `"x-api-key": optional string`

#### Returns

- `data: array of object`

  List of chat metadata sorted chronologically by the request's `order_by` key (default `created_at`), tie break by id. A page can hold fewer than `limit` chats, even none, while `has_more` is true.

  - `id: string`

    Chat ID

  - `created_at: string`

    Creation timestamp

    format: date-time

  - `deleted_at: string or null`

    Deletion timestamp if deleted

    format: date-time

  - `href: string`

    URL to view this chat in claude.ai

  - `model: string or null`

    Model selected for this chat (e.g. 'claude-opus-5'). May be null for legacy chats that never had a model recorded.

  - `name: string`

    Chat name. Empty when `deleted_at` is set.

  - `organization_uuid: string`

    Organization UUID this chat belongs to

  - `project_id: string or null`

    Project ID this chat belongs to

  - `tags: map[string]`

    The tags set on the chat itself, as each tag key's text mapped to its value's text. A project's tags aren't included. Empty when the chat has no tags, when `deleted_at` is set, while the chat is in a project, or when its tags aren't served, so empty doesn't always mean that the chat has none.

  - `updated_at: string`

    Last update timestamp. Updated when the chat receives a new message, is moved into or out of a project, or is deleted in claude.ai. Other edits, such as renaming the chat, are not guaranteed to change it.

    format: date-time

  - `user: object or null`

    The user who created the chat. Null when the API key is restricted to one organization and the creator is no longer a member of it.

    - `id: string`

      User identifier

    - `email_address: string`

      User's email address

  - `organization_id: string`

    **Deprecated**

    Organization ID this chat belongs to

- `first_id: string or null`

  Opaque pagination cursor for the start of the current result set. Pass as `before_id` on the next request to page backwards. Backward pagination is only supported for per-user queries (`user_ids[]` set); org-wide queries do not accept `before_id`. Clients should treat this value as an opaque string and not attempt to parse or interpret its contents, as the format may change without notice. Set whenever `has_more` is true, even on an empty page.

- `has_more: boolean`

  Whether more records may exist beyond the current result set

- `last_id: string or null`

  Opaque pagination cursor for the end of the current result set. Pass as `after_id` on the next request to page forwards. Clients should treat this value as an opaque string and not attempt to parse or interpret its contents, as the format may change without notice. Set whenever `has_more` is true, even on an empty page.

#### Example

```bash
curl https://api.anthropic.com/v1/compliance/apps/chats \
    -H 'anthropic-version: 2026-10-21' \
    -H "Authorization: Bearer $ANTHROPIC_COMPLIANCE_API_KEY"
```

##### Response (200)

```json
{
  "data": [
    {
      "id": "claude_chat_abc123",
      "name": "Product Requirements Discussion",
      "created_at": "2025-06-07T08:09:10Z",
      "updated_at": "2025-06-07T09:10:11Z",
      "organization_id": "org_abc123",
      "organization_uuid": "abcdef01-2345-6789-abcd-ef0123456789",
      "project_id": "claude_proj_xyz789",
      "model": "claude-opus-5",
      "user": {
        "id": "user_xyz456",
        "email_address": "user@example.com"
      },
      "tags": {},
      "href": "https://claude.ai/chat/abcdef01-2345-6789-abcd-ef0123456789"
    }
  ],
  "has_more": false,
  "first_id": "eyJrIjogImNyZWF0ZWRfYXQiLCAidCI6ICIyMDI1LTA2LTA3VDA4OjA5OjEwKzAwOjAwIiwgImlkIjogImFiY2RlZjAxLTIzNDUtNjc4OS1hYmNkLWVmMDEyMzQ1Njc4OSJ9",
  "last_id": "eyJrIjogImNyZWF0ZWRfYXQiLCAidCI6ICIyMDI1LTA2LTA3VDA4OjA5OjEwKzAwOjAwIiwgImlkIjogImFiY2RlZjAxLTIzNDUtNjc4OS1hYmNkLWVmMDEyMzQ1Njc4OSJ9"
}
```

### Delete chat

**DELETE** `/v1/compliance/apps/chats/{claude_chat_id}`

Permanently deletes a chat and all associated messages and
files. This is a destructive operation that cannot be undone.

A chat's remote sessions are deleted first. If that deletion cannot be
confirmed, the request returns a 503 with error code
`chat_delete_remote_sessions_unconfirmed` and leaves the chat unchanged.
You can retry the request.

#### Path parameters

- `claude_chat_id: string`

  The chat ID (tagged ID, e.g., claude_chat_abc123)

#### Headers

- `"anthropic-version": string`

  The version of the Claude API to use. Send an available version on every request. A request that sends any other value, including an empty one, returns a 400 error. This endpoint treats a request that omits this header as version `2023-06-01`; some other Compliance API endpoints return a 400 error instead.

  See [API versions](https://platform.claude.com/docs/en/api/versioning?sdk=http) for the available versions.

- `"x-api-key": optional string`

#### Returns

- `type: optional "claude_chat_deleted"`

  Constant string confirming deletion

  default: claude_chat_deleted

- `claude_chat_id: string`

  The ID of the Claude chat that was deleted

- `id: string`

  **Deprecated**: Use `claude_chat_id` instead; `id` always has the same value.

  Use `claude_chat_id` instead; it has the same value.

#### Example

```bash
curl https://api.anthropic.com/v1/compliance/apps/chats/$CLAUDE_CHAT_ID \
    -X DELETE \
    -H 'anthropic-version: 2026-10-21' \
    -H "Authorization: Bearer $ANTHROPIC_COMPLIANCE_API_KEY"
```

##### Response (200)

```json
{
  "claude_chat_id": "claude_chat_abc123",
  "id": "claude_chat_abc123",
  "type": "claude_chat_deleted"
}
```

## Compliance API › Apps › Chats › Messages

### Get chat messages

**GET** `/v1/compliance/apps/chats/{claude_chat_id}/messages`

Retrieves message history and file metadata for a specific chat.

#### Path parameters

- `claude_chat_id: string`

  The chat ID (tagged ID, e.g., claude_chat_abc123)

#### Query parameters

- `after_id: optional string`

  Pagination cursor for retrieving the next page of results. To paginate, pass the `last_id` value from the most recent response. Clients should treat this value as an opaque string and not attempt to parse or interpret its contents, as the format may change without notice.

- `before_id: optional string`

  Pagination cursor for retrieving the previous page of results. To paginate, pass the `first_id` value from the most recent response. Clients should treat this value as an opaque string and not attempt to parse or interpret its contents, as the format may change without notice.

- `created_at: optional object`

  - `gt: optional string`

    Filter messages created after this time (RFC 3339 format)

    format: date-time

  - `gte: optional string`

    Filter messages created at or after this time (RFC 3339 format)

    format: date-time

  - `lt: optional string`

    Filter messages created before this time (RFC 3339 format)

    format: date-time

  - `lte: optional string`

    Filter messages created at or before this time (RFC 3339 format)

    format: date-time

- `limit: optional number`

  Maximum results (max: 1000). When omitted, the full result set is returned in one response.

  minimum: 1, maximum: 1000

- `order: optional "asc" or "desc"`

  Sort direction for messages within the response. `asc` (the default) returns oldest-first; `desc` returns newest-first.

  default: asc

  - `"asc"`

  - `"desc"`

- `tool_result_max_chars: optional number`

  Maximum characters returned per tool-result text item. Items longer than this are shortened and the block's `truncated` field is set. Pass -1 to disable the limit.

  default: 10000, minimum: -1

- `tool_use_input_max_chars: optional number`

  Maximum characters of JSON-encoded tool input returned per tool_use block. Inputs longer than this are shortened and the block's `truncated` field is set. Pass -1 to disable the limit.

  default: 10000, minimum: -1

- `updated_at: optional object`

  - `gt: optional string`

    Filter messages updated after this time (RFC 3339 format)

    format: date-time

  - `gte: optional string`

    Filter messages updated at or after this time (RFC 3339 format)

    format: date-time

  - `lt: optional string`

    Filter messages updated before this time (RFC 3339 format)

    format: date-time

  - `lte: optional string`

    Filter messages updated at or before this time (RFC 3339 format)

    format: date-time

#### Headers

- `"anthropic-version": string`

  The version of the Claude API to use. Send an available version on every request. A request that sends any other value, including an empty one, returns a 400 error. This endpoint treats a request that omits this header as version `2023-06-01`; some other Compliance API endpoints return a 400 error instead.

  See [API versions](https://platform.claude.com/docs/en/api/versioning?sdk=http) for the available versions.

- `"x-api-key": optional string`

#### Returns

- `id: string`

  Chat ID

- `chat_messages: array of object`

  Array of chat messages in order of created_at

  - `id: string`

    Unique identifier for the message e.g. 'claude_chat_msg_abcd1234'

  - `artifacts: array of object or null`

    Versioned documents generated or updated by the assistant in this message. Download via `GET /v1/compliance/apps/artifacts/{artifact_version_id}/content`.

    - `id: string`

      Artifact ID e.g. 'claude_artifact_abc123'

    - `artifact_type: string or null`

      MIME-like artifact type e.g. 'application/vnd.ant.code'

    - `title: string or null`

      Artifact title

    - `version_id: string`

      Artifact version ID e.g. 'claude_artifact_version_abc123'

  - `content: array of Text or ToolUse or ToolResult`

    Content blocks within the message

    - `Text object`

      Text content block.

      - `type: "text"`

        default: text

      - `added_as_context: boolean`

        True when this text block was added to a human message as context for the assistant: the user did not type it in the message box. The wording of the app's own notes for the assistant is not exported: such a block has an empty `text`. Other added text is exported and can include content that the user or their app chose. False does not mean that the user typed the text. Always false on the last text block of a message, on assistant messages, and on messages sent before 2026-10-09, whose notes are exported in full.

        default: false

      - `text: string`

        Text content from human or assistant

      - `thinking_redacted: boolean`

        True when content enclosed in the assistant's internal-reasoning tags (or the tag markup itself) was removed from `text` during export. Removal never occurs with this field false. Always false on human messages.

        default: false

      - `truncated: boolean`

        True when `text` was shortened by the server's fixed per-string bound (1 MiB). Always false on chat text blocks.

        default: false

    - `ToolUse object`

      Tool invocation requested by the assistant.

      - `type: "tool_use"`

        default: tool_use

      - `id: string or null`

        Tool-use ID, e.g. 'toolu_01AbC...'

      - `input: string`

        Arguments passed to the tool, as a JSON-encoded string. May be shortened — see the `truncated` field

      - `integration_name: string or null`

        Name of the integration that provides this tool, when applicable

      - `mcp_server_url: string or null`

        Base URL (scheme, host, and path only) of the MCP server that provides this tool, when applicable

      - `name: string`

        Name of the tool invoked

      - `truncated: boolean`

        True when `input` was shortened. Pass the endpoint's tool-use input max parameter as -1 to request full content, subject to any server-side maximum the endpoint enforces.

        default: false

    - `ToolResult object`

      Result returned by a tool invocation.

      - `type: "tool_result"`

        default: tool_result

      - `content: array of object`

        Text content returned by the tool. Generated files are surfaced via the message's `generated_files` list; other non-text item types (including images and links) are omitted.

        - `type: "text"`

          default: text

        - `text: string`

          Text returned by the tool

      - `integration_name: string or null`

        Name of the integration that provides this tool, when applicable

      - `is_error: boolean`

        True when the tool reported an error

      - `mcp_server_url: string or null`

        Base URL (scheme, host, and path only) of the MCP server that provides this tool, when applicable

      - `name: string`

        Name of the tool that produced this result

      - `tool_use_id: string or null`

        ID of the tool_use block this result responds to

      - `truncated: boolean`

        True when one or more text items in `content` were shortened. Pass the endpoint's tool-result max parameter as -1 to request full content, subject to any server-side maximum the endpoint enforces.

        default: false

  - `created_at: string`

    Message creation timestamp - For human: when they sent the message, For assistant: when it completed the last content block

    format: date-time

  - `files: array of object or null`

    Binary file attachments uploaded by the user. Download via `GET /v1/compliance/apps/chats/files/{claude_file_id}/content`.

    - `id: string`

      File ID

    - `created_at: string`

      File creation timestamp

      format: date-time

    - `filename: string`

      Display name of the file

    - `md5: string or null`

      Lowercase hex MD5 of the file's preferred downloadable variant, as recorded at upload time. Null when no stored hash is available.

    - `mime_type: string or null`

      MIME type of the file's preferred downloadable variant (e.g. 'application/pdf')

    - `purview_sensitivity_labels: Found or NotApplicable or Unreadable or NotChecked or null`

      The Microsoft Purview sensitivity labels that the file had when it was uploaded. Null when no answer is available, for example because Anthropic had not enabled this field for the organization when the file was uploaded, and always for a project file. Only `found` with an empty `labels` means that the file had no label. `found` alone does not mean that the file had one, so a rule that looks for labeled files must test the entries of `labels` and not only `type`. Treat a `type` that you do not recognize as an answer that is not known. The values come from unsigned text inside the file, so they are a signal to alert on and not proof of how the file is classified.

      - `Found object`

        The file's labels were read. If `labels` is empty, every place where a file of this type can store a label was read, and the file has no label other than ones marked disabled or removed.

        - `type: optional "found"`

          default: found

        - `labels: optional array of object`

          The labels that the file applies, in no particular order: at most 16, and no two with the same `label_id` and `entra_tenant_id`. If there is at least one, others may exist, because part of the file could not be read, the file names more than 16, or an ID in it is not a GUID.

          - `label_id: string`

            ID of the label in Microsoft Purview, a lowercase GUID.

          - `entra_tenant_id: optional string or null`

            Directory (tenant) ID of the Microsoft Entra tenant that the label belongs to, a lowercase GUID. Null or absent when the file does not name exactly one tenant for the label, or names something that is not a GUID.

          - `has_protection: optional boolean or null`

            Whether the file says that the label encrypts it. Null or absent when the file does not say.

          - `label_name: optional string or null`

            The name that the file gives the label, at most 256 characters. Returned only in file metadata and on the files of chat messages, not in the Activity Feed. It can differ from the label's display name in Microsoft Purview, so use `label_id` to look that up. Null or absent when no name was recorded, for example because the file stores no usable name or was uploaded before Anthropic began recording names.

          - `set_at: optional string or null`

            When the file says the label was applied, in UTC and whole seconds. Null or absent when it gives no time that can be read.

            format: date-time

      - `NotApplicable object`

        Labels are not read from files of this type, whether or not such a file could hold one.

        - `type: optional "not_applicable"`

          default: not_applicable

      - `Unreadable object`

        No label could be read because of the file itself, for example because it is damaged or in an older Office format such as .doc.

        - `type: optional "unreadable"`

          default: unreadable

      - `NotChecked object`

        The read was not made or not completed for a reason that has nothing to do with the file's content, such as a timeout.

        - `type: optional "not_checked"`

          default: not_checked

    - `size_bytes: number or null`

      Size in bytes of the file's preferred downloadable variant, if known. Null for older files uploaded before size was recorded.

  - `generated_files: array of object or null`

    Downloadable files the assistant created via tool use (e.g. PDF, spreadsheet, slide deck). Distinct from `files`, which are uploads attached to the message. Download via `GET /v1/compliance/apps/chats/generated-files/{claude_gen_file_id}/content`.

    - `id: string`

      Generated-file id, e.g. 'claude_gen_file_abc123'. Treat the whole id as an opaque string; the encoding may change without notice.

    - `filename: string`

      Display name of the generated file

    - `md5: string or null`

      Lowercase hex MD5 of the generated file, when available. Null when no stored hash is available.

    - `mime_type: string or null`

      MIME type of the file, when known

    - `size_bytes: number or null`

      Size in bytes of the generated file, when available. Null when the file has expired or size is not recorded.

  - `role: "assistant" or "user"`

    Message sender (user or assistant)

    - `"assistant"`

    - `"user"`

- `created_at: string`

  Creation timestamp

  format: date-time

- `deleted_at: string or null`

  Deletion timestamp if deleted

  format: date-time

- `first_id: string or null`

  Opaque pagination cursor for the first message in the current result set. Pass as `before_id` on the next request to page backwards. Clients should treat this value as an opaque string and not attempt to parse or interpret its contents, as the format may change without notice.

- `has_more: boolean`

  Whether more chat messages exist beyond the current result set. Use `last_id` as `after_id` in a follow-up request to page forward.

  default: false

- `href: string`

  URL to view this chat in claude.ai

- `last_id: string or null`

  Opaque pagination cursor for the last message in the current result set. Pass as `after_id` on the next request to page forwards. Clients should treat this value as an opaque string and not attempt to parse or interpret its contents, as the format may change without notice.

- `model: string or null`

  Model selected for this chat (e.g. 'claude-opus-5'). May be null for legacy chats that never had a model recorded.

- `name: string`

  Chat name. Empty when `deleted_at` is set.

- `organization_uuid: string`

  Organization UUID this chat belongs to

- `project_id: string or null`

  Project ID this chat belongs to

- `tags: map[string]`

  The tags set on the chat itself, as each tag key's text mapped to its value's text. A project's tags aren't included. Empty when the chat has no tags, when `deleted_at` is set, while the chat is in a project, or when its tags aren't served, so empty doesn't always mean that the chat has none.

- `updated_at: string`

  Last update timestamp. Updated when the chat receives a new message, is moved into or out of a project, or is deleted in claude.ai. Other edits, such as renaming the chat, are not guaranteed to change it.

  format: date-time

- `user: object or null`

  The user who created the chat. Null when the API key is restricted to one organization and the creator is no longer a member of it.

  - `id: string`

    User identifier

  - `email_address: string`

    User's email address

- `organization_id: string`

  **Deprecated**

  Organization ID this chat belongs to

#### Example

```bash
curl https://api.anthropic.com/v1/compliance/apps/chats/$CLAUDE_CHAT_ID/messages \
    -H 'anthropic-version: 2026-10-21' \
    -H "Authorization: Bearer $ANTHROPIC_COMPLIANCE_API_KEY"
```

##### Response (200)

```json
{
  "id": "claude_chat_abc123",
  "name": "Product Requirements Discussion",
  "created_at": "2025-06-07T08:09:10Z",
  "updated_at": "2025-06-07T08:10:05Z",
  "organization_id": "org_abc123",
  "organization_uuid": "abcdef01-2345-6789-abcd-ef0123456789",
  "project_id": "claude_proj_xyz789",
  "model": "claude-opus-5",
  "user": {
    "id": "user_xyz456",
    "email_address": "user@example.com"
  },
  "tags": {},
  "href": "https://claude.ai/chat/abcdef01-2345-6789-abcd-ef0123456789",
  "chat_messages": [
    {
      "id": "claude_chat_msg_abc123",
      "role": "user",
      "created_at": "2025-06-07T08:09:10Z",
      "content": [
        {
          "type": "text",
          "text": "Can you help me draft requirements for our new dashboard feature?",
          "truncated": false,
          "thinking_redacted": false,
          "added_as_context": false
        }
      ],
      "files": [
        {
          "id": "claude_file_xyz789",
          "filename": "dashboard_mockup_v1.pdf",
          "mime_type": "application/pdf",
          "size_bytes": 12345,
          "md5": "5d41402abc4b2a76b9719d911017c592",
          "created_at": "2025-06-07T08:09:10Z"
        }
      ]
    },
    {
      "id": "claude_chat_msg_def456",
      "role": "assistant",
      "created_at": "2025-06-07T08:09:11Z",
      "content": [
        {
          "type": "text",
          "text": "I'd be happy to help you draft requirements for your dashboard feature...",
          "truncated": false,
          "thinking_redacted": false,
          "added_as_context": false
        }
      ],
      "artifacts": [
        {
          "id": "claude_artifact_abc123",
          "version_id": "claude_artifact_version_xyz789",
          "title": "Dashboard Requirements Draft",
          "artifact_type": "text/markdown"
        }
      ]
    },
    {
      "id": "claude_chat_msg_ghi789",
      "role": "user",
      "created_at": "2025-06-07T08:10:00Z",
      "content": [
        {
          "type": "text",
          "text": "Are there any open support tickets about the dashboard?",
          "truncated": false,
          "thinking_redacted": false,
          "added_as_context": false
        }
      ]
    },
    {
      "id": "claude_chat_msg_jkl012",
      "role": "assistant",
      "created_at": "2025-06-07T08:10:05Z",
      "content": [
        {
          "type": "tool_use",
          "id": "toolu_01Abc",
          "name": "search_tickets",
          "input": "{\"query\":\"dashboard\",\"status\":\"open\"}",
          "truncated": false,
          "integration_name": "Example Integration",
          "mcp_server_url": "https://mcp.example.com"
        },
        {
          "type": "tool_result",
          "tool_use_id": "toolu_01Abc",
          "name": "search_tickets",
          "is_error": false,
          "integration_name": "Example Integration",
          "mcp_server_url": "https://mcp.example.com",
          "content": [
            {
              "type": "text",
              "text": "2 open tickets: #1042 Dashboard loads slowly; #1057 Export button missing"
            }
          ],
          "truncated": false
        },
        {
          "type": "text",
          "text": "There are two open tickets: one about slow loading and one about a missing export button.",
          "truncated": false,
          "thinking_redacted": false,
          "added_as_context": false
        }
      ]
    }
  ],
  "has_more": false,
  "first_id": "eyJtc2dfdXVpZCI6ICIwZjcwYjA2Ni0uLi4ifQ==",
  "last_id": "eyJtc2dfdXVpZCI6ICI3YzFlOWQ0Yi0uLi4ifQ=="
}
```

## Compliance API › Apps › Chats › Files

### Get file metadata

**GET** `/v1/compliance/apps/chats/files/{claude_file_id}`

Retrieves metadata for a file referenced in chat messages, without
downloading the file content. Use the sibling `/content` endpoint to
download the bytes.

#### Path parameters

- `claude_file_id: string`

  The file ID (tagged ID, e.g., claude_file_abc123). Also use this endpoint for the id of any `project_file` that a project's attachments endpoint returns.

#### Headers

- `"anthropic-version": string`

  The version of the Claude API to use. Send an available version on every request. A request that sends any other value, including an empty one, returns a 400 error. This endpoint treats a request that omits this header as version `2023-06-01`; some other Compliance API endpoints return a 400 error instead.

  See [API versions](https://platform.claude.com/docs/en/api/versioning?sdk=http) for the available versions.

- `"x-api-key": optional string`

#### Returns

- `id: string`

  File ID

- `claude_chat_ids: array of string`

  Chats this file is attached to. A file can be referenced by messages across multiple chats.

- `created_at: string`

  File creation timestamp

  format: date-time

- `filename: string or null`

  Display name of the file, if set

- `md5: string or null`

  Lowercase hex MD5 of the file's preferred downloadable variant, as recorded at upload time. Null when no stored hash is available. The sibling `/content` endpoint also sets a `Content-MD5` header (base64 per RFC 1864) computed over the exact served bytes; when the two disagree, the header is authoritative.

- `message_ids: array of string`

  Chat message IDs this file is attached to. A file can be referenced by multiple messages.

- `mime_type: string or null`

  MIME type of the file's preferred downloadable variant (e.g. 'application/pdf'). May be null for files with no downloadable content (e.g. code-interpreter outputs).

- `purview_sensitivity_labels: Found or NotApplicable or Unreadable or NotChecked or null`

  The Microsoft Purview sensitivity labels that the file had when it was uploaded. Null when no answer is available, for example because Anthropic had not enabled this field for the organization when the file was uploaded, and always for a project file. Only `found` with an empty `labels` means that the file had no label. `found` alone does not mean that the file had one, so a rule that looks for labeled files must test the entries of `labels` and not only `type`. Treat a `type` that you do not recognize as an answer that is not known. The values come from unsigned text inside the file, so they are a signal to alert on and not proof of how the file is classified.

  - `Found object`

    The file's labels were read. If `labels` is empty, every place where a file of this type can store a label was read, and the file has no label other than ones marked disabled or removed.

    - `type: optional "found"`

      default: found

    - `labels: optional array of object`

      The labels that the file applies, in no particular order: at most 16, and no two with the same `label_id` and `entra_tenant_id`. If there is at least one, others may exist, because part of the file could not be read, the file names more than 16, or an ID in it is not a GUID.

      - `label_id: string`

        ID of the label in Microsoft Purview, a lowercase GUID.

      - `entra_tenant_id: optional string or null`

        Directory (tenant) ID of the Microsoft Entra tenant that the label belongs to, a lowercase GUID. Null or absent when the file does not name exactly one tenant for the label, or names something that is not a GUID.

      - `has_protection: optional boolean or null`

        Whether the file says that the label encrypts it. Null or absent when the file does not say.

      - `label_name: optional string or null`

        The name that the file gives the label, at most 256 characters. Returned only in file metadata and on the files of chat messages, not in the Activity Feed. It can differ from the label's display name in Microsoft Purview, so use `label_id` to look that up. Null or absent when no name was recorded, for example because the file stores no usable name or was uploaded before Anthropic began recording names.

      - `set_at: optional string or null`

        When the file says the label was applied, in UTC and whole seconds. Null or absent when it gives no time that can be read.

        format: date-time

  - `NotApplicable object`

    Labels are not read from files of this type, whether or not such a file could hold one.

    - `type: optional "not_applicable"`

      default: not_applicable

  - `Unreadable object`

    No label could be read because of the file itself, for example because it is damaged or in an older Office format such as .doc.

    - `type: optional "unreadable"`

      default: unreadable

  - `NotChecked object`

    The read was not made or not completed for a reason that has nothing to do with the file's content, such as a timeout.

    - `type: optional "not_checked"`

      default: not_checked

- `size_bytes: number or null`

  Size in bytes of the file's preferred downloadable variant, if known

#### Example

```bash
curl https://api.anthropic.com/v1/compliance/apps/chats/files/$CLAUDE_FILE_ID \
    -H 'anthropic-version: 2026-10-21' \
    -H "Authorization: Bearer $ANTHROPIC_COMPLIANCE_API_KEY"
```

##### Response (200)

```json
{
  "id": "claude_file_xyz789",
  "filename": "quarterly_report.pdf",
  "mime_type": "application/pdf",
  "size_bytes": 1048576,
  "md5": "5d41402abc4b2a76b9719d911017c592",
  "created_at": "2024-01-15T10:30:00Z",
  "message_ids": [
    "claude_chat_msg_abc123"
  ],
  "claude_chat_ids": [
    "claude_chat_def456"
  ]
}
```

### Delete file

**DELETE** `/v1/compliance/apps/chats/files/{claude_file_id}`

Permanently deletes a specific file. This is a destructive
operation that cannot be undone.

#### Path parameters

- `claude_file_id: string`

  The file ID (tagged ID, e.g., claude_file_abc123)

#### Headers

- `"anthropic-version": string`

  The version of the Claude API to use. Send an available version on every request. A request that sends any other value, including an empty one, returns a 400 error. This endpoint treats a request that omits this header as version `2023-06-01`; some other Compliance API endpoints return a 400 error instead.

  See [API versions](https://platform.claude.com/docs/en/api/versioning?sdk=http) for the available versions.

- `"x-api-key": optional string`

#### Returns

- `type: optional "claude_file_deleted"`

  Constant string confirming deletion

  default: claude_file_deleted

- `claude_file_id: string`

  The ID of the file that was deleted

- `id: string`

  **Deprecated**: Use `claude_file_id` instead; `id` always has the same value.

  Use `claude_file_id` instead; it has the same value.

#### Example

```bash
curl https://api.anthropic.com/v1/compliance/apps/chats/files/$CLAUDE_FILE_ID \
    -X DELETE \
    -H 'anthropic-version: 2026-10-21' \
    -H "Authorization: Bearer $ANTHROPIC_COMPLIANCE_API_KEY"
```

##### Response (200)

```json
{
  "claude_file_id": "claude_file_xyz789",
  "id": "claude_file_xyz789",
  "type": "claude_file_deleted"
}
```

### Download file content

**GET** `/v1/compliance/apps/chats/files/{claude_file_id}/content`

Downloads the binary content of a file referenced in chat messages.

An image file created on or after December 15, 2026 (UTC) downloads as the original
file, in its own format, with any embedded metadata such as location or Content
Credentials. An older image file, or one whose original is unavailable, usually
downloads as a JPEG copy, which may be resized and has no such metadata.

#### Path parameters

- `claude_file_id: string`

  The file ID (tagged ID, e.g., claude_file_abc123). Also use this endpoint for the id of any `project_file` that a project's attachments endpoint returns.

#### Headers

- `"anthropic-version": string`

  The version of the Claude API to use. Send an available version on every request. A request that sends any other value, including an empty one, returns a 400 error. This endpoint treats a request that omits this header as version `2023-06-01`; some other Compliance API endpoints return a 400 error instead.

  See [API versions](https://platform.claude.com/docs/en/api/versioning?sdk=http) for the available versions.

- `"x-api-key": optional string`

#### Example

```bash
curl https://api.anthropic.com/v1/compliance/apps/chats/files/$CLAUDE_FILE_ID/content \
    -H 'anthropic-version: 2026-10-21' \
    -H "Authorization: Bearer $ANTHROPIC_COMPLIANCE_API_KEY"
```

## Compliance API › Apps › Chats › Generated Files

### Get Claude-generated file metadata

**GET** `/v1/compliance/apps/chats/generated-files/{claude_gen_file_id}`

Returns metadata for a file the assistant created via tool use.

Use the sibling `/content` endpoint to download the bytes.

#### Path parameters

- `claude_gen_file_id: string`

  The generated-file id (e.g., 'claude_gen_file_abc123') as returned in `chat_messages[].generated_files[].id` from `GET /v1/compliance/apps/chats/{claude_chat_id}/messages`. Treat it as an opaque string; every id listed there is accepted.

#### Headers

- `"anthropic-version": string`

  The version of the Claude API to use. Send an available version on every request. A request that sends any other value, including an empty one, returns a 400 error. This endpoint treats a request that omits this header as version `2023-06-01`; some other Compliance API endpoints return a 400 error instead.

  See [API versions](https://platform.claude.com/docs/en/api/versioning?sdk=http) for the available versions.

- `"x-api-key": optional string`

#### Returns

- `id: string`

  Opaque generated-file id, e.g. 'claude_gen_file_abc123'.

- `claude_chat_id: string or null`

  The chat this generated file belongs to. When several chats use the file, one of them. Null when no chat is recorded for the file.

- `created_at: string or null`

  File creation timestamp, when available

  format: date-time

- `filename: string`

  Display name of the generated file

- `md5: string or null`

  Lowercase hex MD5 of the stored file. Null when no stored hash is available. The sibling `/content` endpoint also sets a `Content-MD5` header (base64 per RFC 1864) computed over the exact served bytes.

- `mime_type: string or null`

  MIME type of the stored file, when available

- `size_bytes: number or null`

  Size in bytes of the stored file, when available

#### Example

```bash
curl https://api.anthropic.com/v1/compliance/apps/chats/generated-files/$CLAUDE_GEN_FILE_ID \
    -H 'anthropic-version: 2026-10-21' \
    -H "Authorization: Bearer $ANTHROPIC_COMPLIANCE_API_KEY"
```

##### Response (200)

```json
{
  "id": "id",
  "claude_chat_id": "claude_chat_id",
  "created_at": "2019-12-27T18:11:19.117Z",
  "filename": "filename",
  "md5": "md5",
  "mime_type": "mime_type",
  "size_bytes": 0
}
```

### Download a Claude-generated file

**GET** `/v1/compliance/apps/chats/generated-files/{claude_gen_file_id}/content`

Downloads the binary content of a file the assistant created via tool use.

#### Path parameters

- `claude_gen_file_id: string`

  The generated-file id (e.g., 'claude_gen_file_abc123') as returned in `chat_messages[].generated_files[].id` from `GET /v1/compliance/apps/chats/{claude_chat_id}/messages`. Treat it as an opaque string; every id listed there is accepted.

#### Headers

- `"anthropic-version": string`

  The version of the Claude API to use. Send an available version on every request. A request that sends any other value, including an empty one, returns a 400 error. This endpoint treats a request that omits this header as version `2023-06-01`; some other Compliance API endpoints return a 400 error instead.

  See [API versions](https://platform.claude.com/docs/en/api/versioning?sdk=http) for the available versions.

- `"x-api-key": optional string`

#### Example

```bash
curl https://api.anthropic.com/v1/compliance/apps/chats/generated-files/$CLAUDE_GEN_FILE_ID/content \
    -H 'anthropic-version: 2026-10-21' \
    -H "Authorization: Bearer $ANTHROPIC_COMPLIANCE_API_KEY"
```

## Compliance API › Apps › Projects

### List projects

**GET** `/v1/compliance/apps/projects`

Lists project metadata with filtering capabilities. Results
are sorted chronologically (time ascending) by created_at.

#### Query parameters

- `created_at: optional object`

  - `gt: optional string`

    Filter projects created after this time (RFC 3339 format). See `created_at.gte` for polling advice.

    format: date-time

  - `gte: optional string`

    Filter projects created at or after this time (RFC 3339 format). A newly created project can appear behind projects already returned, so when polling, start each window well before the previous poll began and deduplicate by `id`. A project can also join the list with earlier timestamps; omit the time filters to list those too.

    format: date-time

  - `lt: optional string`

    Filter projects created before this time (RFC 3339 format)

    format: date-time

  - `lte: optional string`

    Filter projects created at or before this time (RFC 3339 format)

    format: date-time

- `limit: optional number`

  Maximum results (default: 20, max: 100)

  default: 20, minimum: 1, maximum: 100

- `"organization_ids[]": optional array of string`

  Filter by organization IDs (accepts `org_...` or organization UUID). Enumerate IDs via `GET /v1/compliance/organizations`.

- `page: optional string`

  Opaque pagination token from a previous response's `next_page` field. Pass this to retrieve the next page of results. Clients should treat this value as an opaque string and not attempt to parse or interpret its contents, as the format may change without notice.

- `updated_at: optional object`

  - `gt: optional string`

    Filter projects updated after this time (RFC 3339 format)

    format: date-time

  - `gte: optional string`

    Filter projects updated at or after this time (RFC 3339 format)

    format: date-time

  - `lt: optional string`

    Filter projects updated before this time (RFC 3339 format)

    format: date-time

  - `lte: optional string`

    Filter projects updated at or before this time (RFC 3339 format)

    format: date-time

- `"user_ids[]": optional array of string`

  Filter by user IDs. Enumerate IDs via `GET /v1/compliance/organizations/{org_uuid}/users`.

#### Headers

- `"anthropic-version": string`

  The version of the Claude API to use. Send an available version on every request. A request that sends any other value, including an empty one, returns a 400 error. This endpoint treats a request that omits this header as version `2023-06-01`; some other Compliance API endpoints return a 400 error instead.

  See [API versions](https://platform.claude.com/docs/en/api/versioning?sdk=http) for the available versions.

- `"x-api-key": optional string`

#### Returns

- `data: array of object`

  List of projects sorted by creation date ascending. A page can hold fewer than `limit` projects, even none, while `has_more` is true.

  - `id: string`

    Project identifier. Opaque: more than one prefix is in use (`claude_proj_`, `chan_`), so compare identifiers as whole strings and read a project's kind from `is_coordinated`.

  - `created_at: string`

    Project creation timestamp

    format: date-time

  - `deleted_at: string or null`

    Timestamp when the project was deleted by an end user, or null otherwise. Always null when `is_coordinated` is true.

    format: date-time

  - `href: string or null`

    URL to view this project in claude.ai

  - `is_coordinated: boolean`

    If true, the project's conversations are remote sessions; if false, they are chats

  - `is_private: boolean`

    If false, the project is visible to all organization members; if true the project is accessible only to the creator and specified collaborators. Always true when `is_coordinated` is true.

  - `name: string`

    Project name

  - `organization_uuid: string`

    Organization UUID this project belongs to

  - `updated_at: string`

    Project last update timestamp. When `is_coordinated` is true, it moves only when the project's own record changes: a message in one of its sessions does not move it.

    format: date-time

  - `user: object or null`

    Project creator information, or null if the creator's account has been deleted or the creator is no longer a member of an organization the key may read

    - `id: string`

      User identifier (tagged ID)

    - `email_address: string`

      User's email address

  - `organization_id: string`

    **Deprecated**

    Organization identifier (tagged ID)

- `has_more: boolean`

  Whether more records exist beyond the current result set

- `next_page: string or null`

  Token to retrieve the next page. Use this as the 'page' parameter in your next request

#### Example

```bash
curl https://api.anthropic.com/v1/compliance/apps/projects \
    -H 'anthropic-version: 2026-10-21' \
    -H "Authorization: Bearer $ANTHROPIC_COMPLIANCE_API_KEY"
```

##### Response (200)

```json
{
  "data": [
    {
      "id": "claude_proj_abc123",
      "name": "Q4 Product Planning",
      "created_at": "2025-06-01T10:00:00Z",
      "updated_at": "2025-06-15T14:30:00Z",
      "is_private": true,
      "organization_id": "org_abc123",
      "organization_uuid": "abc12345-6789-0abc-def0-123456789abc",
      "user": {
        "id": "user_xyz456",
        "email_address": "user@example.com"
      },
      "href": "https://claude.ai/project/abcdef01-2345-6789-abcd-ef0123456789"
    }
  ],
  "has_more": true,
  "next_page": "page_eyJjcmVhdGVkX2F0IjoiMjAyNS0wNi0wMVQxMDowMDowMFoiLCJ1dWlkIjoiYWJjMTIzIn0="
}
```

### Get project details

**GET** `/v1/compliance/apps/projects/{project_id}`

Get detailed information for a specific project.

#### Path parameters

- `project_id: string`

  The project ID, as the list endpoint returns it (e.g., claude_proj_abc123)

#### Headers

- `"anthropic-version": string`

  The version of the Claude API to use. Send an available version on every request. A request that sends any other value, including an empty one, returns a 400 error. This endpoint treats a request that omits this header as version `2023-06-01`; some other Compliance API endpoints return a 400 error instead.

  See [API versions](https://platform.claude.com/docs/en/api/versioning?sdk=http) for the available versions.

- `"x-api-key": optional string`

#### Returns

- `id: string`

  Project identifier. Opaque: more than one prefix is in use (`claude_proj_`, `chan_`), so compare identifiers as whole strings and read a project's kind from `is_coordinated`.

- `attachments_count: number`

  Number of attachments contained within this project

- `chats_count: number`

  Number of conversations contained within this project: its chats or, when `is_coordinated` is true, its remote sessions, counted up to 5,000

- `created_at: string`

  Project creation timestamp

  format: date-time

- `deleted_at: string or null`

  Timestamp when the project was deleted by an end user, or null otherwise. Always null when `is_coordinated` is true.

  format: date-time

- `description: string`

  Project description

- `href: string or null`

  URL to view this project in claude.ai

- `instructions: string`

  Project's custom instructions / prompt

- `is_coordinated: boolean`

  If true, the project's conversations are remote sessions; if false, they are chats

- `is_private: boolean`

  If false, the project is visible to all organization members; if true the project is accessible only to the creator and specified collaborators. Always true when `is_coordinated` is true.

- `name: string`

  Project name

- `organization_uuid: string`

  Organization UUID this project belongs to

- `tags: map[string]`

  The project's tags, as each tag key's text mapped to its value's text. Empty when tags aren't served for the project, so empty doesn't always mean that it has none.

- `updated_at: string`

  Project last update timestamp. When `is_coordinated` is true, it moves only when the project's own record changes: a message in one of its sessions does not move it.

  format: date-time

- `user: object or null`

  Project creator information, or null if the creator's account has been deleted or the creator is no longer a member of an organization the key may read

  - `id: string`

    User identifier (tagged ID)

  - `email_address: string`

    User's email address

- `organization_id: string`

  **Deprecated**

  Organization identifier (tagged ID)

#### Example

```bash
curl https://api.anthropic.com/v1/compliance/apps/projects/$PROJECT_ID \
    -H 'anthropic-version: 2026-10-21' \
    -H "Authorization: Bearer $ANTHROPIC_COMPLIANCE_API_KEY"
```

##### Response (200)

```json
{
  "id": "claude_proj_01Nm7PqRsTuVwXyZaBcDeFgH",
  "attachments_count": 3,
  "chats_count": 14,
  "created_at": "2025-03-12T18:22:41.123456Z",
  "deleted_at": "2019-12-27T18:11:19.117Z",
  "description": "Planning and research for the Q3 launch",
  "href": "https://claude.ai/project/3c9d2e1f-7a6b-4c58-9d3e-2f1a7b6c5d48",
  "instructions": "Focus on concise, actionable answers.",
  "is_coordinated": true,
  "is_private": true,
  "name": "Q3 Product Launch",
  "organization_id": "org_015eofRkKpogX7uDKUyvBTph",
  "organization_uuid": "a1b2c3d4-e5f6-4789-a012-3456789abcde",
  "tags": {
    "cost_code": "CC-100"
  },
  "updated_at": "2025-03-14T09:05:17.456789Z",
  "user": {
    "id": "user_01WxYzAbCdEfGhJkMnPqRsTu",
    "email_address": "jane.doe@example.com"
  }
}
```

### Delete project

**DELETE** `/v1/compliance/apps/projects/{project_id}`

Delete a project for compliance purposes.

Hard-deletes the project and all its associated data including:

- All project documents and files
- All role assignments
- Knowledge base (if RAG is enabled)
- Sync sources

Project must have no attached chats - returns 409 if chats exist.

#### Path parameters

- `project_id: string`

  The project ID, as the list endpoint returns it (e.g., claude_proj_abc123)

#### Headers

- `"anthropic-version": string`

  The version of the Claude API to use. Send an available version on every request. A request that sends any other value, including an empty one, returns a 400 error. This endpoint treats a request that omits this header as version `2023-06-01`; some other Compliance API endpoints return a 400 error instead.

  See [API versions](https://platform.claude.com/docs/en/api/versioning?sdk=http) for the available versions.

- `"x-api-key": optional string`

#### Returns

- `type: optional "claude_project_deleted"`

  Constant string confirming deletion.

  default: claude_project_deleted

- `claude_project_id: string`

  The ID of the Claude project that was deleted

- `id: string`

  **Deprecated**: Use `claude_project_id` instead; `id` always has the same value.

  Use `claude_project_id` instead; it has the same value.

#### Example

```bash
curl https://api.anthropic.com/v1/compliance/apps/projects/$PROJECT_ID \
    -X DELETE \
    -H 'anthropic-version: 2026-10-21' \
    -H "Authorization: Bearer $ANTHROPIC_COMPLIANCE_API_KEY"
```

##### Response (200)

```json
{
  "id": "id",
  "claude_project_id": "claude_project_id",
  "type": "claude_project_deleted"
}
```

## Compliance API › Apps › Projects › Attachments

### List project attachments

**GET** `/v1/compliance/apps/projects/{project_id}/attachments`

List files and documents attached to a project.

List files and project documents attached to the project referenced by project_id.
This includes the IDs of attached files, and attached project documents.

The raw binary content of attached files can be downloaded using the
GET /v1/compliance/apps/chats/files/{claude_file_id}/content endpoint.

The text content of attached project documents can be fetched using the
GET /v1/compliance/apps/projects/documents/{claude_proj_doc_id} endpoint.

#### Path parameters

- `project_id: string`

  The project ID, as the list endpoint returns it (e.g., claude_proj_abc123)

#### Query parameters

- `limit: optional number`

  Maximum results (default: 20, max: 100)

  default: 20, minimum: 1, maximum: 100

- `page: optional string`

  Opaque pagination token from a previous response's `next_page` field. Pass this to retrieve the next page of results. Clients should treat this value as an opaque string and not attempt to parse or interpret its contents, as the format may change without notice.

#### Headers

- `"anthropic-version": string`

  The version of the Claude API to use. Send an available version on every request. A request that sends any other value, including an empty one, returns a 400 error. This endpoint treats a request that omits this header as version `2023-06-01`; some other Compliance API endpoints return a 400 error instead.

  See [API versions](https://platform.claude.com/docs/en/api/versioning?sdk=http) for the available versions.

- `"x-api-key": optional string`

#### Returns

- `data: array of ProjectFile or ProjectDoc`

  List of attachments sorted chronologically by created_at, tie break by id

  - `ProjectFile object`

    File attachment reference for compliance responses.

    - `type: "project_file"`

      Discriminator marking this as a binary file

      default: project_file

    - `id: string`

      File identifier (e.g., 'claude_file_abcd'). Opaque: in a project whose `is_coordinated` is true it starts with `claude_proj_file_`, and each save of the file gives it a new `id` and `created_at`, after which the old `id` is not found.

    - `created_at: string`

      Creation timestamp (RFC 3339 format)

      format: date-time

    - `filename: string`

      Display name of the file (e.g., 'document.pdf'). In a project whose `is_coordinated` is true, its path from the project's root.

    - `md5: string or null`

      Lowercase hex MD5 of the file's preferred downloadable variant, when recorded. Null otherwise. Use the per-file `/metadata` endpoint for the authoritative value.

    - `mime_type: string`

      MIME type of the file's preferred downloadable variant when one is recorded, else 'application/octet-stream'. Use the per-file `/metadata` endpoint for the authoritative value.

    - `size_bytes: number or null`

      Size in bytes of the file's preferred downloadable variant, when recorded. Null otherwise. Use the per-file `/metadata` endpoint for the authoritative value.

  - `ProjectDoc object`

    Project document attachment reference for compliance responses.

    - `type: "project_doc"`

      Discriminator marking this as a plain text document

      default: project_doc

    - `id: string`

      Project document identifier (e.g., 'claude_proj_doc_abcd')

    - `created_at: string`

      Creation timestamp (RFC 3339 format)

      format: date-time

    - `filename: string`

      Display name of the document (e.g., 'document.txt')

    - `mime_type: "text/plain"`

      MIME type of the project document, always set to plain text

      default: text/plain

    - `updated_at: string or null`

      Last-modified timestamp of the document. Reserved for future use — currently always null.

      format: date-time

- `has_more: boolean`

  Whether more records exist beyond the current result set

- `next_page: string or null`

  To get the next page, use the 'next_page' from the current response as the 'page' in your next request

#### Example

```bash
curl https://api.anthropic.com/v1/compliance/apps/projects/$PROJECT_ID/attachments \
    -H 'anthropic-version: 2026-10-21' \
    -H "Authorization: Bearer $ANTHROPIC_COMPLIANCE_API_KEY"
```

##### Response (200)

```json
{
  "data": [
    {
      "id": "id",
      "created_at": "2019-12-27T18:11:19.117Z",
      "filename": "filename",
      "md5": "md5",
      "mime_type": "mime_type",
      "size_bytes": 0,
      "type": "project_file"
    }
  ],
  "has_more": true,
  "next_page": "next_page"
}
```

## Compliance API › Apps › Projects › Collaborators

### List project collaborators

**GET** `/v1/compliance/apps/projects/{project_id}/collaborators`

List the users, groups, and organization-wide grants on a project.

Each entry represents one active role assignment on the project. Principals
are returned as a discriminated union on `type` — an individual user, an
RBAC group, the whole organization, or all holders of an organization-level
role.

#### Path parameters

- `project_id: string`

  The project ID, as the list endpoint returns it (e.g., claude_proj_abc123)

#### Query parameters

- `limit: optional number`

  Maximum results (default: 20, max: 100)

  default: 20, minimum: 1, maximum: 100

- `page: optional string`

  Opaque pagination token from a previous response's `next_page` field. Pass this to retrieve the next page of results. Clients should treat this value as an opaque string and not attempt to parse or interpret its contents, as the format may change without notice.

#### Headers

- `"anthropic-version": string`

  The version of the Claude API to use. Send an available version on every request. A request that sends any other value, including an empty one, returns a 400 error. This endpoint treats a request that omits this header as version `2023-06-01`; some other Compliance API endpoints return a 400 error instead.

  See [API versions](https://platform.claude.com/docs/en/api/versioning?sdk=http) for the available versions.

- `"x-api-key": optional string`

#### Returns

- `data: array of User or Group or Organization or OrganizationRole`

  List of collaborators sorted chronologically by granted_at, tie break by the underlying role-assignment UUID

  - `User object`

    An individual user granted a role on a project.

    - `type: "user"`

      Discriminator marking this as an individual user collaborator

      default: user

    - `granted_at: string`

      When this collaborator was granted access (RFC 3339 format)

      format: date-time

    - `role: "admin" or "editor" or "owner" or "viewer"`

      Role granted on the project

      - `"admin"`

      - `"editor"`

      - `"owner"`

      - `"viewer"`

    - `user_id: string or null`

      Identifier of the user granted access (tagged ID), or null if their account has since been deleted

  - `Group object`

    An RBAC group granted a role on a project.

    - `type: "group"`

      Discriminator marking this as a group collaborator

      default: group

    - `granted_at: string`

      When this collaborator was granted access (RFC 3339 format)

      format: date-time

    - `group_id: string`

      Identifier of the group granted access (tagged ID)

    - `role: "admin" or "editor" or "owner" or "viewer"`

      Role granted on the project

      - `"admin"`

      - `"editor"`

      - `"owner"`

      - `"viewer"`

  - `Organization object`

    An entire organization granted a role on a project.

    - `type: "organization"`

      Discriminator marking this as an organization-wide grant

      default: organization

    - `granted_at: string`

      When this collaborator was granted access (RFC 3339 format)

      format: date-time

    - `organization_uuid: string`

      UUID of the organization granted access

    - `role: "admin" or "editor" or "owner" or "viewer"`

      Role granted on the project

      - `"admin"`

      - `"editor"`

      - `"owner"`

      - `"viewer"`

  - `OrganizationRole object`

    All holders of an organization-level role granted a role on a project.

    - `type: "organization_role"`

      Discriminator marking this as a grant to all organization members holding a specific org-level role

      default: organization_role

    - `granted_at: string`

      When this collaborator was granted access (RFC 3339 format)

      format: date-time

    - `organization_role: string`

      The organization-level role whose holders are granted access

    - `role: "admin" or "editor" or "owner" or "viewer"`

      Role granted on the project

      - `"admin"`

      - `"editor"`

      - `"owner"`

      - `"viewer"`

- `has_more: boolean`

  Whether more records exist beyond the current result set

- `next_page: string or null`

  To get the next page, use the 'next_page' from the current response as the 'page' in your next request

#### Example

```bash
curl https://api.anthropic.com/v1/compliance/apps/projects/$PROJECT_ID/collaborators \
    -H 'anthropic-version: 2026-10-21' \
    -H "Authorization: Bearer $ANTHROPIC_COMPLIANCE_API_KEY"
```

##### Response (200)

```json
{
  "data": [
    {
      "granted_at": "2019-12-27T18:11:19.117Z",
      "role": "admin",
      "type": "user",
      "user_id": "user_id"
    }
  ],
  "has_more": true,
  "next_page": "next_page"
}
```

## Compliance API › Apps › Projects › Documents

### Get project document content

**GET** `/v1/compliance/apps/projects/documents/{document_id}`

Get detailed information for a specific project document.

#### Path parameters

- `document_id: string`

  The document ID (tagged ID, e.g., claude_proj_doc_abc123)

#### Headers

- `"anthropic-version": string`

  The version of the Claude API to use. Send an available version on every request. A request that sends any other value, including an empty one, returns a 400 error. This endpoint treats a request that omits this header as version `2023-06-01`; some other Compliance API endpoints return a 400 error instead.

  See [API versions](https://platform.claude.com/docs/en/api/versioning?sdk=http) for the available versions.

- `"x-api-key": optional string`

#### Returns

- `id: string`

  Project document identifier (tagged ID)

- `content: string`

  Document text content

- `created_at: string`

  Document creation timestamp

  format: date-time

- `filename: string`

  Document filename

- `user: object or null`

  Document creator information, or null if the creator's account has been deleted or the creator is no longer a member of an organization the key may read

  - `id: string`

    User identifier (tagged ID)

  - `email_address: string`

    User's email address

#### Example

```bash
curl https://api.anthropic.com/v1/compliance/apps/projects/documents/$DOCUMENT_ID \
    -H 'anthropic-version: 2026-10-21' \
    -H "Authorization: Bearer $ANTHROPIC_COMPLIANCE_API_KEY"
```

##### Response (200)

```json
{
  "id": "claude_proj_doc_01Qr8StUvWxYzAbCdEfGhJjK",
  "content": "# Design notes\n\n- Item one\n- Item two\n",
  "created_at": "2025-03-12T18:22:41.123456Z",
  "filename": "design-notes.txt",
  "user": {
    "id": "user_01WxYzAbCdEfGhJkMnPqRsTu",
    "email_address": "jane.doe@example.com"
  }
}
```

### Get project document metadata

**GET** `/v1/compliance/apps/projects/documents/{document_id}/metadata`

Returns metadata for a project document, without the content body.

Use the sibling `GET /v1/compliance/apps/projects/documents/{document_id}`
endpoint to fetch the document text. The `md5` and `size_bytes`
fields here are computed over the UTF-8 encoding of that text, so a DLP
consumer can dedupe or match hashes without downloading every document.

#### Path parameters

- `document_id: string`

  The document ID (tagged ID, e.g., claude_proj_doc_abc123)

#### Headers

- `"anthropic-version": string`

  The version of the Claude API to use. Send an available version on every request. A request that sends any other value, including an empty one, returns a 400 error. This endpoint treats a request that omits this header as version `2023-06-01`; some other Compliance API endpoints return a 400 error instead.

  See [API versions](https://platform.claude.com/docs/en/api/versioning?sdk=http) for the available versions.

- `"x-api-key": optional string`

#### Returns

- `id: string`

  Project document identifier (tagged ID)

- `claude_project_id: string`

  The project this document belongs to

- `created_at: string`

  Document creation timestamp

  format: date-time

- `filename: string`

  Document filename

- `md5: string`

  Lowercase hex MD5 of the document content (UTF-8 encoded). Matches the `content` field returned by the sibling content endpoint.

- `mime_type: "text/plain"`

  MIME type of the document content, always plain text

  default: text/plain

- `size_bytes: number`

  Size in bytes of the document content (UTF-8 encoded)

- `user: object or null`

  Document creator information, or null if the creator's account has been deleted or the creator is no longer a member of an organization the key may read

  - `id: string`

    User identifier (tagged ID)

  - `email_address: string`

    User's email address

#### Example

```bash
curl https://api.anthropic.com/v1/compliance/apps/projects/documents/$DOCUMENT_ID/metadata \
    -H 'anthropic-version: 2026-10-21' \
    -H "Authorization: Bearer $ANTHROPIC_COMPLIANCE_API_KEY"
```

##### Response (200)

```json
{
  "id": "id",
  "claude_project_id": "claude_project_id",
  "created_at": "2019-12-27T18:11:19.117Z",
  "filename": "filename",
  "md5": "md5",
  "mime_type": "text/plain",
  "size_bytes": 0,
  "user": {
    "id": "user_01WxYzAbCdEfGhJkMnPqRsTu",
    "email_address": "jane.doe@example.com"
  }
}
```

### Delete project document

**DELETE** `/v1/compliance/apps/projects/documents/{document_id}`

Delete a project document for compliance purposes.

Hard-deletes the project document permanently.

#### Path parameters

- `document_id: string`

  The document ID (tagged ID, e.g., claude_proj_doc_abc123)

#### Headers

- `"anthropic-version": string`

  The version of the Claude API to use. Send an available version on every request. A request that sends any other value, including an empty one, returns a 400 error. This endpoint treats a request that omits this header as version `2023-06-01`; some other Compliance API endpoints return a 400 error instead.

  See [API versions](https://platform.claude.com/docs/en/api/versioning?sdk=http) for the available versions.

- `"x-api-key": optional string`

#### Returns

- `type: "claude_project_document_deleted"`

  Constant string confirming deletion.

  default: claude_project_document_deleted

- `claude_project_document_id: string`

  The ID of the project document that was deleted

- `id: string`

  **Deprecated**: Use `claude_project_document_id` instead; `id` always has the same value.

  Use `claude_project_document_id` instead; it has the same value.

#### Example

```bash
curl https://api.anthropic.com/v1/compliance/apps/projects/documents/$DOCUMENT_ID \
    -X DELETE \
    -H 'anthropic-version: 2026-10-21' \
    -H "Authorization: Bearer $ANTHROPIC_COMPLIANCE_API_KEY"
```

##### Response (200)

```json
{
  "id": "id",
  "claude_project_document_id": "claude_project_document_id",
  "type": "claude_project_document_deleted"
}
```

## Compliance API › Apps › Artifacts

### Get artifact metadata

**GET** `/v1/compliance/apps/artifacts/{artifact_version_id}`

Returns metadata for an artifact version, without the content body.

Use the sibling `/content` endpoint to fetch the artifact text. The
`md5` and `size_bytes` fields here are computed over the UTF-8
encoding of that text, so a DLP consumer can dedupe or match hashes
without downloading every artifact.

#### Path parameters

- `artifact_version_id: string`

  The artifact version ID (tagged ID, e.g., claude_artifact_version_abc123)

#### Headers

- `"anthropic-version": string`

  The version of the Claude API to use. Send an available version on every request. A request that sends any other value, including an empty one, returns a 400 error. This endpoint treats a request that omits this header as version `2023-06-01`; some other Compliance API endpoints return a 400 error instead.

  See [API versions](https://platform.claude.com/docs/en/api/versioning?sdk=http) for the available versions.

- `"x-api-key": optional string`

#### Returns

- `id: string`

  Artifact ID e.g. 'claude_artifact_abc123'

- `artifact_type: string or null`

  MIME-like artifact type e.g. 'application/vnd.ant.code'

- `claude_chat_id: string`

  The chat this artifact belongs to

- `created_at: string`

  Artifact version creation timestamp

  format: date-time

- `md5: string`

  Lowercase hex MD5 of the artifact content (UTF-8 encoded). Matches the `content` field returned by the sibling `/content` endpoint.

- `size_bytes: number`

  Size in bytes of the artifact content (UTF-8 encoded)

- `title: string or null`

  Artifact title

- `version_id: string`

  Artifact version ID e.g. 'claude_artifact_version_abc123'

#### Example

```bash
curl https://api.anthropic.com/v1/compliance/apps/artifacts/$ARTIFACT_VERSION_ID \
    -H 'anthropic-version: 2026-10-21' \
    -H "Authorization: Bearer $ANTHROPIC_COMPLIANCE_API_KEY"
```

##### Response (200)

```json
{
  "id": "id",
  "artifact_type": "artifact_type",
  "claude_chat_id": "claude_chat_id",
  "created_at": "2019-12-27T18:11:19.117Z",
  "md5": "md5",
  "size_bytes": 0,
  "title": "title",
  "version_id": "version_id"
}
```

### Download artifact content

**GET** `/v1/compliance/apps/artifacts/{artifact_version_id}/content`

Download the content of an artifact version for compliance purposes.

Returns the full text content of the artifact version.

#### Path parameters

- `artifact_version_id: string`

  The artifact version ID (tagged ID, e.g., claude_artifact_version_abc123)

#### Headers

- `"anthropic-version": string`

  The version of the Claude API to use. Send an available version on every request. A request that sends any other value, including an empty one, returns a 400 error. This endpoint treats a request that omits this header as version `2023-06-01`; some other Compliance API endpoints return a 400 error instead.

  See [API versions](https://platform.claude.com/docs/en/api/versioning?sdk=http) for the available versions.

- `"x-api-key": optional string`

#### Example

```bash
curl https://api.anthropic.com/v1/compliance/apps/artifacts/$ARTIFACT_VERSION_ID/content \
    -H 'anthropic-version: 2026-10-21' \
    -H "Authorization: Bearer $ANTHROPIC_COMPLIANCE_API_KEY"
```

## Compliance API › Apps › Sessions › Local

### List local sessions

**GET** `/v1/compliance/apps/sessions/local`

List local sessions across the organizations the key may read.

Results are ordered by `created_at` descending. Pagination is
forward-only via `next_page`; there is no reverse cursor.

#### Query parameters

- `created_at: optional object`

  - `gt: optional string`

    Only return sessions whose first inference call is strictly after this time (RFC 3339; a UTC offset is required).

    format: date-time

  - `gte: optional string`

    Only return sessions whose first inference call is at or after this time (RFC 3339; a UTC offset is required).

    format: date-time

  - `lt: optional string`

    Only return sessions whose first inference call is strictly before this time (RFC 3339; a UTC offset is required).

    format: date-time

  - `lte: optional string`

    Only return sessions whose first inference call is at or before this time (RFC 3339; a UTC offset is required).

    format: date-time

- `limit: optional number`

  Maximum results (default: 100, max: 500)

  default: 100, minimum: 1, maximum: 500

- `page: optional string`

  Opaque pagination token from a previous response's `next_page` field. Pass this to retrieve the next page of results. Clients should treat this value as an opaque string and not attempt to parse or interpret its contents, as the format may change without notice.

- `updated_at: optional object`

  - `gte: optional string`

    Only return sessions whose last inference call is at or after this time (RFC 3339; a UTC offset is required). Combines with the `created_at` filters and does not change the ordering or pagination. Use it to poll for sessions that have been active since a previous pass — a session that becomes active later can only enter the result, never leave it.

    format: date-time

#### Headers

- `"anthropic-version": string`

  The version of the Claude API to use. Send an available version on every request. A request that sends any other value, including an empty one, returns a 400 error. This endpoint treats a request that omits this header as version `2023-06-01`; some other Compliance API endpoints return a 400 error instead.

  See [API versions](https://platform.claude.com/docs/en/api/versioning?sdk=http) for the available versions.

- `"x-api-key": optional string`

#### Returns

- `data: array of object`

  Page of local sessions, ordered by `created_at` descending; ties are broken by a fixed server-side order. `updated_at` never participates in the ordering; the `updated_at.gte` query parameter filters on it without changing the order or the pagination cursor.

  - `type: "compliance_local_session"`

    default: compliance_local_session

  - `id: string`

    Local session identifier, prefixed `clls_`. Unique within the parent organization. Treat as an opaque string; the format may change without notice.

  - `created_at: string`

    Timestamp of the session's first retained inference call (RFC 3339, UTC). When a session's activity spans the child organization's retention boundary, calls older than the boundary are no longer reflected, so this value is the timestamp of the earliest retained call: always strictly after the boundary, never the boundary itself.

    format: date-time

  - `organization_uuid: string`

    UUID of the child organization the session belongs to

  - `product_surface: string or null`

    The product the session ran in: `cowork` (Cowork in Claude Desktop on the user's machine); `claude_code` (Claude Code); `claude_science` (Claude Science); `claude_in_chrome` (the Claude in Chrome browser extension's built-in chat); `office_agents/excel`, `office_agents/powerpoint`, `office_agents/word` or `office_agents/outlook` (Claude for Microsoft 365, by app); `office_agents/google_docs`, `office_agents/google_sheets` or `office_agents/google_slides` (the Claude add-ins for Google Docs, Google Sheets, and Google Slides, by app); or `office_agents` alone (Claude for Microsoft 365 or one of the Google add-ins, app not identified). New values appear as coverage expands; treat unrecognized values as opaque. `null` when the surface was not recorded.

  - `tags: map[string]`

    The tags that the session's latest retained inference call was sent with, as each tag key's text mapped to its value's text. A tag change shows after the session's next call. Empty when that call had no tags, such as one made in a project, or when the organization's tags aren't served.

  - `truncated: boolean`

    True when the session has more inference calls than the service can return for one session (100,000). The messages endpoint then returns only the session's earliest calls, up to that many, and ends before the session does; `updated_at` is a lower bound on the latest call and can differ between the list and retrieve endpoints. False for every session within that bound.

    default: false

  - `updated_at: string`

    Timestamp of the session's last retained inference call (RFC 3339, UTC). Always at or after `created_at`. When a session's activity spans the child organization's retention boundary, calls older than the boundary are no longer reflected — but because retention removes only the oldest calls, this value (unlike `created_at`) is unaffected until the entire session has aged out. On the list endpoint this value is a lower bound: for a session still active at a page boundary or the upper end of a `created_at` window it can momentarily lag the session's true last activity. Retrieving the session, or its messages, always reflects the exact latest retained call.

    format: date-time

  - `user: object`

    The authenticated user at the time of the session. Always set; `user.id` is always populated. `user.email_address` is null when the user's account has been deleted or the user is no longer a member of an organization the key may read.

    - `id: string`

      User identifier (tagged ID, prefixed `user_`). Always set, so attribution survives after the user's account is deleted or the user leaves the organizations the key may read.

    - `email_address: string or null`

      User's email address. Null when the user's account has been deleted or the user is no longer a member of an organization the key may read. The messages endpoint does not resolve email addresses; this field is always null there.

  - `workspace_id: string or null`

    Workspace identifier (tagged ID, prefixed `wrkspc_`). Null for sessions not attributed to a workspace.

- `next_page: string or null`

  Opaque pagination cursor (prefixed `page_`) for the next page. Null when there is no further page. Treat as an opaque string; the format may change without notice.

#### Example

```bash
curl https://api.anthropic.com/v1/compliance/apps/sessions/local \
    -H 'anthropic-version: 2026-10-21' \
    -H "Authorization: Bearer $ANTHROPIC_COMPLIANCE_API_KEY"
```

##### Response (200)

```json
{
  "data": [
    {
      "type": "compliance_local_session",
      "id": "clls_eyJ2IjoxLCJvIjoiOWEx…",
      "organization_uuid": "9a1e0000-0000-0000-0000-000000000000",
      "workspace_id": "wrkspc_01SvYKoWVRVHoEbwESNvzYdR",
      "user": {
        "id": "user_01GpKpLmNoPqRsTuVwXyZaBc",
        "email_address": "engineer@example.com"
      },
      "product_surface": "cowork",
      "created_at": "2026-07-09T14:02:11Z",
      "updated_at": "2026-07-09T15:47:33Z"
    }
  ]
}
```

### Retrieve a local session

**GET** `/v1/compliance/apps/sessions/local/{local_session_id}`

Retrieve one local session.

The response is the same session object the list endpoint returns,
with `user.email_address` resolved the same way. Retention is
enforced when the response is served: a session whose every
inference call has aged out returns 404.

#### Path parameters

- `local_session_id: string`

#### Headers

- `"anthropic-version": string`

  The version of the Claude API to use. Send an available version on every request. A request that sends any other value, including an empty one, returns a 400 error. This endpoint treats a request that omits this header as version `2023-06-01`; some other Compliance API endpoints return a 400 error instead.

  See [API versions](https://platform.claude.com/docs/en/api/versioning?sdk=http) for the available versions.

- `"x-api-key": optional string`

#### Returns

- `type: "compliance_local_session"`

  default: compliance_local_session

- `id: string`

  Local session identifier, prefixed `clls_`. Unique within the parent organization. Treat as an opaque string; the format may change without notice.

- `created_at: string`

  Timestamp of the session's first retained inference call (RFC 3339, UTC). When a session's activity spans the child organization's retention boundary, calls older than the boundary are no longer reflected, so this value is the timestamp of the earliest retained call: always strictly after the boundary, never the boundary itself.

  format: date-time

- `organization_uuid: string`

  UUID of the child organization the session belongs to

- `product_surface: string or null`

  The product the session ran in: `cowork` (Cowork in Claude Desktop on the user's machine); `claude_code` (Claude Code); `claude_science` (Claude Science); `claude_in_chrome` (the Claude in Chrome browser extension's built-in chat); `office_agents/excel`, `office_agents/powerpoint`, `office_agents/word` or `office_agents/outlook` (Claude for Microsoft 365, by app); `office_agents/google_docs`, `office_agents/google_sheets` or `office_agents/google_slides` (the Claude add-ins for Google Docs, Google Sheets, and Google Slides, by app); or `office_agents` alone (Claude for Microsoft 365 or one of the Google add-ins, app not identified). New values appear as coverage expands; treat unrecognized values as opaque. `null` when the surface was not recorded.

- `tags: map[string]`

  The tags that the session's latest retained inference call was sent with, as each tag key's text mapped to its value's text. A tag change shows after the session's next call. Empty when that call had no tags, such as one made in a project, or when the organization's tags aren't served.

- `truncated: boolean`

  True when the session has more inference calls than the service can return for one session (100,000). The messages endpoint then returns only the session's earliest calls, up to that many, and ends before the session does; `updated_at` is a lower bound on the latest call and can differ between the list and retrieve endpoints. False for every session within that bound.

  default: false

- `updated_at: string`

  Timestamp of the session's last retained inference call (RFC 3339, UTC). Always at or after `created_at`. When a session's activity spans the child organization's retention boundary, calls older than the boundary are no longer reflected — but because retention removes only the oldest calls, this value (unlike `created_at`) is unaffected until the entire session has aged out. On the list endpoint this value is a lower bound: for a session still active at a page boundary or the upper end of a `created_at` window it can momentarily lag the session's true last activity. Retrieving the session, or its messages, always reflects the exact latest retained call.

  format: date-time

- `user: object`

  The authenticated user at the time of the session. Always set; `user.id` is always populated. `user.email_address` is null when the user's account has been deleted or the user is no longer a member of an organization the key may read.

  - `id: string`

    User identifier (tagged ID, prefixed `user_`). Always set, so attribution survives after the user's account is deleted or the user leaves the organizations the key may read.

  - `email_address: string or null`

    User's email address. Null when the user's account has been deleted or the user is no longer a member of an organization the key may read. The messages endpoint does not resolve email addresses; this field is always null there.

- `workspace_id: string or null`

  Workspace identifier (tagged ID, prefixed `wrkspc_`). Null for sessions not attributed to a workspace.

#### Example

```bash
curl https://api.anthropic.com/v1/compliance/apps/sessions/local/$LOCAL_SESSION_ID \
    -H 'anthropic-version: 2026-10-21' \
    -H "Authorization: Bearer $ANTHROPIC_COMPLIANCE_API_KEY"
```

##### Response (200)

```json
{
  "type": "compliance_local_session",
  "id": "clls_eyJ2IjoxLCJvIjoiOWEx…",
  "organization_uuid": "9a1e0000-0000-0000-0000-000000000000",
  "workspace_id": "wrkspc_01SvYKoWVRVHoEbwESNvzYdR",
  "user": {
    "id": "user_01GpKpLmNoPqRsTuVwXyZaBc",
    "email_address": "engineer@example.com"
  },
  "product_surface": "cowork",
  "created_at": "2026-07-09T14:02:11Z",
  "updated_at": "2026-07-09T15:47:33Z"
}
```

## Compliance API › Apps › Sessions › Local › Messages

### Retrieve local session messages

**GET** `/v1/compliance/apps/sessions/local/{local_session_id}/messages`

Read one local session's transcript, oldest-first by default.

Retention is enforced read-side: turns at or before the child
organization's retention boundary are never returned; a session
that straddles the boundary carries one leading
`content_unavailable` placeholder (`reason: "retention_elapsed"`)
in their place. The boundary is pinned on the walk's first page and
honored for 24 hours: a cursor older than that is rejected with an
explicit 400; restart the walk to read under the current boundary.

On a very large session, some pages are too large to read and return a
400; retrying does not help. If the request used `order=desc`, read the
session oldest first from its first page instead (omit `order` and
`page`, then follow `next_page`). Rarely, an oldest-first page returns
this 400 too; contact Anthropic support and quote the `request-id`
response header.

#### Path parameters

- `local_session_id: string`

#### Query parameters

- `limit: optional number`

  Maximum results (default: 100, max: 1000)

  default: 100, minimum: 1, maximum: 1000

- `order: optional "asc" or "desc"`

  Sort direction. `asc` (oldest-first, default) or `desc`. On very large sessions some pages are too large to read and return a 400, far more often with `desc`; read those sessions with `asc`, starting again from the first page.

  default: asc

  - `"asc"`

  - `"desc"`

- `page: optional string`

  Opaque pagination token from a previous response's `next_page` field. Pass this to retrieve the next page of results. Clients should treat this value as an opaque string and not attempt to parse or interpret its contents, as the format may change without notice.

- `tool_result_max_bytes: optional number`

  Truncate each text item inside a tool result to at most this many bytes (cut on a code-point boundary). Pass `-1` to request the server maximum (approximately 1 MiB); larger values are clamped to it. `0` is not a valid value.

  default: 10000, minimum: -1, maximum: 2147483647

- `tool_use_input_max_bytes: optional number`

  Truncate each tool-use input to at most this many bytes (cut on a code-point boundary so the result is valid UTF-8). Pass `-1` to request the server maximum (approximately 1 MiB); larger values are clamped to it. `0` is not a valid value.

  default: 10000, minimum: -1, maximum: 2147483647

#### Headers

- `"anthropic-version": string`

  The version of the Claude API to use. Send an available version on every request. A request that sends any other value, including an empty one, returns a 400 error. This endpoint treats a request that omits this header as version `2023-06-01`; some other Compliance API endpoints return a 400 error instead.

  See [API versions](https://platform.claude.com/docs/en/api/versioning?sdk=http) for the available versions.

- `"x-api-key": optional string`

#### Returns

- `data: array of object`

  Transcript turns for this page, in call order: oldest call first by default, newest call first with `order=desc`. The messages of one call carry the call's timestamp and follow each other in transcript order; a page boundary can fall between them.

  - `type: "compliance_local_session_message"`

    default: compliance_local_session_message

  - `id: string`

    Message identifier, prefixed `clsm_`. Stable for as long as the message's turn is retained: identifiers of retained turns do not change as older turns age out of the organization's retention period. The `retention_elapsed` placeholder's identifier is distinct from every retained turn's and changes only when further turns age out.

  - `content: array of Text or ToolUse or ToolResult`

    Content blocks within the message, discriminated on `type` (`text` / `tool_use` / `tool_result`: the same discriminator values as the claude.ai chat-messages endpoint; the tool variants omit `integration_name` and `mcp_server_url`, and `text` carries `truncated`). Extended-thinking content is never included. The request's `system` field is never included; a presence-only marker message is emitted when it was set. The request's `tools[]` definitions are never included as transcript messages. Project-level instructions (such as CLAUDE.md files) appear in the message stream as a user-role context block and are included. Empty when `provenance.type` is `content_unavailable`.

    - `Text object`

      Text content block.

      - `type: "text"`

        default: text

      - `text: string`

        Text content from the user or the assistant

      - `truncated: boolean`

        True when `text` was shortened by the server's fixed per-string bound (approximately 1 MiB), or when ancillary content the block carried (such as citations) was omitted, or when this block stands in for a non-text block whose content is not shown, or when it is an explanatory marker the server inserted (its text enclosed in square brackets, e.g. prefacing client-asserted history). There is no request parameter that raises the per-string bound.

        default: false

    - `ToolUse object`

      Tool invocation requested by the assistant.

      - `type: "tool_use"`

        default: tool_use

      - `id: string or null`

        Tool-use ID, e.g. 'toolu_01AbC...'

      - `input: string`

        Arguments passed to the tool, as a JSON-encoded string. May be shortened (see the `truncated` field); a truncated value is cut mid-document and is not valid JSON.

      - `name: string`

        Name of the tool invoked

      - `truncated: boolean`

        True when `input` was shortened. Pass `tool_use_input_max_bytes=-1` to request the server maximum.

        default: false

    - `ToolResult object`

      Result returned by a tool invocation.

      - `type: "tool_result"`

        default: tool_result

      - `content: array of object`

        Text content returned by the tool. Non-text item types are omitted and signalled via `truncated` with an in-band item-count marker.

        - `type: "text"`

          default: text

        - `text: string`

          Text returned by the tool

      - `is_error: boolean`

        True when the tool reported an error

      - `name: string`

        Name of the tool that produced this result

      - `tool_use_id: string or null`

        ID of the tool_use block this result responds to

      - `truncated: boolean`

        True when one or more text items in `content` were shortened or non-text items were omitted. Pass `tool_result_max_bytes=-1` to request the server maximum.

        default: false

  - `created_at: string`

    When the message was recorded (RFC 3339, UTC)

    format: date-time

  - `model: string or null`

    The model that served this assistant turn, as reported in the `model` field of the underlying Messages API response. Null on user messages and on any assistant message whose `provenance` is set: client-asserted history and synthetic markers were not produced by a model during this session, and for unavailable content the serving model is not known.

  - `provenance: ContentUnavailable or ClientAsserted or SyntheticMarker or null`

    Where this turn's content came from, discriminated on `type`. Null (the common case) means verified content: on an assistant message, content Claude produced during this session; on a user message, content the client sent in a user turn, not necessarily written by a person. `content_unavailable`: the turn's content cannot be returned and `content` is empty; `reason` says why. `client_asserted`: assistant content the client supplied as conversation history; `content` shows what the model received but its authorship is not verified; never on user-role messages. `synthetic_marker`: a transcript marker the endpoint generated rather than content either party sent during the session. Both `client_asserted` and `synthetic_marker` can result from normal request or client processing, not only client modification. Callers should tolerate unrecognized `type` values.

    - `ContentUnavailable object`

      The turn's content cannot be returned; `content` is empty.

      - `type: "content_unavailable"`

        default: content_unavailable

      - `reason: string`

        Why this turn's content cannot be returned, e.g. `not_captured` (the content was not captured for compliance retrieval), `client_aborted` (the client closed the connection or cancelled the request before the response completed, so the response was not captured for this turn; any partial output already streamed to the client is not included; assistant-role turns only), `cmek_key_revoked` (the content is encrypted under the organization's customer-managed key and that key is unavailable), `retention_elapsed` (the content lies past the organization's retention boundary; on the placeholder standing in for every pre-boundary turn), `oversize` (the message exceeds the server's per-message size bound even after per-block truncation), or `not_yet_available` (the turn was recorded less than about four hours ago and storage did not return its content, for example because it has not arrived yet). Callers should tolerate unrecognized values. The content of a `not_yet_available` turn is not guaranteed to arrive: a later read may return its content or a different reason, and a turn still missing after about four hours reads `not_captured`. To check again, read the session again from its first page; a page cursor you already hold may not return this turn again. When the content arrives, its messages can have different `id`s from this placeholder. `not_captured` is not proof that no record was stored: content that the storage layer's access policies withhold also reads `not_captured`, or `not_yet_available` while the turn is recent.

    - `ClientAsserted object`

      Assistant content the client supplied as conversation history
      rather than produced by Claude during this session. `content` shows
      what the model received but its authorship is not verified; this can
      result from normal request or client processing, not only client
      modification. Never on user-role messages.

      - `type: "client_asserted"`

        default: client_asserted

    - `SyntheticMarker object`

      A transcript marker generated by the endpoint rather than sent by
      either party during the session. Marker messages indicate that the
      prompt history diverged from what was captured, that the request's
      `system` field was present but is not shown, or that earlier turns
      that a request re-sent as history were withheld because they cannot
      be dated against the child organization's data-retention period
      (only for organizations with a finite retention period; the request's
      new user input after its last assistant turn is not affected). The
      marker's text names the cause. Markers that report a mismatch with
      captured history can result from normal request or client processing,
      not only client modification.

      - `type: "synthetic_marker"`

        default: synthetic_marker

  - `role: "assistant" or "user"`

    Message role (`user` or `assistant`)

    - `"assistant"`

    - `"user"`

- `next_page: string or null`

  Opaque pagination cursor (prefixed `page_`) for the next page. Null when there is no further page. Treat as an opaque string; the format may change without notice.

- `session: object`

  The local session the messages belong to. `user.email_address` is always null on this endpoint; the messages endpoint does not resolve email addresses.

  - `type: "compliance_local_session"`

    default: compliance_local_session

  - `id: string`

    Local session identifier, prefixed `clls_`. Unique within the parent organization. Treat as an opaque string; the format may change without notice.

  - `created_at: string`

    Timestamp of the session's first retained inference call (RFC 3339, UTC). When a session's activity spans the child organization's retention boundary, calls older than the boundary are no longer reflected, so this value is the timestamp of the earliest retained call: always strictly after the boundary, never the boundary itself.

    format: date-time

  - `organization_uuid: string`

    UUID of the child organization the session belongs to

  - `product_surface: string or null`

    The product the session ran in: `cowork` (Cowork in Claude Desktop on the user's machine); `claude_code` (Claude Code); `claude_science` (Claude Science); `claude_in_chrome` (the Claude in Chrome browser extension's built-in chat); `office_agents/excel`, `office_agents/powerpoint`, `office_agents/word` or `office_agents/outlook` (Claude for Microsoft 365, by app); `office_agents/google_docs`, `office_agents/google_sheets` or `office_agents/google_slides` (the Claude add-ins for Google Docs, Google Sheets, and Google Slides, by app); or `office_agents` alone (Claude for Microsoft 365 or one of the Google add-ins, app not identified). New values appear as coverage expands; treat unrecognized values as opaque. `null` when the surface was not recorded.

  - `tags: map[string]`

    The tags that the session's latest retained inference call was sent with, as each tag key's text mapped to its value's text. A tag change shows after the session's next call. Empty when that call had no tags, such as one made in a project, or when the organization's tags aren't served.

  - `truncated: boolean`

    True when the session has more inference calls than the service can return for one session (100,000). The messages endpoint then returns only the session's earliest calls, up to that many, and ends before the session does; `updated_at` is a lower bound on the latest call and can differ between the list and retrieve endpoints. False for every session within that bound.

    default: false

  - `updated_at: string`

    Timestamp of the session's last retained inference call (RFC 3339, UTC). Always at or after `created_at`. When a session's activity spans the child organization's retention boundary, calls older than the boundary are no longer reflected — but because retention removes only the oldest calls, this value (unlike `created_at`) is unaffected until the entire session has aged out. On the list endpoint this value is a lower bound: for a session still active at a page boundary or the upper end of a `created_at` window it can momentarily lag the session's true last activity. Retrieving the session, or its messages, always reflects the exact latest retained call.

    format: date-time

  - `user: object`

    The authenticated user at the time of the session. Always set; `user.id` is always populated. `user.email_address` is null when the user's account has been deleted or the user is no longer a member of an organization the key may read.

    - `id: string`

      User identifier (tagged ID, prefixed `user_`). Always set, so attribution survives after the user's account is deleted or the user leaves the organizations the key may read.

    - `email_address: string or null`

      User's email address. Null when the user's account has been deleted or the user is no longer a member of an organization the key may read. The messages endpoint does not resolve email addresses; this field is always null there.

  - `workspace_id: string or null`

    Workspace identifier (tagged ID, prefixed `wrkspc_`). Null for sessions not attributed to a workspace.

#### Example

```bash
curl https://api.anthropic.com/v1/compliance/apps/sessions/local/$LOCAL_SESSION_ID/messages \
    -H 'anthropic-version: 2026-10-21' \
    -H "Authorization: Bearer $ANTHROPIC_COMPLIANCE_API_KEY"
```

##### Response (200)

```json
{
  "data": [
    {
      "id": "clsm_eyJ2IjoxLCJsIjoi…",
      "content": [
        {
          "text": "text",
          "truncated": true,
          "type": "text"
        }
      ],
      "created_at": "2025-03-12T18:22:41.123456Z",
      "model": "claude-opus-5",
      "provenance": null,
      "role": "assistant",
      "type": "compliance_local_session_message"
    }
  ],
  "next_page": "page_eyJ2IjoxLCJmIjoibSIs…",
  "session": {
    "id": "clls_eyJ2IjoxLCJvIjoiOWEx…",
    "created_at": "2025-03-12T18:22:41.123456Z",
    "organization_uuid": "a1b2c3d4-e5f6-4789-a012-3456789abcde",
    "product_surface": "cowork",
    "tags": {
      "foo": "string"
    },
    "truncated": true,
    "type": "compliance_local_session",
    "updated_at": "2025-03-12T18:22:41.123456Z",
    "user": {
      "id": "user_01WxYzAbCdEfGhJkMnPqRsTu",
      "email_address": "jane.doe@example.com"
    },
    "workspace_id": "wrkspc_01SvYKoWVRVHoEbwESNvzYdR"
  }
}
```

## Compliance API › Apps › Sessions › Remote

### List remote sessions

**GET** `/v1/compliance/apps/sessions/remote`

List remote sessions (Cowork sessions that run in Anthropic-managed
cloud environments) across the organizations the key may read.

Each entry carries session metadata only; retrieve a session's
transcript from the messages endpoint. By default the list spans every
such organization; pass up to 500 `organization_ids[]` values to
narrow it. Pass 1 to 10 `user_ids[]` values to scope the
list to specific users: that filter matches the session's owning user,
so agent-owned sessions are excluded whenever it is set. Bound results
in time with the `created_at` range parameters (`created_at.gte`,
`created_at.gt`, `created_at.lt`, `created_at.lte`; RFC 3339). To list
the sessions with transcript activity since a time, use
`order_by=updated_at` with `updated_at.gte` or `updated_at.gt`.

Results are sorted newest first by `created_at`, or, with
`order_by=updated_at`, least recently active first, with at most `limit`
sessions per page (default 100, maximum 500). Pagination is
forward-only: pass the response's `next_page` value back as `page` to
retrieve the next page, and stop when `next_page` is null.

Returns 403 with the `error_code` `organization_compliance_restricted` in
`error.details` when an organization the request covers, or the key's own
organization, has compliance settings that do not allow its remote
sessions to be listed through the Compliance API. No sessions are
returned, and the error does not say which organization it is.

#### Query parameters

- `created_at: optional object`

  - `gt: optional string`

    Filter remote sessions created after this time (RFC 3339 format). See `created_at.gte` for polling advice.

    format: date-time

  - `gte: optional string`

    Filter remote sessions created at or after this time (RFC 3339 format). A session can join the list some time after its `created_at`, behind sessions already returned, so when polling, start each window well before the previous poll began and deduplicate by `id`. An overlap does not cover every such session; omit the time filters to list those too.

    format: date-time

  - `lt: optional string`

    Filter remote sessions created before this time (RFC 3339 format)

    format: date-time

  - `lte: optional string`

    Filter remote sessions created at or before this time (RFC 3339 format)

    format: date-time

- `limit: optional number`

  Maximum results (default: 100, max: 500)

  default: 100, minimum: 1, maximum: 500

- `order_by: optional "created_at" or "updated_at"`

  Sort key. `created_at` (default) lists the newest sessions first. `updated_at` lists the least recently active first. It requires `updated_at.gte` or `updated_at.gt` on every page, within the last 30 days on the first, and allows no other filter except `organization_ids[]`.

  default: created_at

  - `"created_at"`

  - `"updated_at"`

- `"organization_ids[]": optional array of string`

  Filter to specific child organization identifiers. Omit to enumerate every child organization the key may read.

  maxItems: 500

- `page: optional string`

  Opaque pagination token from a previous response's `next_page` field. Pass this to retrieve the next page of results. Clients should treat this value as an opaque string and not attempt to parse or interpret its contents, as the format may change without notice.

- `"project_ids[]": optional array of string`

  Filter to the sessions of up to 10 projects. Takes only the ID of a project whose `is_coordinated` is true; any other project's ID is a 400. Also a 400 when the projects hold more than 5,000 sessions between them. Requires exactly one organization; cannot be combined with `user_ids[]`.

  maxItems: 10

- `updated_at: optional object`

  - `gt: optional string`

    Filter to sessions with transcript activity after this time, or shortly before it (RFC 3339 format). Requires `order_by=updated_at`.

    format: date-time

  - `gte: optional string`

    Filter to sessions with transcript activity at or after this time, or shortly before it (RFC 3339 format). Requires `order_by=updated_at`.

    format: date-time

- `"user_ids[]": optional array of string`

  Filter to sessions owned by specific users (max 10 per request). Agent-owned sessions are excluded when this filter is set.

  maxItems: 10

#### Headers

- `"anthropic-version": string`

  The version of the Claude API to use. Send an available version on every request. A request that sends any other value, including an empty one, returns a 400 error. This endpoint treats a request that omits this header as version `2023-06-01`; some other Compliance API endpoints return a 400 error instead.

  See [API versions](https://platform.claude.com/docs/en/api/versioning?sdk=http) for the available versions.

- `"x-api-key": optional string`

#### Returns

- `data: array of object`

  - `id: string`

    Remote session identifier

  - `agent_id: string or null`

    Identifier of the automated agent that owns the session. Null for user-owned sessions. At most one of `user` and `agent_id` is set.

  - `claude_project_id: string or null`

    ID of the project the session is bound to, as the projects endpoints return it. Null when the session has no project binding.

  - `created_at: string`

    When the session was created (RFC 3339, UTC)

    format: date-time

  - `organization_uuid: string`

    UUID of the organization the session belongs to

  - `product_surface: string or null`

    The Claude product the session was created from. Currently `cowork_remote`, for Cowork sessions started on claude.ai web or mobile, `claude_tag`, for Claude Tag sessions started in Slack, `claude_in_slack_legacy`, for sessions of the earlier Claude in Slack app, and `claude_projects`, for the sessions of a project whose `is_coordinated` is true. More values will appear as other surfaces launch, so treat any unrecognized value as an unclassified surface rather than an error. Null for sessions created before this field was recorded, for surfaces that do not stamp it, and for unrecognized tag values.

  - `scheduled_task_id: string or null`

    ID of the scheduled task whose run started the session, prefixed `trig_`. The task may no longer exist. Null when no task is recorded, even if a task started or ran in the session.

  - `scheduled_task_trigger: "api" or "github_event" or "on_demand" or "scheduled" or null`

    What started the scheduled task's run that created the session: its schedule (`scheduled`), a GitHub event (`github_event`), a call to the task's endpoint (`api`) or a request to run it now (`on_demand`). More values may be added. Set only on sessions returned as the user's chat. Null when not known, and always on the list endpoint.

    - `"api"`

    - `"github_event"`

    - `"on_demand"`

    - `"scheduled"`

  - `slack: object or null`

    A Claude Tag session's Slack conversation: the thread, channel or direct message that the session serves now, or null while that is a thread with no first message yet; otherwise the most recent thread that it served; otherwise the whole channel that it was created for. A whole direct message is not named once its session stops serving it. Null for a session whose `product_surface` is not `claude_tag`, for every session while the list is not narrowed to the products that it serves, and where no conversation is recorded, so null does not show that the session served none. It can change, or become null, while the session exists, and that alone does not move `updated_at`. Always null on the messages endpoint.

    - `channel_id: string`

      Slack's identifier of the channel, e.g. `C0456EFGH`, or of the direct message, e.g. `D0789JKLM`.

    - `thread_id: string or null`

      Slack's identifier of the thread: the `ts` of its first message, e.g. `1700000000.000100`, which Slack and the Activity Feed name `thread_ts`. It is unique only within `channel_id`. Null when the conversation is a whole channel or direct message.

    - `workspace_id: string or null`

      Slack's identifier of the workspace, e.g. `T0123ABCD`, or of the Slack Enterprise Grid, e.g. `E0123ABCD`, where the conversation is recorded under the Grid and not one of its workspaces. Some older workspace identifiers also begin with `E`. Null when neither is recorded.

  - `started_by_user: object or null`

    The user who initiated an agent-owned session (for example, by mentioning Claude in Slack or via a scheduled trigger). Null for user-owned sessions — where the session's `user` started it — and for agent sessions with no human initiator. For initiators no longer a member of an organization the key may read, the object is populated with `email_address` null.

    - `id: string`

      User identifier

    - `email_address: string or null`

      User's email address. Null when the user is no longer a member of an organization the key may read — `id` remains set so attribution is preserved. The messages endpoint does not resolve email addresses; this field is always null there.

  - `status: string`

    Session lifecycle state. One of `active`, `paused`, `archived`, or `failed` — the lifecycle states the owning product surface exposes — plus `pending`, a brief transient state that resolves before any transcript content exists. The list endpoint includes `pending`; the messages endpoint returns 404 for it. Deleted sessions are not returned on either endpoint. Treat unrecognized values as an unknown state rather than an error.

  - `tags: map[string]`

    The tags set on the session itself, as each tag key's text mapped to its value's text. Empty when the session has no tags, while it is in a project, or when its tags aren't served. It can also be empty for a session stored under a customer-managed key, or if the organization's data is kept for a limited time, so empty doesn't always mean that the session has no tags.

  - `updated_at: string`

    When the session was last modified (RFC 3339, UTC)

    format: date-time

  - `user: object or null`

    The user who owns the session. Null for sessions owned by an automated agent rather than a user. At most one of `user` and `agent_id` is set. For users no longer a member of an organization the key may read, the object is populated with `email_address` null.

    - `id: string`

      User identifier

    - `email_address: string or null`

      User's email address. Null when the user is no longer a member of an organization the key may read — `id` remains set so attribution is preserved. The messages endpoint does not resolve email addresses; this field is always null there.

- `next_page: string or null`

  Opaque page token; pass as `page` to retrieve the next page. Null when no rows exist after this page. Treat this value as opaque; do not parse or store it long-term, as the format may change without notice.

#### Example

```bash
curl https://api.anthropic.com/v1/compliance/apps/sessions/remote \
    -H 'anthropic-version: 2026-10-21' \
    -H "Authorization: Bearer $ANTHROPIC_COMPLIANCE_API_KEY"
```

##### Response (200)

```json
{
  "data": [
    {
      "id": "cse_01A0000000000000000000000",
      "organization_uuid": "00000000-0000-0000-0000-000000000000",
      "user": {
        "id": "user_01A0000000000000000000000",
        "email_address": "user@example.com"
      },
      "status": "active",
      "created_at": "2026-01-02T03:04:05.000000Z",
      "updated_at": "2026-01-02T03:04:05.000000Z",
      "product_surface": "cowork_remote",
      "claude_project_id": "claude_proj_01Nm7PqRsTuVwXyZaBcDeFgH",
      "scheduled_task_id": "trig_01A0000000000000000000000"
    }
  ],
  "next_page": "page_AAE..."
}
```

## Compliance API › Apps › Sessions › Remote › Messages

### Retrieve remote session messages

**GET** `/v1/compliance/apps/sessions/remote/{claude_remote_session_id}/messages`

Retrieve one remote session's transcript: user prompts, assistant
responses, and tool calls and results. Thinking blocks and images are
not included. Some notes for the assistant that Claude's apps add to a user's
message, without showing them to the user, are withheld: such a `text` block
is returned empty with `added_as_context: true`. Other added text is returned
in full.

For some products, a session is returned as the messages of the user's chat
instead. Message text that the product did not show the user is left out. See
`truncated` and `content_unavailable`. An entry can also stand for input
outside the chat, such as a task or a reaction. Of a voice call, only what was
saved to the chat is returned. Such a session can gain messages without its
`updated_at` changing, so read it again periodically.

Such a session can also hold the assistant's tool calls, whether or not the
user saw them. A call is an `assistant` entry with `tool_use` blocks, and has
the arguments that the assistant asked for, before any change by the user. Its
result is a `user` entry with `tool_result` blocks and `sent_by_user_id` null,
and can include sensitive data and other people's messages. A block whose
arguments or result are withheld has `truncated` true, and an `assistant`
entry with `content_unavailable` true can stand for withheld calls. Entries
with `role` `control` hold permission requests and answers. Calls and
approvals can be incomplete, and neither an `allow` nor a result proves that a
call ran.

Messages are returned oldest first by default; pass `order=desc` to
reverse. Pagination uses the same `page`/`next_page` scheme as the
list endpoint, with at most `limit` messages per page (default 100,
maximum 1000); keep paginating until `next_page` is null.
`tool_use_input_max_bytes` and `tool_result_max_bytes` cap how many
bytes of each tool-use input and each tool-result text item are
returned; a block shortened by either cap carries `truncated: true`.

The response embeds the session's metadata under `session` alongside
the paginated `data` array. On this endpoint `session.user.email_address`
and `session.started_by_user` are always null; read them from the list
endpoint instead.

Returns 404 while the session is still `pending`, for deleted sessions,
and for sessions outside the organizations the key may read. A
malformed session identifier returns 400.

Returns 403 with the `error_code` `organization_compliance_restricted` in
`error.details` when the session's organization, or the key's own
organization, has compliance settings that do not allow its remote
sessions to be read through the Compliance API. A retry does not help
until those settings change.

#### Path parameters

- `claude_remote_session_id: string`

  The remote session identifier (`cse_...`) to retrieve

#### Query parameters

- `limit: optional number`

  Maximum results (default: 100, max: 1000)

  default: 100, minimum: 1, maximum: 1000

- `order: optional "asc" or "desc"`

  Sort direction. `asc` (oldest-first) or `desc`.

  default: asc

  - `"asc"`

  - `"desc"`

- `page: optional string`

  Opaque pagination token from a previous response's `next_page` field. Pass this to retrieve the next page of results. Clients should treat this value as an opaque string and not attempt to parse or interpret its contents, as the format may change without notice.

- `tool_result_max_bytes: optional number`

  Truncate each text item inside a tool result to at most this many bytes (cut on a code-point boundary). Pass `-1` to request the server maximum. `0` is not a valid value.

  default: 10000, minimum: -1, maximum: 2147483647

- `tool_use_input_max_bytes: optional number`

  Truncate each tool-use input to at most this many bytes (cut on a code-point boundary so the result is valid UTF-8). Pass `-1` to request the server maximum. `0` is not a valid value.

  default: 10000, minimum: -1, maximum: 2147483647

#### Headers

- `"anthropic-version": string`

  The version of the Claude API to use. Send an available version on every request. A request that sends any other value, including an empty one, returns a 400 error. This endpoint treats a request that omits this header as version `2023-06-01`; some other Compliance API endpoints return a 400 error instead.

  See [API versions](https://platform.claude.com/docs/en/api/versioning?sdk=http) for the available versions.

- `"x-api-key": optional string`

#### Returns

- `data: array of object`

  Transcript turns for this page, ordered by transcript position. `created_at` is a commit timestamp and may tie or invert under concurrent writes; do not re-sort by it.

  - `id: string`

    Unique identifier for the message, e.g. `csev_abc123`

  - `content: array of Text or ToolUse or ToolResult or Control`

    Content blocks within the message

    - `Text object`

      Text content block.

      - `type: "text"`

        default: text

      - `added_as_context: boolean`

        True when the server recognized this text block, by its exact wording, as a note that a Claude app adds to a user's message for the assistant, and withheld it: `text` is then empty. The match is on the text alone, so it does not prove that an app wrote the block. False does not mean that the user typed the text: other added text, including some of the apps' notes, is exported in full. Always false on assistant messages.

        default: false

      - `text: string`

        Text content from the user or the assistant. Empty when the text is withheld: see `added_as_context`.

      - `truncated: boolean`

        True when `text` exceeded the server-defined maximum (approximately 1 MiB) and was shortened, or is Claude Code's placeholder for content too large to store. On a session that is returned as the messages of the user's chat, also true when part of the message is left out: for example its files, the words before an edit, or wording that an app added for the assistant. In such a `user` message, a paragraph that is exactly `[…]` can stand for words left out. Not every omission has one, and a user can type one, so read this field, not the mark. False does not show that the text is all that the assistant received.

        default: false

    - `ToolUse object`

      Tool invocation requested by the assistant.

      - `type: "tool_use"`

        default: tool_use

      - `id: string or null`

        Tool-use ID, e.g. 'toolu_01AbC...'

      - `input: string`

        Arguments passed to the tool, as a JSON-encoded string. May be shortened — see the `truncated` field

      - `name: string`

        Name of the tool invoked

      - `truncated: boolean`

        True when `input` was shortened. Pass `tool_use_input_max_bytes=-1` to request full content, subject to the server-side maximum. Also true when the arguments are withheld, whatever limit the request sets.

        default: false

    - `ToolResult object`

      Result returned by a tool invocation.

      - `type: "tool_result"`

        default: tool_result

      - `content: array of object`

        Text content returned by the tool. Non-text item types are omitted.

        - `type: "text"`

          default: text

        - `text: string`

          Text returned by the tool

      - `is_error: boolean`

        True when the tool reported an error

      - `name: string`

        Name of the tool that produced this result

      - `tool_use_id: string or null`

        ID of the tool_use block this result responds to

      - `truncated: boolean`

        True when one or more text items in `content` were shortened, or `content` is Claude Code's placeholder for content too large to store. Pass `tool_result_max_bytes=-1` to request the full content of shortened items, subject to the server-side maximum. Also true when the result is withheld, whatever limit the request sets.

        default: false

    - `Control object`

      A control event in a remote session, such as a permission request for a tool
      call, an answer to one, or a request about a tool call on the user's own computer.
      Carries identifiers and decisions only, not the tool's input or output. More
      values may be added to `subtype`, `decided_by`, `scope`, `reason`,
      `approval_basis`, `caller_permission_mode` and `code`.

      - `type: "control"`

        default: control

      - `approval_basis: string or null`

        For `remote_tool_call`: how the request was allowed. `attested` (the server matched the call to an approval from the user's Claude app), `carried` (it was sent as allowed on another basis, which does not show whether a person approved the call) or `ask` (it was not sent as allowed, which includes a request to decline a call or to say what became of it). Null when the server sent the request as the session wrote it; `decision` and `caller_permission_mode` are then null too.

      - `caller_permission_mode: string or null`

        For `remote_tool_call`: the permission mode that the server sent with the request, e.g. `default`, `plan` or `acceptEdits`. It can differ from the session's own. A session that bypasses permissions shows `auto` or a stricter mode.

      - `code: string or null`

        For `remote_tool_result`: why the server refused the request. `no_approval` (it found no approval that matches), `policy_refused` (a policy, setting or limit does not allow it), `trusted_device_required` (it did not confirm that the session is on a trusted device), `unbound` (it did not confirm that the session has a linked computer), `tool_host_no_live_grant`, `bind_surface` or `not_served` (it could not send the request by this route, and the session can have another), `serving_disabled` (it was not sending requests at the time, or the request was canceled), or `invalid_request` or `unsupported_protocol` (it could not read the request).

      - `decided_by: "none" or "service" or "user" or null`

        For `permission_response`: who answered. `user` (sent from the session owner's signed-in Claude app, which does not show that a person was present), `service` (Anthropic decided) or `none` (nobody answered). Null when not known.

        - `"none"`

        - `"service"`

        - `"user"`

      - `decision: "allow" or "deny" or null`

        For `permission_response`: `allow` or `deny`, or null when the server cannot tell what the answer decided. For `remote_tool_call`: `allow` when the request was sent as allowed, `deny` when the session reported that the call was declined, and otherwise null. Null on other events.

        - `"allow"`

        - `"deny"`

      - `host: string or null`

        For `remote_tool_call` and `remote_tool_result`: the name of the computer that the call was for, as the session reported it, or `unknown` on a `remote_tool_result` whose request named none.

      - `input_sha256: string or null`

        For `remote_tool_call`: a SHA-256 hash of the arguments sent with the request, in hexadecimal. Equal arguments have equal hashes. A request to say what became of a call may not have that call's arguments.

      - `reason: "error" or "expired" or "no_user_present" or 3 more or null`

        For `permission_response`: why the call was denied. `expired` (nobody answered in time), `no_user_present` (nobody was there to ask), `error` (the request could not be shown or answered), `policy` (a rule or setting refused the call), `stopped` (the turn was stopped) or `other`. Null on an allow, and when not known.

        - `"error"`

        - `"expired"`

        - `"no_user_present"`

        - `"other"`

        - `"policy"`

        - `"stopped"`

      - `replay: boolean or null`

        True on a copy of an earlier event. Null otherwise, or when not known.

      - `request_id: string or null`

        Identifier shared by a request and its answers. Null when not known or withheld.

      - `scope: "always" or "once" or "other" or 2 more or null`

        For `permission_response`: how far an allow reaches. `once` (this call), `session` (later calls of the tool in this session), `site` (later calls for one website), `always` (the user's other sessions too) or `other` (more than this call, in another way). Null on a deny, and when not known.

        - `"always"`

        - `"once"`

        - `"other"`

        - `"session"`

        - `"site"`

      - `subtype: string`

        `permission_request` (a request for permission to call a tool), `permission_response` (an answer to one), `remote_tool_call` (the server sent the user's computer a request to make a tool call, to decline it, or to say what became of it) or `remote_tool_result` (the server refused such a request). A call can have several of the last two, and none shows whether the computer ran it. A block with another value can have further fields. Keep it rather than treating it as an error.

      - `tool_name: string or null`

        Name of the tool the event concerns. On a `remote_tool_call`, it is the name on the computer, which can differ from the `tool_use` block's `name`. Null when not known or withheld.

      - `tool_use_id: string or null`

        ID of the `tool_use` block this event concerns, e.g. 'toolu_01AbC...'. That block may not be returned. Null when not known or withheld.

      - `truncated: boolean`

        Always false. Every content block has this field.

        default: false

  - `content_unavailable: boolean`

    True when the stored content could not be returned — it could not be decrypted, or it exceeded the server's per-event size bound. `content` is empty in that case; this distinguishes 'no content' from 'content withheld'. Also true on an entry that is not a message and stands in for stored records this endpoint does not return, and, on a session that is returned as the messages of the user's chat, on a message whose text is withheld and on an entry that stands for withheld tool calls.

    default: false

  - `created_at: string`

    When the message was recorded (RFC 3339, UTC)

    format: date-time

  - `delivery: PollEvent or SessionNotice or QueuedNotification or Unknown or null`

    Set on a message the session received outside its own turns, except as noted below; null on every other entry. This is the attribution for a delivered message: key on these fields, not on the message's first text line, which is written for people reading the transcript. An entry that holds several events has one text block per event; `delivery` describes the first event that names a sender. A delivered message whose content is withheld for size keeps its `delivery`. If its content could not be read, a `poll_event` has `delivery` null; other types carry only `type`, with every other field null, or, if stored before 2026-08-17 UTC, may have `delivery` null. Every value was recorded by the server when it delivered the message, never taken from the message text. More types may be added; treat a `type` you do not recognize as `unknown`.

    - `PollEvent object`

      An event delivered to the session, with or without a Poll tool call: another
      person's Slack message, another bot's post, a wake-up, or an event from a
      source the session subscribed to.

      - `type: "poll_event"`

        default: poll_event

      - `authority: "human_other" or "human_principal" or "peer_agent" or "world_event" or null`

        How the session treats the event, as the server classed it. It does not say who sent the event: a Claude session's Slack post is `world_event`. The values are `human_principal` (a person the server trusts to direct the session on its user's behalf), `human_other` (a person not treated as directing the session for this event), `peer_agent` (treated as another agent) and `world_event` (treated as something the session observed rather than was sent). Null when the server recorded none, or a class this version of the API does not list.

        - `"human_other"`

        - `"human_principal"`

        - `"peer_agent"`

        - `"world_event"`

      - `event_kind: string or null`

        What kind of event was delivered, for example `slack_message`.

      - `sender: SlackUser or SlackBot or SubscribedSource or 2 more or null`

        Who sent the event. Null when the server recorded no single sender: for example a wake-up, reactions from several people, or some bot posts.

        - `SlackUser object`

          A Slack user account: usually a person, though an app's bot user has one too.
          On an edit or deletion, it is the message's author.

          - `type: "slack_user"`

            default: slack_user

          - `user_id: string`

            The account's Slack user ID.

        - `SlackBot object`

          A bot on Slack.

          - `type: "slack_bot"`

            default: slack_bot

          - `bot_id: string`

            Its Slack ID.

        - `SubscribedSource object`

          A source the session subscribed to.

          - `type: "subscribed_source"`

            default: subscribed_source

          - `name: string`

            The source's name.

        - `Server object`

          The server itself sent the event.

          - `type: "server"`

            default: server

        - `Unknown object`

          A sender this version of the API does not describe yet.

          - `type: "unknown"`

            default: unknown

      - `sent_at: string or null`

        When the event was sent (RFC 3339, as the server recorded it): when the Slack message was posted, or when an event from a subscribed source was delivered. Null when the server recorded no time.

    - `SessionNotice object`

      A notice from another remote session or from the server.

      - `type: "session_notice"`

        default: session_notice

      - `notice_class: string or null`

        What kind of notice it is, for example `session_message`.

      - `sender_session_id: string or null`

        The sending remote session's identifier, prefixed `cse_`. Null when the server recorded no sender or the recorded sender is not a session identifier.

    - `QueuedNotification object`

      A notification placed in the session's notification queue, such as a
      pull-request comment, whether or not the session has read it.

      - `type: "queued_notification"`

        default: queued_notification

      - `origin: string or null`

        Where the notification came from, for example `github_webhook`.

      - `queued_at: string or null`

        When the notification was queued (RFC 3339, as the server recorded it). Null when the server recorded no time.

    - `Unknown object`

      A message delivered in a way this version of the API does not describe yet.

      - `type: "unknown"`

        default: unknown

  - `role: "assistant" or "control" or "user"`

    Entry role: `user`, `assistant`, or `control` for a control event, such as a permission request, an answer to one, or a request about a tool call on the user's own computer. A `control` entry can hold other blocks too.

    - `"assistant"`

    - `"control"`

    - `"user"`

  - `sent_by_user_id: string or null`

    Identifier of the human account that sent this turn on an agent-owned session. Often null on user-owned sessions, and null there does not mean that the session's `user` sent the turn. Can also be null on an agent-owned session, where several people may take part, when the turn cannot be attributed to one human account (for example, no sender was recorded). On an entry for a permission request or answer, set only where `decided_by` is `user`.

- `next_page: string or null`

  Opaque page token; pass as `page` to retrieve the next page. Null when no rows exist after this page. Treat this value as opaque; do not parse or store it long-term, as the format may change without notice.

- `session: object`

  Session metadata. `started_by_user`, `user.email_address`, `claude_project_id`, and `slack` are always null on this endpoint.

  - `id: string`

    Remote session identifier

  - `agent_id: string or null`

    Identifier of the automated agent that owns the session. Null for user-owned sessions. At most one of `user` and `agent_id` is set.

  - `claude_project_id: string or null`

    ID of the project the session is bound to, as the projects endpoints return it. Null when the session has no project binding.

  - `created_at: string`

    When the session was created (RFC 3339, UTC)

    format: date-time

  - `organization_uuid: string`

    UUID of the organization the session belongs to

  - `product_surface: string or null`

    The Claude product the session was created from. Currently `cowork_remote`, for Cowork sessions started on claude.ai web or mobile, `claude_tag`, for Claude Tag sessions started in Slack, `claude_in_slack_legacy`, for sessions of the earlier Claude in Slack app, and `claude_projects`, for the sessions of a project whose `is_coordinated` is true. More values will appear as other surfaces launch, so treat any unrecognized value as an unclassified surface rather than an error. Null for sessions created before this field was recorded, for surfaces that do not stamp it, and for unrecognized tag values.

  - `scheduled_task_id: string or null`

    ID of the scheduled task whose run started the session, prefixed `trig_`. The task may no longer exist. Null when no task is recorded, even if a task started or ran in the session.

  - `scheduled_task_trigger: "api" or "github_event" or "on_demand" or "scheduled" or null`

    What started the scheduled task's run that created the session: its schedule (`scheduled`), a GitHub event (`github_event`), a call to the task's endpoint (`api`) or a request to run it now (`on_demand`). More values may be added. Set only on sessions returned as the user's chat. Null when not known, and always on the list endpoint.

    - `"api"`

    - `"github_event"`

    - `"on_demand"`

    - `"scheduled"`

  - `slack: object or null`

    A Claude Tag session's Slack conversation: the thread, channel or direct message that the session serves now, or null while that is a thread with no first message yet; otherwise the most recent thread that it served; otherwise the whole channel that it was created for. A whole direct message is not named once its session stops serving it. Null for a session whose `product_surface` is not `claude_tag`, for every session while the list is not narrowed to the products that it serves, and where no conversation is recorded, so null does not show that the session served none. It can change, or become null, while the session exists, and that alone does not move `updated_at`. Always null on the messages endpoint.

    - `channel_id: string`

      Slack's identifier of the channel, e.g. `C0456EFGH`, or of the direct message, e.g. `D0789JKLM`.

    - `thread_id: string or null`

      Slack's identifier of the thread: the `ts` of its first message, e.g. `1700000000.000100`, which Slack and the Activity Feed name `thread_ts`. It is unique only within `channel_id`. Null when the conversation is a whole channel or direct message.

    - `workspace_id: string or null`

      Slack's identifier of the workspace, e.g. `T0123ABCD`, or of the Slack Enterprise Grid, e.g. `E0123ABCD`, where the conversation is recorded under the Grid and not one of its workspaces. Some older workspace identifiers also begin with `E`. Null when neither is recorded.

  - `started_by_user: object or null`

    The user who initiated an agent-owned session (for example, by mentioning Claude in Slack or via a scheduled trigger). Null for user-owned sessions — where the session's `user` started it — and for agent sessions with no human initiator. For initiators no longer a member of an organization the key may read, the object is populated with `email_address` null.

    - `id: string`

      User identifier

    - `email_address: string or null`

      User's email address. Null when the user is no longer a member of an organization the key may read — `id` remains set so attribution is preserved. The messages endpoint does not resolve email addresses; this field is always null there.

  - `status: string`

    Session lifecycle state. One of `active`, `paused`, `archived`, or `failed` — the lifecycle states the owning product surface exposes — plus `pending`, a brief transient state that resolves before any transcript content exists. The list endpoint includes `pending`; the messages endpoint returns 404 for it. Deleted sessions are not returned on either endpoint. Treat unrecognized values as an unknown state rather than an error.

  - `tags: map[string]`

    The tags set on the session itself, as each tag key's text mapped to its value's text. Empty when the session has no tags, while it is in a project, or when its tags aren't served. It can also be empty for a session stored under a customer-managed key, or if the organization's data is kept for a limited time, so empty doesn't always mean that the session has no tags.

  - `updated_at: string`

    When the session was last modified (RFC 3339, UTC)

    format: date-time

  - `user: object or null`

    The user who owns the session. Null for sessions owned by an automated agent rather than a user. At most one of `user` and `agent_id` is set. For users no longer a member of an organization the key may read, the object is populated with `email_address` null.

    - `id: string`

      User identifier

    - `email_address: string or null`

      User's email address. Null when the user is no longer a member of an organization the key may read — `id` remains set so attribution is preserved. The messages endpoint does not resolve email addresses; this field is always null there.

#### Example

```bash
curl https://api.anthropic.com/v1/compliance/apps/sessions/remote/$CLAUDE_REMOTE_SESSION_ID/messages \
    -H 'anthropic-version: 2026-10-21' \
    -H "Authorization: Bearer $ANTHROPIC_COMPLIANCE_API_KEY"
```

##### Response (200)

```json
{
  "data": [
    {
      "id": "id",
      "content": [
        {
          "added_as_context": true,
          "text": "text",
          "truncated": true,
          "type": "text"
        }
      ],
      "content_unavailable": true,
      "created_at": "2019-12-27T18:11:19.117Z",
      "delivery": {
        "authority": "human_other",
        "event_kind": "event_kind",
        "sender": {
          "type": "slack_user",
          "user_id": "user_id"
        },
        "sent_at": "sent_at",
        "type": "poll_event"
      },
      "role": "assistant",
      "sent_by_user_id": "sent_by_user_id"
    }
  ],
  "next_page": "next_page",
  "session": {
    "id": "id",
    "agent_id": "agent_id",
    "claude_project_id": "claude_project_id",
    "created_at": "2019-12-27T18:11:19.117Z",
    "organization_uuid": "organization_uuid",
    "product_surface": "product_surface",
    "scheduled_task_id": "scheduled_task_id",
    "scheduled_task_trigger": "api",
    "slack": {
      "channel_id": "channel_id",
      "thread_id": "thread_id",
      "workspace_id": "workspace_id"
    },
    "started_by_user": {
      "id": "id",
      "email_address": "email_address"
    },
    "status": "status",
    "tags": {
      "foo": "string"
    },
    "updated_at": "2019-12-27T18:11:19.117Z",
    "user": {
      "id": "id",
      "email_address": "email_address"
    }
  }
}
```

## Compliance API › Apps › Code › Artifacts

### List Code Artifacts

**GET** `/v1/compliance/apps/code/artifacts`

List Artifacts owned by organizations under the parent organization.

Results are sorted by Artifact identifier. Pages may be short or empty
while `next_page` is still set — continue until `next_page` is absent.
Artifacts are sorted by identifier (not creation time): an Artifact
published during an export may land before the cursor and be omitted, so
for a point-in-time-complete export re-enumerate after publishing
quiesces.

Artifacts that have been permanently deleted or removed by data
retention are not returned, and neither are Artifacts owned by a
since-deleted child organization. Artifacts listed in a chat message's
`artifacts` field are a separate resource and are not returned here;
download those with
`GET /v1/compliance/apps/artifacts/{artifact_version_id}/content`.

#### Query parameters

- `limit: optional number`

  Maximum results (default: 20, max: 100)

  default: 20, minimum: 1, maximum: 100

- `"organization_ids[]": optional array of string`

  Filter by organization IDs (accepts `org_...` or organization UUID, up to 500). Enumerate IDs via `GET /v1/compliance/organizations`.

  maxItems: 500

- `page: optional string`

  Opaque pagination token from a previous response's `next_page` field. Pass this to retrieve the next page of results. Clients should treat this value as an opaque string and not attempt to parse or interpret its contents, as the format may change without notice.

- `updated_at: optional object`

  - `gt: optional string`

    Return only Artifacts updated after this time (RFC 3339 format). See `updated_at.gte` for the completeness caveat.

    format: date-time

  - `gte: optional string`

    Return only Artifacts updated at or after this time (RFC 3339 format). Time filters match an eventually-consistent index and Artifacts published before this field was recorded never match — omit the time filter for compliance-complete enumeration. For incremental export, apply a generous overlap margin between windows and dedupe by `id`: adjacent tiling silently misses items whose index update lagged their publish. Folder changes, such as sharing or unsharing a folder or moving an Artifact or folder, can change `read_mode` without changing `updated_at`, so time filters do not pick up those changes. To see an Artifact's current `read_mode`, omit the time filter.

    format: date-time

  - `lt: optional string`

    Return only Artifacts updated before this time (RFC 3339 format). Multiple time operators are AND-ed to the tightest bound. See `updated_at.gte` for the completeness caveat.

    format: date-time

  - `lte: optional string`

    Return only Artifacts updated at or before this time (RFC 3339 format). See `updated_at.gte` for the completeness caveat.

    format: date-time

- `"user_ids[]": optional array of string`

  Filter by owner user IDs (up to 200). Enumerate IDs via `GET /v1/compliance/organizations/{org_uuid}/users`.

  maxItems: 200

#### Headers

- `"anthropic-version": string`

  The version of the Claude API to use. Send an available version on every request. A request that sends any other value, including an empty one, returns a 400 error. This endpoint treats a request that omits this header as version `2023-06-01`; some other Compliance API endpoints return a 400 error instead.

  See [API versions](https://platform.claude.com/docs/en/api/versioning?sdk=http) for the available versions.

- `"x-api-key": optional string`

#### Returns

- `data: array of object`

  Page of Artifacts

  - `id: string`

    Artifact identifier (tagged ID)

  - `artifact_type: "claude_dashboards" or "claude_design" or "claude_design_systems" or 6 more`

    Which kind of Artifact this is: `code` for a page or site that was not made from an Artifact type, whichever Claude product it came from (for example Claude Code, chat or Cowork), or the built-in Artifact type it was made from — `claude_docs` (Claude Docs), `claude_slides` (Slides), `claude_design` (Design), `claude_design_systems` (a design system), `claude_motion` (Motion), `claude_dashboards` (Dashboards) or `claude_sheets` (Claude Sheets). `other` is an Artifact made from a built-in type this list does not name yet.

    - `"claude_dashboards"`

    - `"claude_design"`

    - `"claude_design_systems"`

    - `"claude_docs"`

    - `"claude_motion"`

    - `"claude_sheets"`

    - `"claude_slides"`

    - `"code"`

    - `"other"`

  - `name: string or null`

    The Artifact's current title, or null if none is recorded. Unlike `versions[].name`, it never falls back to a version identifier. It holds the title even when `versions` is empty, which is the case for a Claude Doc or a Claude Sheet. If nobody has named the Artifact, it can be a default title. It can differ from the title of the version that `published_version_id` names, and a Doc's title can differ from the first heading in its export.

  - `organization_uuid: string`

    Organization UUID this Artifact belongs to

  - `owner_user_id: string or null`

    Artifact owner's user identifier (tagged ID), or null for Artifacts published by an agent session rather than a user account. When set, it survives after the owner's account is deleted or the owner leaves every organization under the parent.

  - `published_version_id: string or null`

    Identifier of the version a non-owner viewer would render when `read_mode` permits them — the version the owner has pinned for non-owner readers if one is pinned, otherwise the owner's latest. When `read_mode` is `owner` no non-owner renders any version; the field still reports which version would be served were read_mode widened. Null for a Claude Doc or a Claude Sheet; see `versions`.

  - `read_mode: "org" or "owner" or "public" or "users"`

    Who can view this Artifact: only its owner, a named set of users, every member of its organization, or anyone on the internet (`public`)

    - `"org"`

    - `"owner"`

    - `"public"`

    - `"users"`

  - `updated_at: string or null`

    Artifact last update timestamp, or null for Artifacts published before this field was recorded

    format: date-time

  - `user: object or null`

    Artifact owner with email, or null if the Artifact was published by an agent session, the owner's account has been deleted, or the owner is no longer a member of an organization the key may read

    - `id: string`

      User identifier (tagged ID)

    - `email_address: string`

      User's email address

  - `versions: array of object`

    Up to roughly 20 most-recently-published versions of this Artifact (older versions are not retained). Metadata only — use `GET /v1/compliance/apps/code/artifacts/{artifact_id}/versions/{version_id}` to download a version's content. Empty for a Claude Doc or a Claude Sheet, because their versions hold only the web page that displays them, not the Doc's text or the Sheet's data. Download a Doc's text or a Sheet's data with `GET /v1/compliance/apps/code/artifacts/{artifact_id}/content?multi_file_format=zip`.

    - `id: string`

      Opaque version identifier

    - `created_at: string or null`

      When this version was published

      format: date-time

    - `name: string`

      Artifact title at this version. Falls back to the version identifier when the title for an older version is no longer retained.

- `has_more: boolean`

  Whether `next_page` is set. May be true for a page whose next page is empty — continue until `next_page` is absent.

- `next_page: string or null`

  Token to retrieve the next page. Use this as the 'page' parameter in your next request

#### Example

```bash
curl https://api.anthropic.com/v1/compliance/apps/code/artifacts \
    -H 'anthropic-version: 2026-10-21' \
    -H "Authorization: Bearer $ANTHROPIC_COMPLIANCE_API_KEY"
```

##### Response (200)

```json
{
  "data": [
    {
      "id": "cart_01Tu9VwXyZaBcDeFgHiJkLmN",
      "artifact_type": "code",
      "name": "Team dashboard",
      "organization_uuid": "a1b2c3d4-e5f6-4789-a012-3456789abcde",
      "owner_user_id": "user_01WxYzAbCdEfGhJkMnPqRsTu",
      "published_version_id": "1741803761-9f3a",
      "read_mode": "org",
      "updated_at": "2025-03-14T09:05:17.456789Z",
      "user": {
        "id": "user_01WxYzAbCdEfGhJkMnPqRsTu",
        "email_address": "jane.doe@example.com"
      },
      "versions": [
        {
          "id": "1741803761-9f3a",
          "created_at": "2025-03-12T18:22:41.123456Z",
          "name": "Team dashboard"
        }
      ]
    }
  ],
  "has_more": true,
  "next_page": "cGFnZV90b2tlbl9leGFtcGxlXzE3MzQ1Njc4OTA="
}
```

### Download Code Artifact Version Content

**GET** `/v1/compliance/apps/code/artifacts/{artifact_id}/versions/{version_id}`

Streams the content of one version of an Artifact as the response body, in chunks with no `Content-Length`. With `multi_file_format=zip`, a version with more than one file, other than a Claude Doc's or a Claude Sheet's (an Artifact whose `artifact_type` is `claude_docs` or `claude_sheets`), comes back as a ZIP archive of its files.

Some Artifacts keep content outside their versions' files, such as data saved while people use them and files uploaded separately from a version. A download of a version does not include that content, and a ZIP archive's index, `files.json`, does not list it.

Headers: `Content-Type` (`application/zip` for a ZIP archive, otherwise the stored MIME type), `Content-Disposition: attachment; filename*=utf-8''<name>` (RFC 5987), `Cache-Control: no-store, private` and, when available, `Content-MD5` (base64). `<name>` is `{artifact_id}-{version_id}.zip` for a ZIP archive, otherwise `{artifact_id}-{version_id}.txt`, whatever the content is. `Content-MD5` is only on a single file stored uncompressed, so it is never on a ZIP archive. Check the body against it when present.

Errors specific to this download:

- `404`: the Artifact doesn't exist or the API key cannot read it, or the version is no longer kept. Older versions are dropped as new ones are published, so list the Artifact's versions again. You also get this when the organization's customer-managed encryption key can't be used. Retry once the key can be used again.
- `503`: the content can't be served right now, for example because its upload is still in progress or was abandoned. Retry with backoff.
- `422` with `error.details.error_code` `multi_file_unavailable`: the version cannot be returned as a single file, for example because it has more than one file. Add `multi_file_format=zip` when the error's message says to. A Claude Doc's or a Claude Sheet's version with more than one file gets this error with or without `multi_file_format=zip`, because it holds only the web page that displays the Doc or the Sheet. Download the Doc's text or the Sheet's data with `GET /v1/compliance/apps/code/artifacts/{artifact_id}/content?multi_file_format=zip`.
- `422` with `file_set_unavailable`: the request sets `multi_file_format=zip`, the version has more than one file, and one of them has a path the API cannot export. Do not retry.

An error after the download has started stops the body early, with the `200` status already sent. For example, this happens when a file stored compressed is too large once decompressed. A download that runs past a time limit stops the same way, so a large ZIP archive can end early, for example on a slow connection. For a single file with no `Content-MD5`, the only sign is a transfer that aborts before its last chunk, so treat a download that aborts this way as failed.

A ZIP archive of a version's files holds one top-level folder, named for the Artifact and version. That folder holds an index, `files.json`, and, under `files/`, the version's files that the archive includes. The index is written last, so treat an archive as incomplete if it cannot be opened or has no `files.json` in its top-level folder.

An archive can leave out some of the version's files, even all of them, and the response is still a `200`. Read `files` and `omitted_files` in the index to see which of them the archive holds and which it leaves out. An archive that holds no file has no `files/` folder. An Artifact can also keep content outside the version's files, and neither field shows when that is left out.

`files.json` includes these fields:

- `artifact_id`: the Artifact ID, as in the request.
- `version_id`: the version ID, as in the request.
- `title`: the title of the version in the archive, or that version's ID when no title is kept.
- `created_at`: when the version was published (RFC 3339, UTC), or null when that is not known.
- `files`: one entry for each file under `files/`, with `original_path` (the file's path in the version), `exported_as` (its path in the archive), `sha256` (lowercase hex), `size_bytes` (before compression) and `mime_type`. `exported_as` is the top-level folder, then `files/`, then `original_path`. A name that could not be saved or opened safely on every operating system is changed. Use `exported_as`, not `original_path`, to find a file in the archive.
- `omitted_files`: the version's files left out of the archive, each with `original_path`, `sha256`, `size_bytes` and `mime_type`. Some Artifacts are made from an Artifact type, which is itself an Artifact and holds files shared by everything made from it, such as the app that displays every Slides deck. Those shared files can be left out when an organization other than the Artifact's owns the type, as Anthropic does for its built-in types, or when the type has access rules the API does not recognize. Any other file the version points to in another Artifact can also be left out.

`files` and `omitted_files` together list at most 21,000 files, none over 32 MiB, and the `size_bytes` of the files in `files` add up to at most 1 GiB.

#### Path parameters

- `artifact_id: string`

  The Artifact ID (tagged ID, e.g., cart_abc123)

- `version_id: string`

  Opaque version identifier from the Artifact's `versions` list

#### Query parameters

- `multi_file_format: optional string`

  Set to `zip`, its only value, to ask for a ZIP archive with an index, `files.json`, when a version cannot be returned as a single file, such as when it has more than one file. Any other version can still come back as a single file, so check whether the file name in `Content-Disposition` ends in `.zip`. A Claude Doc's or a Claude Sheet's version never comes back as a ZIP.

#### Headers

- `"anthropic-version": string`

  The version of the Claude API to use. Send an available version on every request. A request that sends any other value, including an empty one, returns a 400 error. This endpoint treats a request that omits this header as version `2023-06-01`; some other Compliance API endpoints return a 400 error instead.

  See [API versions](https://platform.claude.com/docs/en/api/versioning?sdk=http) for the available versions.

- `"x-api-key": optional string`

#### Example

```bash
curl https://api.anthropic.com/v1/compliance/apps/code/artifacts/$ARTIFACT_ID/versions/$VERSION_ID \
    -H 'anthropic-version: 2026-10-21' \
    -H "Authorization: Bearer $ANTHROPIC_COMPLIANCE_API_KEY"
```

### Download Code Artifact Content

**GET** `/v1/compliance/apps/code/artifacts/{artifact_id}/content`

Streams an Artifact's current content as the response body, in chunks with no `Content-Length`.

For a Claude Doc (an Artifact whose `artifact_type` is `claude_docs`), the request must set `multi_file_format=zip`, and the content is the Doc's text as a ZIP archive of Word files. That ZIP has no `files.json`. It holds one Word file per text tab, in tab order, named `NN-<tab id>.docx`, where `NN` counts from `01`. A Doc with one text tab gets one file, `01-document.docx`.

For a Claude Sheet (an Artifact whose `artifact_type` is `claude_sheets`), the request must set `multi_file_format=zip` too, and the content is the Sheet's data as a ZIP archive that holds one .xlsx file, named `01-<id>.xlsx`, where `<id>` is an opaque identifier. The file has all of the Sheet's tabs and, when the Sheet has dropdowns, one more hidden tab that lists their options. It leaves out charts, conditional formatting and comments, among other things. A formula that an .xlsx file cannot hold is written as its result. If the Sheet's formulas cannot be calculated in time, every formula comes with `#VALUE!` in place of its result. That ZIP has no `files.json` either.

For any other Artifact, the download is of the latest version. With `multi_file_format=zip`, when the latest version has more than one file, it comes back as a ZIP archive of its files. Some Artifacts keep content outside their versions' files, such as data saved while people use them and files uploaded separately from a version. A single file does not include that content. A ZIP archive of a version's files includes it only if its index, `files.json`, lists it.

Headers: `Content-Type` (`application/zip` for a ZIP archive, otherwise the stored MIME type), `Content-Disposition: attachment; filename*=utf-8''<name>` (RFC 5987), `Cache-Control: no-store, private` and, when available, `Content-MD5` (base64). `<name>` is `{artifact_id}.zip` for a ZIP archive, otherwise `{artifact_id}.txt`, whatever the content is. `Content-MD5` is always on a Claude Doc's or a Claude Sheet's ZIP, only on a single file stored uncompressed, and never on a ZIP archive of a version's files. Check the body against it when present.

Errors specific to this download:

- `404`: the Artifact doesn't exist, or the API key cannot read it.
- `400` with `error.details.error_code` `cmek_key_disabled`: the organization's customer-managed encryption key can't be used, for example because it is disabled or revoked. Retry once the key can be used again.
- `503`: the content can't be produced right now. Wait the number of seconds in the `Retry-After` header, or retry with backoff when it is absent.
- `422` with `multi_file_unavailable`: the Artifact is a Claude Doc or a Claude Sheet and the request does not set `multi_file_format=zip`, or the latest version cannot be returned as a single file. Add the parameter when the error's message says to.
- `422` with `file_set_unavailable`: the request sets `multi_file_format=zip`, the Artifact is neither a Claude Doc nor a Claude Sheet, and one of the latest version's files has a path the API cannot export. Do not retry.
- `422` with `document_unavailable`: Claude Docs has no document it can export for the Doc, for example because it has no text tab or is in the trash. For a Claude Sheet, nothing can be returned as an .xlsx file, for example because the Sheet is in the trash. Retrying will not help unless that changes.
- `422` with `document_too_large`: the Doc's or the Sheet's export is over 16 MiB. Do not retry.
- `422` with `cmek_org_unsupported`: the organization uses customer-managed encryption keys and the export can't be served for it right now. Try again later, and contact Anthropic support if this continues.

An error after the download has started stops the body early, with the `200` status already sent. For example, this happens when a file stored compressed is too large once decompressed. A download that runs past a time limit stops the same way, so a large ZIP archive can end early, for example on a slow connection. For a single file with no `Content-MD5`, the only sign is a transfer that aborts before its last chunk, so treat a download that aborts this way as failed.

A ZIP archive of a version's files holds one top-level folder, named for the Artifact. That folder holds an index, `files.json`, and, under `files/`, the version's files that the archive includes. The index is written last, so treat an archive as incomplete if it cannot be opened or has no `files.json` in its top-level folder.

An archive can leave out some of the version's files, even all of them, and the response is still a `200`. Read `files` and `omitted_files` in the index to see which of them the archive holds and which it leaves out. An archive that holds no file has no `files/` folder. An Artifact can also keep content outside the version's files, and neither field shows when that is left out.

`files.json` includes these fields:

- `artifact_id`: the Artifact ID, as in the request.
- `version_id`: null.
- `title`: the title of the version in the archive, or that version's ID when no title is kept.
- `created_at`: when the version was published (RFC 3339, UTC), or null when that is not known.
- `files`: one entry for each file under `files/`, with `original_path` (the file's path in the version), `exported_as` (its path in the archive), `sha256` (lowercase hex), `size_bytes` (before compression) and `mime_type`. `exported_as` is the top-level folder, then `files/`, then `original_path`. A name that could not be saved or opened safely on every operating system is changed. Use `exported_as`, not `original_path`, to find a file in the archive.
- `omitted_files`: the version's files left out of the archive, each with `original_path`, `sha256`, `size_bytes` and `mime_type`. Some Artifacts are made from an Artifact type, which is itself an Artifact and holds files shared by everything made from it, such as the app that displays every Slides deck. Those shared files can be left out when an organization other than the Artifact's owns the type, as Anthropic does for its built-in types, or when the type has access rules the API does not recognize. Any other file the version points to in another Artifact can also be left out.

`files` and `omitted_files` together list at most 21,000 files, none over 32 MiB, and the `size_bytes` of the files in `files` add up to at most 1 GiB.

For a Claude Data dashboard (`claude_dashboards`) or a Claude Motion film (`claude_motion`), the ZIP archive also has the Artifact's content. For a dashboard, that is its page, its queries, the rows that editors saved and saved query results. For a film, that is its code, its text, the changes that editors made and a list of its media files. The content is in `files/_data.jsonl`, with one JSON object per line, each with a `type`:

- A `record` line has `collection`, `key` and `data`.
- The `end` line comes last and has `whole`.

The file is cut short at 30 MiB, at about 10,000 records or after a time limit, and the response is still a `200`. A dashboard's saved query results are cut first, then its saved rows. A film's list of media files is cut first, then its code and editors' changes. If records may be missing, the file is named `files/_data.partial.jsonl` and `whole` is `false`. These limits can change.

The file has only the current content, which can change without a new version. It omits earlier versions, a dashboard's drafts and a film's other variants. It can hold material that a film doesn't show.

It also omits uploaded files, although a record can hold an uploaded file's address or a small image, font or sound. It omits each person's private content, other organizations' saved results and any collection that the app doesn't export. Records can identify people. Saved query results contain rows fetched with one member's access to a data source. The format of `collection`, `key` and `data` is app-specific and can change without notice. Ignore unknown types and fields.

#### Path parameters

- `artifact_id: string`

  The Artifact ID (tagged ID, e.g., cart_abc123)

#### Query parameters

- `multi_file_format: optional string`

  Set to `zip`, its only value. A Claude Doc downloads only this way, as a ZIP archive of Word files, one per text tab. So does a Claude Sheet, as a ZIP archive that holds one .xlsx file. For any other Artifact, when the latest version has more than one file, it comes back as a ZIP archive of its files with an index, `files.json`. Otherwise the latest version can still come back as a single file, so check whether the file name in `Content-Disposition` ends in `.zip`.

#### Headers

- `"anthropic-version": string`

  The version of the Claude API to use. Send an available version on every request. A request that sends any other value, including an empty one, returns a 400 error. This endpoint treats a request that omits this header as version `2023-06-01`; some other Compliance API endpoints return a 400 error instead.

  See [API versions](https://platform.claude.com/docs/en/api/versioning?sdk=http) for the available versions.

- `"x-api-key": optional string`

#### Example

```bash
curl https://api.anthropic.com/v1/compliance/apps/code/artifacts/$ARTIFACT_ID/content \
    -H 'anthropic-version: 2026-10-21' \
    -H "Authorization: Bearer $ANTHROPIC_COMPLIANCE_API_KEY"
```

### Delete Code Artifact

**DELETE** `/v1/compliance/apps/code/artifacts/{artifact_id}`

Permanently deletes a Code Artifact and all its versions. This is a
destructive operation that cannot be undone. A 200 response means the
deletion is initiated and the Artifact is claimed; content removal
completes asynchronously.

Returns 404 for Artifacts that don't exist or belong to another parent
organization. Returns 404 on a repeated delete of an already-deleted
Artifact. Returns 403 with error code `deletion_not_allowed` in place of the 404
when the server cannot delete in every organization that the key reaches.

#### Path parameters

- `artifact_id: string`

  The Artifact ID (tagged ID, e.g., cart_abc123)

#### Headers

- `"anthropic-version": string`

  The version of the Claude API to use. Send an available version on every request. A request that sends any other value, including an empty one, returns a 400 error. This endpoint treats a request that omits this header as version `2023-06-01`; some other Compliance API endpoints return a 400 error instead.

  See [API versions](https://platform.claude.com/docs/en/api/versioning?sdk=http) for the available versions.

- `"x-api-key": optional string`

#### Returns

- `type: "code_artifact_deleted"`

  Constant string confirming deletion

  default: code_artifact_deleted

- `code_artifact_id: string`

  The ID of the Artifact that was deleted

- `id: string`

  **Deprecated**: Use `code_artifact_id` instead; `id` always has the same value.

  Use `code_artifact_id` instead; it has the same value.

#### Example

```bash
curl https://api.anthropic.com/v1/compliance/apps/code/artifacts/$ARTIFACT_ID \
    -X DELETE \
    -H 'anthropic-version: 2026-10-21' \
    -H "Authorization: Bearer $ANTHROPIC_COMPLIANCE_API_KEY"
```

##### Response (200)

```json
{
  "code_artifact_id": "cart_xyz789",
  "id": "cart_xyz789",
  "type": "code_artifact_deleted"
}
```