---
title: Files
url: https://platform.claude.com/docs/en/api/files
---

# Files

## Upload File

**POST** `/v1/files`

Upload File

### Headers

- `"anthropic-version": optional string`

  The version of the Claude API you want to use.

  Read more about versioning and our version history [here](https://platform.claude.com/docs/en/api/versioning?sdk=http).

- `"anthropic-workspace-id": optional string`

  Optional header to select the Workspace for this request. The value is a Workspace ID (for example, `wrkspc_011CZkZaBF1tNoB5wlCeusgy`).

  Only needed for credentials that can act on more than one Workspace. A credential that belongs to a specific Workspace may omit it; if sent, it must match that Workspace.

### Body parameters (form-data)

- `file: file`

  The file to upload. Only the final path component of the part's `filename` is kept; an absent or empty `filename` is replaced with `unnamed` plus the extension for the file's stored `mime_type`, when known.

  format: binary

- `expires_in_seconds: optional number`

  Seconds from upload until the file expires and its bytes become permanently unavailable. Must be between 3600 (one hour) and 7776000 (ninety days).

  minimum: 3600, maximum: 7776000

### Returns

- `FileMetadata object`

  - `type: "file"`

    Object type.

    For files, this is always `"file"`.

  - `id: string`

    Unique object identifier.

    The format and length of IDs may change over time.

  - `created_at: string`

    RFC 3339 datetime string representing when the file was created.

    format: date-time

  - `filename: string`

    Original filename of the uploaded file.

    minLength: 1, maxLength: 500

  - `mime_type: string`

    MIME type of the file.

    minLength: 1, maxLength: 255

  - `size_bytes: number`

    Size of the file in bytes.

    minimum: 0

  - `downloadable: optional boolean`

    Whether the file can be downloaded.

    default: false

  - `expires_at: optional string or null`

    RFC 3339 datetime string representing when the file will expire and become unavailable for download. Null if the file does not expire. For files uploaded with `expires_in_seconds`, this is the upload time plus that value.

    format: date-time

### Errors

Any method can also return the general [HTTP errors](https://platform.claude.com/docs/en/api/errors?sdk=http).

Each code below is the value of `error.details.error_code` in the response body.

- `claude_code_key_creator_not_member` (HTTP status 400)

  The API key belongs to the Claude Code workspace, and the user who created it is no longer a member of the organization or of that workspace.

- `cmek_key_disabled` (HTTP status 400)

  The workspace's customer-managed encryption key is disabled or revoked. Re-enable the key, then retry.

- `cmek_key_network_blocked` (HTTP status 400)

  The key management service's network access controls blocked the request to the workspace's customer-managed encryption key. The key itself may be healthy.

- `organization_on_hold` (HTTP status 400)

  Anthropic has disabled the organization for trust and safety reasons. An organization disabled for any other reason, such as billing, does not get this code. `appeal_url`, when present, is where the organization can appeal.

- `storage_quota_exceeded` (HTTP status 400)

  The organization's file storage quota is exhausted. Delete files to free up space, then retry the upload.

### Example

```bash
curl https://api.anthropic.com/v1/files \
    -H 'Content-Type: multipart/form-data' \
    -H 'anthropic-version: 2026-10-21' \
    -H "Authorization: Bearer $ANTHROPIC_API_KEY" \
    -F 'file=@/path/to/file'
```

#### Response (200)

```json
{
  "id": "file_011CNha8iCJcU1wXNR6q4V8w",
  "created_at": "2025-04-15T18:37:24.100435Z",
  "filename": "document.pdf",
  "mime_type": "application/pdf",
  "size_bytes": 102400,
  "type": "file",
  "downloadable": false,
  "expires_at": "2025-05-15T18:37:24.100435Z"
}
```

### Example (Claude Platform on AWS)

```bash
curl https://aws-external-anthropic.$AWS_REGION.api.aws/v1/files \
    -H 'Content-Type: multipart/form-data' \
    -H 'anthropic-version: 2026-10-21' \
    -H "Authorization: Bearer $ANTHROPIC_AWS_API_KEY" \
    -H "anthropic-workspace-id: $ANTHROPIC_AWS_WORKSPACE_ID" \
    -F 'file=@/path/to/file'
```

### Example (Google Cloud, Anthropic managed)

```bash
curl https://claude.googleapis.com/v1/projects/$ANTHROPIC_GOOGLE_CLOUD_PROJECT/locations/global/workspaces/$ANTHROPIC_GOOGLE_CLOUD_WORKSPACE_ID/invoke/v1/files \
    -H 'Content-Type: multipart/form-data' \
    -H 'anthropic-version: 2026-10-21' \
    -H "Authorization: Bearer $(gcloud auth application-default print-access-token)" \
    -F 'file=@/path/to/file'
```

### Example (Microsoft Foundry)

```bash
curl https://$ANTHROPIC_FOUNDRY_RESOURCE.services.ai.azure.com/anthropic/v1/files \
    -H 'Content-Type: multipart/form-data' \
    -H 'anthropic-version: 2026-10-21' \
    -H "api-key: $ANTHROPIC_FOUNDRY_API_KEY" \
    -F 'file=@/path/to/file'
```

## List Files

**GET** `/v1/files`

List Files

### Query parameters

- `"ids[]": optional array of string`

  Restrict the result set to Files whose `id` is in this list. At most 100 entries (after de-duplication). Mutually exclusive with `page` and `limit`. When supplied, the response is always a single page (`next_page` is null). IDs that do not resolve to a visible File — including deleted Files — are silently omitted.

- `limit: optional number`

  Number of items to return per page.

  Defaults to `20`. Ranges from `1` to `1000`.

  default: 20, minimum: 1, maximum: 1000

- `page: optional string`

  Opaque page cursor returned in a prior list response's `next_page`. Prefixed `page_`.

### Headers

- `"anthropic-version": optional string`

  The version of the Claude API you want to use.

  Read more about versioning and our version history [here](https://platform.claude.com/docs/en/api/versioning?sdk=http).

- `"anthropic-workspace-id": optional string`

  Optional header to select the Workspace for this request. The value is a Workspace ID (for example, `wrkspc_011CZkZaBF1tNoB5wlCeusgy`).

  Only needed for credentials that can act on more than one Workspace. A credential that belongs to a specific Workspace may omit it; if sent, it must match that Workspace.

### Returns

- `data: array of FileMetadata`

  List of file metadata objects.

  - `type: "file"`

    Object type.

    For files, this is always `"file"`.

  - `id: string`

    Unique object identifier.

    The format and length of IDs may change over time.

  - `created_at: string`

    RFC 3339 datetime string representing when the file was created.

    format: date-time

  - `filename: string`

    Original filename of the uploaded file.

    minLength: 1, maxLength: 500

  - `mime_type: string`

    MIME type of the file.

    minLength: 1, maxLength: 255

  - `size_bytes: number`

    Size of the file in bytes.

    minimum: 0

  - `downloadable: optional boolean`

    Whether the file can be downloaded.

    default: false

  - `expires_at: optional string or null`

    RFC 3339 datetime string representing when the file will expire and become unavailable for download. Null if the file does not expire. For files uploaded with `expires_in_seconds`, this is the upload time plus that value.

    format: date-time

- `next_page: optional string or null`

  Opaque cursor for the next page. Supply as `?page=` to fetch the next page; null when there are no more results.

### Errors

Any method can also return the general [HTTP errors](https://platform.claude.com/docs/en/api/errors?sdk=http).

Each code below is the value of `error.details.error_code` in the response body.

- `claude_code_key_creator_not_member` (HTTP status 400)

  The API key belongs to the Claude Code workspace, and the user who created it is no longer a member of the organization or of that workspace.

- `cmek_key_disabled` (HTTP status 400)

  The workspace's customer-managed encryption key is disabled or revoked. Re-enable the key, then retry.

- `cmek_key_network_blocked` (HTTP status 400)

  The key management service's network access controls blocked the request to the workspace's customer-managed encryption key. The key itself may be healthy.

- `organization_on_hold` (HTTP status 400)

  Anthropic has disabled the organization for trust and safety reasons. An organization disabled for any other reason, such as billing, does not get this code. `appeal_url`, when present, is where the organization can appeal.

### Example

```bash
curl https://api.anthropic.com/v1/files \
    -H 'anthropic-version: 2026-10-21' \
    -H "Authorization: Bearer $ANTHROPIC_API_KEY"
```

#### Response (200)

```json
{
  "data": [
    {
      "id": "file_011CNha8iCJcU1wXNR6q4V8w",
      "created_at": "2025-04-15T18:37:24.100435Z",
      "filename": "document.pdf",
      "mime_type": "application/pdf",
      "size_bytes": 102400,
      "type": "file",
      "downloadable": false,
      "expires_at": "2025-05-15T18:37:24.100435Z"
    }
  ],
  "next_page": "next_page"
}
```

### Example (Claude Platform on AWS)

```bash
curl https://aws-external-anthropic.$AWS_REGION.api.aws/v1/files \
    -H 'anthropic-version: 2026-10-21' \
    --aws-sigv4 "aws:amz:$AWS_REGION:aws-external-anthropic" \
    --user "$AWS_ACCESS_KEY_ID:$AWS_SECRET_ACCESS_KEY" \
    -H "x-amz-security-token: $AWS_SESSION_TOKEN" \
    -H "anthropic-workspace-id: $ANTHROPIC_AWS_WORKSPACE_ID"
```

### Example (Google Cloud, Anthropic managed)

```bash
curl https://claude.googleapis.com/v1/projects/$ANTHROPIC_GOOGLE_CLOUD_PROJECT/locations/global/workspaces/$ANTHROPIC_GOOGLE_CLOUD_WORKSPACE_ID/invoke/v1/files \
    -H 'anthropic-version: 2026-10-21' \
    -H "Authorization: Bearer $(gcloud auth application-default print-access-token)"
```

### Example (Microsoft Foundry)

```bash
curl https://$ANTHROPIC_FOUNDRY_RESOURCE.services.ai.azure.com/anthropic/v1/files \
    -H 'anthropic-version: 2026-10-21' \
    -H "api-key: $ANTHROPIC_FOUNDRY_API_KEY"
```

## Download File

**GET** `/v1/files/{file_id}/content`

Download File

### Path parameters

- `file_id: string`

  ID of the File.

### Headers

- `"anthropic-version": optional string`

  The version of the Claude API you want to use.

  Read more about versioning and our version history [here](https://platform.claude.com/docs/en/api/versioning?sdk=http).

- `"anthropic-workspace-id": optional string`

  Optional header to select the Workspace for this request. The value is a Workspace ID (for example, `wrkspc_011CZkZaBF1tNoB5wlCeusgy`).

  Only needed for credentials that can act on more than one Workspace. A credential that belongs to a specific Workspace may omit it; if sent, it must match that Workspace.

### Errors

Any method can also return the general [HTTP errors](https://platform.claude.com/docs/en/api/errors?sdk=http).

Each code below is the value of `error.details.error_code` in the response body.

- `claude_code_key_creator_not_member` (HTTP status 400)

  The API key belongs to the Claude Code workspace, and the user who created it is no longer a member of the organization or of that workspace.

- `cmek_key_disabled` (HTTP status 400)

  The workspace's customer-managed encryption key is disabled or revoked. Re-enable the key, then retry.

- `cmek_key_network_blocked` (HTTP status 400)

  The key management service's network access controls blocked the request to the workspace's customer-managed encryption key. The key itself may be healthy.

- `file_not_downloadable` (HTTP status 400)

  The file has `downloadable: false`. Only files generated by a tool, such as the code execution tool, can be downloaded.

- `organization_on_hold` (HTTP status 400)

  Anthropic has disabled the organization for trust and safety reasons. An organization disabled for any other reason, such as billing, does not get this code. `appeal_url`, when present, is where the organization can appeal.

- `file_expired` (HTTP status 404)

  The file's `expires_at` has passed, so its content is no longer available.

### Example

```bash
curl https://api.anthropic.com/v1/files/$FILE_ID/content \
    -H 'anthropic-version: 2026-10-21' \
    -H "Authorization: Bearer $ANTHROPIC_API_KEY"
```

### Example (Claude Platform on AWS)

```bash
curl https://aws-external-anthropic.$AWS_REGION.api.aws/v1/files/$FILE_ID/content \
    -H 'anthropic-version: 2026-10-21' \
    --aws-sigv4 "aws:amz:$AWS_REGION:aws-external-anthropic" \
    --user "$AWS_ACCESS_KEY_ID:$AWS_SECRET_ACCESS_KEY" \
    -H "x-amz-security-token: $AWS_SESSION_TOKEN" \
    -H "anthropic-workspace-id: $ANTHROPIC_AWS_WORKSPACE_ID"
```

### Example (Google Cloud, Anthropic managed)

```bash
curl https://claude.googleapis.com/v1/projects/$ANTHROPIC_GOOGLE_CLOUD_PROJECT/locations/global/workspaces/$ANTHROPIC_GOOGLE_CLOUD_WORKSPACE_ID/invoke/v1/files/$FILE_ID/content \
    -H 'anthropic-version: 2026-10-21' \
    -H "Authorization: Bearer $(gcloud auth application-default print-access-token)"
```

### Example (Microsoft Foundry)

```bash
curl https://$ANTHROPIC_FOUNDRY_RESOURCE.services.ai.azure.com/anthropic/v1/files/$FILE_ID/content \
    -H 'anthropic-version: 2026-10-21' \
    -H "api-key: $ANTHROPIC_FOUNDRY_API_KEY"
```

## Get File Metadata

**GET** `/v1/files/{file_id}`

Get File Metadata

### Path parameters

- `file_id: string`

  ID of the File.

### Headers

- `"anthropic-version": optional string`

  The version of the Claude API you want to use.

  Read more about versioning and our version history [here](https://platform.claude.com/docs/en/api/versioning?sdk=http).

- `"anthropic-workspace-id": optional string`

  Optional header to select the Workspace for this request. The value is a Workspace ID (for example, `wrkspc_011CZkZaBF1tNoB5wlCeusgy`).

  Only needed for credentials that can act on more than one Workspace. A credential that belongs to a specific Workspace may omit it; if sent, it must match that Workspace.

### Returns

- `FileMetadata object`

  - `type: "file"`

    Object type.

    For files, this is always `"file"`.

  - `id: string`

    Unique object identifier.

    The format and length of IDs may change over time.

  - `created_at: string`

    RFC 3339 datetime string representing when the file was created.

    format: date-time

  - `filename: string`

    Original filename of the uploaded file.

    minLength: 1, maxLength: 500

  - `mime_type: string`

    MIME type of the file.

    minLength: 1, maxLength: 255

  - `size_bytes: number`

    Size of the file in bytes.

    minimum: 0

  - `downloadable: optional boolean`

    Whether the file can be downloaded.

    default: false

  - `expires_at: optional string or null`

    RFC 3339 datetime string representing when the file will expire and become unavailable for download. Null if the file does not expire. For files uploaded with `expires_in_seconds`, this is the upload time plus that value.

    format: date-time

### Errors

Any method can also return the general [HTTP errors](https://platform.claude.com/docs/en/api/errors?sdk=http).

Each code below is the value of `error.details.error_code` in the response body.

- `claude_code_key_creator_not_member` (HTTP status 400)

  The API key belongs to the Claude Code workspace, and the user who created it is no longer a member of the organization or of that workspace.

- `cmek_key_disabled` (HTTP status 400)

  The workspace's customer-managed encryption key is disabled or revoked. Re-enable the key, then retry.

- `cmek_key_network_blocked` (HTTP status 400)

  The key management service's network access controls blocked the request to the workspace's customer-managed encryption key. The key itself may be healthy.

- `organization_on_hold` (HTTP status 400)

  Anthropic has disabled the organization for trust and safety reasons. An organization disabled for any other reason, such as billing, does not get this code. `appeal_url`, when present, is where the organization can appeal.

### Example

```bash
curl https://api.anthropic.com/v1/files/$FILE_ID \
    -H 'anthropic-version: 2026-10-21' \
    -H "Authorization: Bearer $ANTHROPIC_API_KEY"
```

#### Response (200)

```json
{
  "id": "file_011CNha8iCJcU1wXNR6q4V8w",
  "created_at": "2025-04-15T18:37:24.100435Z",
  "filename": "document.pdf",
  "mime_type": "application/pdf",
  "size_bytes": 102400,
  "type": "file",
  "downloadable": false,
  "expires_at": "2025-05-15T18:37:24.100435Z"
}
```

### Example (Claude Platform on AWS)

```bash
curl https://aws-external-anthropic.$AWS_REGION.api.aws/v1/files/$FILE_ID \
    -H 'anthropic-version: 2026-10-21' \
    --aws-sigv4 "aws:amz:$AWS_REGION:aws-external-anthropic" \
    --user "$AWS_ACCESS_KEY_ID:$AWS_SECRET_ACCESS_KEY" \
    -H "x-amz-security-token: $AWS_SESSION_TOKEN" \
    -H "anthropic-workspace-id: $ANTHROPIC_AWS_WORKSPACE_ID"
```

### Example (Google Cloud, Anthropic managed)

```bash
curl https://claude.googleapis.com/v1/projects/$ANTHROPIC_GOOGLE_CLOUD_PROJECT/locations/global/workspaces/$ANTHROPIC_GOOGLE_CLOUD_WORKSPACE_ID/invoke/v1/files/$FILE_ID \
    -H 'anthropic-version: 2026-10-21' \
    -H "Authorization: Bearer $(gcloud auth application-default print-access-token)"
```

### Example (Microsoft Foundry)

```bash
curl https://$ANTHROPIC_FOUNDRY_RESOURCE.services.ai.azure.com/anthropic/v1/files/$FILE_ID \
    -H 'anthropic-version: 2026-10-21' \
    -H "api-key: $ANTHROPIC_FOUNDRY_API_KEY"
```

## Delete File

**DELETE** `/v1/files/{file_id}`

Delete File

### Path parameters

- `file_id: string`

  ID of the File.

### Headers

- `"anthropic-version": optional string`

  The version of the Claude API you want to use.

  Read more about versioning and our version history [here](https://platform.claude.com/docs/en/api/versioning?sdk=http).

- `"anthropic-workspace-id": optional string`

  Optional header to select the Workspace for this request. The value is a Workspace ID (for example, `wrkspc_011CZkZaBF1tNoB5wlCeusgy`).

  Only needed for credentials that can act on more than one Workspace. A credential that belongs to a specific Workspace may omit it; if sent, it must match that Workspace.

### Returns

- `DeletedFile object`

  - `type: optional "file_deleted"`

    Deleted object type.

    For file deletion, this is always `"file_deleted"`.

    default: file_deleted

  - `id: string`

    ID of the deleted file.

### Errors

Any method can also return the general [HTTP errors](https://platform.claude.com/docs/en/api/errors?sdk=http).

Each code below is the value of `error.details.error_code` in the response body.

- `claude_code_key_creator_not_member` (HTTP status 400)

  The API key belongs to the Claude Code workspace, and the user who created it is no longer a member of the organization or of that workspace.

- `cmek_key_disabled` (HTTP status 400)

  The workspace's customer-managed encryption key is disabled or revoked. Re-enable the key, then retry.

- `cmek_key_network_blocked` (HTTP status 400)

  The key management service's network access controls blocked the request to the workspace's customer-managed encryption key. The key itself may be healthy.

- `organization_on_hold` (HTTP status 400)

  Anthropic has disabled the organization for trust and safety reasons. An organization disabled for any other reason, such as billing, does not get this code. `appeal_url`, when present, is where the organization can appeal.

### Example

```bash
curl https://api.anthropic.com/v1/files/$FILE_ID \
    -X DELETE \
    -H 'anthropic-version: 2026-10-21' \
    -H "Authorization: Bearer $ANTHROPIC_API_KEY"
```

#### Response (200)

```json
{
  "id": "file_011CNha8iCJcU1wXNR6q4V8w",
  "type": "file_deleted"
}
```

### Example (Claude Platform on AWS)

```bash
curl https://aws-external-anthropic.$AWS_REGION.api.aws/v1/files/$FILE_ID \
    -X DELETE \
    -H 'anthropic-version: 2026-10-21' \
    --aws-sigv4 "aws:amz:$AWS_REGION:aws-external-anthropic" \
    --user "$AWS_ACCESS_KEY_ID:$AWS_SECRET_ACCESS_KEY" \
    -H "x-amz-security-token: $AWS_SESSION_TOKEN" \
    -H "anthropic-workspace-id: $ANTHROPIC_AWS_WORKSPACE_ID"
```

### Example (Google Cloud, Anthropic managed)

```bash
curl https://claude.googleapis.com/v1/projects/$ANTHROPIC_GOOGLE_CLOUD_PROJECT/locations/global/workspaces/$ANTHROPIC_GOOGLE_CLOUD_WORKSPACE_ID/invoke/v1/files/$FILE_ID \
    -X DELETE \
    -H 'anthropic-version: 2026-10-21' \
    -H "Authorization: Bearer $(gcloud auth application-default print-access-token)"
```

### Example (Microsoft Foundry)

```bash
curl https://$ANTHROPIC_FOUNDRY_RESOURCE.services.ai.azure.com/anthropic/v1/files/$FILE_ID \
    -X DELETE \
    -H 'anthropic-version: 2026-10-21' \
    -H "api-key: $ANTHROPIC_FOUNDRY_API_KEY"
```

## Domain types

### Deleted File

- `DeletedFile object`

  - `type: optional "file_deleted"`

    Deleted object type.

    For file deletion, this is always `"file_deleted"`.

    default: file_deleted

  - `id: string`

    ID of the deleted file.

### File Expired Error Details

- `FileExpiredErrorDetails object`

  - `error_code: "file_expired"`

### File Metadata

- `FileMetadata object`

  - `type: "file"`

    Object type.

    For files, this is always `"file"`.

  - `id: string`

    Unique object identifier.

    The format and length of IDs may change over time.

  - `created_at: string`

    RFC 3339 datetime string representing when the file was created.

    format: date-time

  - `filename: string`

    Original filename of the uploaded file.

    minLength: 1, maxLength: 500

  - `mime_type: string`

    MIME type of the file.

    minLength: 1, maxLength: 255

  - `size_bytes: number`

    Size of the file in bytes.

    minimum: 0

  - `downloadable: optional boolean`

    Whether the file can be downloaded.

    default: false

  - `expires_at: optional string or null`

    RFC 3339 datetime string representing when the file will expire and become unavailable for download. Null if the file does not expire. For files uploaded with `expires_in_seconds`, this is the upload time plus that value.

    format: date-time

### File Not Downloadable Error Details

- `FileNotDownloadableErrorDetails object`

  - `error_code: "file_not_downloadable"`

### Storage Quota Exceeded Error Details

- `StorageQuotaExceededErrorDetails object`

  - `error_code: "storage_quota_exceeded"`

## Errors

### file_not_downloadable

HTTP status 400

- `error_code: "file_not_downloadable"`

  The file has `downloadable: false`. Only files generated by a tool, such as the code execution tool, can be downloaded.

  - `details: FileNotDownloadableErrorDetails`

    - `error_code: "file_not_downloadable"`

### storage_quota_exceeded

HTTP status 400

- `error_code: "storage_quota_exceeded"`

  The organization's file storage quota is exhausted. Delete files to free up space, then retry the upload.

  - `details: StorageQuotaExceededErrorDetails`

    - `error_code: "storage_quota_exceeded"`

### file_expired

HTTP status 404

- `error_code: "file_expired"`

  The file's `expires_at` has passed, so its content is no longer available.

  - `details: FileExpiredErrorDetails`

    - `error_code: "file_expired"`