---
title: Messages
url: https://platform.claude.com/docs/en/api/messages
---

# Messages

## Create a Message

**POST** `/v1/messages`

Send a structured list of input messages with text and/or image content, and the model will generate the next message in the conversation.

The Messages API can be used for either single queries or stateless multi-turn conversations.

Learn more about the Messages API in our [user guide](https://platform.claude.com/docs/en/get-started?sdk=http)

### Headers

- `"anthropic-version": optional string`

  The version of the Claude API you want to use.

  Read more about versioning and our version history [here](https://platform.claude.com/docs/en/api/versioning?sdk=http).

- `"anthropic-user-profile-id": optional string`

  The user profile ID to attribute this request to. Use when acting on behalf of a party other than your organization.

- `"anthropic-workspace-id": optional string`

  Optional header to select the Workspace for this request. The value is a Workspace ID (for example, `wrkspc_011CZkZaBF1tNoB5wlCeusgy`).

  Only needed for credentials that can act on more than one Workspace. A credential that belongs to a specific Workspace may omit it; if sent, it must match that Workspace.

### Body parameters

- `max_tokens: number`

  The maximum number of tokens to generate before stopping.

  Note that our models may stop _before_ reaching this maximum. The limit applies to each call to the requested model. A request that uses server tools can call the model more than once, so `usage.output_tokens` can exceed `max_tokens`.

  Set to `0` to populate the [prompt cache](https://platform.claude.com/docs/en/build-with-claude/prompt-caching?sdk=http#pre-warming-the-cache) without generating a response.

  Different models have different maximum values for this parameter.  See [models](https://platform.claude.com/docs/en/about-claude/models/overview?sdk=http) for details.

  minimum: 0

- `messages: array of MessageParam`

  Input messages.

  Our models are trained to operate on alternating `user` and `assistant` conversational turns. When creating a new `Message`, you specify the prior conversational turns with the `messages` parameter, and the model then generates the next `Message` in the conversation. Consecutive `user` or `assistant` turns in your request will be combined into a single turn.

  Each input message must be an object with a `role` and `content`. You can specify a single `user`-role message, or you can include multiple `user` and `assistant` messages.

  If the final message uses the `assistant` role, the response content will continue immediately from the content in that message. This can be used to constrain part of the model's response. This is called prefill. On models that don't support prefill, creating a message that ends with a partial `assistant` response returns a 400 error. See [Prefill not supported](https://platform.claude.com/docs/en/api/errors?sdk=http#prefill-not-supported).

  Example with a single `user` message:

  ```json
  [{"role": "user", "content": "Hello, Claude"}]
  ```

  Example with multiple conversational turns:

  ```json
  [
    {"role": "user", "content": "Hello there."},
    {"role": "assistant", "content": "Hi, I'm Claude. How can I help you?"},
    {"role": "user", "content": "Can you explain LLMs in plain English?"},
  ]
  ```

  Example with a partially-filled response from Claude, for models that support prefill:

  ```json
  [
    {"role": "user", "content": "What's the Greek name for Sun? (A) Sol (B) Helios (C) Sun"},
    {"role": "assistant", "content": "The best answer is ("},
  ]
  ```

  Each input message `content` may be either a single `string` or an array of content blocks, where each block has a specific `type`. Using a `string` for `content` is shorthand for an array of one content block of type `"text"`. The following input messages are equivalent:

  ```json
  {"role": "user", "content": "Hello, Claude"}
  ```

  ```json
  {"role": "user", "content": [{"type": "text", "text": "Hello, Claude"}]}
  ```

  See [input examples](https://platform.claude.com/docs/en/build-with-claude/working-with-messages?sdk=http).

  Note that if you want to include a [system prompt](https://platform.claude.com/docs/en/build-with-claude/prompt-engineering/claude-prompting-best-practices?sdk=http#give-claude-a-role), you can use the top-level `system` parameter.

  There is a limit of 100,000 messages in a single request.

  - `UserMessageParam object`

    - `content: MessageContentParam`

      - `string`

      - `array of ContentBlockParam`

        - `TextBlockParam object`

          - `type: "text"`

          - `text: string`

            minLength: 1

          - `cache_control: optional CacheControlEphemeral or null`

            Create a cache control breakpoint at this content block.

            - `type: "ephemeral"`

            - `ttl: optional "5m" or "1h"`

              The time-to-live for the cache control breakpoint.

              This may be one the following values:

              - `5m`: 5 minutes
              - `1h`: 1 hour

              Defaults to `5m`. See [prompt caching pricing](https://platform.claude.com/docs/en/build-with-claude/prompt-caching?sdk=http) for details.

              - `"5m"`

              - `"1h"`

          - `citations: optional array of TextCitationParam or null`

            - `CitationCharLocationParam object`

              - `type: "char_location"`

              - `cited_text: string`

              - `document_index: number`

                minimum: 0

              - `document_title: string or null`

                minLength: 1, maxLength: 500

              - `end_char_index: number`

              - `start_char_index: number`

                minimum: 0

            - `CitationPageLocationParam object`

              - `type: "page_location"`

              - `cited_text: string`

              - `document_index: number`

                minimum: 0

              - `document_title: string or null`

                minLength: 1, maxLength: 500

              - `end_page_number: number`

              - `start_page_number: number`

                minimum: 1

            - `CitationContentBlockLocationParam object`

              - `type: "content_block_location"`

              - `cited_text: string`

                The full text of the cited block range, concatenated.

                Always equals the contents of `content[start_block_index:end_block_index]` joined together. The text block is the minimal citable unit; this field is never a substring of a single block. Not counted toward output tokens, and not counted toward input tokens when sent back in subsequent turns.

              - `document_index: number`

                minimum: 0

              - `document_title: string or null`

                minLength: 1, maxLength: 500

              - `end_block_index: number`

                Exclusive 0-based end index of the cited block range in the source's `content` array.

                Always greater than `start_block_index`; a single-block citation has `end_block_index = start_block_index + 1`.

              - `start_block_index: number`

                0-based index of the first cited block in the source's `content` array.

                minimum: 0

            - `CitationWebSearchResultLocationParam object`

              - `type: "web_search_result_location"`

              - `cited_text: string`

              - `encrypted_index: string`

              - `title: string or null`

                minLength: 1, maxLength: 512

              - `url: string`

                minLength: 1

            - `CitationSearchResultLocationParam object`

              - `type: "search_result_location"`

              - `cited_text: string`

                The full text of the cited block range, concatenated.

                Always equals the contents of `content[start_block_index:end_block_index]` joined together. The text block is the minimal citable unit; this field is never a substring of a single block. Not counted toward output tokens, and not counted toward input tokens when sent back in subsequent turns.

              - `end_block_index: number`

                Exclusive 0-based end index of the cited block range in the source's `content` array.

                Always greater than `start_block_index`; a single-block citation has `end_block_index = start_block_index + 1`.

              - `search_result_index: number`

                0-based index of the cited search result among all `search_result` content blocks in the request, in the order they appear across messages and tool results.

                Counted separately from `document_index`; server-side web search results are not included in this count.

                minimum: 0

              - `source: string`

              - `start_block_index: number`

                0-based index of the first cited block in the source's `content` array.

                minimum: 0

              - `title: string or null`

        - `ImageBlockParam object`

          - `type: "image"`

          - `source: Base64ImageSource or URLImageSource or FileImageSource`

            - `Base64ImageSource object`

              - `type: "base64"`

              - `data: string`

                format: byte

              - `media_type: "image/jpeg" or "image/png" or "image/gif" or "image/webp"`

                - `"image/jpeg"`

                - `"image/png"`

                - `"image/gif"`

                - `"image/webp"`

            - `URLImageSource object`

              - `type: "url"`

              - `url: string`

            - `FileImageSource object`

              - `type: "file"`

              - `file_id: string`

          - `cache_control: optional CacheControlEphemeral or null`

            Create a cache control breakpoint at this content block.

          - `transformations: optional ImageTransformationsParam or null`

            Configures the transformations the server applies to this image before the model observes it. Each key names a condition the server transforms images for; its value selects the transformation applied. Omitted keys keep their default behavior, and an empty object is equivalent to omitting the field.

            - `oversized_image: optional "downsize" or "error"`

              What the server does when this image exceeds the model's maximum image size. `"downsize"` (the default) scales the image down to fit, which changes the dimensions the model observes without telling you. `"error"` instead rejects the request with a 400 error naming the image's dimensions and the largest dimensions that fit, so you can scale the image deliberately — your image is never silently scaled down.

              - `"downsize"`

              - `"error"`

        - `DocumentBlockParam object`

          - `type: "document"`

          - `source: Base64PDFSource or PlainTextSource or ContentBlockSource or 2 more`

            - `Base64PDFSource object`

              - `type: "base64"`

              - `data: string`

                format: byte

              - `media_type: "application/pdf"`

            - `PlainTextSource object`

              - `type: "text"`

              - `data: string`

              - `media_type: "text/plain"`

            - `ContentBlockSource object`

              - `type: "content"`

              - `content: string or array of ContentBlockSourceContent`

                - `string`

                - `ContentBlockSourceContent = array of ContentBlockSourceContent`

                  - `TextBlockParam object`

                  - `ImageBlockParam object`

            - `URLPDFSource object`

              - `type: "url"`

              - `url: string`

            - `FileDocumentSource object`

              - `type: "file"`

              - `file_id: string`

          - `cache_control: optional CacheControlEphemeral or null`

            Create a cache control breakpoint at this content block.

          - `citations: optional CitationsConfigParam or null`

            - `enabled: optional boolean`

          - `context: optional string or null`

            minLength: 1

          - `title: optional string or null`

            minLength: 1, maxLength: 500

        - `SearchResultBlockParam object`

          - `type: "search_result"`

          - `content: array of TextBlockParam`

            - `type: "text"`

            - `text: string`

              minLength: 1

            - `cache_control: optional CacheControlEphemeral or null`

              Create a cache control breakpoint at this content block.

            - `citations: optional array of TextCitationParam or null`

          - `source: string`

          - `title: string`

          - `cache_control: optional CacheControlEphemeral or null`

            Create a cache control breakpoint at this content block.

          - `citations: optional CitationsConfigParam`

        - `ThinkingBlockParam object`

          - `type: "thinking"`

          - `signature: string`

            The `signature` value of this thinking block, exactly as returned by the API in a previous response. Used to verify that the block was generated by Claude.

            Thinking blocks must be passed back unmodified and in their original order; a modified block results in a 400 `invalid_request_error`.

          - `thinking: string`

            The `thinking` text of this block as returned by the API.

        - `RedactedThinkingBlockParam object`

          - `type: "redacted_thinking"`

          - `data: string`

            The `data` value of this redacted thinking block, exactly as returned by the API in a previous response. Opaque and encrypted; pass it back unchanged.

        - `ToolUseBlockParam object`

          - `type: "tool_use"`

          - `id: string`

            pattern: ^[a-zA-Z0-9_-]+$

          - `input: map[unknown]`

          - `name: string`

            minLength: 1, maxLength: 200

          - `cache_control: optional CacheControlEphemeral or null`

            Create a cache control breakpoint at this content block.

          - `caller: optional DirectCaller or ServerToolCaller or ServerToolCaller20260120`

            - `DirectCaller object`

              Tool invocation directly from the model.

              - `type: "direct"`

            - `ServerToolCaller object`

              Tool invocation generated by a server-side tool.

              - `type: "code_execution_20250825"`

              - `tool_id: string`

                pattern: ^srvtoolu_[a-zA-Z0-9_]+$

            - `ServerToolCaller20260120 object`

              - `type: "code_execution_20260120"`

              - `tool_id: string`

                pattern: ^srvtoolu_[a-zA-Z0-9_]+$

          - `toolset_name: optional string or null`

            For a toolset member tool_use, the toolset family this member belongs to.

            minLength: 1, maxLength: 64, pattern: ^[a-zA-Z0-9_-]+$

        - `ToolResultBlockParam object`

          - `type: "tool_result"`

          - `tool_use_id: string`

            pattern: ^[a-zA-Z0-9_-]+$

          - `cache_control: optional CacheControlEphemeral or null`

            Create a cache control breakpoint at this content block.

          - `content: optional string or array of TextBlockParam or ImageBlockParam or SearchResultBlockParam or 3 more`

            - `string`

            - `array of TextBlockParam or ImageBlockParam or SearchResultBlockParam or 3 more`

              - `TextBlockParam object`

              - `ImageBlockParam object`

              - `SearchResultBlockParam object`

              - `DocumentBlockParam object`

              - `ToolReferenceBlockParam object`

                Tool reference block that can be included in tool_result content.

                - `type: "tool_reference"`

                - `tool_name: string`

                  minLength: 1, maxLength: 256, pattern: ^[a-zA-Z0-9_-]{1,256}$

                - `cache_control: optional CacheControlEphemeral or null`

                  Create a cache control breakpoint at this content block.

              - `BrowserStateBlockParam object`

                The caller's browser state after a browser toolset member call —
                the full inventory of open tabs, which tab is active, and any side
                effects (tabs opened, download state changes) the call produced.

                At most one per `tool_result`, only on a non-error result answering a
                browser toolset member `tool_use`. The server renders the
                model-visible text from it; the model never sees the raw fields.

                - `type: "browser_state"`

                - `tabs: array of BrowserStateTabEntry`

                  All tabs open in the browser after this call — the full inventory, not a delta. May be empty. Whenever non-empty, exactly one entry carries `active: true`.

                  maxItems: 100

                  - `tab_id: string`

                    The caller-assigned identifier for this tab, unique within the inventory.

                    minLength: 1, maxLength: 4096, pattern: ^[^\x00-\x1f\x7f-\x9f\u2028\u2029]*$

                  - `title: string`

                    The title of the page the tab is showing. May be empty.

                    maxLength: 4096, pattern: ^[^\x00-\x1f\x7f-\x9f\u2028\u2029]*$

                  - `url: string`

                    The URL of the page the tab is showing. May be empty.

                    maxLength: 4096, pattern: ^[^\x00-\x1f\x7f-\x9f\u2028\u2029]*$

                  - `active: optional boolean`

                    Whether this tab is the active tab after this call. Whenever `tabs` is non-empty, exactly one entry is marked `active: true`.

                - `cache_control: optional CacheControlEphemeral or null`

                  Create a cache control breakpoint at this content block.

                - `state_changes: optional array of BrowserStateChange or null`

                  Tabs opened and download state changes during this call. "Nothing to report" is expressed by omitting the field, never by an empty list.

                  minItems: 1, maxItems: 200

                  - `BrowserStateChangeTabOpened object`

                    A tab this call's execution opened that remains open at its end —
                    the creation delta of the `tabs` inventory, not an event log.

                    Carries only the `tab_id`; the tab's `title` and `url` live on its
                    `tabs` entry, which must include the same `tab_id`. A tab opened
                    during a failed call gets no deferred `tab_opened`; it simply appears
                    in the next result's `tabs` inventory.

                    - `type: "tab_opened"`

                    - `tab_id: string`

                      The `tab_id` of the opened tab, present in `tabs`.

                      minLength: 1, maxLength: 4096, pattern: ^[^\x00-\x1f\x7f-\x9f\u2028\u2029]*$

                  - `BrowserStateChangeDownloadStarted object`

                    A file download that started during this call.

                    - `type: "download_started"`

                    - `download_id: string`

                      The caller-assigned identifier for this download, stable across the state changes reporting it.

                      minLength: 1, maxLength: 4096, pattern: ^[^\x00-\x1f\x7f-\x9f\u2028\u2029]*$

                    - `url: string`

                      The final post-redirect URL the download was served from.

                      maxLength: 4096, pattern: ^[^\x00-\x1f\x7f-\x9f\u2028\u2029]*$

                  - `BrowserStateChangeDownloadCompleted object`

                    A file download that finished during this call, reported with the
                    same `download_id` as its `download_started` — or without a prior
                    `download_started`, when the download finished during the call that
                    started it (at most one state change per `download_id` per result).

                    - `type: "download_completed"`

                    - `download_id: string`

                      The caller-assigned identifier for this download, stable across the state changes reporting it.

                      minLength: 1, maxLength: 4096, pattern: ^[^\x00-\x1f\x7f-\x9f\u2028\u2029]*$

                    - `url: string`

                      The final post-redirect URL the download was served from.

                      maxLength: 4096, pattern: ^[^\x00-\x1f\x7f-\x9f\u2028\u2029]*$

                    - `path: optional string or null`

                      Where the executor saved the file, on the executor's filesystem. Only included when another tool in the same environment can read the file at that path.

                      maxLength: 4096, pattern: ^[^\x00-\x1f\x7f-\x9f\u2028\u2029]*$

                    - `size_bytes: optional number or null`

                      The completed download's size.

                      minimum: 0

                  - `BrowserStateChangeDownloadFailed object`

                    A file download that failed — or was cancelled — during this call.

                    - `type: "download_failed"`

                    - `download_id: string`

                      The caller-assigned identifier for this download, stable across the state changes reporting it.

                      minLength: 1, maxLength: 4096, pattern: ^[^\x00-\x1f\x7f-\x9f\u2028\u2029]*$

                    - `url: string`

                      The final post-redirect URL the download was served from.

                      maxLength: 4096, pattern: ^[^\x00-\x1f\x7f-\x9f\u2028\u2029]*$

                    - `error: optional string or null`

                      The failure or cancellation detail, when known.

                      maxLength: 4096, pattern: ^[^\x00-\x1f\x7f-\x9f\u2028\u2029]*$

          - `is_error: optional boolean`

          - `status: optional "running" or "completed" or "failed"`

            The state of the tool call after this result. `running` keeps the call open, so that later `user` messages can send more results for it. `running` works only for a call to a custom tool that the request defines, and only when the model made that call directly, not from code execution. The request must then declare the `wait_20261101` tool. `completed` and `failed` end the call, and `failed` means the same as `is_error: true`. `status` and `is_error` cannot be sent together. Without `status`, the call ends as `failed` if `is_error` is true, and as `completed` otherwise.

            - `"running"`

            - `"completed"`

            - `"failed"`

          - `toolset_name: optional string or null`

            For a toolset member tool_result, the toolset family of the paired tool_use.

            minLength: 1, maxLength: 64, pattern: ^[a-zA-Z0-9_-]+$

        - `ServerToolUseBlockParam object`

          - `type: "server_tool_use"`

          - `id: string`

            pattern: ^srvtoolu_[a-zA-Z0-9_]+$

          - `input: map[unknown]`

          - `name: "web_search" or "web_fetch" or "code_execution" or 4 more`

            - `"web_search"`

            - `"web_fetch"`

            - `"code_execution"`

            - `"bash_code_execution"`

            - `"text_editor_code_execution"`

            - `"tool_search_tool_regex"`

            - `"tool_search_tool_bm25"`

          - `cache_control: optional CacheControlEphemeral or null`

            Create a cache control breakpoint at this content block.

          - `caller: optional DirectCaller or ServerToolCaller or ServerToolCaller20260120`

            - `DirectCaller object`

              Tool invocation directly from the model.

            - `ServerToolCaller object`

              Tool invocation generated by a server-side tool.

            - `ServerToolCaller20260120 object`

        - `WebSearchToolResultBlockParam object`

          - `type: "web_search_tool_result"`

          - `content: WebSearchToolResultBlockParamContent`

            - `WebSearchToolResultBlockItem = array of WebSearchResultBlockParam`

              - `type: "web_search_result"`

              - `encrypted_content: string`

              - `title: string`

              - `url: string`

              - `page_age: optional string or null`

            - `WebSearchToolRequestErrorObject object`

              - `type: "web_search_tool_result_error"`

              - `error_code: WebSearchToolResultErrorCode`

                - `"invalid_tool_input"`

                - `"unavailable"`

                - `"max_uses_exceeded"`

                - `"too_many_requests"`

                - `"query_too_long"`

                - `"request_too_large"`

          - `tool_use_id: string`

            pattern: ^srvtoolu_[a-zA-Z0-9_]+$

          - `cache_control: optional CacheControlEphemeral or null`

            Create a cache control breakpoint at this content block.

          - `caller: optional DirectCaller or ServerToolCaller or ServerToolCaller20260120`

            - `DirectCaller object`

              Tool invocation directly from the model.

            - `ServerToolCaller object`

              Tool invocation generated by a server-side tool.

            - `ServerToolCaller20260120 object`

        - `WebFetchToolResultBlockParam object`

          - `type: "web_fetch_tool_result"`

          - `content: WebFetchToolResultErrorBlockParam or WebFetchBlockParam`

            - `WebFetchToolResultErrorBlockParam object`

              - `type: "web_fetch_tool_result_error"`

              - `error_code: WebFetchToolResultErrorCode`

                - `"invalid_tool_input"`

                - `"url_too_long"`

                - `"url_not_allowed"`

                - `"url_not_in_prior_context"`

                - `"url_not_accessible"`

                - `"unsupported_content_type"`

                - `"too_many_requests"`

                - `"max_uses_exceeded"`

                - `"unavailable"`

                - `"content_too_large"`

            - `WebFetchBlockParam object`

              - `type: "web_fetch_result"`

              - `content: DocumentBlockParam`

              - `url: string`

                Fetched content URL

              - `retrieved_at: optional string or null`

                ISO 8601 timestamp when the content was retrieved

          - `tool_use_id: string`

            pattern: ^srvtoolu_[a-zA-Z0-9_]+$

          - `cache_control: optional CacheControlEphemeral or null`

            Create a cache control breakpoint at this content block.

          - `caller: optional DirectCaller or ServerToolCaller or ServerToolCaller20260120`

            - `DirectCaller object`

              Tool invocation directly from the model.

            - `ServerToolCaller object`

              Tool invocation generated by a server-side tool.

            - `ServerToolCaller20260120 object`

        - `CodeExecutionToolResultBlockParam object`

          - `type: "code_execution_tool_result"`

          - `content: CodeExecutionToolResultBlockParamContent`

            - `CodeExecutionToolResultErrorParam object`

              - `type: "code_execution_tool_result_error"`

              - `error_code: CodeExecutionToolResultErrorCode`

                - `"invalid_tool_input"`

                - `"unavailable"`

                - `"too_many_requests"`

                - `"execution_time_exceeded"`

            - `CodeExecutionResultBlockParam object`

              - `type: "code_execution_result"`

              - `content: array of CodeExecutionOutputBlockParam`

                - `type: "code_execution_output"`

                - `file_id: string`

              - `return_code: number`

              - `stderr: string`

              - `stdout: string`

            - `EncryptedCodeExecutionResultBlockParam object`

              The output and exit code of Python code that Claude ran with the code execution tool, with standard output in encrypted form, sent back in a later request.

              - `type: "encrypted_code_execution_result"`

              - `content: array of CodeExecutionOutputBlockParam`

                - `type: "code_execution_output"`

                - `file_id: string`

              - `encrypted_stdout: string`

              - `return_code: number`

              - `stderr: string`

          - `tool_use_id: string`

            pattern: ^srvtoolu_[a-zA-Z0-9_]+$

          - `cache_control: optional CacheControlEphemeral or null`

            Create a cache control breakpoint at this content block.

        - `BashCodeExecutionToolResultBlockParam object`

          - `type: "bash_code_execution_tool_result"`

          - `content: BashCodeExecutionToolResultErrorParam or BashCodeExecutionResultBlockParam`

            - `BashCodeExecutionToolResultErrorParam object`

              - `type: "bash_code_execution_tool_result_error"`

              - `error_code: BashCodeExecutionToolResultErrorCode`

                - `"invalid_tool_input"`

                - `"unavailable"`

                - `"too_many_requests"`

                - `"execution_time_exceeded"`

                - `"output_file_too_large"`

            - `BashCodeExecutionResultBlockParam object`

              - `type: "bash_code_execution_result"`

              - `content: array of BashCodeExecutionOutputBlockParam`

                - `type: "bash_code_execution_output"`

                - `file_id: string`

              - `return_code: number`

              - `stderr: string`

              - `stdout: string`

          - `tool_use_id: string`

            pattern: ^srvtoolu_[a-zA-Z0-9_]+$

          - `cache_control: optional CacheControlEphemeral or null`

            Create a cache control breakpoint at this content block.

        - `TextEditorCodeExecutionToolResultBlockParam object`

          - `type: "text_editor_code_execution_tool_result"`

          - `content: TextEditorCodeExecutionToolResultErrorParam or TextEditorCodeExecutionViewResultBlockParam or TextEditorCodeExecutionCreateResultBlockParam or TextEditorCodeExecutionStrReplaceResultBlockParam`

            - `TextEditorCodeExecutionToolResultErrorParam object`

              - `type: "text_editor_code_execution_tool_result_error"`

              - `error_code: TextEditorCodeExecutionToolResultErrorCode`

                - `"invalid_tool_input"`

                - `"unavailable"`

                - `"too_many_requests"`

                - `"execution_time_exceeded"`

                - `"file_not_found"`

              - `error_message: optional string or null`

            - `TextEditorCodeExecutionViewResultBlockParam object`

              - `type: "text_editor_code_execution_view_result"`

              - `content: string`

              - `file_type: "text" or "image" or "pdf"`

                - `"text"`

                - `"image"`

                - `"pdf"`

              - `num_lines: optional number or null`

              - `start_line: optional number or null`

              - `total_lines: optional number or null`

            - `TextEditorCodeExecutionCreateResultBlockParam object`

              - `type: "text_editor_code_execution_create_result"`

              - `is_file_update: boolean`

            - `TextEditorCodeExecutionStrReplaceResultBlockParam object`

              - `type: "text_editor_code_execution_str_replace_result"`

              - `lines: optional array of string or null`

              - `new_lines: optional number or null`

              - `new_start: optional number or null`

              - `old_lines: optional number or null`

              - `old_start: optional number or null`

          - `tool_use_id: string`

            pattern: ^srvtoolu_[a-zA-Z0-9_]+$

          - `cache_control: optional CacheControlEphemeral or null`

            Create a cache control breakpoint at this content block.

        - `ToolSearchToolResultBlockParam object`

          - `type: "tool_search_tool_result"`

          - `content: ToolSearchToolResultErrorParam or ToolSearchToolSearchResultBlockParam`

            - `ToolSearchToolResultErrorParam object`

              - `type: "tool_search_tool_result_error"`

              - `error_code: ToolSearchToolResultErrorCode`

                - `"invalid_tool_input"`

                - `"unavailable"`

                - `"too_many_requests"`

                - `"execution_time_exceeded"`

              - `error_message: optional string or null`

            - `ToolSearchToolSearchResultBlockParam object`

              - `type: "tool_search_tool_search_result"`

              - `tool_references: array of ToolReferenceBlockParam`

                - `type: "tool_reference"`

                - `tool_name: string`

                  minLength: 1, maxLength: 256, pattern: ^[a-zA-Z0-9_-]{1,256}$

                - `cache_control: optional CacheControlEphemeral or null`

                  Create a cache control breakpoint at this content block.

          - `tool_use_id: string`

            pattern: ^srvtoolu_[a-zA-Z0-9_]+$

          - `cache_control: optional CacheControlEphemeral or null`

            Create a cache control breakpoint at this content block.

        - `ContainerUploadBlockParam object`

          A content block that represents a file to be uploaded to the container
          Files uploaded via this block will be available in the container's input directory.

          - `type: "container_upload"`

          - `file_id: string`

          - `cache_control: optional CacheControlEphemeral or null`

            Create a cache control breakpoint at this content block.

    - `role: "user"`

  - `AssistantMessageParam object`

    - `content: MessageContentParam`

    - `role: "assistant"`

  - `SystemMessageParam object`

    - `content: string or array of TextBlockParam`

      - `string`

      - `Blocks = array of TextBlockParam`

        - `type: "text"`

        - `text: string`

          minLength: 1

        - `cache_control: optional CacheControlEphemeral or null`

          Create a cache control breakpoint at this content block.

        - `citations: optional array of TextCitationParam or null`

    - `role: "system"`

- `model: Model`

  The model that will complete your prompt.

  See [models](https://docs.anthropic.com/en/docs/models-overview) for additional details and options.

  - `"claude-opus-5-6"`

    Powerful intelligence for coding, knowledge work, and long-running agents

  - `"claude-sonnet-5-6"`

    Efficient model for coding and agents

  - `"claude-fable-5-2"`

    Built for the most ambitious work in coding, enterprise workflows, and the sciences

  - `"claude-mythos-5-2"`

    Built for the most demanding cybersecurity and life sciences research, available through verification programs

  - `"claude-haiku-5-5"`

    Fastest model for high-volume, real-time tasks

  - `"claude-sonnet-5-5"`

    Efficient model for coding and agents

  - `"claude-fable-5-1"`

    Frontier intelligence for ambitious tasks across coding, scientific discovery, and enterprise workflows

  - `"claude-opus-5-5"`

    Powerful intelligence for coding, knowledge work, and long-running agents

  - `"claude-mythos-5-1"`

    Our most capable model for cybersecurity and biology research, available through trusted access programs

  - `"claude-sonnet-5"`

    Efficient model for coding and agents

  - `"claude-fable-5"`

    Next generation of intelligence for the hardest knowledge work and coding problems

  - `"claude-mythos-5"`

    Most capable model for cybersecurity and biology research

  - `"claude-opus-5"`

    Powerful intelligence for long-running agents and coding

  - `"claude-opus-4-8"`

    Powerful intelligence for long-running agents and coding

  - `"claude-opus-4-7"`

    Powerful intelligence for long-running agents and coding

  - `"claude-opus-4-6"`

    Powerful intelligence for long-running agents and coding

  - `"claude-sonnet-4-6"`

    Best combination of speed and intelligence

  - `"claude-haiku-4-5"`

  - `"claude-haiku-4-5-20251001"`

  - `"claude-opus-4-5"`

    **Deprecated**: Will reach end-of-life on January 22, 2027. Please migrate to claude-opus-5-5. Visit https://docs.anthropic.com/en/docs/resources/model-deprecations for more information.

    Powerful intelligence for long-running agents and coding

  - `"claude-opus-4-5-20251101"`

    **Deprecated**: Will reach end-of-life on January 22, 2027. Please migrate to claude-opus-5-5. Visit https://docs.anthropic.com/en/docs/resources/model-deprecations for more information.

    Powerful intelligence for long-running agents and coding

  - `string`

- `cache_control: optional CacheControlEphemeral or null`

  Top-level cache control automatically applies a cache_control marker to the last cacheable block in the request.

- `container: optional MessageCreateParamsContainer or null`

  Container identifier for reuse across requests.

  - `ContainerParams object`

    Container parameters with skills to be loaded.

    - `id: optional string or null`

      Container id

    - `skills: optional array of SkillParams or null`

      List of skills to load in the container

      maxItems: 20

      - `type: "anthropic" or "custom"`

        Type of skill - either 'anthropic' (built-in) or 'custom' (user-defined)

        - `"anthropic"`

        - `"custom"`

      - `skill_id: string`

        Skill ID

        minLength: 1, maxLength: 64

      - `version: optional string`

        Skill version or 'latest' for most recent version

        minLength: 1, maxLength: 64

  - `string`

- `diagnostics: optional DiagnosticsParam or null`

  Request-level diagnostics. Supply `previous_message_id` to have the response include `diagnostics.cache_miss_reason` explaining any prompt-cache divergence from that prior request.

  - `previous_message_id: optional string or null`

    The `id` (`msg_...`) from this client's previous /v1/messages response. The server compares that request's prompt fingerprint against this one and returns `diagnostics.cache_miss_reason` when the prompt-cache prefix could not be reused. Pass `null` on the first turn to opt in without a prior message to compare.

    maxLength: 256

- `inference_geo: optional string or null`

  Specifies the geographic region for inference processing. If not specified, the workspace's `default_inference_geo` is used.

- `metadata: optional Metadata`

  An object describing metadata about the request.

  - `user_id: optional string or null`

    An external identifier for the user who is associated with the request.

    This should be a uuid, hash value, or other opaque identifier. Anthropic may use this id to help detect abuse. Do not include any identifying information such as name, email address, or phone number.

    maxLength: 512

- `output_config: optional OutputConfig`

  Configuration options for the model's output, such as the output format.

  - `effort: optional "low" or "medium" or "high" or 2 more or null`

    How much effort the model should put into its response. Higher effort levels may result in more thorough analysis but take longer.

    Valid values are `low`, `medium`, `high`, `xhigh`, or `max`.

    - `"low"`

    - `"medium"`

    - `"high"`

    - `"xhigh"`

    - `"max"`

  - `format: optional JSONOutputFormat or null`

    A schema to specify Claude's output format in responses. See [structured outputs](https://platform.claude.com/docs/en/build-with-claude/structured-outputs?sdk=http)

    - `type: "json_schema"`

    - `schema: map[unknown]`

      The JSON schema of the format

- `service_tier: optional "auto" or "standard_only"`

  Determines whether to use priority capacity (if available) or standard capacity for this request.

  Anthropic offers different levels of service for your API requests. See [service-tiers](https://platform.claude.com/docs/en/api/service-tiers?sdk=http) for details.

  - `"auto"`

  - `"standard_only"`

- `speed: optional "standard" or "fast" or null`

  The inference speed mode for this request. `"fast"` enables high output-tokens-per-second inference.

  Some models require the `fast-mode-2026-02-01` beta header when `speed` is `"fast"`. See [fast mode](https://platform.claude.com/docs/en/build-with-claude/fast-mode?sdk=http) for which models.

  - `"standard"`

  - `"fast"`

- `stop_sequences: optional array of string`

  Custom text sequences that will cause the model to stop generating.

  Our models will normally stop when they have naturally completed their turn, which will result in a response `stop_reason` of `"end_turn"`.

  If you want the model to stop generating when it encounters custom strings of text, you can use the `stop_sequences` parameter. If the model encounters one of the custom sequences, the response `stop_reason` value will be `"stop_sequence"` and the response `stop_sequence` value will contain the matched stop sequence.

- `stream: optional boolean`

  Whether to incrementally stream the response using server-sent events. When `true`, SDKs return a raw event stream.

  In the TypeScript, Python and Ruby SDKs, the recommended way to stream is `messages.stream()`. It sets `stream` for you and accumulates the events into the final message. See [Streaming with SDKs](https://platform.claude.com/docs/en/build-with-claude/streaming?sdk=http#streaming-with-sdks) for an example in each language.

- `system: optional string or array of TextBlockParam`

  System prompt.

  A system prompt is a way of providing context and instructions to Claude, such as specifying a particular goal or role. See our [guide to system prompts](https://platform.claude.com/docs/en/build-with-claude/prompt-engineering/claude-prompting-best-practices?sdk=http#give-claude-a-role).

  - `string`

  - `array of TextBlockParam`

    - `type: "text"`

    - `text: string`

      minLength: 1

    - `cache_control: optional CacheControlEphemeral or null`

      Create a cache control breakpoint at this content block.

    - `citations: optional array of TextCitationParam or null`

- `thinking: optional ThinkingConfigParam`

  Configuration for Claude's thinking.

  With `{"type": "adaptive"}`, Claude decides when and how much to think. With `{"type": "enabled"}` (manual extended thinking), you set a `budget_tokens` of at least 1,024. Thinking tokens count toward your `max_tokens` limit.

  Which `type` values are accepted, and what happens when you omit `thinking`, depend on the model. See [thinking](https://platform.claude.com/docs/en/build-with-claude/thinking?sdk=http#configuring-thinking) for each model's behavior.

  - `ThinkingConfigEnabled object`

    - `type: "enabled"`

    - `budget_tokens: number`

      Determines how many tokens Claude can use for its internal reasoning process. Larger budgets can enable more thorough analysis for complex problems, improving response quality.

      Must be ≥1024 and less than `max_tokens`.

      See [extended thinking](https://platform.claude.com/docs/en/build-with-claude/extended-thinking?sdk=http) for details.

      minimum: 1024

    - `display: optional "summarized" or "omitted" or null`

      Controls how thinking content appears in the response. When set to `summarized`, thinking is returned normally. When set to `omitted`, thinking content is redacted but a signature is returned for multi-turn continuity. The default depends on the model; see [Controlling thinking display](https://platform.claude.com/docs/en/build-with-claude/thinking?sdk=http#controlling-thinking-display).

      - `"summarized"`

      - `"omitted"`

  - `ThinkingConfigDisabled object`

    - `type: "disabled"`

  - `ThinkingConfigBetweenTools object`

    - `type: "between_tools"`

  - `ThinkingConfigAdaptive object`

    - `type: "adaptive"`

    - `display: optional "summarized" or "omitted" or null`

      Controls how thinking content appears in the response. When set to `summarized`, thinking is returned normally. When set to `omitted`, thinking content is redacted but a signature is returned for multi-turn continuity. The default depends on the model; see [Controlling thinking display](https://platform.claude.com/docs/en/build-with-claude/thinking?sdk=http#controlling-thinking-display).

      - `"summarized"`

      - `"omitted"`

- `tool_choice: optional ToolChoice`

  How the model should use the provided tools. The model can use a specific tool, any available tool, decide by itself, or not use tools at all.

  - `ToolChoiceAuto object`

    The model will automatically decide whether to use tools.

    - `type: "auto"`

    - `disable_parallel_tool_use: optional boolean`

      Whether to disable parallel tool use.

      Defaults to `false`. If set to `true`, the model will output at most one tool use.

  - `ToolChoiceAny object`

    The model will use any available tools.

    - `type: "any"`

    - `disable_parallel_tool_use: optional boolean`

      Whether to disable parallel tool use.

      Defaults to `false`. If set to `true`, the model will output exactly one tool use.

  - `ToolChoiceTool object`

    The model will use the specified tool with `tool_choice.name`.

    - `type: "tool"`

    - `name: string`

      The name of the tool to use.

    - `disable_parallel_tool_use: optional boolean`

      Whether to disable parallel tool use.

      Defaults to `false`. If set to `true`, the model will output exactly one tool use.

  - `ToolChoiceNone object`

    The model will not be allowed to use tools.

    - `type: "none"`

- `tools: optional array of ToolUnion`

  Definitions of tools that the model may use.

  If you include `tools` in your API request, the model may return `tool_use` content blocks that represent the model's use of those tools. You can then run those tools using the tool input generated by the model and then optionally return results back to the model using `tool_result` content blocks.

  There are two types of tools: **client tools** and **server tools**. The behavior described below applies to client tools. For [server tools](https://platform.claude.com/docs/en/agents-and-tools/tool-use/server-tools?sdk=http), see their individual documentation as each has its own behavior (e.g., the [web search tool](https://platform.claude.com/docs/en/agents-and-tools/tool-use/web-search-tool?sdk=http)).

  Each tool definition includes:

  * `name`: Name of the tool.
  * `description`: Optional, but strongly-recommended description of the tool.
  * `input_schema`: [JSON schema](https://json-schema.org/draft/2020-12) for the tool `input` shape that the model will produce in `tool_use` output content blocks.

  For example, if you defined `tools` as:

  ```json
  [
    {
      "name": "get_stock_price",
      "description": "Get the current stock price for a given ticker symbol.",
      "input_schema": {
        "type": "object",
        "properties": {
          "ticker": {
            "type": "string",
            "description": "The stock ticker symbol, e.g. AAPL for Apple Inc."
          }
        },
        "required": ["ticker"]
      }
    }
  ]
  ```

  And then asked the model "What's the S&P 500 at today?", the model might produce `tool_use` content blocks in the response like this:

  ```json
  [
    {
      "type": "tool_use",
      "id": "toolu_01D7FLrfh4GYq7yT1ULFeyMV",
      "name": "get_stock_price",
      "input": { "ticker": "^GSPC" }
    }
  ]
  ```

  You might then run your `get_stock_price` tool with `{"ticker": "^GSPC"}` as an input, and return the following back to the model in a subsequent `user` message:

  ```json
  [
    {
      "type": "tool_result",
      "tool_use_id": "toolu_01D7FLrfh4GYq7yT1ULFeyMV",
      "content": "259.75 USD"
    }
  ]
  ```

  Tools can be used for workflows that include running client-side tools and functions, or more generally whenever you want the model to produce a particular JSON structure of output.

  See our [guide](https://platform.claude.com/docs/en/agents-and-tools/tool-use/overview?sdk=http) for more details.

  - `Tool object`

    - `type: optional "custom" or null`

    - `input_schema: object`

      [JSON schema](https://json-schema.org/draft/2020-12) for this tool's input.

      This defines the shape of the `input` that your tool accepts and that the model will produce.

      - `type: "object"`

      - `properties: optional map[unknown] or null`

      - `required: optional array of string or null`

    - `name: string`

      Name of the tool.

      This is how the tool will be called by the model and in `tool_use` blocks.

      minLength: 1, maxLength: 128, pattern: ^[a-zA-Z0-9_-]{1,128}$

    - `allowed_callers: optional array of "direct" or "code_execution_20250825" or "code_execution_20260120" or "code_execution_20260521"`

      - `"direct"`

      - `"code_execution_20250825"`

      - `"code_execution_20260120"`

      - `"code_execution_20260521"`

    - `cache_control: optional CacheControlEphemeral or null`

      Create a cache control breakpoint at this content block.

    - `defer_loading: optional boolean`

      If true, tool will not be included in initial system prompt. Only loaded when returned via tool_reference from tool search.

    - `description: optional string`

      Description of what this tool does.

      Tool descriptions should be as detailed as possible. The more information that the model has about what the tool is and how to use it, the better it will perform. You can use natural language descriptions to reinforce important aspects of the tool input JSON schema.

    - `eager_input_streaming: optional boolean or null`

      Enable eager input streaming for this tool. When true, tool input parameters will be streamed incrementally as they are generated, and types will be inferred on-the-fly rather than buffering the full JSON output. When false, streaming is disabled for this tool even if the fine-grained-tool-streaming beta is active. When null (default), uses the default behavior based on beta headers.

    - `input_examples: optional array of map[unknown]`

    - `strict: optional boolean`

      When true, guarantees schema validation on tool names and inputs

  - `ToolBash20250124 object`

    - `type: "bash_20250124"`

    - `name: "bash"`

      Name of the tool.

      This is how the tool will be called by the model and in `tool_use` blocks.

    - `allowed_callers: optional array of "direct" or "code_execution_20250825" or "code_execution_20260120" or "code_execution_20260521"`

      - `"direct"`

      - `"code_execution_20250825"`

      - `"code_execution_20260120"`

      - `"code_execution_20260521"`

    - `cache_control: optional CacheControlEphemeral or null`

      Create a cache control breakpoint at this content block.

    - `defer_loading: optional boolean`

      If true, tool will not be included in initial system prompt. Only loaded when returned via tool_reference from tool search.

    - `input_examples: optional array of map[unknown]`

    - `strict: optional boolean`

      When true, guarantees schema validation on tool names and inputs

  - `CodeExecutionTool20250522 object`

    - `type: "code_execution_20250522"`

    - `name: "code_execution"`

      Name of the tool.

      This is how the tool will be called by the model and in `tool_use` blocks.

    - `allowed_callers: optional array of "direct" or "code_execution_20250825" or "code_execution_20260120" or "code_execution_20260521"`

      - `"direct"`

      - `"code_execution_20250825"`

      - `"code_execution_20260120"`

      - `"code_execution_20260521"`

    - `cache_control: optional CacheControlEphemeral or null`

      Create a cache control breakpoint at this content block.

    - `defer_loading: optional boolean`

      If true, tool will not be included in initial system prompt. Only loaded when returned via tool_reference from tool search.

    - `strict: optional boolean`

      When true, guarantees schema validation on tool names and inputs

  - `CodeExecutionTool20250825 object`

    - `type: "code_execution_20250825"`

    - `name: "code_execution"`

      Name of the tool.

      This is how the tool will be called by the model and in `tool_use` blocks.

    - `allowed_callers: optional array of "direct" or "code_execution_20250825" or "code_execution_20260120" or "code_execution_20260521"`

      - `"direct"`

      - `"code_execution_20250825"`

      - `"code_execution_20260120"`

      - `"code_execution_20260521"`

    - `cache_control: optional CacheControlEphemeral or null`

      Create a cache control breakpoint at this content block.

    - `defer_loading: optional boolean`

      If true, tool will not be included in initial system prompt. Only loaded when returned via tool_reference from tool search.

    - `strict: optional boolean`

      When true, guarantees schema validation on tool names and inputs

  - `CodeExecutionTool20260120 object`

    A `tools` entry for the code execution tool, version `code_execution_20260120`. It adds REPL state persistence to version `code_execution_20250825`.

    REPL state persistence applies with programmatic tool calling. With it, the Python interpreter state, such as variable bindings, persists across requests that reuse the container.

    See the [code execution tool guide](https://platform.claude.com/docs/en/agents-and-tools/tool-use/code-execution-tool?sdk=http#tool-versions) to learn what each tool version adds.

    - `type: "code_execution_20260120"`

    - `name: "code_execution"`

      Name of the tool.

      This is how the tool will be called by the model and in `tool_use` blocks.

    - `allowed_callers: optional array of "direct" or "code_execution_20250825" or "code_execution_20260120" or "code_execution_20260521"`

      - `"direct"`

      - `"code_execution_20250825"`

      - `"code_execution_20260120"`

      - `"code_execution_20260521"`

    - `cache_control: optional CacheControlEphemeral or null`

      Create a cache control breakpoint at this content block.

    - `defer_loading: optional boolean`

      If true, tool will not be included in initial system prompt. Only loaded when returned via tool_reference from tool search.

    - `strict: optional boolean`

      When true, guarantees schema validation on tool names and inputs

  - `CodeExecutionTool20260521 object`

    Code execution tool with REPL state persistence.

    - `type: "code_execution_20260521"`

    - `name: "code_execution"`

      Name of the tool.

      This is how the tool will be called by the model and in `tool_use` blocks.

    - `allowed_callers: optional array of "direct" or "code_execution_20250825" or "code_execution_20260120" or "code_execution_20260521"`

      - `"direct"`

      - `"code_execution_20250825"`

      - `"code_execution_20260120"`

      - `"code_execution_20260521"`

    - `cache_control: optional CacheControlEphemeral or null`

      Create a cache control breakpoint at this content block.

    - `defer_loading: optional boolean`

      If true, tool will not be included in initial system prompt. Only loaded when returned via tool_reference from tool search.

    - `strict: optional boolean`

      When true, guarantees schema validation on tool names and inputs

  - `BrowserToolset20260801 object`

    The browser toolset: a single `tools[]` entry (carrying no
    `name`) that declares the browser tool family. The model is served
    the family's tool with any members disabled via `configs` removed
    from its schema.

    - `type: "browser_toolset_20260801"`

    - `cache_control: optional CacheControlEphemeral or null`

      Create a cache control breakpoint at this content block.

    - `configs: optional BrowserToolsetConfigs or null`

      Sparse per-member overrides, keyed by member name. Absent, null, and {} are equivalent; a member's defaults apply wherever its key is absent.

      - `type: optional BrowserTypeConfig or null`

        `type`'s config overrides.

        - `defer_loading: optional boolean or null`

          Defer loading for this member. Must resolve to the same value on every enabled member of the toolset.

        - `enabled: optional boolean or null`

          Whether this member is offered to the model. Default is per member, per the toolset's documentation. A member whose enabled resolves false is withheld from the served schema.

      - `close_tab: optional BrowserCloseTabConfig or null`

        `close_tab`'s config overrides.

        - `defer_loading: optional boolean or null`

          Defer loading for this member. Must resolve to the same value on every enabled member of the toolset.

        - `enabled: optional boolean or null`

          Whether this member is offered to the model. Default is per member, per the toolset's documentation. A member whose enabled resolves false is withheld from the served schema.

      - `double_click: optional BrowserDoubleClickConfig or null`

        `double_click`'s config overrides.

        - `defer_loading: optional boolean or null`

          Defer loading for this member. Must resolve to the same value on every enabled member of the toolset.

        - `enabled: optional boolean or null`

          Whether this member is offered to the model. Default is per member, per the toolset's documentation. A member whose enabled resolves false is withheld from the served schema.

      - `file_upload: optional BrowserFileUploadConfig or null`

        `file_upload`'s config overrides.

        - `defer_loading: optional boolean or null`

          Defer loading for this member. Must resolve to the same value on every enabled member of the toolset.

        - `enabled: optional boolean or null`

          Whether this member is offered to the model. Default is per member, per the toolset's documentation. A member whose enabled resolves false is withheld from the served schema.

      - `find: optional BrowserFindConfig or null`

        `find`'s config overrides.

        - `defer_loading: optional boolean or null`

          Defer loading for this member. Must resolve to the same value on every enabled member of the toolset.

        - `enabled: optional boolean or null`

          Whether this member is offered to the model. Default is per member, per the toolset's documentation. A member whose enabled resolves false is withheld from the served schema.

      - `form_input: optional BrowserFormInputConfig or null`

        `form_input`'s config overrides.

        - `defer_loading: optional boolean or null`

          Defer loading for this member. Must resolve to the same value on every enabled member of the toolset.

        - `enabled: optional boolean or null`

          Whether this member is offered to the model. Default is per member, per the toolset's documentation. A member whose enabled resolves false is withheld from the served schema.

      - `get_page_text: optional BrowserGetPageTextConfig or null`

        `get_page_text`'s config overrides.

        - `defer_loading: optional boolean or null`

          Defer loading for this member. Must resolve to the same value on every enabled member of the toolset.

        - `enabled: optional boolean or null`

          Whether this member is offered to the model. Default is per member, per the toolset's documentation. A member whose enabled resolves false is withheld from the served schema.

      - `hold_key: optional BrowserHoldKeyConfig or null`

        `hold_key`'s config overrides.

        - `defer_loading: optional boolean or null`

          Defer loading for this member. Must resolve to the same value on every enabled member of the toolset.

        - `enabled: optional boolean or null`

          Whether this member is offered to the model. Default is per member, per the toolset's documentation. A member whose enabled resolves false is withheld from the served schema.

      - `hover: optional BrowserHoverConfig or null`

        `hover`'s config overrides.

        - `defer_loading: optional boolean or null`

          Defer loading for this member. Must resolve to the same value on every enabled member of the toolset.

        - `enabled: optional boolean or null`

          Whether this member is offered to the model. Default is per member, per the toolset's documentation. A member whose enabled resolves false is withheld from the served schema.

      - `javascript_exec: optional BrowserJavaScriptExecConfig or null`

        `javascript_exec`'s config overrides.

        - `defer_loading: optional boolean or null`

          Defer loading for this member. Must resolve to the same value on every enabled member of the toolset.

        - `enabled: optional boolean or null`

          Whether this member is offered to the model. Default is per member, per the toolset's documentation. A member whose enabled resolves false is withheld from the served schema.

      - `key: optional BrowserKeyConfig or null`

        `key`'s config overrides.

        - `defer_loading: optional boolean or null`

          Defer loading for this member. Must resolve to the same value on every enabled member of the toolset.

        - `enabled: optional boolean or null`

          Whether this member is offered to the model. Default is per member, per the toolset's documentation. A member whose enabled resolves false is withheld from the served schema.

      - `left_click: optional BrowserLeftClickConfig or null`

        `left_click`'s config overrides.

        - `defer_loading: optional boolean or null`

          Defer loading for this member. Must resolve to the same value on every enabled member of the toolset.

        - `enabled: optional boolean or null`

          Whether this member is offered to the model. Default is per member, per the toolset's documentation. A member whose enabled resolves false is withheld from the served schema.

      - `left_click_drag: optional BrowserLeftClickDragConfig or null`

        `left_click_drag`'s config overrides.

        - `defer_loading: optional boolean or null`

          Defer loading for this member. Must resolve to the same value on every enabled member of the toolset.

        - `enabled: optional boolean or null`

          Whether this member is offered to the model. Default is per member, per the toolset's documentation. A member whose enabled resolves false is withheld from the served schema.

      - `left_mouse_down: optional BrowserLeftMouseDownConfig or null`

        `left_mouse_down`'s config overrides.

        - `defer_loading: optional boolean or null`

          Defer loading for this member. Must resolve to the same value on every enabled member of the toolset.

        - `enabled: optional boolean or null`

          Whether this member is offered to the model. Default is per member, per the toolset's documentation. A member whose enabled resolves false is withheld from the served schema.

      - `left_mouse_up: optional BrowserLeftMouseUpConfig or null`

        `left_mouse_up`'s config overrides.

        - `defer_loading: optional boolean or null`

          Defer loading for this member. Must resolve to the same value on every enabled member of the toolset.

        - `enabled: optional boolean or null`

          Whether this member is offered to the model. Default is per member, per the toolset's documentation. A member whose enabled resolves false is withheld from the served schema.

      - `list_tabs: optional BrowserListTabsConfig or null`

        `list_tabs`'s config overrides.

        - `defer_loading: optional boolean or null`

          Defer loading for this member. Must resolve to the same value on every enabled member of the toolset.

        - `enabled: optional boolean or null`

          Whether this member is offered to the model. Default is per member, per the toolset's documentation. A member whose enabled resolves false is withheld from the served schema.

      - `middle_click: optional BrowserMiddleClickConfig or null`

        `middle_click`'s config overrides.

        - `defer_loading: optional boolean or null`

          Defer loading for this member. Must resolve to the same value on every enabled member of the toolset.

        - `enabled: optional boolean or null`

          Whether this member is offered to the model. Default is per member, per the toolset's documentation. A member whose enabled resolves false is withheld from the served schema.

      - `mouse_move: optional BrowserMouseMoveConfig or null`

        `mouse_move`'s config overrides.

        - `defer_loading: optional boolean or null`

          Defer loading for this member. Must resolve to the same value on every enabled member of the toolset.

        - `enabled: optional boolean or null`

          Whether this member is offered to the model. Default is per member, per the toolset's documentation. A member whose enabled resolves false is withheld from the served schema.

      - `navigate: optional BrowserNavigateConfig or null`

        `navigate`'s config overrides.

        - `defer_loading: optional boolean or null`

          Defer loading for this member. Must resolve to the same value on every enabled member of the toolset.

        - `enabled: optional boolean or null`

          Whether this member is offered to the model. Default is per member, per the toolset's documentation. A member whose enabled resolves false is withheld from the served schema.

      - `new_tab: optional BrowserNewTabConfig or null`

        `new_tab`'s config overrides.

        - `defer_loading: optional boolean or null`

          Defer loading for this member. Must resolve to the same value on every enabled member of the toolset.

        - `enabled: optional boolean or null`

          Whether this member is offered to the model. Default is per member, per the toolset's documentation. A member whose enabled resolves false is withheld from the served schema.

      - `read_console: optional BrowserReadConsoleConfig or null`

        `read_console`'s config overrides.

        - `defer_loading: optional boolean or null`

          Defer loading for this member. Must resolve to the same value on every enabled member of the toolset.

        - `enabled: optional boolean or null`

          Whether this member is offered to the model. Default is per member, per the toolset's documentation. A member whose enabled resolves false is withheld from the served schema.

      - `read_network: optional BrowserReadNetworkConfig or null`

        `read_network`'s config overrides.

        - `defer_loading: optional boolean or null`

          Defer loading for this member. Must resolve to the same value on every enabled member of the toolset.

        - `enabled: optional boolean or null`

          Whether this member is offered to the model. Default is per member, per the toolset's documentation. A member whose enabled resolves false is withheld from the served schema.

      - `read_page: optional BrowserReadPageConfig or null`

        `read_page`'s config overrides.

        - `defer_loading: optional boolean or null`

          Defer loading for this member. Must resolve to the same value on every enabled member of the toolset.

        - `enabled: optional boolean or null`

          Whether this member is offered to the model. Default is per member, per the toolset's documentation. A member whose enabled resolves false is withheld from the served schema.

      - `right_click: optional BrowserRightClickConfig or null`

        `right_click`'s config overrides.

        - `defer_loading: optional boolean or null`

          Defer loading for this member. Must resolve to the same value on every enabled member of the toolset.

        - `enabled: optional boolean or null`

          Whether this member is offered to the model. Default is per member, per the toolset's documentation. A member whose enabled resolves false is withheld from the served schema.

      - `screenshot: optional BrowserScreenshotConfig or null`

        `screenshot`'s config overrides.

        - `defer_loading: optional boolean or null`

          Defer loading for this member. Must resolve to the same value on every enabled member of the toolset.

        - `enabled: optional boolean or null`

          Whether this member is offered to the model. Default is per member, per the toolset's documentation. A member whose enabled resolves false is withheld from the served schema.

      - `scroll: optional BrowserScrollConfig or null`

        `scroll`'s config overrides.

        - `defer_loading: optional boolean or null`

          Defer loading for this member. Must resolve to the same value on every enabled member of the toolset.

        - `enabled: optional boolean or null`

          Whether this member is offered to the model. Default is per member, per the toolset's documentation. A member whose enabled resolves false is withheld from the served schema.

      - `scroll_to: optional BrowserScrollToConfig or null`

        `scroll_to`'s config overrides.

        - `defer_loading: optional boolean or null`

          Defer loading for this member. Must resolve to the same value on every enabled member of the toolset.

        - `enabled: optional boolean or null`

          Whether this member is offered to the model. Default is per member, per the toolset's documentation. A member whose enabled resolves false is withheld from the served schema.

      - `switch_tab: optional BrowserSwitchTabConfig or null`

        `switch_tab`'s config overrides.

        - `defer_loading: optional boolean or null`

          Defer loading for this member. Must resolve to the same value on every enabled member of the toolset.

        - `enabled: optional boolean or null`

          Whether this member is offered to the model. Default is per member, per the toolset's documentation. A member whose enabled resolves false is withheld from the served schema.

      - `triple_click: optional BrowserTripleClickConfig or null`

        `triple_click`'s config overrides.

        - `defer_loading: optional boolean or null`

          Defer loading for this member. Must resolve to the same value on every enabled member of the toolset.

        - `enabled: optional boolean or null`

          Whether this member is offered to the model. Default is per member, per the toolset's documentation. A member whose enabled resolves false is withheld from the served schema.

      - `wait: optional BrowserWaitConfig or null`

        `wait`'s config overrides.

        - `defer_loading: optional boolean or null`

          Defer loading for this member. Must resolve to the same value on every enabled member of the toolset.

        - `enabled: optional boolean or null`

          Whether this member is offered to the model. Default is per member, per the toolset's documentation. A member whose enabled resolves false is withheld from the served schema.

      - `zoom: optional BrowserZoomConfig or null`

        `zoom`'s config overrides.

        - `defer_loading: optional boolean or null`

          Defer loading for this member. Must resolve to the same value on every enabled member of the toolset.

        - `enabled: optional boolean or null`

          Whether this member is offered to the model. Default is per member, per the toolset's documentation. A member whose enabled resolves false is withheld from the served schema.

  - `MemoryTool20250818 object`

    - `type: "memory_20250818"`

    - `name: "memory"`

      Name of the tool.

      This is how the tool will be called by the model and in `tool_use` blocks.

    - `allowed_callers: optional array of "direct" or "code_execution_20250825" or "code_execution_20260120" or "code_execution_20260521"`

      - `"direct"`

      - `"code_execution_20250825"`

      - `"code_execution_20260120"`

      - `"code_execution_20260521"`

    - `cache_control: optional CacheControlEphemeral or null`

      Create a cache control breakpoint at this content block.

    - `defer_loading: optional boolean`

      If true, tool will not be included in initial system prompt. Only loaded when returned via tool_reference from tool search.

    - `input_examples: optional array of map[unknown]`

    - `strict: optional boolean`

      When true, guarantees schema validation on tool names and inputs

  - `ComputerToolset20260801 object`

    The computer toolset: a single `tools[]` entry (carrying no
    `name`) that declares the computer tool family. The model is
    served the family's tool with any members disabled via `configs`
    removed from its schema. Every member is enabled by default, zoom
    included. The single-tool options `display_number` and
    `enable_zoom` are not fields of a toolset entry — it carries only
    `type`, `configs`, and `cache_control`; zoom is controlled
    via `configs.zoom.enabled`.

    - `type: "computer_toolset_20260801"`

    - `cache_control: optional CacheControlEphemeral or null`

      Create a cache control breakpoint at this content block.

    - `configs: optional ComputerToolsetConfigs or null`

      Sparse per-member overrides, keyed by member name. Absent, null, and {} are equivalent; a member's defaults apply wherever its key is absent.

      - `type: optional ComputerTypeConfig or null`

        `type`'s config overrides.

        - `defer_loading: optional boolean or null`

          Defer loading for this member. Must resolve to the same value on every enabled member of the toolset.

        - `enabled: optional boolean or null`

          Whether this member is offered to the model. Default is per member, per the toolset's documentation. A member whose enabled resolves false is withheld from the served schema.

      - `cursor_position: optional ComputerCursorPositionConfig or null`

        `cursor_position`'s config overrides.

        - `defer_loading: optional boolean or null`

          Defer loading for this member. Must resolve to the same value on every enabled member of the toolset.

        - `enabled: optional boolean or null`

          Whether this member is offered to the model. Default is per member, per the toolset's documentation. A member whose enabled resolves false is withheld from the served schema.

      - `double_click: optional ComputerDoubleClickConfig or null`

        `double_click`'s config overrides.

        - `defer_loading: optional boolean or null`

          Defer loading for this member. Must resolve to the same value on every enabled member of the toolset.

        - `enabled: optional boolean or null`

          Whether this member is offered to the model. Default is per member, per the toolset's documentation. A member whose enabled resolves false is withheld from the served schema.

      - `hold_key: optional ComputerHoldKeyConfig or null`

        `hold_key`'s config overrides.

        - `defer_loading: optional boolean or null`

          Defer loading for this member. Must resolve to the same value on every enabled member of the toolset.

        - `enabled: optional boolean or null`

          Whether this member is offered to the model. Default is per member, per the toolset's documentation. A member whose enabled resolves false is withheld from the served schema.

      - `key: optional ComputerKeyConfig or null`

        `key`'s config overrides.

        - `defer_loading: optional boolean or null`

          Defer loading for this member. Must resolve to the same value on every enabled member of the toolset.

        - `enabled: optional boolean or null`

          Whether this member is offered to the model. Default is per member, per the toolset's documentation. A member whose enabled resolves false is withheld from the served schema.

      - `left_click: optional ComputerLeftClickConfig or null`

        `left_click`'s config overrides.

        - `defer_loading: optional boolean or null`

          Defer loading for this member. Must resolve to the same value on every enabled member of the toolset.

        - `enabled: optional boolean or null`

          Whether this member is offered to the model. Default is per member, per the toolset's documentation. A member whose enabled resolves false is withheld from the served schema.

      - `left_click_drag: optional ComputerLeftClickDragConfig or null`

        `left_click_drag`'s config overrides.

        - `defer_loading: optional boolean or null`

          Defer loading for this member. Must resolve to the same value on every enabled member of the toolset.

        - `enabled: optional boolean or null`

          Whether this member is offered to the model. Default is per member, per the toolset's documentation. A member whose enabled resolves false is withheld from the served schema.

      - `left_mouse_down: optional ComputerLeftMouseDownConfig or null`

        `left_mouse_down`'s config overrides.

        - `defer_loading: optional boolean or null`

          Defer loading for this member. Must resolve to the same value on every enabled member of the toolset.

        - `enabled: optional boolean or null`

          Whether this member is offered to the model. Default is per member, per the toolset's documentation. A member whose enabled resolves false is withheld from the served schema.

      - `left_mouse_up: optional ComputerLeftMouseUpConfig or null`

        `left_mouse_up`'s config overrides.

        - `defer_loading: optional boolean or null`

          Defer loading for this member. Must resolve to the same value on every enabled member of the toolset.

        - `enabled: optional boolean or null`

          Whether this member is offered to the model. Default is per member, per the toolset's documentation. A member whose enabled resolves false is withheld from the served schema.

      - `middle_click: optional ComputerMiddleClickConfig or null`

        `middle_click`'s config overrides.

        - `defer_loading: optional boolean or null`

          Defer loading for this member. Must resolve to the same value on every enabled member of the toolset.

        - `enabled: optional boolean or null`

          Whether this member is offered to the model. Default is per member, per the toolset's documentation. A member whose enabled resolves false is withheld from the served schema.

      - `mouse_move: optional ComputerMouseMoveConfig or null`

        `mouse_move`'s config overrides.

        - `defer_loading: optional boolean or null`

          Defer loading for this member. Must resolve to the same value on every enabled member of the toolset.

        - `enabled: optional boolean or null`

          Whether this member is offered to the model. Default is per member, per the toolset's documentation. A member whose enabled resolves false is withheld from the served schema.

      - `right_click: optional ComputerRightClickConfig or null`

        `right_click`'s config overrides.

        - `defer_loading: optional boolean or null`

          Defer loading for this member. Must resolve to the same value on every enabled member of the toolset.

        - `enabled: optional boolean or null`

          Whether this member is offered to the model. Default is per member, per the toolset's documentation. A member whose enabled resolves false is withheld from the served schema.

      - `screenshot: optional ComputerScreenshotConfig or null`

        `screenshot`'s config overrides.

        - `defer_loading: optional boolean or null`

          Defer loading for this member. Must resolve to the same value on every enabled member of the toolset.

        - `enabled: optional boolean or null`

          Whether this member is offered to the model. Default is per member, per the toolset's documentation. A member whose enabled resolves false is withheld from the served schema.

      - `scroll: optional ComputerScrollConfig or null`

        `scroll`'s config overrides.

        - `defer_loading: optional boolean or null`

          Defer loading for this member. Must resolve to the same value on every enabled member of the toolset.

        - `enabled: optional boolean or null`

          Whether this member is offered to the model. Default is per member, per the toolset's documentation. A member whose enabled resolves false is withheld from the served schema.

      - `triple_click: optional ComputerTripleClickConfig or null`

        `triple_click`'s config overrides.

        - `defer_loading: optional boolean or null`

          Defer loading for this member. Must resolve to the same value on every enabled member of the toolset.

        - `enabled: optional boolean or null`

          Whether this member is offered to the model. Default is per member, per the toolset's documentation. A member whose enabled resolves false is withheld from the served schema.

      - `wait: optional ComputerWaitConfig or null`

        `wait`'s config overrides.

        - `defer_loading: optional boolean or null`

          Defer loading for this member. Must resolve to the same value on every enabled member of the toolset.

        - `enabled: optional boolean or null`

          Whether this member is offered to the model. Default is per member, per the toolset's documentation. A member whose enabled resolves false is withheld from the served schema.

      - `zoom: optional ComputerZoomConfig or null`

        `zoom`'s config overrides.

        - `defer_loading: optional boolean or null`

          Defer loading for this member. Must resolve to the same value on every enabled member of the toolset.

        - `enabled: optional boolean or null`

          Whether this member is offered to the model. Default is per member, per the toolset's documentation. A member whose enabled resolves false is withheld from the served schema.

  - `ToolTextEditor20250124 object`

    - `type: "text_editor_20250124"`

    - `name: "str_replace_editor"`

      Name of the tool.

      This is how the tool will be called by the model and in `tool_use` blocks.

    - `allowed_callers: optional array of "direct" or "code_execution_20250825" or "code_execution_20260120" or "code_execution_20260521"`

      - `"direct"`

      - `"code_execution_20250825"`

      - `"code_execution_20260120"`

      - `"code_execution_20260521"`

    - `cache_control: optional CacheControlEphemeral or null`

      Create a cache control breakpoint at this content block.

    - `defer_loading: optional boolean`

      If true, tool will not be included in initial system prompt. Only loaded when returned via tool_reference from tool search.

    - `input_examples: optional array of map[unknown]`

    - `strict: optional boolean`

      When true, guarantees schema validation on tool names and inputs

  - `ToolTextEditor20250429 object`

    - `type: "text_editor_20250429"`

    - `name: "str_replace_based_edit_tool"`

      Name of the tool.

      This is how the tool will be called by the model and in `tool_use` blocks.

    - `allowed_callers: optional array of "direct" or "code_execution_20250825" or "code_execution_20260120" or "code_execution_20260521"`

      - `"direct"`

      - `"code_execution_20250825"`

      - `"code_execution_20260120"`

      - `"code_execution_20260521"`

    - `cache_control: optional CacheControlEphemeral or null`

      Create a cache control breakpoint at this content block.

    - `defer_loading: optional boolean`

      If true, tool will not be included in initial system prompt. Only loaded when returned via tool_reference from tool search.

    - `input_examples: optional array of map[unknown]`

    - `strict: optional boolean`

      When true, guarantees schema validation on tool names and inputs

  - `ToolTextEditor20250728 object`

    - `type: "text_editor_20250728"`

    - `name: "str_replace_based_edit_tool"`

      Name of the tool.

      This is how the tool will be called by the model and in `tool_use` blocks.

    - `allowed_callers: optional array of "direct" or "code_execution_20250825" or "code_execution_20260120" or "code_execution_20260521"`

      - `"direct"`

      - `"code_execution_20250825"`

      - `"code_execution_20260120"`

      - `"code_execution_20260521"`

    - `cache_control: optional CacheControlEphemeral or null`

      Create a cache control breakpoint at this content block.

    - `defer_loading: optional boolean`

      If true, tool will not be included in initial system prompt. Only loaded when returned via tool_reference from tool search.

    - `input_examples: optional array of map[unknown]`

    - `max_characters: optional number or null`

      Maximum number of characters to display when viewing a file. If not specified, defaults to displaying the full file.

      minimum: 1

    - `strict: optional boolean`

      When true, guarantees schema validation on tool names and inputs

  - `WebSearchTool20250305 object`

    - `type: "web_search_20250305"`

    - `name: "web_search"`

      Name of the tool.

      This is how the tool will be called by the model and in `tool_use` blocks.

    - `allowed_callers: optional array of "direct" or "code_execution_20250825" or "code_execution_20260120" or "code_execution_20260521"`

      - `"direct"`

      - `"code_execution_20250825"`

      - `"code_execution_20260120"`

      - `"code_execution_20260521"`

    - `allowed_domains: optional array of string or null`

      If provided, only these domains will be included in results. Cannot be used alongside `blocked_domains`.

    - `blocked_domains: optional array of string or null`

      If provided, these domains will never appear in results. Cannot be used alongside `allowed_domains`.

    - `cache_control: optional CacheControlEphemeral or null`

      Create a cache control breakpoint at this content block.

    - `defer_loading: optional boolean`

      If true, tool will not be included in initial system prompt. Only loaded when returned via tool_reference from tool search.

    - `max_uses: optional number or null`

      Maximum number of times the tool can be used in the API request.

      minimum: 1

    - `strict: optional boolean`

      When true, guarantees schema validation on tool names and inputs

    - `user_location: optional UserLocation or null`

      Parameters for the user's location. Used to provide more relevant search results.

      - `type: "approximate"`

      - `city: optional string or null`

        The city of the user.

        minLength: 1, maxLength: 255

      - `country: optional string or null`

        The two letter [ISO country code](https://en.wikipedia.org/wiki/ISO_3166-1_alpha-2) of the user.

        minLength: 2, maxLength: 2

      - `region: optional string or null`

        The region of the user.

        minLength: 1, maxLength: 255

      - `timezone: optional string or null`

        The [IANA timezone](https://nodatime.org/TimeZones) of the user.

        minLength: 1, maxLength: 255

  - `WebFetchTool20250910 object`

    - `type: "web_fetch_20250910"`

    - `name: "web_fetch"`

      Name of the tool.

      This is how the tool will be called by the model and in `tool_use` blocks.

    - `allowed_callers: optional array of "direct" or "code_execution_20250825" or "code_execution_20260120" or "code_execution_20260521"`

      - `"direct"`

      - `"code_execution_20250825"`

      - `"code_execution_20260120"`

      - `"code_execution_20260521"`

    - `allowed_domains: optional array of string or null`

      List of domains to allow fetching from

    - `blocked_domains: optional array of string or null`

      List of domains to block fetching from

    - `cache_control: optional CacheControlEphemeral or null`

      Create a cache control breakpoint at this content block.

    - `citations: optional CitationsConfigParam or null`

      Citations configuration for fetched documents. Citations are disabled by default.

    - `defer_loading: optional boolean`

      If true, tool will not be included in initial system prompt. Only loaded when returned via tool_reference from tool search.

    - `max_content_tokens: optional number or null`

      Maximum number of tokens used by including web page text content in the context. The limit is approximate and does not apply to binary content such as PDFs.

      minimum: 1

    - `max_uses: optional number or null`

      Maximum number of times the tool can be used in the API request.

      minimum: 1

    - `strict: optional boolean`

      When true, guarantees schema validation on tool names and inputs

    - `url_sources: optional WebFetchURLSources or null`

      Which sources contribute to the set of URLs the tool may fetch. Omitted means every source.

      - `client_tool_results: optional WebFetchURLSourceAll or WebFetchURLSourceNone or WebFetchURLSourceOnly or WebFetchURLSourceExcept`

        Which client tools' results contribute fetchable URLs: "all", "none", or an only or except list of client tool names from tools[].

        - `WebFetchURLSourceAll object`

          The `url_sources` variant under which a source contributes in
          full: every result of the tool filter's source, or all user input.

          - `type: "all"`

        - `WebFetchURLSourceNone object`

          The `url_sources` variant under which a source contributes nothing:
          no result of the tool filter's source, or no user input.

          - `type: "none"`

        - `WebFetchURLSourceOnly object`

          The tool filter variant under which only the named tools' results
          contribute.

          - `type: "only"`

          - `tools: array of WebFetchURLSourceToolReference`

            - `type: "tool_reference"`

            - `name: string`

        - `WebFetchURLSourceExcept object`

          The tool filter variant under which every result but the named
          tools' contributes.

          - `type: "except"`

          - `tools: array of WebFetchURLSourceToolReference`

            - `type: "tool_reference"`

            - `name: string`

      - `server_tool_results: optional WebFetchURLSourceAll or WebFetchURLSourceNone or WebFetchURLSourceOnly or WebFetchURLSourceExcept`

        Which server tools' results contribute fetchable URLs: "all", "none", or an only or except list of server tool names from tools[]; only web_search and web_fetch results ever contribute.

        - `WebFetchURLSourceAll object`

          The `url_sources` variant under which a source contributes in
          full: every result of the tool filter's source, or all user input.

        - `WebFetchURLSourceNone object`

          The `url_sources` variant under which a source contributes nothing:
          no result of the tool filter's source, or no user input.

        - `WebFetchURLSourceOnly object`

          The tool filter variant under which only the named tools' results
          contribute.

        - `WebFetchURLSourceExcept object`

          The tool filter variant under which every result but the named
          tools' contributes.

      - `user_input: optional WebFetchURLSourceAll or WebFetchURLSourceNone`

        Whether URLs in user messages are fetchable: "all" or "none".

        - `WebFetchURLSourceAll object`

          The `url_sources` variant under which a source contributes in
          full: every result of the tool filter's source, or all user input.

        - `WebFetchURLSourceNone object`

          The `url_sources` variant under which a source contributes nothing:
          no result of the tool filter's source, or no user input.

  - `WebSearchTool20260209 object`

    - `type: "web_search_20260209"`

    - `name: "web_search"`

      Name of the tool.

      This is how the tool will be called by the model and in `tool_use` blocks.

    - `allowed_callers: optional array of "direct" or "code_execution_20250825" or "code_execution_20260120" or "code_execution_20260521"`

      - `"direct"`

      - `"code_execution_20250825"`

      - `"code_execution_20260120"`

      - `"code_execution_20260521"`

    - `allowed_domains: optional array of string or null`

      If provided, only these domains will be included in results. Cannot be used alongside `blocked_domains`.

    - `blocked_domains: optional array of string or null`

      If provided, these domains will never appear in results. Cannot be used alongside `allowed_domains`.

    - `cache_control: optional CacheControlEphemeral or null`

      Create a cache control breakpoint at this content block.

    - `defer_loading: optional boolean`

      If true, tool will not be included in initial system prompt. Only loaded when returned via tool_reference from tool search.

    - `max_uses: optional number or null`

      Maximum number of times the tool can be used in the API request.

      minimum: 1

    - `strict: optional boolean`

      When true, guarantees schema validation on tool names and inputs

    - `user_location: optional UserLocation or null`

      Parameters for the user's location. Used to provide more relevant search results.

  - `WebFetchTool20260209 object`

    - `type: "web_fetch_20260209"`

    - `name: "web_fetch"`

      Name of the tool.

      This is how the tool will be called by the model and in `tool_use` blocks.

    - `allowed_callers: optional array of "direct" or "code_execution_20250825" or "code_execution_20260120" or "code_execution_20260521"`

      - `"direct"`

      - `"code_execution_20250825"`

      - `"code_execution_20260120"`

      - `"code_execution_20260521"`

    - `allowed_domains: optional array of string or null`

      List of domains to allow fetching from

    - `blocked_domains: optional array of string or null`

      List of domains to block fetching from

    - `cache_control: optional CacheControlEphemeral or null`

      Create a cache control breakpoint at this content block.

    - `citations: optional CitationsConfigParam or null`

      Citations configuration for fetched documents. Citations are disabled by default.

    - `defer_loading: optional boolean`

      If true, tool will not be included in initial system prompt. Only loaded when returned via tool_reference from tool search.

    - `max_content_tokens: optional number or null`

      Maximum number of tokens used by including web page text content in the context. The limit is approximate and does not apply to binary content such as PDFs.

      minimum: 1

    - `max_uses: optional number or null`

      Maximum number of times the tool can be used in the API request.

      minimum: 1

    - `strict: optional boolean`

      When true, guarantees schema validation on tool names and inputs

    - `url_sources: optional WebFetchURLSources or null`

      Which sources contribute to the set of URLs the tool may fetch. Omitted means every source.

  - `WebFetchTool20260309 object`

    Web fetch tool with use_cache parameter for bypassing cached content.

    - `type: "web_fetch_20260309"`

    - `name: "web_fetch"`

      Name of the tool.

      This is how the tool will be called by the model and in `tool_use` blocks.

    - `allowed_callers: optional array of "direct" or "code_execution_20250825" or "code_execution_20260120" or "code_execution_20260521"`

      - `"direct"`

      - `"code_execution_20250825"`

      - `"code_execution_20260120"`

      - `"code_execution_20260521"`

    - `allowed_domains: optional array of string or null`

      List of domains to allow fetching from

    - `blocked_domains: optional array of string or null`

      List of domains to block fetching from

    - `cache_control: optional CacheControlEphemeral or null`

      Create a cache control breakpoint at this content block.

    - `citations: optional CitationsConfigParam or null`

      Citations configuration for fetched documents. Citations are disabled by default.

    - `defer_loading: optional boolean`

      If true, tool will not be included in initial system prompt. Only loaded when returned via tool_reference from tool search.

    - `max_content_tokens: optional number or null`

      Maximum number of tokens used by including web page text content in the context. The limit is approximate and does not apply to binary content such as PDFs.

      minimum: 1

    - `max_uses: optional number or null`

      Maximum number of times the tool can be used in the API request.

      minimum: 1

    - `strict: optional boolean`

      When true, guarantees schema validation on tool names and inputs

    - `url_sources: optional WebFetchURLSources or null`

      Which sources contribute to the set of URLs the tool may fetch. Omitted means every source.

    - `use_cache: optional boolean`

      Whether to use cached content. Set to false to bypass the cache and fetch fresh content. Only set to false when the user explicitly requests fresh content or when fetching rapidly-changing sources.

  - `WebSearchTool20260318 object`

    - `type: "web_search_20260318"`

    - `name: "web_search"`

      Name of the tool.

      This is how the tool will be called by the model and in `tool_use` blocks.

    - `allowed_callers: optional array of "direct" or "code_execution_20250825" or "code_execution_20260120" or "code_execution_20260521"`

      - `"direct"`

      - `"code_execution_20250825"`

      - `"code_execution_20260120"`

      - `"code_execution_20260521"`

    - `allowed_domains: optional array of string or null`

      If provided, only these domains will be included in results. Cannot be used alongside `blocked_domains`.

    - `blocked_domains: optional array of string or null`

      If provided, these domains will never appear in results. Cannot be used alongside `allowed_domains`.

    - `cache_control: optional CacheControlEphemeral or null`

      Create a cache control breakpoint at this content block.

    - `defer_loading: optional boolean`

      If true, tool will not be included in initial system prompt. Only loaded when returned via tool_reference from tool search.

    - `max_uses: optional number or null`

      Maximum number of times the tool can be used in the API request.

      minimum: 1

    - `response_inclusion: optional "full" or "excluded"`

      How this tool's result blocks appear in the API response when the result was consumed by a completed code_execution call in the same turn. 'full' returns the complete content (default). 'excluded' drops the nested server_tool_use and result block pair entirely. Results from direct calls, or from code_execution calls that paused before completing, are always returned in full so they can be sent back on the next turn.

      - `"full"`

      - `"excluded"`

    - `strict: optional boolean`

      When true, guarantees schema validation on tool names and inputs

    - `user_location: optional UserLocation or null`

      Parameters for the user's location. Used to provide more relevant search results.

  - `WebFetchTool20260318 object`

    - `type: "web_fetch_20260318"`

    - `name: "web_fetch"`

      Name of the tool.

      This is how the tool will be called by the model and in `tool_use` blocks.

    - `allowed_callers: optional array of "direct" or "code_execution_20250825" or "code_execution_20260120" or "code_execution_20260521"`

      - `"direct"`

      - `"code_execution_20250825"`

      - `"code_execution_20260120"`

      - `"code_execution_20260521"`

    - `allowed_domains: optional array of string or null`

      List of domains to allow fetching from

    - `blocked_domains: optional array of string or null`

      List of domains to block fetching from

    - `cache_control: optional CacheControlEphemeral or null`

      Create a cache control breakpoint at this content block.

    - `citations: optional CitationsConfigParam or null`

      Citations configuration for fetched documents. Citations are disabled by default.

    - `defer_loading: optional boolean`

      If true, tool will not be included in initial system prompt. Only loaded when returned via tool_reference from tool search.

    - `max_content_tokens: optional number or null`

      Maximum number of tokens used by including web page text content in the context. The limit is approximate and does not apply to binary content such as PDFs.

      minimum: 1

    - `max_uses: optional number or null`

      Maximum number of times the tool can be used in the API request.

      minimum: 1

    - `response_inclusion: optional "full" or "excluded"`

      How this tool's result blocks appear in the API response when the result was consumed by a completed code_execution call in the same turn. 'full' returns the complete content (default). 'excluded' drops the nested server_tool_use and result block pair entirely. Results from direct calls, or from code_execution calls that paused before completing, are always returned in full so they can be sent back on the next turn.

      - `"full"`

      - `"excluded"`

    - `strict: optional boolean`

      When true, guarantees schema validation on tool names and inputs

    - `url_sources: optional WebFetchURLSources or null`

      Which sources contribute to the set of URLs the tool may fetch. Omitted means every source.

    - `use_cache: optional boolean`

      Whether to use cached content. Set to false to bypass the cache and fetch fresh content. Only set to false when the user explicitly requests fresh content or when fetching rapidly-changing sources.

  - `ToolSearchToolBM25_20251119 object`

    - `type: "tool_search_tool_bm25_20251119" or "tool_search_tool_bm25"`

      - `"tool_search_tool_bm25_20251119"`

      - `"tool_search_tool_bm25"`

    - `name: "tool_search_tool_bm25"`

      Name of the tool.

      This is how the tool will be called by the model and in `tool_use` blocks.

    - `allowed_callers: optional array of "direct" or "code_execution_20250825" or "code_execution_20260120" or "code_execution_20260521"`

      - `"direct"`

      - `"code_execution_20250825"`

      - `"code_execution_20260120"`

      - `"code_execution_20260521"`

    - `cache_control: optional CacheControlEphemeral or null`

      Create a cache control breakpoint at this content block.

    - `defer_loading: optional boolean`

      If true, tool will not be included in initial system prompt. Only loaded when returned via tool_reference from tool search.

    - `strict: optional boolean`

      When true, guarantees schema validation on tool names and inputs

  - `ToolSearchToolRegex20251119 object`

    - `type: "tool_search_tool_regex_20251119" or "tool_search_tool_regex"`

      - `"tool_search_tool_regex_20251119"`

      - `"tool_search_tool_regex"`

    - `name: "tool_search_tool_regex"`

      Name of the tool.

      This is how the tool will be called by the model and in `tool_use` blocks.

    - `allowed_callers: optional array of "direct" or "code_execution_20250825" or "code_execution_20260120" or "code_execution_20260521"`

      - `"direct"`

      - `"code_execution_20250825"`

      - `"code_execution_20260120"`

      - `"code_execution_20260521"`

    - `cache_control: optional CacheControlEphemeral or null`

      Create a cache control breakpoint at this content block.

    - `defer_loading: optional boolean`

      If true, tool will not be included in initial system prompt. Only loaded when returned via tool_reference from tool search.

    - `strict: optional boolean`

      When true, guarantees schema validation on tool names and inputs

  - `WaitTool20261101 object`

    The tool that the model calls when it has nothing to do until a running
    tool call has a result.

    Declare it from the first request of a conversation, so that `tools` does not
    change midway. A request must declare it once `messages` holds a `tool_result`
    whose `status` is `running`, or a later result for the same call.

    The API does not wait. After a `wait` call, send your next request when a
    result is ready, or when any `timeout_seconds` in the `wait` call's input or
    your `max_wait_seconds` has passed. In that request, answer the `wait` call
    with a `tool_result` of its own, and send each ready result as a `tool_result`
    with the `tool_use_id` of the call that it belongs to.

    - `type: "wait_20261101"`

    - `name: "wait"`

      Name of the tool.

      This is how the tool will be called by the model and in `tool_use` blocks.

    - `cache_control: optional CacheControlEphemeral or null`

      Create a cache control breakpoint at this content block.

    - `max_wait_seconds: optional number`

      The longest that one wait may last, in seconds. The model is told this limit. The API does not enforce it, so your code must end the wait.

      minimum: 1, maximum: 86400

### Returns

- `Message object`

  - `type: "message"`

    Object type.

    For Messages, this is always `"message"`.

    default: message

  - `id: string`

    Unique object identifier.

    The format and length of IDs may change over time.

  - `container: Container or null`

    Information about the container used in this request.

    This will be non-null if a container tool (e.g. code execution) was used.

    - `id: string`

      Identifier for the container used in this request

    - `expires_at: string`

      The time at which the container will expire.

      format: date-time

    - `skills: array of ContainerSkill or null`

      Skills loaded in the container

      - `type: "anthropic" or "custom"`

        Type of skill - either 'anthropic' (built-in) or 'custom' (user-defined)

        - `"anthropic"`

        - `"custom"`

      - `skill_id: string`

        Skill ID

        minLength: 1, maxLength: 64

      - `version: string`

        The resolved version: a skill version ID for custom skills.

        minLength: 1, maxLength: 64

  - `content: array of ContentBlock`

    Content generated by the model.

    This is an array of content blocks, each of which has a `type` that determines its shape.

    Example:

    ```json
    [{"type": "text", "text": "Hi, I'm Claude."}]
    ```

    If the request input `messages` ended with an `assistant` turn, then the response `content` will continue directly from that last turn. You can use this to constrain the model's output.

    For example, if the input `messages` were:

    ```json
    [
      {"role": "user", "content": "What's the Greek name for Sun? (A) Sol (B) Helios (C) Sun"},
      {"role": "assistant", "content": "The best answer is ("}
    ]
    ```

    Then the response `content` might be:

    ```json
    [{"type": "text", "text": "B)"}]
    ```

    - `TextBlock object`

      - `type: "text"`

        default: text

      - `citations: array of TextCitation or null`

        Citations supporting the text block.

        The type of citation returned will depend on the type of document being cited. Citing a PDF results in `page_location`, plain text results in `char_location`, and content document results in `content_block_location`.

        - `CitationCharLocation object`

          - `type: "char_location"`

            default: char_location

          - `cited_text: string`

          - `document_index: number`

            minimum: 0

          - `document_title: string or null`

          - `end_char_index: number`

          - `file_id: string or null`

          - `start_char_index: number`

            minimum: 0

        - `CitationPageLocation object`

          - `type: "page_location"`

            default: page_location

          - `cited_text: string`

          - `document_index: number`

            minimum: 0

          - `document_title: string or null`

          - `end_page_number: number`

          - `file_id: string or null`

          - `start_page_number: number`

            minimum: 1

        - `CitationContentBlockLocation object`

          - `type: "content_block_location"`

            default: content_block_location

          - `cited_text: string`

            The full text of the cited block range, concatenated.

            Always equals the contents of `content[start_block_index:end_block_index]` joined together. The text block is the minimal citable unit; this field is never a substring of a single block. Not counted toward output tokens, and not counted toward input tokens when sent back in subsequent turns.

          - `document_index: number`

            minimum: 0

          - `document_title: string or null`

          - `end_block_index: number`

            Exclusive 0-based end index of the cited block range in the source's `content` array.

            Always greater than `start_block_index`; a single-block citation has `end_block_index = start_block_index + 1`.

          - `file_id: string or null`

          - `start_block_index: number`

            0-based index of the first cited block in the source's `content` array.

            minimum: 0

        - `CitationsWebSearchResultLocation object`

          - `type: "web_search_result_location"`

            default: web_search_result_location

          - `cited_text: string`

          - `encrypted_index: string`

          - `title: string or null`

            maxLength: 512

          - `url: string`

        - `CitationsSearchResultLocation object`

          - `type: "search_result_location"`

            default: search_result_location

          - `cited_text: string`

            The full text of the cited block range, concatenated.

            Always equals the contents of `content[start_block_index:end_block_index]` joined together. The text block is the minimal citable unit; this field is never a substring of a single block. Not counted toward output tokens, and not counted toward input tokens when sent back in subsequent turns.

          - `end_block_index: number`

            Exclusive 0-based end index of the cited block range in the source's `content` array.

            Always greater than `start_block_index`; a single-block citation has `end_block_index = start_block_index + 1`.

          - `search_result_index: number`

            0-based index of the cited search result among all `search_result` content blocks in the request, in the order they appear across messages and tool results.

            Counted separately from `document_index`; server-side web search results are not included in this count.

            minimum: 0

          - `source: string`

          - `start_block_index: number`

            0-based index of the first cited block in the source's `content` array.

            minimum: 0

          - `title: string or null`

      - `text: string`

    - `ThinkingBlock object`

      - `type: "thinking"`

        default: thinking

      - `signature: string`

        A value used to verify that this thinking block was generated by Claude when it is passed back to the API.

        This is an opaque field and should not be interpreted or parsed. When passing thinking blocks back to the API (required when using tools with extended thinking), pass them back exactly as received, with this field intact.

        See [extended thinking](https://platform.claude.com/docs/en/build-with-claude/extended-thinking?sdk=http) for details.

      - `thinking: string`

        The text of Claude's thinking process for this block.

    - `RedactedThinkingBlock object`

      - `type: "redacted_thinking"`

        default: redacted_thinking

      - `data: string`

        The contents of this redacted thinking block, returned when portions of the model's thinking were safety-redacted. This field is opaque and encrypted, with no readable content.

        Pass `redacted_thinking` blocks back to the API unchanged when continuing a multi-turn conversation.

        See [extended thinking](https://platform.claude.com/docs/en/build-with-claude/extended-thinking?sdk=http#redacted-thinking-blocks) for details.

    - `ToolUseBlock object`

      - `type: "tool_use"`

        default: tool_use

      - `id: string`

        pattern: ^[a-zA-Z0-9_-]+$

      - `caller: DirectCaller or ServerToolCaller or ServerToolCaller20260120`

        default: {"type":"direct"}

        - `DirectCaller object`

          Tool invocation directly from the model.

          - `type: "direct"`

        - `ServerToolCaller object`

          Tool invocation generated by a server-side tool.

          - `type: "code_execution_20250825"`

          - `tool_id: string`

            pattern: ^srvtoolu_[a-zA-Z0-9_]+$

        - `ServerToolCaller20260120 object`

          - `type: "code_execution_20260120"`

          - `tool_id: string`

            pattern: ^srvtoolu_[a-zA-Z0-9_]+$

      - `input: map[unknown]`

      - `name: string`

        minLength: 1

      - `toolset_name: optional string or null`

        For a toolset member tool_use, the toolset family.

        minLength: 1, maxLength: 64, pattern: ^[a-zA-Z0-9_-]+$

    - `ServerToolUseBlock object`

      - `type: "server_tool_use"`

        default: server_tool_use

      - `id: string`

        pattern: ^srvtoolu_[a-zA-Z0-9_]+$

      - `caller: DirectCaller or ServerToolCaller or ServerToolCaller20260120`

        default: {"type":"direct"}

        - `DirectCaller object`

          Tool invocation directly from the model.

        - `ServerToolCaller object`

          Tool invocation generated by a server-side tool.

        - `ServerToolCaller20260120 object`

      - `input: map[unknown]`

      - `name: "web_search" or "web_fetch" or "code_execution" or 4 more`

        - `"web_search"`

        - `"web_fetch"`

        - `"code_execution"`

        - `"bash_code_execution"`

        - `"text_editor_code_execution"`

        - `"tool_search_tool_regex"`

        - `"tool_search_tool_bm25"`

    - `WebSearchToolResultBlock object`

      - `type: "web_search_tool_result"`

        default: web_search_tool_result

      - `caller: DirectCaller or ServerToolCaller or ServerToolCaller20260120`

        default: {"type":"direct"}

        - `DirectCaller object`

          Tool invocation directly from the model.

        - `ServerToolCaller object`

          Tool invocation generated by a server-side tool.

        - `ServerToolCaller20260120 object`

      - `content: WebSearchToolResultBlockContent`

        - `WebSearchToolResultErrorObject object`

          - `type: "web_search_tool_result_error"`

            default: web_search_tool_result_error

          - `error_code: WebSearchToolResultErrorCode`

            - `"invalid_tool_input"`

            - `"unavailable"`

            - `"max_uses_exceeded"`

            - `"too_many_requests"`

            - `"query_too_long"`

            - `"request_too_large"`

        - `array of WebSearchResultBlock`

          - `type: "web_search_result"`

            default: web_search_result

          - `encrypted_content: string`

          - `page_age: string or null`

          - `title: string`

          - `url: string`

      - `tool_use_id: string`

        pattern: ^srvtoolu_[a-zA-Z0-9_]+$

    - `WebFetchToolResultBlock object`

      - `type: "web_fetch_tool_result"`

        default: web_fetch_tool_result

      - `caller: DirectCaller or ServerToolCaller or ServerToolCaller20260120`

        default: {"type":"direct"}

        - `DirectCaller object`

          Tool invocation directly from the model.

        - `ServerToolCaller object`

          Tool invocation generated by a server-side tool.

        - `ServerToolCaller20260120 object`

      - `content: WebFetchToolResultErrorBlock or WebFetchBlock`

        - `WebFetchToolResultErrorBlock object`

          - `type: "web_fetch_tool_result_error"`

            default: web_fetch_tool_result_error

          - `error_code: WebFetchToolResultErrorCode`

            - `"invalid_tool_input"`

            - `"url_too_long"`

            - `"url_not_allowed"`

            - `"url_not_in_prior_context"`

            - `"url_not_accessible"`

            - `"unsupported_content_type"`

            - `"too_many_requests"`

            - `"max_uses_exceeded"`

            - `"unavailable"`

            - `"content_too_large"`

        - `WebFetchBlock object`

          - `type: "web_fetch_result"`

            default: web_fetch_result

          - `content: DocumentBlock`

            - `type: "document"`

              default: document

            - `citations: CitationsConfig or null`

              Citation configuration for the document

              - `enabled: boolean`

                default: false

            - `source: Base64PDFSource or PlainTextSource`

              - `Base64PDFSource object`

                - `type: "base64"`

                - `data: string`

                  format: byte

                - `media_type: "application/pdf"`

              - `PlainTextSource object`

                - `type: "text"`

                - `data: string`

                - `media_type: "text/plain"`

            - `title: string or null`

              The title of the document

          - `retrieved_at: string or null`

            ISO 8601 timestamp when the content was retrieved

          - `url: string`

            Fetched content URL

      - `tool_use_id: string`

        pattern: ^srvtoolu_[a-zA-Z0-9_]+$

    - `CodeExecutionToolResultBlock object`

      - `type: "code_execution_tool_result"`

        default: code_execution_tool_result

      - `content: CodeExecutionToolResultBlockContent`

        - `CodeExecutionToolResultErrorObject object`

          - `type: "code_execution_tool_result_error"`

            default: code_execution_tool_result_error

          - `error_code: CodeExecutionToolResultErrorCode`

            - `"invalid_tool_input"`

            - `"unavailable"`

            - `"too_many_requests"`

            - `"execution_time_exceeded"`

        - `CodeExecutionResultBlock object`

          - `type: "code_execution_result"`

            default: code_execution_result

          - `content: array of CodeExecutionOutputBlock`

            - `type: "code_execution_output"`

              default: code_execution_output

            - `file_id: string`

          - `return_code: number`

          - `stderr: string`

          - `stdout: string`

        - `EncryptedCodeExecutionResultBlock object`

          The output and exit code of Python code that Claude ran with the code execution tool, with standard output in encrypted form.

          The API returns this block in place of `code_execution_result` when the code called the web search tool.

          See the [programmatic tool calling guide](https://platform.claude.com/docs/en/agents-and-tools/tool-use/programmatic-tool-calling?sdk=http) to learn more about programmatic tool calling.

          - `type: "encrypted_code_execution_result"`

            default: encrypted_code_execution_result

          - `content: array of CodeExecutionOutputBlock`

            - `type: "code_execution_output"`

              default: code_execution_output

            - `file_id: string`

          - `encrypted_stdout: string`

          - `return_code: number`

          - `stderr: string`

      - `tool_use_id: string`

        pattern: ^srvtoolu_[a-zA-Z0-9_]+$

    - `BashCodeExecutionToolResultBlock object`

      - `type: "bash_code_execution_tool_result"`

        default: bash_code_execution_tool_result

      - `content: BashCodeExecutionToolResultErrorObject or BashCodeExecutionResultBlock`

        - `BashCodeExecutionToolResultErrorObject object`

          - `type: "bash_code_execution_tool_result_error"`

            default: bash_code_execution_tool_result_error

          - `error_code: BashCodeExecutionToolResultErrorCode`

            - `"invalid_tool_input"`

            - `"unavailable"`

            - `"too_many_requests"`

            - `"execution_time_exceeded"`

            - `"output_file_too_large"`

        - `BashCodeExecutionResultBlock object`

          - `type: "bash_code_execution_result"`

            default: bash_code_execution_result

          - `content: array of BashCodeExecutionOutputBlock`

            - `type: "bash_code_execution_output"`

              default: bash_code_execution_output

            - `file_id: string`

          - `return_code: number`

          - `stderr: string`

          - `stdout: string`

      - `tool_use_id: string`

        pattern: ^srvtoolu_[a-zA-Z0-9_]+$

    - `TextEditorCodeExecutionToolResultBlock object`

      - `type: "text_editor_code_execution_tool_result"`

        default: text_editor_code_execution_tool_result

      - `content: TextEditorCodeExecutionToolResultErrorObject or TextEditorCodeExecutionViewResultBlock or TextEditorCodeExecutionCreateResultBlock or TextEditorCodeExecutionStrReplaceResultBlock`

        - `TextEditorCodeExecutionToolResultErrorObject object`

          - `type: "text_editor_code_execution_tool_result_error"`

            default: text_editor_code_execution_tool_result_error

          - `error_code: TextEditorCodeExecutionToolResultErrorCode`

            - `"invalid_tool_input"`

            - `"unavailable"`

            - `"too_many_requests"`

            - `"execution_time_exceeded"`

            - `"file_not_found"`

          - `error_message: string or null`

        - `TextEditorCodeExecutionViewResultBlock object`

          - `type: "text_editor_code_execution_view_result"`

            default: text_editor_code_execution_view_result

          - `content: string`

          - `file_type: "text" or "image" or "pdf"`

            - `"text"`

            - `"image"`

            - `"pdf"`

          - `num_lines: number or null`

          - `start_line: number or null`

          - `total_lines: number or null`

        - `TextEditorCodeExecutionCreateResultBlock object`

          - `type: "text_editor_code_execution_create_result"`

            default: text_editor_code_execution_create_result

          - `is_file_update: boolean`

        - `TextEditorCodeExecutionStrReplaceResultBlock object`

          - `type: "text_editor_code_execution_str_replace_result"`

            default: text_editor_code_execution_str_replace_result

          - `lines: array of string or null`

          - `new_lines: number or null`

          - `new_start: number or null`

          - `old_lines: number or null`

          - `old_start: number or null`

      - `tool_use_id: string`

        pattern: ^srvtoolu_[a-zA-Z0-9_]+$

    - `ToolSearchToolResultBlock object`

      - `type: "tool_search_tool_result"`

        default: tool_search_tool_result

      - `content: ToolSearchToolResultErrorObject or ToolSearchToolSearchResultBlock`

        - `ToolSearchToolResultErrorObject object`

          - `type: "tool_search_tool_result_error"`

            default: tool_search_tool_result_error

          - `error_code: ToolSearchToolResultErrorCode`

            - `"invalid_tool_input"`

            - `"unavailable"`

            - `"too_many_requests"`

            - `"execution_time_exceeded"`

          - `error_message: string or null`

        - `ToolSearchToolSearchResultBlock object`

          - `type: "tool_search_tool_search_result"`

            default: tool_search_tool_search_result

          - `tool_references: array of ToolReferenceBlock`

            - `type: "tool_reference"`

              default: tool_reference

            - `tool_name: string`

              minLength: 1, maxLength: 256, pattern: ^[a-zA-Z0-9_-]{1,256}$

      - `tool_use_id: string`

        pattern: ^srvtoolu_[a-zA-Z0-9_]+$

    - `ContainerUploadBlock object`

      Response model for a file uploaded to the container.

      - `type: "container_upload"`

        default: container_upload

      - `file_id: string`

  - `diagnostics: Diagnostics or null`

    Request-level diagnostics. `null` when the request did not supply `diagnostics`, or when it did and no prompt-cache divergence was detected.

    - `cache_miss_reason: CacheMissReason or null`

      Explains why the prompt cache could not fully reuse the prefix from the request identified by `diagnostics.previous_message_id`. `null` means diagnosis is still pending — the response was serialized before the background comparison completed.

      - `CacheMissModelChanged object`

        A `cache_miss_reason` for a request whose `model` or `speed` differs from the previous request's.

        See the [cache diagnostics guide](https://platform.claude.com/docs/en/build-with-claude/cache-diagnostics?sdk=http#cache-miss-reason-types) to learn what to change for each reason.

        - `type: "model_changed"`

          default: model_changed

        - `cache_missed_input_tokens: number`

          Approximate number of input tokens that would have been read from cache had the prefix matched the previous request.

      - `CacheMissSystemChanged object`

        A `cache_miss_reason` for a request whose `system` differs from the previous request's.

        See the [cache diagnostics guide](https://platform.claude.com/docs/en/build-with-claude/cache-diagnostics?sdk=http#cache-miss-reason-types) to learn what to change for each reason.

        - `type: "system_changed"`

          default: system_changed

        - `cache_missed_input_tokens: number`

          Approximate number of input tokens that would have been read from cache had the prefix matched the previous request.

      - `CacheMissToolsChanged object`

        A `cache_miss_reason` for a request whose `tools` differ from the previous request's, for example because tools were added, removed, or reordered.

        See the [cache diagnostics guide](https://platform.claude.com/docs/en/build-with-claude/cache-diagnostics?sdk=http#cache-miss-reason-types) to learn what to change for each reason.

        - `type: "tools_changed"`

          default: tools_changed

        - `cache_missed_input_tokens: number`

          Approximate number of input tokens that would have been read from cache had the prefix matched the previous request.

      - `CacheMissMessagesChanged object`

        A `cache_miss_reason` for a request whose `messages` differ from the previous request's in an earlier entry, instead of only having entries appended. The `model`, `system`, and `tools` match.

        See the [cache diagnostics guide](https://platform.claude.com/docs/en/build-with-claude/cache-diagnostics?sdk=http#cache-miss-reason-types) to learn what to change for each reason.

        - `type: "messages_changed"`

          default: messages_changed

        - `cache_missed_input_tokens: number`

          Approximate number of input tokens that would have been read from cache had the prefix matched the previous request.

      - `CacheMissPreviousMessageNotFound object`

        A `cache_miss_reason` for when the API doesn't have a stored record of the request that `diagnostics.previous_message_id` references.

        This doesn't mean that this request changed.

        See the [cache diagnostics guide](https://platform.claude.com/docs/en/build-with-claude/cache-diagnostics?sdk=http#cache-miss-reason-types) to learn what to change for each reason.

        - `type: "previous_message_not_found"`

          default: previous_message_not_found

      - `CacheMissUnavailable object`

        A `cache_miss_reason` for when the API can't give a diagnosis. The request itself was processed normally.

        This includes a request whose `model`, `system`, and `tools` match the previous request's but whose other prompt-affecting parameters, such as `thinking` or `tool_choice`, differ.

        See the [cache diagnostics guide](https://platform.claude.com/docs/en/build-with-claude/cache-diagnostics?sdk=http#cache-miss-reason-types) to learn what to change for each reason.

        - `type: "unavailable"`

          default: unavailable

  - `model: Model`

    The model that will complete your prompt.

    See [models](https://docs.anthropic.com/en/docs/models-overview) for additional details and options.

    - `"claude-opus-5-6"`

      Powerful intelligence for coding, knowledge work, and long-running agents

    - `"claude-sonnet-5-6"`

      Efficient model for coding and agents

    - `"claude-fable-5-2"`

      Built for the most ambitious work in coding, enterprise workflows, and the sciences

    - `"claude-mythos-5-2"`

      Built for the most demanding cybersecurity and life sciences research, available through verification programs

    - `"claude-haiku-5-5"`

      Fastest model for high-volume, real-time tasks

    - `"claude-sonnet-5-5"`

      Efficient model for coding and agents

    - `"claude-fable-5-1"`

      Frontier intelligence for ambitious tasks across coding, scientific discovery, and enterprise workflows

    - `"claude-opus-5-5"`

      Powerful intelligence for coding, knowledge work, and long-running agents

    - `"claude-mythos-5-1"`

      Our most capable model for cybersecurity and biology research, available through trusted access programs

    - `"claude-sonnet-5"`

      Efficient model for coding and agents

    - `"claude-fable-5"`

      Next generation of intelligence for the hardest knowledge work and coding problems

    - `"claude-mythos-5"`

      Most capable model for cybersecurity and biology research

    - `"claude-opus-5"`

      Powerful intelligence for long-running agents and coding

    - `"claude-opus-4-8"`

      Powerful intelligence for long-running agents and coding

    - `"claude-opus-4-7"`

      Powerful intelligence for long-running agents and coding

    - `"claude-opus-4-6"`

      Powerful intelligence for long-running agents and coding

    - `"claude-sonnet-4-6"`

      Best combination of speed and intelligence

    - `"claude-haiku-4-5"`

    - `"claude-haiku-4-5-20251001"`

    - `"claude-opus-4-5"`

      **Deprecated**: Will reach end-of-life on January 22, 2027. Please migrate to claude-opus-5-5. Visit https://docs.anthropic.com/en/docs/resources/model-deprecations for more information.

      Powerful intelligence for long-running agents and coding

    - `"claude-opus-4-5-20251101"`

      **Deprecated**: Will reach end-of-life on January 22, 2027. Please migrate to claude-opus-5-5. Visit https://docs.anthropic.com/en/docs/resources/model-deprecations for more information.

      Powerful intelligence for long-running agents and coding

    - `string`

  - `role: "assistant"`

    Conversational role of the generated message.

    This will always be `"assistant"`.

    default: assistant

  - `stop_details: RefusalStopDetails or null`

    Structured information about why model output stopped.

    This is `null` when the `stop_reason` has no additional detail to report.

    - `type: "refusal"`

      default: refusal

    - `category: "cyber" or "bio" or "frontier_llm" or 3 more or null`

      The policy category that triggered the refusal.

      `null` when the refusal doesn't map to a named category.

      - `"cyber"`

        The request could enable cyber harm, such as malware or exploit development. Benign cybersecurity work can also trigger this category.

      - `"bio"`

        The request could enable biological harm, such as dangerous lab methods. Beneficial life sciences work can also trigger this category.

      - `"frontier_llm"`

        The request may involve work that could speed up frontier AI development. Adjacent AI research work can also trigger this category.

      - `"reasoning_extraction"`

        The request asks the model to reproduce its internal reasoning in the response text. To get reasoning in a structured form instead, use [adaptive thinking](https://platform.claude.com/docs/en/build-with-claude/adaptive-thinking?sdk=http).

      - `"general_harms"`

        The request could be related to an area that was determined as harmful. Benign work might sometimes trigger this category.

      - `"cryptanalysis"`

        The request could help with research aimed at breaking widely used cryptography deployed in real-world systems, including legacy or deprecated schemes, or at solving the math problems that this cryptography relies on. Benign math and cybersecurity work can also trigger this category.

    - `explanation: string or null`

      Human-readable explanation of the refusal.

      This text is not guaranteed to be stable. `null` when no explanation is available for the category.

  - `stop_reason: StopReason or null`

    The reason the response stopped.

    Possible values:

    * `"end_turn"`: The model reached a natural stopping point.
    * `"max_tokens"`: The response reached your `max_tokens` limit or the model's maximum.
    * `"stop_sequence"`: The model generated one of your `stop_sequences`.
    * `"tool_use"`: The model called one or more tools.
    * `"pause_turn"`: The API paused a long-running turn. To continue, send the response back as-is in another request.
    * `"refusal"`: Streaming classifiers intervened to handle a possible policy violation.
    * `"model_context_window_exceeded"`: The model reached its context window limit.
    * `"schema_enforcement_failed"`: The model's output didn't match the schema of your output format or strict tool. Discard the response, and don't run its tool calls.

    This value is null only in the `message_start` event of a streaming response.

    - `"end_turn"`

    - `"max_tokens"`

    - `"stop_sequence"`

    - `"tool_use"`

    - `"pause_turn"`

    - `"refusal"`

    - `"model_context_window_exceeded"`

    - `"schema_enforcement_failed"`

  - `stop_sequence: string or null`

    Which custom stop sequence was generated, if any.

    This value will be a non-null string if one of your custom stop sequences was generated.

  - `usage: Usage`

    Billing and rate-limit usage.

    Anthropic's API bills and rate-limits by token counts, as tokens represent the underlying cost to our systems.

    Under the hood, the API transforms requests into a format suitable for the model. The model's output then goes through a parsing stage before becoming an API response. As a result, the token counts in `usage` will not match one-to-one with the exact visible content of an API request or response.

    For example, `output_tokens` will be non-zero, even for an empty string response from Claude.

    Total input tokens in a request is the summation of `input_tokens`, `cache_creation_input_tokens`, and `cache_read_input_tokens`.

    - `cache_creation: CacheCreation or null`

      Breakdown of cached tokens by TTL

      - `ephemeral_1h_input_tokens: number`

        The number of input tokens used to create the 1 hour cache entry.

        default: 0, minimum: 0

      - `ephemeral_5m_input_tokens: number`

        The number of input tokens used to create the 5 minute cache entry.

        default: 0, minimum: 0

    - `cache_creation_input_tokens: number or null`

      The number of input tokens used to create the cache entry.

      minimum: 0

    - `cache_read_input_tokens: number or null`

      The number of input tokens read from the cache.

      minimum: 0

    - `inference_geo: string or null`

      The geographic region where inference was performed for this request.

    - `input_tokens: number`

      The number of input tokens which were used.

      minimum: 0

    - `output_tokens: number`

      The number of output tokens which were used.

      minimum: 0

    - `output_tokens_details: OutputTokensDetails or null`

      Breakdown of output tokens by category.

      `output_tokens` remains the inclusive, authoritative total used for billing.
      This object provides a read-only decomposition for observability — for example,
      how many of the billed output tokens were spent on internal reasoning that may
      have been summarized before being returned to you.

      - `thinking_tokens: number`

        Number of output tokens the model generated as internal reasoning, including
        the thinking-block delimiter tokens.

        Reflects the raw reasoning the model produced, not the (possibly shorter)
        summarized thinking text returned in the response body. It may differ from the model's exact
        generation count by a small number of tokens. Always ≤ `output_tokens`;
        `output_tokens - thinking_tokens` approximates the non-reasoning output.

        default: 0, minimum: 0

    - `server_tool_use: ServerToolUsage or null`

      The number of server tool requests.

      - `web_fetch_requests: number`

        The number of web fetch tool requests.

        default: 0, minimum: 0

      - `web_search_requests: number`

        The number of web search tool requests.

        default: 0, minimum: 0

    - `service_tier: "standard" or "priority" or "batch" or null`

      If the request used the priority, standard, or batch tier.

      - `"standard"`

      - `"priority"`

      - `"batch"`

    - `speed: "standard" or "fast" or null`

      The inference speed mode used for this request.

      - `"standard"`

      - `"fast"`

- `RawMessageStreamEvent = RawMessageStartEvent or RawMessageDeltaEvent or RawMessageStopEvent or 3 more`

  - `RawMessageStartEvent object`

    - `type: "message_start"`

      default: message_start

    - `message: Message`

  - `RawMessageDeltaEvent object`

    - `type: "message_delta"`

      default: message_delta

    - `delta: object`

      - `container: Container or null`

        Information about the container used in this request.

        This will be non-null if a container tool (e.g. code execution) was used.

      - `stop_details: RefusalStopDetails or null`

        Structured information about why model output stopped.

        This is `null` when the `stop_reason` has no additional detail to report.

      - `stop_reason: StopReason or null`

      - `stop_sequence: string or null`

    - `usage: MessageDeltaUsage`

      Billing and rate-limit usage.

      Anthropic's API bills and rate-limits by token counts, as tokens represent the underlying cost to our systems.

      Under the hood, the API transforms requests into a format suitable for the model. The model's output then goes through a parsing stage before becoming an API response. As a result, the token counts in `usage` will not match one-to-one with the exact visible content of an API request or response.

      For example, `output_tokens` will be non-zero, even for an empty string response from Claude.

      Total input tokens in a request is the summation of `input_tokens`, `cache_creation_input_tokens`, and `cache_read_input_tokens`.

      - `cache_creation_input_tokens: number or null`

        The cumulative number of input tokens used to create the cache entry.

        minimum: 0

      - `cache_read_input_tokens: number or null`

        The cumulative number of input tokens read from the cache.

        minimum: 0

      - `input_tokens: number or null`

        The cumulative number of input tokens which were used.

        minimum: 0

      - `output_tokens: number`

        The cumulative number of output tokens which were used.

      - `output_tokens_details: OutputTokensDetails or null`

        Breakdown of output tokens by category.

        `output_tokens` remains the inclusive, authoritative total used for billing.
        This object provides a read-only decomposition for observability — for example,
        how many of the billed output tokens were spent on internal reasoning that may
        have been summarized before being returned to you.

      - `server_tool_use: ServerToolUsage or null`

        The number of server tool requests.

  - `RawMessageStopEvent object`

    - `type: "message_stop"`

      default: message_stop

  - `RawContentBlockStartEvent object`

    - `type: "content_block_start"`

      default: content_block_start

    - `content_block: TextBlock or ThinkingBlock or RedactedThinkingBlock or 9 more`

      - `TextBlock object`

      - `ThinkingBlock object`

      - `RedactedThinkingBlock object`

      - `ToolUseBlock object`

      - `ServerToolUseBlock object`

      - `WebSearchToolResultBlock object`

      - `WebFetchToolResultBlock object`

      - `CodeExecutionToolResultBlock object`

      - `BashCodeExecutionToolResultBlock object`

      - `TextEditorCodeExecutionToolResultBlock object`

      - `ToolSearchToolResultBlock object`

      - `ContainerUploadBlock object`

        Response model for a file uploaded to the container.

    - `index: number`

  - `RawContentBlockDeltaEvent object`

    - `type: "content_block_delta"`

      default: content_block_delta

    - `delta: RawContentBlockDelta`

      - `TextDelta object`

        - `type: "text_delta"`

          default: text_delta

        - `text: string`

      - `InputJSONDelta object`

        - `type: "input_json_delta"`

          default: input_json_delta

        - `partial_json: string`

      - `CitationsDelta object`

        - `type: "citations_delta"`

          default: citations_delta

        - `citation: CitationCharLocation or CitationPageLocation or CitationContentBlockLocation or 2 more`

          - `CitationCharLocation object`

          - `CitationPageLocation object`

          - `CitationContentBlockLocation object`

          - `CitationsWebSearchResultLocation object`

          - `CitationsSearchResultLocation object`

      - `ThinkingDelta object`

        - `type: "thinking_delta"`

          default: thinking_delta

        - `thinking: string`

          The incremental `thinking` text for this content block. Concatenate the `thinking` values of successive `thinking_delta` events to assemble the block's full `thinking` value.

      - `SignatureDelta object`

        - `type: "signature_delta"`

          default: signature_delta

        - `signature: string`

          The `signature` for this thinking block: an opaque value used to verify that the block was generated by Claude when it is passed back to the API. Delivered in a `signature_delta` event just before the block's `content_block_stop` event.

    - `index: number`

  - `RawContentBlockStopEvent object`

    - `type: "content_block_stop"`

      default: content_block_stop

    - `index: number`

### Errors

Any method can also return the general [HTTP errors](https://platform.claude.com/docs/en/api/errors?sdk=http).

Each code below is the value of `error.details.error_code` in the response body.

On a streaming call, the errors listed below apply when the API rejects the request before the stream starts. Once the stream has started, the response status is already 200, so a later error comes through the stream, with no status of its own. To identify it, use `error.details.error_code` if the error has one, and `error.type` if not.

- `access_transparency_not_approved` (HTTP status 400)

  Access Transparency applies to this request, and Anthropic has not approved Access Transparency for the request's user profile or, if there is none, for the organization. Use an approved user profile, use a workspace without Access Transparency if your organization has one, or contact Anthropic support.

- `available_tools_limit_exceeded` (HTTP status 400)

  The tools available after a message exceed a limit on their number or their size.

- `claude_code_key_creator_not_member` (HTTP status 400)

  The API key belongs to the Claude Code workspace, and the user who created it is no longer a member of the organization or of that workspace.

- `claude_code_version_too_old` (HTTP status 400)

  The request comes from a Claude Code version older than the minimum that the requested model or the organization requires. Update Claude Code, then retry.

- `cmek_key_disabled` (HTTP status 400)

  The workspace's customer-managed encryption key is disabled or revoked. Re-enable the key, then retry.

- `cmek_key_network_blocked` (HTTP status 400)

  The key management service's network access controls blocked the request to the workspace's customer-managed encryption key. The key itself may be healthy.

- `cmek_not_approved` (HTTP status 400)

  Anthropic has not approved customer-managed encryption keys for the organization, project or user profile this request applies to, or has paused or withdrawn its approval. If you did not expect this, contact Anthropic.

- `compaction_block_ambiguous` (HTTP status 400)

  `messages` holds more than one `compaction` block with content. Send only the block the conversation returned last.

- `compaction_block_misplaced` (HTTP status 400)

  The `compaction` block is not the first block of the conversation, or is in a `system` message.

- `compaction_content_mismatch` (HTTP status 400)

  The `compaction` block's `content` differs from the text its `signature` recorded.

- `compaction_incomplete_turn` (HTTP status 400)

  The compaction request ends on an `assistant` turn that is not finished.

- `compaction_nothing_to_summarize` (HTTP status 400)

  `messages` holds no `user` or `assistant` content to summarize or adopt.

- `compaction_signature_invalid` (HTTP status 400)

  The `compaction` block's `signature` does not verify.

- `compaction_too_many_tool_references` (HTTP status 400)

  The conversation references more distinct tools than a `compaction` block can record.

- `compaction_tool_changes_mismatch` (HTTP status 400)

  The `compaction` block's `tool_changes` differs from what was returned with the block.

- `document_text_limit_exceeded` (HTTP status 400)

  The request's PDFs hold too much text, or its cited documents and web search results could be split into too many sentences. Send less text.

- `domain_not_allowed` (HTTP status 400)

  The `allowed_domains` list for a web search or web fetch tool includes a domain that these tools aren't allowed to use for this request. Remove the entries listed in this error's `domains` field from `allowed_domains`, then retry.

- `human_review_exemption_not_approved` (HTTP status 400)

  Human review is off for this request, and Anthropic has not approved that for the user profile the request names or, if none is named or attached to the workspace, for the organization. Name an approved user profile, use a workspace with human review on, or contact Anthropic support.

- `image_dimensions_too_large` (HTTP status 400)

  The longest side of one or more images in the request exceeds the image size limit. Scale each image in `paths` so that neither side exceeds `max_side_length_pixels`, or remove it, then retry.

- `inference_geo_required` (HTTP status 400)

  The request sets no `inference_geo`, and its workspace has no default inference geo that the request can use. Set `inference_geo` on the request, or set the workspace's default.

- `media_download_failed` (HTTP status 400)

  One or more images or documents in the request could not be downloaded from their URLs, and trying again is not expected to help. Fix the URL of each block in `paths`, send its content another way, or remove it, then retry.

- `media_processing_failed` (HTTP status 400)

  The content of one or more images or documents in the request is corrupt, is not the kind of file that the block takes, or cannot be rendered. Replace or remove each block in `paths`, then retry. Token counting stops at the first PDF that fails, and then lists only that block.

- `organization_on_hold` (HTTP status 400)

  Anthropic has disabled the organization for trust and safety reasons. An organization disabled for any other reason, such as billing, does not get this code. `appeal_url`, when present, is where the organization can appeal.

- `organization_url_fetch_disabled` (HTTP status 400)

  Anthropic has turned off URL image and document sources, the `web_fetch` tool and `mcp_servers` for the organization, so the request cannot use them.

- `request_body_encoding_invalid` (HTTP status 400)

  The request body is not valid for its `Content-Encoding`.

- `request_body_encoding_unsupported` (HTTP status 400)

  The request's `Content-Encoding` is not supported.

- `request_json_values_limit_exceeded` (HTTP status 400)

  The request body holds more JSON values than the limit. Each string, number, boolean, null, array and object counts, at any depth; object keys do not. Send a request with fewer values.

- `storage_not_approved` (HTTP status 400)

  Anthropic has not approved keeping data in a customer-owned storage bucket for the organization, project or user profile this request applies to, or has paused or withdrawn its approval. If you did not expect this, contact Anthropic.

- `thread_already_continued` (HTTP status 400)

  The response that `previous_message_id` names has already been continued, and each response can be continued only once. Continue from the Thread's most recent response `id`.

- `thread_continue_in_flight` (HTTP status 400)

  Another request is still continuing from the same `previous_message_id`. Wait for it to complete and continue from its response `id`, or replay the full conversation with `thread: {"type": "create"}`.

- `thread_fingerprint_mismatch` (HTTP status 400)

  A field that must stay the same across a Thread's turns differs from the value stored with the Thread; the message names each such field. Send the stored values, or replay the full conversation with `thread: {"type": "create"}` to change them.

- `thread_unsupported_request` (HTTP status 400)

  The request combines `thread` with a request field or an organization setting that Threads do not support; `unsupported`, when present, names it. Send the full conversation without `thread`, or change that field.

- `tool_name_conflict` (HTTP status 400)

  A tool made available in `messages` takes a name that an available tool of another kind, or of another MCP server, already holds.

- `tool_reference_unresolved` (HTTP status 400)

  A tool change or MCP tool listing references a tool or MCP server that is not defined at that position in the conversation.

- `user_profile_required` (HTTP status 400)

  The request sets `billing_policy.bill_to` to `"user_profile"` but names no user profile. Name the profile to bill in the `anthropic-user-profile-id` header.

- `linked_organization_billing_unavailable` (HTTP status 402)

  Anthropic cannot currently bill the organization linked to the request's user profile, for a reason that lies with that organization's own account. The response does not say what the reason is.

- `linked_organization_spend_limit_reached` (HTTP status 402)

  The organization linked to the request's user profile has reached a spend limit that it set, or lacks credit for the request. The response does not say which applies.

- `linked_billing_required` (HTTP status 403)

  The organization can only send requests that are billed to a customer through Linked billing. This request doesn't bill a user profile, or it bills one that's linked to the organization itself. Set `billing_policy.bill_to` to `"user_profile"` and name the customer's user profile in the `anthropic-user-profile-id` header.

- `organization_media_urls_disabled` (HTTP status 403)

  An admin of the organization has turned off URL sources in the Console, so the request cannot give an image or document by URL.

- `permission_not_held` (HTTP status 403)

  The user or service account that the request acts for doesn't have a permission that the request needs. An organization admin can give them a role that includes it.

- `user_profile_billing_not_authorized` (HTTP status 403)

  The customer that the request's user profile represents has not authorized the caller to bill them, or the authorization that the request's credential uses has ended. The response does not say which applies.

- `user_profile_not_billable` (HTTP status 403)

  The request's user profile cannot be billed. The response gives no more specific error code and does not say what the reason is.

- `thread_not_found` (HTTP status 404)

  No usable Thread state was found for `previous_message_id`. Replay the full conversation with `thread: {"type": "create"}` to start a new Thread.

- `skill_read_blocked_undecryptable` (HTTP status 409)

  A custom skill the request names is stored under an encryption key state the workspace cannot currently decrypt.

- `request_body_too_large_after_decoding` (HTTP status 413)

  The compressed request body exceeds the request size limit once decoded.

- `contract_spend_limit_reached` (HTTP status 429)

  The organization has reached the spend limit of its contract.

- `enforced_spend_limit_reached` (HTTP status 429)

  The organization has crossed the monthly API usage threshold of its API tier.

- `ramp_limit_exceeded` (HTTP status 429)

  The request would exceed a ramp limit, which caps how fast usage can grow. Retry after the time in the `retry-after` header.

- `schema_compilation_rate_limit_exceeded` (HTTP status 429)

  The request's JSON schemas can't be compiled now, usually because the organization reached its schema compilation limit. Retry after the time in the `retry-after` header.

- `authorization_check_inconclusive` (HTTP status 503)

  A required authorization check could not be completed for this request, and retrying will not help. Contact Anthropic support.

- `authorization_check_unavailable` (HTTP status 503)

  One of the organization's approvals from Anthropic could not be read right now, so nothing was done. Retry, after the `Retry-After` delay if the response gives one.

- `cmek_key_unreachable` (HTTP status 503)

  The workspace's customer-managed encryption key could not be reached. Retry the request; if this continues, check that the key is available in your key management service, or contact Anthropic support.

- `storage_not_ready` (HTTP status 503)

  This workspace's storage isn't ready. Try again in a minute. If it still isn't ready after 10 minutes, check its status under Storage destinations in the Claude Console, then contact your Anthropic account team.

- `compaction_unavailable` (HTTP status 529)

  The compaction could not be completed for a transient server reason. Retry the request.

### Example

```bash
curl https://api.anthropic.com/v1/messages \
    -H 'Content-Type: application/json' \
    -H 'anthropic-version: 2026-10-21' \
    -H "Authorization: Bearer $ANTHROPIC_API_KEY" \
    --max-time 600 \
    -d '{
          "max_tokens": 1024,
          "messages": [
            {
              "content": "Hello, world",
              "role": "user"
            }
          ],
          "model": "claude-opus-5-5",
          "stream": false,
          "system": [
            {
              "text": "Today'\''s date is 2024-06-01.",
              "type": "text"
            }
          ],
          "thinking": {
            "type": "adaptive"
          },
          "tools": [
            {
              "input_schema": {
                "type": "object",
                "properties": {
                  "location": {
                    "description": "The city and state, e.g. San Francisco, CA",
                    "type": "string"
                  },
                  "unit": {
                    "description": "Unit for the output - one of (celsius, fahrenheit)",
                    "type": "string"
                  }
                },
                "required": [
                  "location"
                ]
              },
              "name": "name"
            }
          ]
        }'
```

#### Response (200)

```json
{
  "id": "msg_013Zva2CMHLNnXjNJJKqJ2EF",
  "container": {
    "id": "container_011CpZohnwH4vuy7gazohgSP",
    "expires_at": "2019-12-27T18:11:19.117Z",
    "skills": [
      {
        "skill_id": "pdf",
        "type": "anthropic",
        "version": "latest"
      }
    ]
  },
  "content": [
    {
      "citations": null,
      "text": "Hi! My name is Claude.",
      "type": "text"
    }
  ],
  "diagnostics": null,
  "model": "claude-opus-5-5",
  "role": "assistant",
  "stop_details": null,
  "stop_reason": "end_turn",
  "stop_sequence": null,
  "type": "message",
  "usage": {
    "cache_creation": {
      "ephemeral_1h_input_tokens": 0,
      "ephemeral_5m_input_tokens": 0
    },
    "cache_creation_input_tokens": 2051,
    "cache_read_input_tokens": 2051,
    "inference_geo": "global",
    "input_tokens": 2095,
    "output_tokens": 503,
    "output_tokens_details": {
      "thinking_tokens": 0
    },
    "server_tool_use": {
      "web_fetch_requests": 2,
      "web_search_requests": 0
    },
    "service_tier": "standard",
    "speed": "standard"
  }
}
```

### Example (Amazon Bedrock)

```bash
curl https://bedrock-mantle.$AWS_REGION.api.aws/anthropic/v1/messages \
    -H 'Content-Type: application/json' \
    -H 'anthropic-version: 2026-10-21' \
    --aws-sigv4 "aws:amz:$AWS_REGION:bedrock-mantle" \
    --user "$AWS_ACCESS_KEY_ID:$AWS_SECRET_ACCESS_KEY" \
    -H "x-amz-security-token: $AWS_SESSION_TOKEN" \
    --max-time 600 \
    -d '{
          "max_tokens": 1024,
          "messages": [
            {
              "content": "Hello, world",
              "role": "user"
            }
          ],
          "model": "anthropic.claude-opus-5-5",
          "stream": false,
          "system": [
            {
              "text": "Today'\''s date is 2024-06-01.",
              "type": "text"
            }
          ],
          "thinking": {
            "type": "adaptive"
          },
          "tools": [
            {
              "input_schema": {
                "type": "object",
                "properties": {
                  "location": {
                    "description": "The city and state, e.g. San Francisco, CA",
                    "type": "string"
                  },
                  "unit": {
                    "description": "Unit for the output - one of (celsius, fahrenheit)",
                    "type": "string"
                  }
                },
                "required": [
                  "location"
                ]
              },
              "name": "name"
            }
          ]
        }'
```

### Example (Claude Platform on AWS)

```bash
curl https://aws-external-anthropic.$AWS_REGION.api.aws/v1/messages \
    -H 'Content-Type: application/json' \
    -H 'anthropic-version: 2026-10-21' \
    --aws-sigv4 "aws:amz:$AWS_REGION:aws-external-anthropic" \
    --user "$AWS_ACCESS_KEY_ID:$AWS_SECRET_ACCESS_KEY" \
    -H "x-amz-security-token: $AWS_SESSION_TOKEN" \
    -H "anthropic-workspace-id: $ANTHROPIC_AWS_WORKSPACE_ID" \
    --max-time 600 \
    -d '{
          "max_tokens": 1024,
          "messages": [
            {
              "content": "Hello, world",
              "role": "user"
            }
          ],
          "model": "claude-opus-5-5",
          "stream": false,
          "system": [
            {
              "text": "Today'\''s date is 2024-06-01.",
              "type": "text"
            }
          ],
          "thinking": {
            "type": "adaptive"
          },
          "tools": [
            {
              "input_schema": {
                "type": "object",
                "properties": {
                  "location": {
                    "description": "The city and state, e.g. San Francisco, CA",
                    "type": "string"
                  },
                  "unit": {
                    "description": "Unit for the output - one of (celsius, fahrenheit)",
                    "type": "string"
                  }
                },
                "required": [
                  "location"
                ]
              },
              "name": "name"
            }
          ]
        }'
```

### Example (Google Cloud, Anthropic managed)

```bash
curl https://claude.googleapis.com/v1/projects/$ANTHROPIC_GOOGLE_CLOUD_PROJECT/locations/global/workspaces/$ANTHROPIC_GOOGLE_CLOUD_WORKSPACE_ID/invoke/v1/messages \
    -H 'Content-Type: application/json' \
    -H 'anthropic-version: 2026-10-21' \
    -H "Authorization: Bearer $(gcloud auth application-default print-access-token)" \
    --max-time 600 \
    -d '{
          "max_tokens": 1024,
          "messages": [
            {
              "content": "Hello, world",
              "role": "user"
            }
          ],
          "model": "claude-opus-5-5",
          "stream": false,
          "system": [
            {
              "text": "Today'\''s date is 2024-06-01.",
              "type": "text"
            }
          ],
          "thinking": {
            "type": "adaptive"
          },
          "tools": [
            {
              "input_schema": {
                "type": "object",
                "properties": {
                  "location": {
                    "description": "The city and state, e.g. San Francisco, CA",
                    "type": "string"
                  },
                  "unit": {
                    "description": "Unit for the output - one of (celsius, fahrenheit)",
                    "type": "string"
                  }
                },
                "required": [
                  "location"
                ]
              },
              "name": "name"
            }
          ]
        }'
```

### Example (Microsoft Foundry)

```bash
curl https://$ANTHROPIC_FOUNDRY_RESOURCE.services.ai.azure.com/anthropic/v1/messages \
    -H 'Content-Type: application/json' \
    -H 'anthropic-version: 2026-10-21' \
    -H "api-key: $ANTHROPIC_FOUNDRY_API_KEY" \
    --max-time 600 \
    -d '{
          "max_tokens": 1024,
          "messages": [
            {
              "content": "Hello, world",
              "role": "user"
            }
          ],
          "model": "claude-opus-5-5",
          "stream": false,
          "system": [
            {
              "text": "Today'\''s date is 2024-06-01.",
              "type": "text"
            }
          ],
          "thinking": {
            "type": "adaptive"
          },
          "tools": [
            {
              "input_schema": {
                "type": "object",
                "properties": {
                  "location": {
                    "description": "The city and state, e.g. San Francisco, CA",
                    "type": "string"
                  },
                  "unit": {
                    "description": "Unit for the output - one of (celsius, fahrenheit)",
                    "type": "string"
                  }
                },
                "required": [
                  "location"
                ]
              },
              "name": "name"
            }
          ]
        }'
```

### Example (Google Cloud, Google managed)

```bash
curl https://aiplatform.googleapis.com/v1/projects/$ANTHROPIC_VERTEX_PROJECT_ID/locations/global/publishers/anthropic/models/claude-opus-5-5:rawPredict \
    -H 'Content-Type: application/json' \
    -H "Authorization: Bearer $(gcloud auth application-default print-access-token)" \
    --max-time 600 \
    -d '{
          "anthropic_version": "2026-10-21",
          "max_tokens": 1024,
          "messages": [
            {
              "content": "Hello, world",
              "role": "user"
            }
          ],
          "stream": false,
          "system": [
            {
              "text": "Today'\''s date is 2024-06-01.",
              "type": "text"
            }
          ],
          "thinking": {
            "type": "adaptive"
          },
          "tools": [
            {
              "input_schema": {
                "type": "object",
                "properties": {
                  "location": {
                    "description": "The city and state, e.g. San Francisco, CA",
                    "type": "string"
                  },
                  "unit": {
                    "description": "Unit for the output - one of (celsius, fahrenheit)",
                    "type": "string"
                  }
                },
                "required": [
                  "location"
                ]
              },
              "name": "name"
            }
          ]
        }'
```

## Count tokens in a Message

**POST** `/v1/messages/count_tokens`

Count the number of tokens in a Message.

The Token Count API can be used to count the number of tokens in a Message, including tools, images, and documents, without creating it.

Learn more about token counting in our [user guide](https://platform.claude.com/docs/en/build-with-claude/token-counting?sdk=http)

### Headers

- `"anthropic-version": optional string`

  The version of the Claude API you want to use.

  Read more about versioning and our version history [here](https://platform.claude.com/docs/en/api/versioning?sdk=http).

- `"anthropic-user-profile-id": optional string`

  The user profile ID to attribute this request to. Use when acting on behalf of a party other than your organization.

- `"anthropic-workspace-id": optional string`

  Optional header to select the Workspace for this request. The value is a Workspace ID (for example, `wrkspc_011CZkZaBF1tNoB5wlCeusgy`).

  Only needed for credentials that can act on more than one Workspace. A credential that belongs to a specific Workspace may omit it; if sent, it must match that Workspace.

### Body parameters

- `messages: array of MessageParam`

  Input messages.

  Our models are trained to operate on alternating `user` and `assistant` conversational turns. When creating a new `Message`, you specify the prior conversational turns with the `messages` parameter, and the model then generates the next `Message` in the conversation. Consecutive `user` or `assistant` turns in your request will be combined into a single turn.

  Each input message must be an object with a `role` and `content`. You can specify a single `user`-role message, or you can include multiple `user` and `assistant` messages.

  If the final message uses the `assistant` role, the response content will continue immediately from the content in that message. This can be used to constrain part of the model's response. This is called prefill. On models that don't support prefill, creating a message that ends with a partial `assistant` response returns a 400 error. See [Prefill not supported](https://platform.claude.com/docs/en/api/errors?sdk=http#prefill-not-supported).

  Example with a single `user` message:

  ```json
  [{"role": "user", "content": "Hello, Claude"}]
  ```

  Example with multiple conversational turns:

  ```json
  [
    {"role": "user", "content": "Hello there."},
    {"role": "assistant", "content": "Hi, I'm Claude. How can I help you?"},
    {"role": "user", "content": "Can you explain LLMs in plain English?"},
  ]
  ```

  Example with a partially-filled response from Claude, for models that support prefill:

  ```json
  [
    {"role": "user", "content": "What's the Greek name for Sun? (A) Sol (B) Helios (C) Sun"},
    {"role": "assistant", "content": "The best answer is ("},
  ]
  ```

  Each input message `content` may be either a single `string` or an array of content blocks, where each block has a specific `type`. Using a `string` for `content` is shorthand for an array of one content block of type `"text"`. The following input messages are equivalent:

  ```json
  {"role": "user", "content": "Hello, Claude"}
  ```

  ```json
  {"role": "user", "content": [{"type": "text", "text": "Hello, Claude"}]}
  ```

  See [input examples](https://platform.claude.com/docs/en/build-with-claude/working-with-messages?sdk=http).

  Note that if you want to include a [system prompt](https://platform.claude.com/docs/en/build-with-claude/prompt-engineering/claude-prompting-best-practices?sdk=http#give-claude-a-role), you can use the top-level `system` parameter.

  There is a limit of 100,000 messages in a single request.

  - `UserMessageParam object`

    - `content: MessageContentParam`

      - `string`

      - `array of ContentBlockParam`

        - `TextBlockParam object`

          - `type: "text"`

          - `text: string`

            minLength: 1

          - `cache_control: optional CacheControlEphemeral or null`

            Create a cache control breakpoint at this content block.

            - `type: "ephemeral"`

            - `ttl: optional "5m" or "1h"`

              The time-to-live for the cache control breakpoint.

              This may be one the following values:

              - `5m`: 5 minutes
              - `1h`: 1 hour

              Defaults to `5m`. See [prompt caching pricing](https://platform.claude.com/docs/en/build-with-claude/prompt-caching?sdk=http) for details.

              - `"5m"`

              - `"1h"`

          - `citations: optional array of TextCitationParam or null`

            - `CitationCharLocationParam object`

              - `type: "char_location"`

              - `cited_text: string`

              - `document_index: number`

                minimum: 0

              - `document_title: string or null`

                minLength: 1, maxLength: 500

              - `end_char_index: number`

              - `start_char_index: number`

                minimum: 0

            - `CitationPageLocationParam object`

              - `type: "page_location"`

              - `cited_text: string`

              - `document_index: number`

                minimum: 0

              - `document_title: string or null`

                minLength: 1, maxLength: 500

              - `end_page_number: number`

              - `start_page_number: number`

                minimum: 1

            - `CitationContentBlockLocationParam object`

              - `type: "content_block_location"`

              - `cited_text: string`

                The full text of the cited block range, concatenated.

                Always equals the contents of `content[start_block_index:end_block_index]` joined together. The text block is the minimal citable unit; this field is never a substring of a single block. Not counted toward output tokens, and not counted toward input tokens when sent back in subsequent turns.

              - `document_index: number`

                minimum: 0

              - `document_title: string or null`

                minLength: 1, maxLength: 500

              - `end_block_index: number`

                Exclusive 0-based end index of the cited block range in the source's `content` array.

                Always greater than `start_block_index`; a single-block citation has `end_block_index = start_block_index + 1`.

              - `start_block_index: number`

                0-based index of the first cited block in the source's `content` array.

                minimum: 0

            - `CitationWebSearchResultLocationParam object`

              - `type: "web_search_result_location"`

              - `cited_text: string`

              - `encrypted_index: string`

              - `title: string or null`

                minLength: 1, maxLength: 512

              - `url: string`

                minLength: 1

            - `CitationSearchResultLocationParam object`

              - `type: "search_result_location"`

              - `cited_text: string`

                The full text of the cited block range, concatenated.

                Always equals the contents of `content[start_block_index:end_block_index]` joined together. The text block is the minimal citable unit; this field is never a substring of a single block. Not counted toward output tokens, and not counted toward input tokens when sent back in subsequent turns.

              - `end_block_index: number`

                Exclusive 0-based end index of the cited block range in the source's `content` array.

                Always greater than `start_block_index`; a single-block citation has `end_block_index = start_block_index + 1`.

              - `search_result_index: number`

                0-based index of the cited search result among all `search_result` content blocks in the request, in the order they appear across messages and tool results.

                Counted separately from `document_index`; server-side web search results are not included in this count.

                minimum: 0

              - `source: string`

              - `start_block_index: number`

                0-based index of the first cited block in the source's `content` array.

                minimum: 0

              - `title: string or null`

        - `ImageBlockParam object`

          - `type: "image"`

          - `source: Base64ImageSource or URLImageSource or FileImageSource`

            - `Base64ImageSource object`

              - `type: "base64"`

              - `data: string`

                format: byte

              - `media_type: "image/jpeg" or "image/png" or "image/gif" or "image/webp"`

                - `"image/jpeg"`

                - `"image/png"`

                - `"image/gif"`

                - `"image/webp"`

            - `URLImageSource object`

              - `type: "url"`

              - `url: string`

            - `FileImageSource object`

              - `type: "file"`

              - `file_id: string`

          - `cache_control: optional CacheControlEphemeral or null`

            Create a cache control breakpoint at this content block.

          - `transformations: optional ImageTransformationsParam or null`

            Configures the transformations the server applies to this image before the model observes it. Each key names a condition the server transforms images for; its value selects the transformation applied. Omitted keys keep their default behavior, and an empty object is equivalent to omitting the field.

            - `oversized_image: optional "downsize" or "error"`

              What the server does when this image exceeds the model's maximum image size. `"downsize"` (the default) scales the image down to fit, which changes the dimensions the model observes without telling you. `"error"` instead rejects the request with a 400 error naming the image's dimensions and the largest dimensions that fit, so you can scale the image deliberately — your image is never silently scaled down.

              - `"downsize"`

              - `"error"`

        - `DocumentBlockParam object`

          - `type: "document"`

          - `source: Base64PDFSource or PlainTextSource or ContentBlockSource or 2 more`

            - `Base64PDFSource object`

              - `type: "base64"`

              - `data: string`

                format: byte

              - `media_type: "application/pdf"`

            - `PlainTextSource object`

              - `type: "text"`

              - `data: string`

              - `media_type: "text/plain"`

            - `ContentBlockSource object`

              - `type: "content"`

              - `content: string or array of ContentBlockSourceContent`

                - `string`

                - `ContentBlockSourceContent = array of ContentBlockSourceContent`

                  - `TextBlockParam object`

                  - `ImageBlockParam object`

            - `URLPDFSource object`

              - `type: "url"`

              - `url: string`

            - `FileDocumentSource object`

              - `type: "file"`

              - `file_id: string`

          - `cache_control: optional CacheControlEphemeral or null`

            Create a cache control breakpoint at this content block.

          - `citations: optional CitationsConfigParam or null`

            - `enabled: optional boolean`

          - `context: optional string or null`

            minLength: 1

          - `title: optional string or null`

            minLength: 1, maxLength: 500

        - `SearchResultBlockParam object`

          - `type: "search_result"`

          - `content: array of TextBlockParam`

            - `type: "text"`

            - `text: string`

              minLength: 1

            - `cache_control: optional CacheControlEphemeral or null`

              Create a cache control breakpoint at this content block.

            - `citations: optional array of TextCitationParam or null`

          - `source: string`

          - `title: string`

          - `cache_control: optional CacheControlEphemeral or null`

            Create a cache control breakpoint at this content block.

          - `citations: optional CitationsConfigParam`

        - `ThinkingBlockParam object`

          - `type: "thinking"`

          - `signature: string`

            The `signature` value of this thinking block, exactly as returned by the API in a previous response. Used to verify that the block was generated by Claude.

            Thinking blocks must be passed back unmodified and in their original order; a modified block results in a 400 `invalid_request_error`.

          - `thinking: string`

            The `thinking` text of this block as returned by the API.

        - `RedactedThinkingBlockParam object`

          - `type: "redacted_thinking"`

          - `data: string`

            The `data` value of this redacted thinking block, exactly as returned by the API in a previous response. Opaque and encrypted; pass it back unchanged.

        - `ToolUseBlockParam object`

          - `type: "tool_use"`

          - `id: string`

            pattern: ^[a-zA-Z0-9_-]+$

          - `input: map[unknown]`

          - `name: string`

            minLength: 1, maxLength: 200

          - `cache_control: optional CacheControlEphemeral or null`

            Create a cache control breakpoint at this content block.

          - `caller: optional DirectCaller or ServerToolCaller or ServerToolCaller20260120`

            - `DirectCaller object`

              Tool invocation directly from the model.

              - `type: "direct"`

            - `ServerToolCaller object`

              Tool invocation generated by a server-side tool.

              - `type: "code_execution_20250825"`

              - `tool_id: string`

                pattern: ^srvtoolu_[a-zA-Z0-9_]+$

            - `ServerToolCaller20260120 object`

              - `type: "code_execution_20260120"`

              - `tool_id: string`

                pattern: ^srvtoolu_[a-zA-Z0-9_]+$

          - `toolset_name: optional string or null`

            For a toolset member tool_use, the toolset family this member belongs to.

            minLength: 1, maxLength: 64, pattern: ^[a-zA-Z0-9_-]+$

        - `ToolResultBlockParam object`

          - `type: "tool_result"`

          - `tool_use_id: string`

            pattern: ^[a-zA-Z0-9_-]+$

          - `cache_control: optional CacheControlEphemeral or null`

            Create a cache control breakpoint at this content block.

          - `content: optional string or array of TextBlockParam or ImageBlockParam or SearchResultBlockParam or 3 more`

            - `string`

            - `array of TextBlockParam or ImageBlockParam or SearchResultBlockParam or 3 more`

              - `TextBlockParam object`

              - `ImageBlockParam object`

              - `SearchResultBlockParam object`

              - `DocumentBlockParam object`

              - `ToolReferenceBlockParam object`

                Tool reference block that can be included in tool_result content.

                - `type: "tool_reference"`

                - `tool_name: string`

                  minLength: 1, maxLength: 256, pattern: ^[a-zA-Z0-9_-]{1,256}$

                - `cache_control: optional CacheControlEphemeral or null`

                  Create a cache control breakpoint at this content block.

              - `BrowserStateBlockParam object`

                The caller's browser state after a browser toolset member call —
                the full inventory of open tabs, which tab is active, and any side
                effects (tabs opened, download state changes) the call produced.

                At most one per `tool_result`, only on a non-error result answering a
                browser toolset member `tool_use`. The server renders the
                model-visible text from it; the model never sees the raw fields.

                - `type: "browser_state"`

                - `tabs: array of BrowserStateTabEntry`

                  All tabs open in the browser after this call — the full inventory, not a delta. May be empty. Whenever non-empty, exactly one entry carries `active: true`.

                  maxItems: 100

                  - `tab_id: string`

                    The caller-assigned identifier for this tab, unique within the inventory.

                    minLength: 1, maxLength: 4096, pattern: ^[^\x00-\x1f\x7f-\x9f\u2028\u2029]*$

                  - `title: string`

                    The title of the page the tab is showing. May be empty.

                    maxLength: 4096, pattern: ^[^\x00-\x1f\x7f-\x9f\u2028\u2029]*$

                  - `url: string`

                    The URL of the page the tab is showing. May be empty.

                    maxLength: 4096, pattern: ^[^\x00-\x1f\x7f-\x9f\u2028\u2029]*$

                  - `active: optional boolean`

                    Whether this tab is the active tab after this call. Whenever `tabs` is non-empty, exactly one entry is marked `active: true`.

                - `cache_control: optional CacheControlEphemeral or null`

                  Create a cache control breakpoint at this content block.

                - `state_changes: optional array of BrowserStateChange or null`

                  Tabs opened and download state changes during this call. "Nothing to report" is expressed by omitting the field, never by an empty list.

                  minItems: 1, maxItems: 200

                  - `BrowserStateChangeTabOpened object`

                    A tab this call's execution opened that remains open at its end —
                    the creation delta of the `tabs` inventory, not an event log.

                    Carries only the `tab_id`; the tab's `title` and `url` live on its
                    `tabs` entry, which must include the same `tab_id`. A tab opened
                    during a failed call gets no deferred `tab_opened`; it simply appears
                    in the next result's `tabs` inventory.

                    - `type: "tab_opened"`

                    - `tab_id: string`

                      The `tab_id` of the opened tab, present in `tabs`.

                      minLength: 1, maxLength: 4096, pattern: ^[^\x00-\x1f\x7f-\x9f\u2028\u2029]*$

                  - `BrowserStateChangeDownloadStarted object`

                    A file download that started during this call.

                    - `type: "download_started"`

                    - `download_id: string`

                      The caller-assigned identifier for this download, stable across the state changes reporting it.

                      minLength: 1, maxLength: 4096, pattern: ^[^\x00-\x1f\x7f-\x9f\u2028\u2029]*$

                    - `url: string`

                      The final post-redirect URL the download was served from.

                      maxLength: 4096, pattern: ^[^\x00-\x1f\x7f-\x9f\u2028\u2029]*$

                  - `BrowserStateChangeDownloadCompleted object`

                    A file download that finished during this call, reported with the
                    same `download_id` as its `download_started` — or without a prior
                    `download_started`, when the download finished during the call that
                    started it (at most one state change per `download_id` per result).

                    - `type: "download_completed"`

                    - `download_id: string`

                      The caller-assigned identifier for this download, stable across the state changes reporting it.

                      minLength: 1, maxLength: 4096, pattern: ^[^\x00-\x1f\x7f-\x9f\u2028\u2029]*$

                    - `url: string`

                      The final post-redirect URL the download was served from.

                      maxLength: 4096, pattern: ^[^\x00-\x1f\x7f-\x9f\u2028\u2029]*$

                    - `path: optional string or null`

                      Where the executor saved the file, on the executor's filesystem. Only included when another tool in the same environment can read the file at that path.

                      maxLength: 4096, pattern: ^[^\x00-\x1f\x7f-\x9f\u2028\u2029]*$

                    - `size_bytes: optional number or null`

                      The completed download's size.

                      minimum: 0

                  - `BrowserStateChangeDownloadFailed object`

                    A file download that failed — or was cancelled — during this call.

                    - `type: "download_failed"`

                    - `download_id: string`

                      The caller-assigned identifier for this download, stable across the state changes reporting it.

                      minLength: 1, maxLength: 4096, pattern: ^[^\x00-\x1f\x7f-\x9f\u2028\u2029]*$

                    - `url: string`

                      The final post-redirect URL the download was served from.

                      maxLength: 4096, pattern: ^[^\x00-\x1f\x7f-\x9f\u2028\u2029]*$

                    - `error: optional string or null`

                      The failure or cancellation detail, when known.

                      maxLength: 4096, pattern: ^[^\x00-\x1f\x7f-\x9f\u2028\u2029]*$

          - `is_error: optional boolean`

          - `status: optional "running" or "completed" or "failed"`

            The state of the tool call after this result. `running` keeps the call open, so that later `user` messages can send more results for it. `running` works only for a call to a custom tool that the request defines, and only when the model made that call directly, not from code execution. The request must then declare the `wait_20261101` tool. `completed` and `failed` end the call, and `failed` means the same as `is_error: true`. `status` and `is_error` cannot be sent together. Without `status`, the call ends as `failed` if `is_error` is true, and as `completed` otherwise.

            - `"running"`

            - `"completed"`

            - `"failed"`

          - `toolset_name: optional string or null`

            For a toolset member tool_result, the toolset family of the paired tool_use.

            minLength: 1, maxLength: 64, pattern: ^[a-zA-Z0-9_-]+$

        - `ServerToolUseBlockParam object`

          - `type: "server_tool_use"`

          - `id: string`

            pattern: ^srvtoolu_[a-zA-Z0-9_]+$

          - `input: map[unknown]`

          - `name: "web_search" or "web_fetch" or "code_execution" or 4 more`

            - `"web_search"`

            - `"web_fetch"`

            - `"code_execution"`

            - `"bash_code_execution"`

            - `"text_editor_code_execution"`

            - `"tool_search_tool_regex"`

            - `"tool_search_tool_bm25"`

          - `cache_control: optional CacheControlEphemeral or null`

            Create a cache control breakpoint at this content block.

          - `caller: optional DirectCaller or ServerToolCaller or ServerToolCaller20260120`

            - `DirectCaller object`

              Tool invocation directly from the model.

            - `ServerToolCaller object`

              Tool invocation generated by a server-side tool.

            - `ServerToolCaller20260120 object`

        - `WebSearchToolResultBlockParam object`

          - `type: "web_search_tool_result"`

          - `content: WebSearchToolResultBlockParamContent`

            - `WebSearchToolResultBlockItem = array of WebSearchResultBlockParam`

              - `type: "web_search_result"`

              - `encrypted_content: string`

              - `title: string`

              - `url: string`

              - `page_age: optional string or null`

            - `WebSearchToolRequestErrorObject object`

              - `type: "web_search_tool_result_error"`

              - `error_code: WebSearchToolResultErrorCode`

                - `"invalid_tool_input"`

                - `"unavailable"`

                - `"max_uses_exceeded"`

                - `"too_many_requests"`

                - `"query_too_long"`

                - `"request_too_large"`

          - `tool_use_id: string`

            pattern: ^srvtoolu_[a-zA-Z0-9_]+$

          - `cache_control: optional CacheControlEphemeral or null`

            Create a cache control breakpoint at this content block.

          - `caller: optional DirectCaller or ServerToolCaller or ServerToolCaller20260120`

            - `DirectCaller object`

              Tool invocation directly from the model.

            - `ServerToolCaller object`

              Tool invocation generated by a server-side tool.

            - `ServerToolCaller20260120 object`

        - `WebFetchToolResultBlockParam object`

          - `type: "web_fetch_tool_result"`

          - `content: WebFetchToolResultErrorBlockParam or WebFetchBlockParam`

            - `WebFetchToolResultErrorBlockParam object`

              - `type: "web_fetch_tool_result_error"`

              - `error_code: WebFetchToolResultErrorCode`

                - `"invalid_tool_input"`

                - `"url_too_long"`

                - `"url_not_allowed"`

                - `"url_not_in_prior_context"`

                - `"url_not_accessible"`

                - `"unsupported_content_type"`

                - `"too_many_requests"`

                - `"max_uses_exceeded"`

                - `"unavailable"`

                - `"content_too_large"`

            - `WebFetchBlockParam object`

              - `type: "web_fetch_result"`

              - `content: DocumentBlockParam`

              - `url: string`

                Fetched content URL

              - `retrieved_at: optional string or null`

                ISO 8601 timestamp when the content was retrieved

          - `tool_use_id: string`

            pattern: ^srvtoolu_[a-zA-Z0-9_]+$

          - `cache_control: optional CacheControlEphemeral or null`

            Create a cache control breakpoint at this content block.

          - `caller: optional DirectCaller or ServerToolCaller or ServerToolCaller20260120`

            - `DirectCaller object`

              Tool invocation directly from the model.

            - `ServerToolCaller object`

              Tool invocation generated by a server-side tool.

            - `ServerToolCaller20260120 object`

        - `CodeExecutionToolResultBlockParam object`

          - `type: "code_execution_tool_result"`

          - `content: CodeExecutionToolResultBlockParamContent`

            - `CodeExecutionToolResultErrorParam object`

              - `type: "code_execution_tool_result_error"`

              - `error_code: CodeExecutionToolResultErrorCode`

                - `"invalid_tool_input"`

                - `"unavailable"`

                - `"too_many_requests"`

                - `"execution_time_exceeded"`

            - `CodeExecutionResultBlockParam object`

              - `type: "code_execution_result"`

              - `content: array of CodeExecutionOutputBlockParam`

                - `type: "code_execution_output"`

                - `file_id: string`

              - `return_code: number`

              - `stderr: string`

              - `stdout: string`

            - `EncryptedCodeExecutionResultBlockParam object`

              The output and exit code of Python code that Claude ran with the code execution tool, with standard output in encrypted form, sent back in a later request.

              - `type: "encrypted_code_execution_result"`

              - `content: array of CodeExecutionOutputBlockParam`

                - `type: "code_execution_output"`

                - `file_id: string`

              - `encrypted_stdout: string`

              - `return_code: number`

              - `stderr: string`

          - `tool_use_id: string`

            pattern: ^srvtoolu_[a-zA-Z0-9_]+$

          - `cache_control: optional CacheControlEphemeral or null`

            Create a cache control breakpoint at this content block.

        - `BashCodeExecutionToolResultBlockParam object`

          - `type: "bash_code_execution_tool_result"`

          - `content: BashCodeExecutionToolResultErrorParam or BashCodeExecutionResultBlockParam`

            - `BashCodeExecutionToolResultErrorParam object`

              - `type: "bash_code_execution_tool_result_error"`

              - `error_code: BashCodeExecutionToolResultErrorCode`

                - `"invalid_tool_input"`

                - `"unavailable"`

                - `"too_many_requests"`

                - `"execution_time_exceeded"`

                - `"output_file_too_large"`

            - `BashCodeExecutionResultBlockParam object`

              - `type: "bash_code_execution_result"`

              - `content: array of BashCodeExecutionOutputBlockParam`

                - `type: "bash_code_execution_output"`

                - `file_id: string`

              - `return_code: number`

              - `stderr: string`

              - `stdout: string`

          - `tool_use_id: string`

            pattern: ^srvtoolu_[a-zA-Z0-9_]+$

          - `cache_control: optional CacheControlEphemeral or null`

            Create a cache control breakpoint at this content block.

        - `TextEditorCodeExecutionToolResultBlockParam object`

          - `type: "text_editor_code_execution_tool_result"`

          - `content: TextEditorCodeExecutionToolResultErrorParam or TextEditorCodeExecutionViewResultBlockParam or TextEditorCodeExecutionCreateResultBlockParam or TextEditorCodeExecutionStrReplaceResultBlockParam`

            - `TextEditorCodeExecutionToolResultErrorParam object`

              - `type: "text_editor_code_execution_tool_result_error"`

              - `error_code: TextEditorCodeExecutionToolResultErrorCode`

                - `"invalid_tool_input"`

                - `"unavailable"`

                - `"too_many_requests"`

                - `"execution_time_exceeded"`

                - `"file_not_found"`

              - `error_message: optional string or null`

            - `TextEditorCodeExecutionViewResultBlockParam object`

              - `type: "text_editor_code_execution_view_result"`

              - `content: string`

              - `file_type: "text" or "image" or "pdf"`

                - `"text"`

                - `"image"`

                - `"pdf"`

              - `num_lines: optional number or null`

              - `start_line: optional number or null`

              - `total_lines: optional number or null`

            - `TextEditorCodeExecutionCreateResultBlockParam object`

              - `type: "text_editor_code_execution_create_result"`

              - `is_file_update: boolean`

            - `TextEditorCodeExecutionStrReplaceResultBlockParam object`

              - `type: "text_editor_code_execution_str_replace_result"`

              - `lines: optional array of string or null`

              - `new_lines: optional number or null`

              - `new_start: optional number or null`

              - `old_lines: optional number or null`

              - `old_start: optional number or null`

          - `tool_use_id: string`

            pattern: ^srvtoolu_[a-zA-Z0-9_]+$

          - `cache_control: optional CacheControlEphemeral or null`

            Create a cache control breakpoint at this content block.

        - `ToolSearchToolResultBlockParam object`

          - `type: "tool_search_tool_result"`

          - `content: ToolSearchToolResultErrorParam or ToolSearchToolSearchResultBlockParam`

            - `ToolSearchToolResultErrorParam object`

              - `type: "tool_search_tool_result_error"`

              - `error_code: ToolSearchToolResultErrorCode`

                - `"invalid_tool_input"`

                - `"unavailable"`

                - `"too_many_requests"`

                - `"execution_time_exceeded"`

              - `error_message: optional string or null`

            - `ToolSearchToolSearchResultBlockParam object`

              - `type: "tool_search_tool_search_result"`

              - `tool_references: array of ToolReferenceBlockParam`

                - `type: "tool_reference"`

                - `tool_name: string`

                  minLength: 1, maxLength: 256, pattern: ^[a-zA-Z0-9_-]{1,256}$

                - `cache_control: optional CacheControlEphemeral or null`

                  Create a cache control breakpoint at this content block.

          - `tool_use_id: string`

            pattern: ^srvtoolu_[a-zA-Z0-9_]+$

          - `cache_control: optional CacheControlEphemeral or null`

            Create a cache control breakpoint at this content block.

        - `ContainerUploadBlockParam object`

          A content block that represents a file to be uploaded to the container
          Files uploaded via this block will be available in the container's input directory.

          - `type: "container_upload"`

          - `file_id: string`

          - `cache_control: optional CacheControlEphemeral or null`

            Create a cache control breakpoint at this content block.

    - `role: "user"`

  - `AssistantMessageParam object`

    - `content: MessageContentParam`

    - `role: "assistant"`

  - `SystemMessageParam object`

    - `content: string or array of TextBlockParam`

      - `string`

      - `Blocks = array of TextBlockParam`

        - `type: "text"`

        - `text: string`

          minLength: 1

        - `cache_control: optional CacheControlEphemeral or null`

          Create a cache control breakpoint at this content block.

        - `citations: optional array of TextCitationParam or null`

    - `role: "system"`

- `model: Model`

  The model that will complete your prompt.

  See [models](https://docs.anthropic.com/en/docs/models-overview) for additional details and options.

  - `"claude-opus-5-6"`

    Powerful intelligence for coding, knowledge work, and long-running agents

  - `"claude-sonnet-5-6"`

    Efficient model for coding and agents

  - `"claude-fable-5-2"`

    Built for the most ambitious work in coding, enterprise workflows, and the sciences

  - `"claude-mythos-5-2"`

    Built for the most demanding cybersecurity and life sciences research, available through verification programs

  - `"claude-haiku-5-5"`

    Fastest model for high-volume, real-time tasks

  - `"claude-sonnet-5-5"`

    Efficient model for coding and agents

  - `"claude-fable-5-1"`

    Frontier intelligence for ambitious tasks across coding, scientific discovery, and enterprise workflows

  - `"claude-opus-5-5"`

    Powerful intelligence for coding, knowledge work, and long-running agents

  - `"claude-mythos-5-1"`

    Our most capable model for cybersecurity and biology research, available through trusted access programs

  - `"claude-sonnet-5"`

    Efficient model for coding and agents

  - `"claude-fable-5"`

    Next generation of intelligence for the hardest knowledge work and coding problems

  - `"claude-mythos-5"`

    Most capable model for cybersecurity and biology research

  - `"claude-opus-5"`

    Powerful intelligence for long-running agents and coding

  - `"claude-opus-4-8"`

    Powerful intelligence for long-running agents and coding

  - `"claude-opus-4-7"`

    Powerful intelligence for long-running agents and coding

  - `"claude-opus-4-6"`

    Powerful intelligence for long-running agents and coding

  - `"claude-sonnet-4-6"`

    Best combination of speed and intelligence

  - `"claude-haiku-4-5"`

  - `"claude-haiku-4-5-20251001"`

  - `"claude-opus-4-5"`

    **Deprecated**: Will reach end-of-life on January 22, 2027. Please migrate to claude-opus-5-5. Visit https://docs.anthropic.com/en/docs/resources/model-deprecations for more information.

    Powerful intelligence for long-running agents and coding

  - `"claude-opus-4-5-20251101"`

    **Deprecated**: Will reach end-of-life on January 22, 2027. Please migrate to claude-opus-5-5. Visit https://docs.anthropic.com/en/docs/resources/model-deprecations for more information.

    Powerful intelligence for long-running agents and coding

  - `string`

- `cache_control: optional CacheControlEphemeral or null`

  Top-level cache control automatically applies a cache_control marker to the last cacheable block in the request.

- `output_config: optional OutputConfig`

  Configuration options for the model's output, such as the output format.

  - `effort: optional "low" or "medium" or "high" or 2 more or null`

    How much effort the model should put into its response. Higher effort levels may result in more thorough analysis but take longer.

    Valid values are `low`, `medium`, `high`, `xhigh`, or `max`.

    - `"low"`

    - `"medium"`

    - `"high"`

    - `"xhigh"`

    - `"max"`

  - `format: optional JSONOutputFormat or null`

    A schema to specify Claude's output format in responses. See [structured outputs](https://platform.claude.com/docs/en/build-with-claude/structured-outputs?sdk=http)

    - `type: "json_schema"`

    - `schema: map[unknown]`

      The JSON schema of the format

- `speed: optional "standard" or "fast" or null`

  The inference speed mode for this request. `"fast"` enables high output-tokens-per-second inference.

  Some models require the `fast-mode-2026-02-01` beta header when `speed` is `"fast"`. See [fast mode](https://platform.claude.com/docs/en/build-with-claude/fast-mode?sdk=http) for which models.

  - `"standard"`

  - `"fast"`

- `system: optional string or array of TextBlockParam`

  System prompt.

  A system prompt is a way of providing context and instructions to Claude, such as specifying a particular goal or role. See our [guide to system prompts](https://platform.claude.com/docs/en/build-with-claude/prompt-engineering/claude-prompting-best-practices?sdk=http#give-claude-a-role).

  - `string`

  - `array of TextBlockParam`

    - `type: "text"`

    - `text: string`

      minLength: 1

    - `cache_control: optional CacheControlEphemeral or null`

      Create a cache control breakpoint at this content block.

    - `citations: optional array of TextCitationParam or null`

- `thinking: optional ThinkingConfigParam`

  Configuration for Claude's thinking.

  With `{"type": "adaptive"}`, Claude decides when and how much to think. With `{"type": "enabled"}` (manual extended thinking), you set a `budget_tokens` of at least 1,024. Thinking tokens count toward your `max_tokens` limit.

  Which `type` values are accepted, and what happens when you omit `thinking`, depend on the model. See [thinking](https://platform.claude.com/docs/en/build-with-claude/thinking?sdk=http#configuring-thinking) for each model's behavior.

  - `ThinkingConfigEnabled object`

    - `type: "enabled"`

    - `budget_tokens: number`

      Determines how many tokens Claude can use for its internal reasoning process. Larger budgets can enable more thorough analysis for complex problems, improving response quality.

      Must be ≥1024 and less than `max_tokens`.

      See [extended thinking](https://platform.claude.com/docs/en/build-with-claude/extended-thinking?sdk=http) for details.

      minimum: 1024

    - `display: optional "summarized" or "omitted" or null`

      Controls how thinking content appears in the response. When set to `summarized`, thinking is returned normally. When set to `omitted`, thinking content is redacted but a signature is returned for multi-turn continuity. The default depends on the model; see [Controlling thinking display](https://platform.claude.com/docs/en/build-with-claude/thinking?sdk=http#controlling-thinking-display).

      - `"summarized"`

      - `"omitted"`

  - `ThinkingConfigDisabled object`

    - `type: "disabled"`

  - `ThinkingConfigBetweenTools object`

    - `type: "between_tools"`

  - `ThinkingConfigAdaptive object`

    - `type: "adaptive"`

    - `display: optional "summarized" or "omitted" or null`

      Controls how thinking content appears in the response. When set to `summarized`, thinking is returned normally. When set to `omitted`, thinking content is redacted but a signature is returned for multi-turn continuity. The default depends on the model; see [Controlling thinking display](https://platform.claude.com/docs/en/build-with-claude/thinking?sdk=http#controlling-thinking-display).

      - `"summarized"`

      - `"omitted"`

- `tool_choice: optional ToolChoice`

  How the model should use the provided tools. The model can use a specific tool, any available tool, decide by itself, or not use tools at all.

  - `ToolChoiceAuto object`

    The model will automatically decide whether to use tools.

    - `type: "auto"`

    - `disable_parallel_tool_use: optional boolean`

      Whether to disable parallel tool use.

      Defaults to `false`. If set to `true`, the model will output at most one tool use.

  - `ToolChoiceAny object`

    The model will use any available tools.

    - `type: "any"`

    - `disable_parallel_tool_use: optional boolean`

      Whether to disable parallel tool use.

      Defaults to `false`. If set to `true`, the model will output exactly one tool use.

  - `ToolChoiceTool object`

    The model will use the specified tool with `tool_choice.name`.

    - `type: "tool"`

    - `name: string`

      The name of the tool to use.

    - `disable_parallel_tool_use: optional boolean`

      Whether to disable parallel tool use.

      Defaults to `false`. If set to `true`, the model will output exactly one tool use.

  - `ToolChoiceNone object`

    The model will not be allowed to use tools.

    - `type: "none"`

- `tools: optional array of MessageCountTokensTool`

  Definitions of tools that the model may use.

  If you include `tools` in your API request, the model may return `tool_use` content blocks that represent the model's use of those tools. You can then run those tools using the tool input generated by the model and then optionally return results back to the model using `tool_result` content blocks.

  There are two types of tools: **client tools** and **server tools**. The behavior described below applies to client tools. For [server tools](https://platform.claude.com/docs/en/agents-and-tools/tool-use/server-tools?sdk=http), see their individual documentation as each has its own behavior (e.g., the [web search tool](https://platform.claude.com/docs/en/agents-and-tools/tool-use/web-search-tool?sdk=http)).

  Each tool definition includes:

  * `name`: Name of the tool.
  * `description`: Optional, but strongly-recommended description of the tool.
  * `input_schema`: [JSON schema](https://json-schema.org/draft/2020-12) for the tool `input` shape that the model will produce in `tool_use` output content blocks.

  For example, if you defined `tools` as:

  ```json
  [
    {
      "name": "get_stock_price",
      "description": "Get the current stock price for a given ticker symbol.",
      "input_schema": {
        "type": "object",
        "properties": {
          "ticker": {
            "type": "string",
            "description": "The stock ticker symbol, e.g. AAPL for Apple Inc."
          }
        },
        "required": ["ticker"]
      }
    }
  ]
  ```

  And then asked the model "What's the S&P 500 at today?", the model might produce `tool_use` content blocks in the response like this:

  ```json
  [
    {
      "type": "tool_use",
      "id": "toolu_01D7FLrfh4GYq7yT1ULFeyMV",
      "name": "get_stock_price",
      "input": { "ticker": "^GSPC" }
    }
  ]
  ```

  You might then run your `get_stock_price` tool with `{"ticker": "^GSPC"}` as an input, and return the following back to the model in a subsequent `user` message:

  ```json
  [
    {
      "type": "tool_result",
      "tool_use_id": "toolu_01D7FLrfh4GYq7yT1ULFeyMV",
      "content": "259.75 USD"
    }
  ]
  ```

  Tools can be used for workflows that include running client-side tools and functions, or more generally whenever you want the model to produce a particular JSON structure of output.

  See our [guide](https://platform.claude.com/docs/en/agents-and-tools/tool-use/overview?sdk=http) for more details.

  - `Tool object`

    - `type: optional "custom" or null`

    - `input_schema: object`

      [JSON schema](https://json-schema.org/draft/2020-12) for this tool's input.

      This defines the shape of the `input` that your tool accepts and that the model will produce.

      - `type: "object"`

      - `properties: optional map[unknown] or null`

      - `required: optional array of string or null`

    - `name: string`

      Name of the tool.

      This is how the tool will be called by the model and in `tool_use` blocks.

      minLength: 1, maxLength: 128, pattern: ^[a-zA-Z0-9_-]{1,128}$

    - `allowed_callers: optional array of "direct" or "code_execution_20250825" or "code_execution_20260120" or "code_execution_20260521"`

      - `"direct"`

      - `"code_execution_20250825"`

      - `"code_execution_20260120"`

      - `"code_execution_20260521"`

    - `cache_control: optional CacheControlEphemeral or null`

      Create a cache control breakpoint at this content block.

    - `defer_loading: optional boolean`

      If true, tool will not be included in initial system prompt. Only loaded when returned via tool_reference from tool search.

    - `description: optional string`

      Description of what this tool does.

      Tool descriptions should be as detailed as possible. The more information that the model has about what the tool is and how to use it, the better it will perform. You can use natural language descriptions to reinforce important aspects of the tool input JSON schema.

    - `eager_input_streaming: optional boolean or null`

      Enable eager input streaming for this tool. When true, tool input parameters will be streamed incrementally as they are generated, and types will be inferred on-the-fly rather than buffering the full JSON output. When false, streaming is disabled for this tool even if the fine-grained-tool-streaming beta is active. When null (default), uses the default behavior based on beta headers.

    - `input_examples: optional array of map[unknown]`

    - `strict: optional boolean`

      When true, guarantees schema validation on tool names and inputs

  - `ToolBash20250124 object`

    - `type: "bash_20250124"`

    - `name: "bash"`

      Name of the tool.

      This is how the tool will be called by the model and in `tool_use` blocks.

    - `allowed_callers: optional array of "direct" or "code_execution_20250825" or "code_execution_20260120" or "code_execution_20260521"`

      - `"direct"`

      - `"code_execution_20250825"`

      - `"code_execution_20260120"`

      - `"code_execution_20260521"`

    - `cache_control: optional CacheControlEphemeral or null`

      Create a cache control breakpoint at this content block.

    - `defer_loading: optional boolean`

      If true, tool will not be included in initial system prompt. Only loaded when returned via tool_reference from tool search.

    - `input_examples: optional array of map[unknown]`

    - `strict: optional boolean`

      When true, guarantees schema validation on tool names and inputs

  - `CodeExecutionTool20250522 object`

    - `type: "code_execution_20250522"`

    - `name: "code_execution"`

      Name of the tool.

      This is how the tool will be called by the model and in `tool_use` blocks.

    - `allowed_callers: optional array of "direct" or "code_execution_20250825" or "code_execution_20260120" or "code_execution_20260521"`

      - `"direct"`

      - `"code_execution_20250825"`

      - `"code_execution_20260120"`

      - `"code_execution_20260521"`

    - `cache_control: optional CacheControlEphemeral or null`

      Create a cache control breakpoint at this content block.

    - `defer_loading: optional boolean`

      If true, tool will not be included in initial system prompt. Only loaded when returned via tool_reference from tool search.

    - `strict: optional boolean`

      When true, guarantees schema validation on tool names and inputs

  - `CodeExecutionTool20250825 object`

    - `type: "code_execution_20250825"`

    - `name: "code_execution"`

      Name of the tool.

      This is how the tool will be called by the model and in `tool_use` blocks.

    - `allowed_callers: optional array of "direct" or "code_execution_20250825" or "code_execution_20260120" or "code_execution_20260521"`

      - `"direct"`

      - `"code_execution_20250825"`

      - `"code_execution_20260120"`

      - `"code_execution_20260521"`

    - `cache_control: optional CacheControlEphemeral or null`

      Create a cache control breakpoint at this content block.

    - `defer_loading: optional boolean`

      If true, tool will not be included in initial system prompt. Only loaded when returned via tool_reference from tool search.

    - `strict: optional boolean`

      When true, guarantees schema validation on tool names and inputs

  - `CodeExecutionTool20260120 object`

    A `tools` entry for the code execution tool, version `code_execution_20260120`. It adds REPL state persistence to version `code_execution_20250825`.

    REPL state persistence applies with programmatic tool calling. With it, the Python interpreter state, such as variable bindings, persists across requests that reuse the container.

    See the [code execution tool guide](https://platform.claude.com/docs/en/agents-and-tools/tool-use/code-execution-tool?sdk=http#tool-versions) to learn what each tool version adds.

    - `type: "code_execution_20260120"`

    - `name: "code_execution"`

      Name of the tool.

      This is how the tool will be called by the model and in `tool_use` blocks.

    - `allowed_callers: optional array of "direct" or "code_execution_20250825" or "code_execution_20260120" or "code_execution_20260521"`

      - `"direct"`

      - `"code_execution_20250825"`

      - `"code_execution_20260120"`

      - `"code_execution_20260521"`

    - `cache_control: optional CacheControlEphemeral or null`

      Create a cache control breakpoint at this content block.

    - `defer_loading: optional boolean`

      If true, tool will not be included in initial system prompt. Only loaded when returned via tool_reference from tool search.

    - `strict: optional boolean`

      When true, guarantees schema validation on tool names and inputs

  - `CodeExecutionTool20260521 object`

    Code execution tool with REPL state persistence.

    - `type: "code_execution_20260521"`

    - `name: "code_execution"`

      Name of the tool.

      This is how the tool will be called by the model and in `tool_use` blocks.

    - `allowed_callers: optional array of "direct" or "code_execution_20250825" or "code_execution_20260120" or "code_execution_20260521"`

      - `"direct"`

      - `"code_execution_20250825"`

      - `"code_execution_20260120"`

      - `"code_execution_20260521"`

    - `cache_control: optional CacheControlEphemeral or null`

      Create a cache control breakpoint at this content block.

    - `defer_loading: optional boolean`

      If true, tool will not be included in initial system prompt. Only loaded when returned via tool_reference from tool search.

    - `strict: optional boolean`

      When true, guarantees schema validation on tool names and inputs

  - `BrowserToolset20260801 object`

    The browser toolset: a single `tools[]` entry (carrying no
    `name`) that declares the browser tool family. The model is served
    the family's tool with any members disabled via `configs` removed
    from its schema.

    - `type: "browser_toolset_20260801"`

    - `cache_control: optional CacheControlEphemeral or null`

      Create a cache control breakpoint at this content block.

    - `configs: optional BrowserToolsetConfigs or null`

      Sparse per-member overrides, keyed by member name. Absent, null, and {} are equivalent; a member's defaults apply wherever its key is absent.

      - `type: optional BrowserTypeConfig or null`

        `type`'s config overrides.

        - `defer_loading: optional boolean or null`

          Defer loading for this member. Must resolve to the same value on every enabled member of the toolset.

        - `enabled: optional boolean or null`

          Whether this member is offered to the model. Default is per member, per the toolset's documentation. A member whose enabled resolves false is withheld from the served schema.

      - `close_tab: optional BrowserCloseTabConfig or null`

        `close_tab`'s config overrides.

        - `defer_loading: optional boolean or null`

          Defer loading for this member. Must resolve to the same value on every enabled member of the toolset.

        - `enabled: optional boolean or null`

          Whether this member is offered to the model. Default is per member, per the toolset's documentation. A member whose enabled resolves false is withheld from the served schema.

      - `double_click: optional BrowserDoubleClickConfig or null`

        `double_click`'s config overrides.

        - `defer_loading: optional boolean or null`

          Defer loading for this member. Must resolve to the same value on every enabled member of the toolset.

        - `enabled: optional boolean or null`

          Whether this member is offered to the model. Default is per member, per the toolset's documentation. A member whose enabled resolves false is withheld from the served schema.

      - `file_upload: optional BrowserFileUploadConfig or null`

        `file_upload`'s config overrides.

        - `defer_loading: optional boolean or null`

          Defer loading for this member. Must resolve to the same value on every enabled member of the toolset.

        - `enabled: optional boolean or null`

          Whether this member is offered to the model. Default is per member, per the toolset's documentation. A member whose enabled resolves false is withheld from the served schema.

      - `find: optional BrowserFindConfig or null`

        `find`'s config overrides.

        - `defer_loading: optional boolean or null`

          Defer loading for this member. Must resolve to the same value on every enabled member of the toolset.

        - `enabled: optional boolean or null`

          Whether this member is offered to the model. Default is per member, per the toolset's documentation. A member whose enabled resolves false is withheld from the served schema.

      - `form_input: optional BrowserFormInputConfig or null`

        `form_input`'s config overrides.

        - `defer_loading: optional boolean or null`

          Defer loading for this member. Must resolve to the same value on every enabled member of the toolset.

        - `enabled: optional boolean or null`

          Whether this member is offered to the model. Default is per member, per the toolset's documentation. A member whose enabled resolves false is withheld from the served schema.

      - `get_page_text: optional BrowserGetPageTextConfig or null`

        `get_page_text`'s config overrides.

        - `defer_loading: optional boolean or null`

          Defer loading for this member. Must resolve to the same value on every enabled member of the toolset.

        - `enabled: optional boolean or null`

          Whether this member is offered to the model. Default is per member, per the toolset's documentation. A member whose enabled resolves false is withheld from the served schema.

      - `hold_key: optional BrowserHoldKeyConfig or null`

        `hold_key`'s config overrides.

        - `defer_loading: optional boolean or null`

          Defer loading for this member. Must resolve to the same value on every enabled member of the toolset.

        - `enabled: optional boolean or null`

          Whether this member is offered to the model. Default is per member, per the toolset's documentation. A member whose enabled resolves false is withheld from the served schema.

      - `hover: optional BrowserHoverConfig or null`

        `hover`'s config overrides.

        - `defer_loading: optional boolean or null`

          Defer loading for this member. Must resolve to the same value on every enabled member of the toolset.

        - `enabled: optional boolean or null`

          Whether this member is offered to the model. Default is per member, per the toolset's documentation. A member whose enabled resolves false is withheld from the served schema.

      - `javascript_exec: optional BrowserJavaScriptExecConfig or null`

        `javascript_exec`'s config overrides.

        - `defer_loading: optional boolean or null`

          Defer loading for this member. Must resolve to the same value on every enabled member of the toolset.

        - `enabled: optional boolean or null`

          Whether this member is offered to the model. Default is per member, per the toolset's documentation. A member whose enabled resolves false is withheld from the served schema.

      - `key: optional BrowserKeyConfig or null`

        `key`'s config overrides.

        - `defer_loading: optional boolean or null`

          Defer loading for this member. Must resolve to the same value on every enabled member of the toolset.

        - `enabled: optional boolean or null`

          Whether this member is offered to the model. Default is per member, per the toolset's documentation. A member whose enabled resolves false is withheld from the served schema.

      - `left_click: optional BrowserLeftClickConfig or null`

        `left_click`'s config overrides.

        - `defer_loading: optional boolean or null`

          Defer loading for this member. Must resolve to the same value on every enabled member of the toolset.

        - `enabled: optional boolean or null`

          Whether this member is offered to the model. Default is per member, per the toolset's documentation. A member whose enabled resolves false is withheld from the served schema.

      - `left_click_drag: optional BrowserLeftClickDragConfig or null`

        `left_click_drag`'s config overrides.

        - `defer_loading: optional boolean or null`

          Defer loading for this member. Must resolve to the same value on every enabled member of the toolset.

        - `enabled: optional boolean or null`

          Whether this member is offered to the model. Default is per member, per the toolset's documentation. A member whose enabled resolves false is withheld from the served schema.

      - `left_mouse_down: optional BrowserLeftMouseDownConfig or null`

        `left_mouse_down`'s config overrides.

        - `defer_loading: optional boolean or null`

          Defer loading for this member. Must resolve to the same value on every enabled member of the toolset.

        - `enabled: optional boolean or null`

          Whether this member is offered to the model. Default is per member, per the toolset's documentation. A member whose enabled resolves false is withheld from the served schema.

      - `left_mouse_up: optional BrowserLeftMouseUpConfig or null`

        `left_mouse_up`'s config overrides.

        - `defer_loading: optional boolean or null`

          Defer loading for this member. Must resolve to the same value on every enabled member of the toolset.

        - `enabled: optional boolean or null`

          Whether this member is offered to the model. Default is per member, per the toolset's documentation. A member whose enabled resolves false is withheld from the served schema.

      - `list_tabs: optional BrowserListTabsConfig or null`

        `list_tabs`'s config overrides.

        - `defer_loading: optional boolean or null`

          Defer loading for this member. Must resolve to the same value on every enabled member of the toolset.

        - `enabled: optional boolean or null`

          Whether this member is offered to the model. Default is per member, per the toolset's documentation. A member whose enabled resolves false is withheld from the served schema.

      - `middle_click: optional BrowserMiddleClickConfig or null`

        `middle_click`'s config overrides.

        - `defer_loading: optional boolean or null`

          Defer loading for this member. Must resolve to the same value on every enabled member of the toolset.

        - `enabled: optional boolean or null`

          Whether this member is offered to the model. Default is per member, per the toolset's documentation. A member whose enabled resolves false is withheld from the served schema.

      - `mouse_move: optional BrowserMouseMoveConfig or null`

        `mouse_move`'s config overrides.

        - `defer_loading: optional boolean or null`

          Defer loading for this member. Must resolve to the same value on every enabled member of the toolset.

        - `enabled: optional boolean or null`

          Whether this member is offered to the model. Default is per member, per the toolset's documentation. A member whose enabled resolves false is withheld from the served schema.

      - `navigate: optional BrowserNavigateConfig or null`

        `navigate`'s config overrides.

        - `defer_loading: optional boolean or null`

          Defer loading for this member. Must resolve to the same value on every enabled member of the toolset.

        - `enabled: optional boolean or null`

          Whether this member is offered to the model. Default is per member, per the toolset's documentation. A member whose enabled resolves false is withheld from the served schema.

      - `new_tab: optional BrowserNewTabConfig or null`

        `new_tab`'s config overrides.

        - `defer_loading: optional boolean or null`

          Defer loading for this member. Must resolve to the same value on every enabled member of the toolset.

        - `enabled: optional boolean or null`

          Whether this member is offered to the model. Default is per member, per the toolset's documentation. A member whose enabled resolves false is withheld from the served schema.

      - `read_console: optional BrowserReadConsoleConfig or null`

        `read_console`'s config overrides.

        - `defer_loading: optional boolean or null`

          Defer loading for this member. Must resolve to the same value on every enabled member of the toolset.

        - `enabled: optional boolean or null`

          Whether this member is offered to the model. Default is per member, per the toolset's documentation. A member whose enabled resolves false is withheld from the served schema.

      - `read_network: optional BrowserReadNetworkConfig or null`

        `read_network`'s config overrides.

        - `defer_loading: optional boolean or null`

          Defer loading for this member. Must resolve to the same value on every enabled member of the toolset.

        - `enabled: optional boolean or null`

          Whether this member is offered to the model. Default is per member, per the toolset's documentation. A member whose enabled resolves false is withheld from the served schema.

      - `read_page: optional BrowserReadPageConfig or null`

        `read_page`'s config overrides.

        - `defer_loading: optional boolean or null`

          Defer loading for this member. Must resolve to the same value on every enabled member of the toolset.

        - `enabled: optional boolean or null`

          Whether this member is offered to the model. Default is per member, per the toolset's documentation. A member whose enabled resolves false is withheld from the served schema.

      - `right_click: optional BrowserRightClickConfig or null`

        `right_click`'s config overrides.

        - `defer_loading: optional boolean or null`

          Defer loading for this member. Must resolve to the same value on every enabled member of the toolset.

        - `enabled: optional boolean or null`

          Whether this member is offered to the model. Default is per member, per the toolset's documentation. A member whose enabled resolves false is withheld from the served schema.

      - `screenshot: optional BrowserScreenshotConfig or null`

        `screenshot`'s config overrides.

        - `defer_loading: optional boolean or null`

          Defer loading for this member. Must resolve to the same value on every enabled member of the toolset.

        - `enabled: optional boolean or null`

          Whether this member is offered to the model. Default is per member, per the toolset's documentation. A member whose enabled resolves false is withheld from the served schema.

      - `scroll: optional BrowserScrollConfig or null`

        `scroll`'s config overrides.

        - `defer_loading: optional boolean or null`

          Defer loading for this member. Must resolve to the same value on every enabled member of the toolset.

        - `enabled: optional boolean or null`

          Whether this member is offered to the model. Default is per member, per the toolset's documentation. A member whose enabled resolves false is withheld from the served schema.

      - `scroll_to: optional BrowserScrollToConfig or null`

        `scroll_to`'s config overrides.

        - `defer_loading: optional boolean or null`

          Defer loading for this member. Must resolve to the same value on every enabled member of the toolset.

        - `enabled: optional boolean or null`

          Whether this member is offered to the model. Default is per member, per the toolset's documentation. A member whose enabled resolves false is withheld from the served schema.

      - `switch_tab: optional BrowserSwitchTabConfig or null`

        `switch_tab`'s config overrides.

        - `defer_loading: optional boolean or null`

          Defer loading for this member. Must resolve to the same value on every enabled member of the toolset.

        - `enabled: optional boolean or null`

          Whether this member is offered to the model. Default is per member, per the toolset's documentation. A member whose enabled resolves false is withheld from the served schema.

      - `triple_click: optional BrowserTripleClickConfig or null`

        `triple_click`'s config overrides.

        - `defer_loading: optional boolean or null`

          Defer loading for this member. Must resolve to the same value on every enabled member of the toolset.

        - `enabled: optional boolean or null`

          Whether this member is offered to the model. Default is per member, per the toolset's documentation. A member whose enabled resolves false is withheld from the served schema.

      - `wait: optional BrowserWaitConfig or null`

        `wait`'s config overrides.

        - `defer_loading: optional boolean or null`

          Defer loading for this member. Must resolve to the same value on every enabled member of the toolset.

        - `enabled: optional boolean or null`

          Whether this member is offered to the model. Default is per member, per the toolset's documentation. A member whose enabled resolves false is withheld from the served schema.

      - `zoom: optional BrowserZoomConfig or null`

        `zoom`'s config overrides.

        - `defer_loading: optional boolean or null`

          Defer loading for this member. Must resolve to the same value on every enabled member of the toolset.

        - `enabled: optional boolean or null`

          Whether this member is offered to the model. Default is per member, per the toolset's documentation. A member whose enabled resolves false is withheld from the served schema.

  - `MemoryTool20250818 object`

    - `type: "memory_20250818"`

    - `name: "memory"`

      Name of the tool.

      This is how the tool will be called by the model and in `tool_use` blocks.

    - `allowed_callers: optional array of "direct" or "code_execution_20250825" or "code_execution_20260120" or "code_execution_20260521"`

      - `"direct"`

      - `"code_execution_20250825"`

      - `"code_execution_20260120"`

      - `"code_execution_20260521"`

    - `cache_control: optional CacheControlEphemeral or null`

      Create a cache control breakpoint at this content block.

    - `defer_loading: optional boolean`

      If true, tool will not be included in initial system prompt. Only loaded when returned via tool_reference from tool search.

    - `input_examples: optional array of map[unknown]`

    - `strict: optional boolean`

      When true, guarantees schema validation on tool names and inputs

  - `ComputerToolset20260801 object`

    The computer toolset: a single `tools[]` entry (carrying no
    `name`) that declares the computer tool family. The model is
    served the family's tool with any members disabled via `configs`
    removed from its schema. Every member is enabled by default, zoom
    included. The single-tool options `display_number` and
    `enable_zoom` are not fields of a toolset entry — it carries only
    `type`, `configs`, and `cache_control`; zoom is controlled
    via `configs.zoom.enabled`.

    - `type: "computer_toolset_20260801"`

    - `cache_control: optional CacheControlEphemeral or null`

      Create a cache control breakpoint at this content block.

    - `configs: optional ComputerToolsetConfigs or null`

      Sparse per-member overrides, keyed by member name. Absent, null, and {} are equivalent; a member's defaults apply wherever its key is absent.

      - `type: optional ComputerTypeConfig or null`

        `type`'s config overrides.

        - `defer_loading: optional boolean or null`

          Defer loading for this member. Must resolve to the same value on every enabled member of the toolset.

        - `enabled: optional boolean or null`

          Whether this member is offered to the model. Default is per member, per the toolset's documentation. A member whose enabled resolves false is withheld from the served schema.

      - `cursor_position: optional ComputerCursorPositionConfig or null`

        `cursor_position`'s config overrides.

        - `defer_loading: optional boolean or null`

          Defer loading for this member. Must resolve to the same value on every enabled member of the toolset.

        - `enabled: optional boolean or null`

          Whether this member is offered to the model. Default is per member, per the toolset's documentation. A member whose enabled resolves false is withheld from the served schema.

      - `double_click: optional ComputerDoubleClickConfig or null`

        `double_click`'s config overrides.

        - `defer_loading: optional boolean or null`

          Defer loading for this member. Must resolve to the same value on every enabled member of the toolset.

        - `enabled: optional boolean or null`

          Whether this member is offered to the model. Default is per member, per the toolset's documentation. A member whose enabled resolves false is withheld from the served schema.

      - `hold_key: optional ComputerHoldKeyConfig or null`

        `hold_key`'s config overrides.

        - `defer_loading: optional boolean or null`

          Defer loading for this member. Must resolve to the same value on every enabled member of the toolset.

        - `enabled: optional boolean or null`

          Whether this member is offered to the model. Default is per member, per the toolset's documentation. A member whose enabled resolves false is withheld from the served schema.

      - `key: optional ComputerKeyConfig or null`

        `key`'s config overrides.

        - `defer_loading: optional boolean or null`

          Defer loading for this member. Must resolve to the same value on every enabled member of the toolset.

        - `enabled: optional boolean or null`

          Whether this member is offered to the model. Default is per member, per the toolset's documentation. A member whose enabled resolves false is withheld from the served schema.

      - `left_click: optional ComputerLeftClickConfig or null`

        `left_click`'s config overrides.

        - `defer_loading: optional boolean or null`

          Defer loading for this member. Must resolve to the same value on every enabled member of the toolset.

        - `enabled: optional boolean or null`

          Whether this member is offered to the model. Default is per member, per the toolset's documentation. A member whose enabled resolves false is withheld from the served schema.

      - `left_click_drag: optional ComputerLeftClickDragConfig or null`

        `left_click_drag`'s config overrides.

        - `defer_loading: optional boolean or null`

          Defer loading for this member. Must resolve to the same value on every enabled member of the toolset.

        - `enabled: optional boolean or null`

          Whether this member is offered to the model. Default is per member, per the toolset's documentation. A member whose enabled resolves false is withheld from the served schema.

      - `left_mouse_down: optional ComputerLeftMouseDownConfig or null`

        `left_mouse_down`'s config overrides.

        - `defer_loading: optional boolean or null`

          Defer loading for this member. Must resolve to the same value on every enabled member of the toolset.

        - `enabled: optional boolean or null`

          Whether this member is offered to the model. Default is per member, per the toolset's documentation. A member whose enabled resolves false is withheld from the served schema.

      - `left_mouse_up: optional ComputerLeftMouseUpConfig or null`

        `left_mouse_up`'s config overrides.

        - `defer_loading: optional boolean or null`

          Defer loading for this member. Must resolve to the same value on every enabled member of the toolset.

        - `enabled: optional boolean or null`

          Whether this member is offered to the model. Default is per member, per the toolset's documentation. A member whose enabled resolves false is withheld from the served schema.

      - `middle_click: optional ComputerMiddleClickConfig or null`

        `middle_click`'s config overrides.

        - `defer_loading: optional boolean or null`

          Defer loading for this member. Must resolve to the same value on every enabled member of the toolset.

        - `enabled: optional boolean or null`

          Whether this member is offered to the model. Default is per member, per the toolset's documentation. A member whose enabled resolves false is withheld from the served schema.

      - `mouse_move: optional ComputerMouseMoveConfig or null`

        `mouse_move`'s config overrides.

        - `defer_loading: optional boolean or null`

          Defer loading for this member. Must resolve to the same value on every enabled member of the toolset.

        - `enabled: optional boolean or null`

          Whether this member is offered to the model. Default is per member, per the toolset's documentation. A member whose enabled resolves false is withheld from the served schema.

      - `right_click: optional ComputerRightClickConfig or null`

        `right_click`'s config overrides.

        - `defer_loading: optional boolean or null`

          Defer loading for this member. Must resolve to the same value on every enabled member of the toolset.

        - `enabled: optional boolean or null`

          Whether this member is offered to the model. Default is per member, per the toolset's documentation. A member whose enabled resolves false is withheld from the served schema.

      - `screenshot: optional ComputerScreenshotConfig or null`

        `screenshot`'s config overrides.

        - `defer_loading: optional boolean or null`

          Defer loading for this member. Must resolve to the same value on every enabled member of the toolset.

        - `enabled: optional boolean or null`

          Whether this member is offered to the model. Default is per member, per the toolset's documentation. A member whose enabled resolves false is withheld from the served schema.

      - `scroll: optional ComputerScrollConfig or null`

        `scroll`'s config overrides.

        - `defer_loading: optional boolean or null`

          Defer loading for this member. Must resolve to the same value on every enabled member of the toolset.

        - `enabled: optional boolean or null`

          Whether this member is offered to the model. Default is per member, per the toolset's documentation. A member whose enabled resolves false is withheld from the served schema.

      - `triple_click: optional ComputerTripleClickConfig or null`

        `triple_click`'s config overrides.

        - `defer_loading: optional boolean or null`

          Defer loading for this member. Must resolve to the same value on every enabled member of the toolset.

        - `enabled: optional boolean or null`

          Whether this member is offered to the model. Default is per member, per the toolset's documentation. A member whose enabled resolves false is withheld from the served schema.

      - `wait: optional ComputerWaitConfig or null`

        `wait`'s config overrides.

        - `defer_loading: optional boolean or null`

          Defer loading for this member. Must resolve to the same value on every enabled member of the toolset.

        - `enabled: optional boolean or null`

          Whether this member is offered to the model. Default is per member, per the toolset's documentation. A member whose enabled resolves false is withheld from the served schema.

      - `zoom: optional ComputerZoomConfig or null`

        `zoom`'s config overrides.

        - `defer_loading: optional boolean or null`

          Defer loading for this member. Must resolve to the same value on every enabled member of the toolset.

        - `enabled: optional boolean or null`

          Whether this member is offered to the model. Default is per member, per the toolset's documentation. A member whose enabled resolves false is withheld from the served schema.

  - `ToolTextEditor20250124 object`

    - `type: "text_editor_20250124"`

    - `name: "str_replace_editor"`

      Name of the tool.

      This is how the tool will be called by the model and in `tool_use` blocks.

    - `allowed_callers: optional array of "direct" or "code_execution_20250825" or "code_execution_20260120" or "code_execution_20260521"`

      - `"direct"`

      - `"code_execution_20250825"`

      - `"code_execution_20260120"`

      - `"code_execution_20260521"`

    - `cache_control: optional CacheControlEphemeral or null`

      Create a cache control breakpoint at this content block.

    - `defer_loading: optional boolean`

      If true, tool will not be included in initial system prompt. Only loaded when returned via tool_reference from tool search.

    - `input_examples: optional array of map[unknown]`

    - `strict: optional boolean`

      When true, guarantees schema validation on tool names and inputs

  - `ToolTextEditor20250429 object`

    - `type: "text_editor_20250429"`

    - `name: "str_replace_based_edit_tool"`

      Name of the tool.

      This is how the tool will be called by the model and in `tool_use` blocks.

    - `allowed_callers: optional array of "direct" or "code_execution_20250825" or "code_execution_20260120" or "code_execution_20260521"`

      - `"direct"`

      - `"code_execution_20250825"`

      - `"code_execution_20260120"`

      - `"code_execution_20260521"`

    - `cache_control: optional CacheControlEphemeral or null`

      Create a cache control breakpoint at this content block.

    - `defer_loading: optional boolean`

      If true, tool will not be included in initial system prompt. Only loaded when returned via tool_reference from tool search.

    - `input_examples: optional array of map[unknown]`

    - `strict: optional boolean`

      When true, guarantees schema validation on tool names and inputs

  - `ToolTextEditor20250728 object`

    - `type: "text_editor_20250728"`

    - `name: "str_replace_based_edit_tool"`

      Name of the tool.

      This is how the tool will be called by the model and in `tool_use` blocks.

    - `allowed_callers: optional array of "direct" or "code_execution_20250825" or "code_execution_20260120" or "code_execution_20260521"`

      - `"direct"`

      - `"code_execution_20250825"`

      - `"code_execution_20260120"`

      - `"code_execution_20260521"`

    - `cache_control: optional CacheControlEphemeral or null`

      Create a cache control breakpoint at this content block.

    - `defer_loading: optional boolean`

      If true, tool will not be included in initial system prompt. Only loaded when returned via tool_reference from tool search.

    - `input_examples: optional array of map[unknown]`

    - `max_characters: optional number or null`

      Maximum number of characters to display when viewing a file. If not specified, defaults to displaying the full file.

      minimum: 1

    - `strict: optional boolean`

      When true, guarantees schema validation on tool names and inputs

  - `WebSearchTool20250305 object`

    - `type: "web_search_20250305"`

    - `name: "web_search"`

      Name of the tool.

      This is how the tool will be called by the model and in `tool_use` blocks.

    - `allowed_callers: optional array of "direct" or "code_execution_20250825" or "code_execution_20260120" or "code_execution_20260521"`

      - `"direct"`

      - `"code_execution_20250825"`

      - `"code_execution_20260120"`

      - `"code_execution_20260521"`

    - `allowed_domains: optional array of string or null`

      If provided, only these domains will be included in results. Cannot be used alongside `blocked_domains`.

    - `blocked_domains: optional array of string or null`

      If provided, these domains will never appear in results. Cannot be used alongside `allowed_domains`.

    - `cache_control: optional CacheControlEphemeral or null`

      Create a cache control breakpoint at this content block.

    - `defer_loading: optional boolean`

      If true, tool will not be included in initial system prompt. Only loaded when returned via tool_reference from tool search.

    - `max_uses: optional number or null`

      Maximum number of times the tool can be used in the API request.

      minimum: 1

    - `strict: optional boolean`

      When true, guarantees schema validation on tool names and inputs

    - `user_location: optional UserLocation or null`

      Parameters for the user's location. Used to provide more relevant search results.

      - `type: "approximate"`

      - `city: optional string or null`

        The city of the user.

        minLength: 1, maxLength: 255

      - `country: optional string or null`

        The two letter [ISO country code](https://en.wikipedia.org/wiki/ISO_3166-1_alpha-2) of the user.

        minLength: 2, maxLength: 2

      - `region: optional string or null`

        The region of the user.

        minLength: 1, maxLength: 255

      - `timezone: optional string or null`

        The [IANA timezone](https://nodatime.org/TimeZones) of the user.

        minLength: 1, maxLength: 255

  - `WebFetchTool20250910 object`

    - `type: "web_fetch_20250910"`

    - `name: "web_fetch"`

      Name of the tool.

      This is how the tool will be called by the model and in `tool_use` blocks.

    - `allowed_callers: optional array of "direct" or "code_execution_20250825" or "code_execution_20260120" or "code_execution_20260521"`

      - `"direct"`

      - `"code_execution_20250825"`

      - `"code_execution_20260120"`

      - `"code_execution_20260521"`

    - `allowed_domains: optional array of string or null`

      List of domains to allow fetching from

    - `blocked_domains: optional array of string or null`

      List of domains to block fetching from

    - `cache_control: optional CacheControlEphemeral or null`

      Create a cache control breakpoint at this content block.

    - `citations: optional CitationsConfigParam or null`

      Citations configuration for fetched documents. Citations are disabled by default.

    - `defer_loading: optional boolean`

      If true, tool will not be included in initial system prompt. Only loaded when returned via tool_reference from tool search.

    - `max_content_tokens: optional number or null`

      Maximum number of tokens used by including web page text content in the context. The limit is approximate and does not apply to binary content such as PDFs.

      minimum: 1

    - `max_uses: optional number or null`

      Maximum number of times the tool can be used in the API request.

      minimum: 1

    - `strict: optional boolean`

      When true, guarantees schema validation on tool names and inputs

    - `url_sources: optional WebFetchURLSources or null`

      Which sources contribute to the set of URLs the tool may fetch. Omitted means every source.

      - `client_tool_results: optional WebFetchURLSourceAll or WebFetchURLSourceNone or WebFetchURLSourceOnly or WebFetchURLSourceExcept`

        Which client tools' results contribute fetchable URLs: "all", "none", or an only or except list of client tool names from tools[].

        - `WebFetchURLSourceAll object`

          The `url_sources` variant under which a source contributes in
          full: every result of the tool filter's source, or all user input.

          - `type: "all"`

        - `WebFetchURLSourceNone object`

          The `url_sources` variant under which a source contributes nothing:
          no result of the tool filter's source, or no user input.

          - `type: "none"`

        - `WebFetchURLSourceOnly object`

          The tool filter variant under which only the named tools' results
          contribute.

          - `type: "only"`

          - `tools: array of WebFetchURLSourceToolReference`

            - `type: "tool_reference"`

            - `name: string`

        - `WebFetchURLSourceExcept object`

          The tool filter variant under which every result but the named
          tools' contributes.

          - `type: "except"`

          - `tools: array of WebFetchURLSourceToolReference`

            - `type: "tool_reference"`

            - `name: string`

      - `server_tool_results: optional WebFetchURLSourceAll or WebFetchURLSourceNone or WebFetchURLSourceOnly or WebFetchURLSourceExcept`

        Which server tools' results contribute fetchable URLs: "all", "none", or an only or except list of server tool names from tools[]; only web_search and web_fetch results ever contribute.

        - `WebFetchURLSourceAll object`

          The `url_sources` variant under which a source contributes in
          full: every result of the tool filter's source, or all user input.

        - `WebFetchURLSourceNone object`

          The `url_sources` variant under which a source contributes nothing:
          no result of the tool filter's source, or no user input.

        - `WebFetchURLSourceOnly object`

          The tool filter variant under which only the named tools' results
          contribute.

        - `WebFetchURLSourceExcept object`

          The tool filter variant under which every result but the named
          tools' contributes.

      - `user_input: optional WebFetchURLSourceAll or WebFetchURLSourceNone`

        Whether URLs in user messages are fetchable: "all" or "none".

        - `WebFetchURLSourceAll object`

          The `url_sources` variant under which a source contributes in
          full: every result of the tool filter's source, or all user input.

        - `WebFetchURLSourceNone object`

          The `url_sources` variant under which a source contributes nothing:
          no result of the tool filter's source, or no user input.

  - `WebSearchTool20260209 object`

    - `type: "web_search_20260209"`

    - `name: "web_search"`

      Name of the tool.

      This is how the tool will be called by the model and in `tool_use` blocks.

    - `allowed_callers: optional array of "direct" or "code_execution_20250825" or "code_execution_20260120" or "code_execution_20260521"`

      - `"direct"`

      - `"code_execution_20250825"`

      - `"code_execution_20260120"`

      - `"code_execution_20260521"`

    - `allowed_domains: optional array of string or null`

      If provided, only these domains will be included in results. Cannot be used alongside `blocked_domains`.

    - `blocked_domains: optional array of string or null`

      If provided, these domains will never appear in results. Cannot be used alongside `allowed_domains`.

    - `cache_control: optional CacheControlEphemeral or null`

      Create a cache control breakpoint at this content block.

    - `defer_loading: optional boolean`

      If true, tool will not be included in initial system prompt. Only loaded when returned via tool_reference from tool search.

    - `max_uses: optional number or null`

      Maximum number of times the tool can be used in the API request.

      minimum: 1

    - `strict: optional boolean`

      When true, guarantees schema validation on tool names and inputs

    - `user_location: optional UserLocation or null`

      Parameters for the user's location. Used to provide more relevant search results.

  - `WebFetchTool20260209 object`

    - `type: "web_fetch_20260209"`

    - `name: "web_fetch"`

      Name of the tool.

      This is how the tool will be called by the model and in `tool_use` blocks.

    - `allowed_callers: optional array of "direct" or "code_execution_20250825" or "code_execution_20260120" or "code_execution_20260521"`

      - `"direct"`

      - `"code_execution_20250825"`

      - `"code_execution_20260120"`

      - `"code_execution_20260521"`

    - `allowed_domains: optional array of string or null`

      List of domains to allow fetching from

    - `blocked_domains: optional array of string or null`

      List of domains to block fetching from

    - `cache_control: optional CacheControlEphemeral or null`

      Create a cache control breakpoint at this content block.

    - `citations: optional CitationsConfigParam or null`

      Citations configuration for fetched documents. Citations are disabled by default.

    - `defer_loading: optional boolean`

      If true, tool will not be included in initial system prompt. Only loaded when returned via tool_reference from tool search.

    - `max_content_tokens: optional number or null`

      Maximum number of tokens used by including web page text content in the context. The limit is approximate and does not apply to binary content such as PDFs.

      minimum: 1

    - `max_uses: optional number or null`

      Maximum number of times the tool can be used in the API request.

      minimum: 1

    - `strict: optional boolean`

      When true, guarantees schema validation on tool names and inputs

    - `url_sources: optional WebFetchURLSources or null`

      Which sources contribute to the set of URLs the tool may fetch. Omitted means every source.

  - `WebFetchTool20260309 object`

    Web fetch tool with use_cache parameter for bypassing cached content.

    - `type: "web_fetch_20260309"`

    - `name: "web_fetch"`

      Name of the tool.

      This is how the tool will be called by the model and in `tool_use` blocks.

    - `allowed_callers: optional array of "direct" or "code_execution_20250825" or "code_execution_20260120" or "code_execution_20260521"`

      - `"direct"`

      - `"code_execution_20250825"`

      - `"code_execution_20260120"`

      - `"code_execution_20260521"`

    - `allowed_domains: optional array of string or null`

      List of domains to allow fetching from

    - `blocked_domains: optional array of string or null`

      List of domains to block fetching from

    - `cache_control: optional CacheControlEphemeral or null`

      Create a cache control breakpoint at this content block.

    - `citations: optional CitationsConfigParam or null`

      Citations configuration for fetched documents. Citations are disabled by default.

    - `defer_loading: optional boolean`

      If true, tool will not be included in initial system prompt. Only loaded when returned via tool_reference from tool search.

    - `max_content_tokens: optional number or null`

      Maximum number of tokens used by including web page text content in the context. The limit is approximate and does not apply to binary content such as PDFs.

      minimum: 1

    - `max_uses: optional number or null`

      Maximum number of times the tool can be used in the API request.

      minimum: 1

    - `strict: optional boolean`

      When true, guarantees schema validation on tool names and inputs

    - `url_sources: optional WebFetchURLSources or null`

      Which sources contribute to the set of URLs the tool may fetch. Omitted means every source.

    - `use_cache: optional boolean`

      Whether to use cached content. Set to false to bypass the cache and fetch fresh content. Only set to false when the user explicitly requests fresh content or when fetching rapidly-changing sources.

  - `WebSearchTool20260318 object`

    - `type: "web_search_20260318"`

    - `name: "web_search"`

      Name of the tool.

      This is how the tool will be called by the model and in `tool_use` blocks.

    - `allowed_callers: optional array of "direct" or "code_execution_20250825" or "code_execution_20260120" or "code_execution_20260521"`

      - `"direct"`

      - `"code_execution_20250825"`

      - `"code_execution_20260120"`

      - `"code_execution_20260521"`

    - `allowed_domains: optional array of string or null`

      If provided, only these domains will be included in results. Cannot be used alongside `blocked_domains`.

    - `blocked_domains: optional array of string or null`

      If provided, these domains will never appear in results. Cannot be used alongside `allowed_domains`.

    - `cache_control: optional CacheControlEphemeral or null`

      Create a cache control breakpoint at this content block.

    - `defer_loading: optional boolean`

      If true, tool will not be included in initial system prompt. Only loaded when returned via tool_reference from tool search.

    - `max_uses: optional number or null`

      Maximum number of times the tool can be used in the API request.

      minimum: 1

    - `response_inclusion: optional "full" or "excluded"`

      How this tool's result blocks appear in the API response when the result was consumed by a completed code_execution call in the same turn. 'full' returns the complete content (default). 'excluded' drops the nested server_tool_use and result block pair entirely. Results from direct calls, or from code_execution calls that paused before completing, are always returned in full so they can be sent back on the next turn.

      - `"full"`

      - `"excluded"`

    - `strict: optional boolean`

      When true, guarantees schema validation on tool names and inputs

    - `user_location: optional UserLocation or null`

      Parameters for the user's location. Used to provide more relevant search results.

  - `WebFetchTool20260318 object`

    - `type: "web_fetch_20260318"`

    - `name: "web_fetch"`

      Name of the tool.

      This is how the tool will be called by the model and in `tool_use` blocks.

    - `allowed_callers: optional array of "direct" or "code_execution_20250825" or "code_execution_20260120" or "code_execution_20260521"`

      - `"direct"`

      - `"code_execution_20250825"`

      - `"code_execution_20260120"`

      - `"code_execution_20260521"`

    - `allowed_domains: optional array of string or null`

      List of domains to allow fetching from

    - `blocked_domains: optional array of string or null`

      List of domains to block fetching from

    - `cache_control: optional CacheControlEphemeral or null`

      Create a cache control breakpoint at this content block.

    - `citations: optional CitationsConfigParam or null`

      Citations configuration for fetched documents. Citations are disabled by default.

    - `defer_loading: optional boolean`

      If true, tool will not be included in initial system prompt. Only loaded when returned via tool_reference from tool search.

    - `max_content_tokens: optional number or null`

      Maximum number of tokens used by including web page text content in the context. The limit is approximate and does not apply to binary content such as PDFs.

      minimum: 1

    - `max_uses: optional number or null`

      Maximum number of times the tool can be used in the API request.

      minimum: 1

    - `response_inclusion: optional "full" or "excluded"`

      How this tool's result blocks appear in the API response when the result was consumed by a completed code_execution call in the same turn. 'full' returns the complete content (default). 'excluded' drops the nested server_tool_use and result block pair entirely. Results from direct calls, or from code_execution calls that paused before completing, are always returned in full so they can be sent back on the next turn.

      - `"full"`

      - `"excluded"`

    - `strict: optional boolean`

      When true, guarantees schema validation on tool names and inputs

    - `url_sources: optional WebFetchURLSources or null`

      Which sources contribute to the set of URLs the tool may fetch. Omitted means every source.

    - `use_cache: optional boolean`

      Whether to use cached content. Set to false to bypass the cache and fetch fresh content. Only set to false when the user explicitly requests fresh content or when fetching rapidly-changing sources.

  - `ToolSearchToolBM25_20251119 object`

    - `type: "tool_search_tool_bm25_20251119" or "tool_search_tool_bm25"`

      - `"tool_search_tool_bm25_20251119"`

      - `"tool_search_tool_bm25"`

    - `name: "tool_search_tool_bm25"`

      Name of the tool.

      This is how the tool will be called by the model and in `tool_use` blocks.

    - `allowed_callers: optional array of "direct" or "code_execution_20250825" or "code_execution_20260120" or "code_execution_20260521"`

      - `"direct"`

      - `"code_execution_20250825"`

      - `"code_execution_20260120"`

      - `"code_execution_20260521"`

    - `cache_control: optional CacheControlEphemeral or null`

      Create a cache control breakpoint at this content block.

    - `defer_loading: optional boolean`

      If true, tool will not be included in initial system prompt. Only loaded when returned via tool_reference from tool search.

    - `strict: optional boolean`

      When true, guarantees schema validation on tool names and inputs

  - `ToolSearchToolRegex20251119 object`

    - `type: "tool_search_tool_regex_20251119" or "tool_search_tool_regex"`

      - `"tool_search_tool_regex_20251119"`

      - `"tool_search_tool_regex"`

    - `name: "tool_search_tool_regex"`

      Name of the tool.

      This is how the tool will be called by the model and in `tool_use` blocks.

    - `allowed_callers: optional array of "direct" or "code_execution_20250825" or "code_execution_20260120" or "code_execution_20260521"`

      - `"direct"`

      - `"code_execution_20250825"`

      - `"code_execution_20260120"`

      - `"code_execution_20260521"`

    - `cache_control: optional CacheControlEphemeral or null`

      Create a cache control breakpoint at this content block.

    - `defer_loading: optional boolean`

      If true, tool will not be included in initial system prompt. Only loaded when returned via tool_reference from tool search.

    - `strict: optional boolean`

      When true, guarantees schema validation on tool names and inputs

  - `WaitTool20261101 object`

    The tool that the model calls when it has nothing to do until a running
    tool call has a result.

    Declare it from the first request of a conversation, so that `tools` does not
    change midway. A request must declare it once `messages` holds a `tool_result`
    whose `status` is `running`, or a later result for the same call.

    The API does not wait. After a `wait` call, send your next request when a
    result is ready, or when any `timeout_seconds` in the `wait` call's input or
    your `max_wait_seconds` has passed. In that request, answer the `wait` call
    with a `tool_result` of its own, and send each ready result as a `tool_result`
    with the `tool_use_id` of the call that it belongs to.

    - `type: "wait_20261101"`

    - `name: "wait"`

      Name of the tool.

      This is how the tool will be called by the model and in `tool_use` blocks.

    - `cache_control: optional CacheControlEphemeral or null`

      Create a cache control breakpoint at this content block.

    - `max_wait_seconds: optional number`

      The longest that one wait may last, in seconds. The model is told this limit. The API does not enforce it, so your code must end the wait.

      minimum: 1, maximum: 86400

### Returns

- `MessageTokensCount object`

  - `input_tokens: number`

    The total number of tokens across the provided list of messages, system prompt, and tools.

### Errors

Any method can also return the general [HTTP errors](https://platform.claude.com/docs/en/api/errors?sdk=http).

Each code below is the value of `error.details.error_code` in the response body.

- `available_tools_limit_exceeded` (HTTP status 400)

  The tools available after a message exceed a limit on their number or their size.

- `claude_code_key_creator_not_member` (HTTP status 400)

  The API key belongs to the Claude Code workspace, and the user who created it is no longer a member of the organization or of that workspace.

- `compaction_block_ambiguous` (HTTP status 400)

  `messages` holds more than one `compaction` block with content. Send only the block the conversation returned last.

- `compaction_block_misplaced` (HTTP status 400)

  The `compaction` block is not the first block of the conversation, or is in a `system` message.

- `compaction_content_mismatch` (HTTP status 400)

  The `compaction` block's `content` differs from the text its `signature` recorded.

- `compaction_nothing_to_summarize` (HTTP status 400)

  `messages` holds no `user` or `assistant` content to summarize or adopt.

- `compaction_signature_invalid` (HTTP status 400)

  The `compaction` block's `signature` does not verify.

- `compaction_tool_changes_mismatch` (HTTP status 400)

  The `compaction` block's `tool_changes` differs from what was returned with the block.

- `document_text_limit_exceeded` (HTTP status 400)

  The request's PDFs hold too much text, or its cited documents and web search results could be split into too many sentences. Send less text.

- `media_processing_failed` (HTTP status 400)

  The content of one or more images or documents in the request is corrupt, is not the kind of file that the block takes, or cannot be rendered. Replace or remove each block in `paths`, then retry. Token counting stops at the first PDF that fails, and then lists only that block.

- `organization_on_hold` (HTTP status 400)

  Anthropic has disabled the organization for trust and safety reasons. An organization disabled for any other reason, such as billing, does not get this code. `appeal_url`, when present, is where the organization can appeal.

- `organization_url_fetch_disabled` (HTTP status 400)

  Anthropic has turned off URL image and document sources, the `web_fetch` tool and `mcp_servers` for the organization, so the request cannot use them.

- `request_body_encoding_invalid` (HTTP status 400)

  The request body is not valid for its `Content-Encoding`.

- `request_body_encoding_unsupported` (HTTP status 400)

  The request's `Content-Encoding` is not supported.

- `request_json_values_limit_exceeded` (HTTP status 400)

  The request body holds more JSON values than the limit. Each string, number, boolean, null, array and object counts, at any depth; object keys do not. Send a request with fewer values.

- `tool_name_conflict` (HTTP status 400)

  A tool made available in `messages` takes a name that an available tool of another kind, or of another MCP server, already holds.

- `tool_reference_unresolved` (HTTP status 400)

  A tool change or MCP tool listing references a tool or MCP server that is not defined at that position in the conversation.

- `organization_media_urls_disabled` (HTTP status 403)

  An admin of the organization has turned off URL sources in the Console, so the request cannot give an image or document by URL.

- `request_body_too_large_after_decoding` (HTTP status 413)

  The compressed request body exceeds the request size limit once decoded.

- `enforced_spend_limit_reached` (HTTP status 429)

  The organization has crossed the monthly API usage threshold of its API tier.

- `compaction_unavailable` (HTTP status 529)

  The compaction could not be completed for a transient server reason. Retry the request.

### Example

```bash
curl https://api.anthropic.com/v1/messages/count_tokens \
    -H 'Content-Type: application/json' \
    -H 'anthropic-version: 2026-10-21' \
    -H "Authorization: Bearer $ANTHROPIC_API_KEY" \
    -d '{
          "messages": [
            {
              "content": "Hello, world",
              "role": "user"
            }
          ],
          "model": "claude-opus-5-5",
          "system": [
            {
              "text": "Today'\''s date is 2024-06-01.",
              "type": "text"
            }
          ],
          "thinking": {
            "type": "adaptive"
          },
          "tools": [
            {
              "input_schema": {
                "type": "object",
                "properties": {
                  "location": {
                    "description": "The city and state, e.g. San Francisco, CA",
                    "type": "string"
                  },
                  "unit": {
                    "description": "Unit for the output - one of (celsius, fahrenheit)",
                    "type": "string"
                  }
                },
                "required": [
                  "location"
                ]
              },
              "name": "name"
            }
          ]
        }'
```

#### Response (200)

```json
{
  "input_tokens": 2095
}
```

### Example (Amazon Bedrock)

```bash
curl https://bedrock-mantle.$AWS_REGION.api.aws/anthropic/v1/messages/count_tokens \
    -H 'Content-Type: application/json' \
    -H 'anthropic-version: 2026-10-21' \
    --aws-sigv4 "aws:amz:$AWS_REGION:bedrock-mantle" \
    --user "$AWS_ACCESS_KEY_ID:$AWS_SECRET_ACCESS_KEY" \
    -H "x-amz-security-token: $AWS_SESSION_TOKEN" \
    -d '{
          "messages": [
            {
              "content": "Hello, world",
              "role": "user"
            }
          ],
          "model": "anthropic.claude-opus-5-5",
          "system": [
            {
              "text": "Today'\''s date is 2024-06-01.",
              "type": "text"
            }
          ],
          "thinking": {
            "type": "adaptive"
          },
          "tools": [
            {
              "input_schema": {
                "type": "object",
                "properties": {
                  "location": {
                    "description": "The city and state, e.g. San Francisco, CA",
                    "type": "string"
                  },
                  "unit": {
                    "description": "Unit for the output - one of (celsius, fahrenheit)",
                    "type": "string"
                  }
                },
                "required": [
                  "location"
                ]
              },
              "name": "name"
            }
          ]
        }'
```

### Example (Claude Platform on AWS)

```bash
curl https://aws-external-anthropic.$AWS_REGION.api.aws/v1/messages/count_tokens \
    -H 'Content-Type: application/json' \
    -H 'anthropic-version: 2026-10-21' \
    --aws-sigv4 "aws:amz:$AWS_REGION:aws-external-anthropic" \
    --user "$AWS_ACCESS_KEY_ID:$AWS_SECRET_ACCESS_KEY" \
    -H "x-amz-security-token: $AWS_SESSION_TOKEN" \
    -H "anthropic-workspace-id: $ANTHROPIC_AWS_WORKSPACE_ID" \
    -d '{
          "messages": [
            {
              "content": "Hello, world",
              "role": "user"
            }
          ],
          "model": "claude-opus-5-5",
          "system": [
            {
              "text": "Today'\''s date is 2024-06-01.",
              "type": "text"
            }
          ],
          "thinking": {
            "type": "adaptive"
          },
          "tools": [
            {
              "input_schema": {
                "type": "object",
                "properties": {
                  "location": {
                    "description": "The city and state, e.g. San Francisco, CA",
                    "type": "string"
                  },
                  "unit": {
                    "description": "Unit for the output - one of (celsius, fahrenheit)",
                    "type": "string"
                  }
                },
                "required": [
                  "location"
                ]
              },
              "name": "name"
            }
          ]
        }'
```

### Example (Google Cloud, Anthropic managed)

```bash
curl https://claude.googleapis.com/v1/projects/$ANTHROPIC_GOOGLE_CLOUD_PROJECT/locations/global/workspaces/$ANTHROPIC_GOOGLE_CLOUD_WORKSPACE_ID/invoke/v1/messages/count_tokens \
    -H 'Content-Type: application/json' \
    -H 'anthropic-version: 2026-10-21' \
    -H "Authorization: Bearer $(gcloud auth application-default print-access-token)" \
    -d '{
          "messages": [
            {
              "content": "Hello, world",
              "role": "user"
            }
          ],
          "model": "claude-opus-5-5",
          "system": [
            {
              "text": "Today'\''s date is 2024-06-01.",
              "type": "text"
            }
          ],
          "thinking": {
            "type": "adaptive"
          },
          "tools": [
            {
              "input_schema": {
                "type": "object",
                "properties": {
                  "location": {
                    "description": "The city and state, e.g. San Francisco, CA",
                    "type": "string"
                  },
                  "unit": {
                    "description": "Unit for the output - one of (celsius, fahrenheit)",
                    "type": "string"
                  }
                },
                "required": [
                  "location"
                ]
              },
              "name": "name"
            }
          ]
        }'
```

### Example (Microsoft Foundry)

```bash
curl https://$ANTHROPIC_FOUNDRY_RESOURCE.services.ai.azure.com/anthropic/v1/messages/count_tokens \
    -H 'Content-Type: application/json' \
    -H 'anthropic-version: 2026-10-21' \
    -H "api-key: $ANTHROPIC_FOUNDRY_API_KEY" \
    -d '{
          "messages": [
            {
              "content": "Hello, world",
              "role": "user"
            }
          ],
          "model": "claude-opus-5-5",
          "system": [
            {
              "text": "Today'\''s date is 2024-06-01.",
              "type": "text"
            }
          ],
          "thinking": {
            "type": "adaptive"
          },
          "tools": [
            {
              "input_schema": {
                "type": "object",
                "properties": {
                  "location": {
                    "description": "The city and state, e.g. San Francisco, CA",
                    "type": "string"
                  },
                  "unit": {
                    "description": "Unit for the output - one of (celsius, fahrenheit)",
                    "type": "string"
                  }
                },
                "required": [
                  "location"
                ]
              },
              "name": "name"
            }
          ]
        }'
```

### Example (Google Cloud, Google managed)

```bash
curl https://aiplatform.googleapis.com/v1/projects/$ANTHROPIC_VERTEX_PROJECT_ID/locations/global/publishers/anthropic/models/count-tokens:rawPredict \
    -H 'Content-Type: application/json' \
    -H "Authorization: Bearer $(gcloud auth application-default print-access-token)" \
    -d '{
          "anthropic_version": "2026-10-21",
          "model": "claude-opus-5-5",
          "messages": [
            {
              "content": "Hello, world",
              "role": "user"
            }
          ],
          "system": [
            {
              "text": "Today'\''s date is 2024-06-01.",
              "type": "text"
            }
          ],
          "thinking": {
            "type": "adaptive"
          },
          "tools": [
            {
              "input_schema": {
                "type": "object",
                "properties": {
                  "location": {
                    "description": "The city and state, e.g. San Francisco, CA",
                    "type": "string"
                  },
                  "unit": {
                    "description": "Unit for the output - one of (celsius, fahrenheit)",
                    "type": "string"
                  }
                },
                "required": [
                  "location"
                ]
              },
              "name": "name"
            }
          ]
        }'
```

## Domain types

### Assistant Message Param

- `AssistantMessageParam object`

  - `content: MessageContentParam`

    - `string`

    - `array of ContentBlockParam`

      - `TextBlockParam object`

        - `type: "text"`

        - `text: string`

          minLength: 1

        - `cache_control: optional CacheControlEphemeral or null`

          Create a cache control breakpoint at this content block.

          - `type: "ephemeral"`

          - `ttl: optional "5m" or "1h"`

            The time-to-live for the cache control breakpoint.

            This may be one the following values:

            - `5m`: 5 minutes
            - `1h`: 1 hour

            Defaults to `5m`. See [prompt caching pricing](https://platform.claude.com/docs/en/build-with-claude/prompt-caching?sdk=http) for details.

            - `"5m"`

            - `"1h"`

        - `citations: optional array of TextCitationParam or null`

          - `CitationCharLocationParam object`

            - `type: "char_location"`

            - `cited_text: string`

            - `document_index: number`

              minimum: 0

            - `document_title: string or null`

              minLength: 1, maxLength: 500

            - `end_char_index: number`

            - `start_char_index: number`

              minimum: 0

          - `CitationPageLocationParam object`

            - `type: "page_location"`

            - `cited_text: string`

            - `document_index: number`

              minimum: 0

            - `document_title: string or null`

              minLength: 1, maxLength: 500

            - `end_page_number: number`

            - `start_page_number: number`

              minimum: 1

          - `CitationContentBlockLocationParam object`

            - `type: "content_block_location"`

            - `cited_text: string`

              The full text of the cited block range, concatenated.

              Always equals the contents of `content[start_block_index:end_block_index]` joined together. The text block is the minimal citable unit; this field is never a substring of a single block. Not counted toward output tokens, and not counted toward input tokens when sent back in subsequent turns.

            - `document_index: number`

              minimum: 0

            - `document_title: string or null`

              minLength: 1, maxLength: 500

            - `end_block_index: number`

              Exclusive 0-based end index of the cited block range in the source's `content` array.

              Always greater than `start_block_index`; a single-block citation has `end_block_index = start_block_index + 1`.

            - `start_block_index: number`

              0-based index of the first cited block in the source's `content` array.

              minimum: 0

          - `CitationWebSearchResultLocationParam object`

            - `type: "web_search_result_location"`

            - `cited_text: string`

            - `encrypted_index: string`

            - `title: string or null`

              minLength: 1, maxLength: 512

            - `url: string`

              minLength: 1

          - `CitationSearchResultLocationParam object`

            - `type: "search_result_location"`

            - `cited_text: string`

              The full text of the cited block range, concatenated.

              Always equals the contents of `content[start_block_index:end_block_index]` joined together. The text block is the minimal citable unit; this field is never a substring of a single block. Not counted toward output tokens, and not counted toward input tokens when sent back in subsequent turns.

            - `end_block_index: number`

              Exclusive 0-based end index of the cited block range in the source's `content` array.

              Always greater than `start_block_index`; a single-block citation has `end_block_index = start_block_index + 1`.

            - `search_result_index: number`

              0-based index of the cited search result among all `search_result` content blocks in the request, in the order they appear across messages and tool results.

              Counted separately from `document_index`; server-side web search results are not included in this count.

              minimum: 0

            - `source: string`

            - `start_block_index: number`

              0-based index of the first cited block in the source's `content` array.

              minimum: 0

            - `title: string or null`

      - `ImageBlockParam object`

        - `type: "image"`

        - `source: Base64ImageSource or URLImageSource or FileImageSource`

          - `Base64ImageSource object`

            - `type: "base64"`

            - `data: string`

              format: byte

            - `media_type: "image/jpeg" or "image/png" or "image/gif" or "image/webp"`

              - `"image/jpeg"`

              - `"image/png"`

              - `"image/gif"`

              - `"image/webp"`

          - `URLImageSource object`

            - `type: "url"`

            - `url: string`

          - `FileImageSource object`

            - `type: "file"`

            - `file_id: string`

        - `cache_control: optional CacheControlEphemeral or null`

          Create a cache control breakpoint at this content block.

        - `transformations: optional ImageTransformationsParam or null`

          Configures the transformations the server applies to this image before the model observes it. Each key names a condition the server transforms images for; its value selects the transformation applied. Omitted keys keep their default behavior, and an empty object is equivalent to omitting the field.

          - `oversized_image: optional "downsize" or "error"`

            What the server does when this image exceeds the model's maximum image size. `"downsize"` (the default) scales the image down to fit, which changes the dimensions the model observes without telling you. `"error"` instead rejects the request with a 400 error naming the image's dimensions and the largest dimensions that fit, so you can scale the image deliberately — your image is never silently scaled down.

            - `"downsize"`

            - `"error"`

      - `DocumentBlockParam object`

        - `type: "document"`

        - `source: Base64PDFSource or PlainTextSource or ContentBlockSource or 2 more`

          - `Base64PDFSource object`

            - `type: "base64"`

            - `data: string`

              format: byte

            - `media_type: "application/pdf"`

          - `PlainTextSource object`

            - `type: "text"`

            - `data: string`

            - `media_type: "text/plain"`

          - `ContentBlockSource object`

            - `type: "content"`

            - `content: string or array of ContentBlockSourceContent`

              - `string`

              - `ContentBlockSourceContent = array of ContentBlockSourceContent`

                - `TextBlockParam object`

                - `ImageBlockParam object`

          - `URLPDFSource object`

            - `type: "url"`

            - `url: string`

          - `FileDocumentSource object`

            - `type: "file"`

            - `file_id: string`

        - `cache_control: optional CacheControlEphemeral or null`

          Create a cache control breakpoint at this content block.

        - `citations: optional CitationsConfigParam or null`

          - `enabled: optional boolean`

        - `context: optional string or null`

          minLength: 1

        - `title: optional string or null`

          minLength: 1, maxLength: 500

      - `SearchResultBlockParam object`

        - `type: "search_result"`

        - `content: array of TextBlockParam`

          - `type: "text"`

          - `text: string`

            minLength: 1

          - `cache_control: optional CacheControlEphemeral or null`

            Create a cache control breakpoint at this content block.

          - `citations: optional array of TextCitationParam or null`

        - `source: string`

        - `title: string`

        - `cache_control: optional CacheControlEphemeral or null`

          Create a cache control breakpoint at this content block.

        - `citations: optional CitationsConfigParam`

      - `ThinkingBlockParam object`

        - `type: "thinking"`

        - `signature: string`

          The `signature` value of this thinking block, exactly as returned by the API in a previous response. Used to verify that the block was generated by Claude.

          Thinking blocks must be passed back unmodified and in their original order; a modified block results in a 400 `invalid_request_error`.

        - `thinking: string`

          The `thinking` text of this block as returned by the API.

      - `RedactedThinkingBlockParam object`

        - `type: "redacted_thinking"`

        - `data: string`

          The `data` value of this redacted thinking block, exactly as returned by the API in a previous response. Opaque and encrypted; pass it back unchanged.

      - `ToolUseBlockParam object`

        - `type: "tool_use"`

        - `id: string`

          pattern: ^[a-zA-Z0-9_-]+$

        - `input: map[unknown]`

        - `name: string`

          minLength: 1, maxLength: 200

        - `cache_control: optional CacheControlEphemeral or null`

          Create a cache control breakpoint at this content block.

        - `caller: optional DirectCaller or ServerToolCaller or ServerToolCaller20260120`

          - `DirectCaller object`

            Tool invocation directly from the model.

            - `type: "direct"`

          - `ServerToolCaller object`

            Tool invocation generated by a server-side tool.

            - `type: "code_execution_20250825"`

            - `tool_id: string`

              pattern: ^srvtoolu_[a-zA-Z0-9_]+$

          - `ServerToolCaller20260120 object`

            - `type: "code_execution_20260120"`

            - `tool_id: string`

              pattern: ^srvtoolu_[a-zA-Z0-9_]+$

        - `toolset_name: optional string or null`

          For a toolset member tool_use, the toolset family this member belongs to.

          minLength: 1, maxLength: 64, pattern: ^[a-zA-Z0-9_-]+$

      - `ToolResultBlockParam object`

        - `type: "tool_result"`

        - `tool_use_id: string`

          pattern: ^[a-zA-Z0-9_-]+$

        - `cache_control: optional CacheControlEphemeral or null`

          Create a cache control breakpoint at this content block.

        - `content: optional string or array of TextBlockParam or ImageBlockParam or SearchResultBlockParam or 3 more`

          - `string`

          - `array of TextBlockParam or ImageBlockParam or SearchResultBlockParam or 3 more`

            - `TextBlockParam object`

            - `ImageBlockParam object`

            - `SearchResultBlockParam object`

            - `DocumentBlockParam object`

            - `ToolReferenceBlockParam object`

              Tool reference block that can be included in tool_result content.

              - `type: "tool_reference"`

              - `tool_name: string`

                minLength: 1, maxLength: 256, pattern: ^[a-zA-Z0-9_-]{1,256}$

              - `cache_control: optional CacheControlEphemeral or null`

                Create a cache control breakpoint at this content block.

            - `BrowserStateBlockParam object`

              The caller's browser state after a browser toolset member call —
              the full inventory of open tabs, which tab is active, and any side
              effects (tabs opened, download state changes) the call produced.

              At most one per `tool_result`, only on a non-error result answering a
              browser toolset member `tool_use`. The server renders the
              model-visible text from it; the model never sees the raw fields.

              - `type: "browser_state"`

              - `tabs: array of BrowserStateTabEntry`

                All tabs open in the browser after this call — the full inventory, not a delta. May be empty. Whenever non-empty, exactly one entry carries `active: true`.

                maxItems: 100

                - `tab_id: string`

                  The caller-assigned identifier for this tab, unique within the inventory.

                  minLength: 1, maxLength: 4096, pattern: ^[^\x00-\x1f\x7f-\x9f\u2028\u2029]*$

                - `title: string`

                  The title of the page the tab is showing. May be empty.

                  maxLength: 4096, pattern: ^[^\x00-\x1f\x7f-\x9f\u2028\u2029]*$

                - `url: string`

                  The URL of the page the tab is showing. May be empty.

                  maxLength: 4096, pattern: ^[^\x00-\x1f\x7f-\x9f\u2028\u2029]*$

                - `active: optional boolean`

                  Whether this tab is the active tab after this call. Whenever `tabs` is non-empty, exactly one entry is marked `active: true`.

              - `cache_control: optional CacheControlEphemeral or null`

                Create a cache control breakpoint at this content block.

              - `state_changes: optional array of BrowserStateChange or null`

                Tabs opened and download state changes during this call. "Nothing to report" is expressed by omitting the field, never by an empty list.

                minItems: 1, maxItems: 200

                - `BrowserStateChangeTabOpened object`

                  A tab this call's execution opened that remains open at its end —
                  the creation delta of the `tabs` inventory, not an event log.

                  Carries only the `tab_id`; the tab's `title` and `url` live on its
                  `tabs` entry, which must include the same `tab_id`. A tab opened
                  during a failed call gets no deferred `tab_opened`; it simply appears
                  in the next result's `tabs` inventory.

                  - `type: "tab_opened"`

                  - `tab_id: string`

                    The `tab_id` of the opened tab, present in `tabs`.

                    minLength: 1, maxLength: 4096, pattern: ^[^\x00-\x1f\x7f-\x9f\u2028\u2029]*$

                - `BrowserStateChangeDownloadStarted object`

                  A file download that started during this call.

                  - `type: "download_started"`

                  - `download_id: string`

                    The caller-assigned identifier for this download, stable across the state changes reporting it.

                    minLength: 1, maxLength: 4096, pattern: ^[^\x00-\x1f\x7f-\x9f\u2028\u2029]*$

                  - `url: string`

                    The final post-redirect URL the download was served from.

                    maxLength: 4096, pattern: ^[^\x00-\x1f\x7f-\x9f\u2028\u2029]*$

                - `BrowserStateChangeDownloadCompleted object`

                  A file download that finished during this call, reported with the
                  same `download_id` as its `download_started` — or without a prior
                  `download_started`, when the download finished during the call that
                  started it (at most one state change per `download_id` per result).

                  - `type: "download_completed"`

                  - `download_id: string`

                    The caller-assigned identifier for this download, stable across the state changes reporting it.

                    minLength: 1, maxLength: 4096, pattern: ^[^\x00-\x1f\x7f-\x9f\u2028\u2029]*$

                  - `url: string`

                    The final post-redirect URL the download was served from.

                    maxLength: 4096, pattern: ^[^\x00-\x1f\x7f-\x9f\u2028\u2029]*$

                  - `path: optional string or null`

                    Where the executor saved the file, on the executor's filesystem. Only included when another tool in the same environment can read the file at that path.

                    maxLength: 4096, pattern: ^[^\x00-\x1f\x7f-\x9f\u2028\u2029]*$

                  - `size_bytes: optional number or null`

                    The completed download's size.

                    minimum: 0

                - `BrowserStateChangeDownloadFailed object`

                  A file download that failed — or was cancelled — during this call.

                  - `type: "download_failed"`

                  - `download_id: string`

                    The caller-assigned identifier for this download, stable across the state changes reporting it.

                    minLength: 1, maxLength: 4096, pattern: ^[^\x00-\x1f\x7f-\x9f\u2028\u2029]*$

                  - `url: string`

                    The final post-redirect URL the download was served from.

                    maxLength: 4096, pattern: ^[^\x00-\x1f\x7f-\x9f\u2028\u2029]*$

                  - `error: optional string or null`

                    The failure or cancellation detail, when known.

                    maxLength: 4096, pattern: ^[^\x00-\x1f\x7f-\x9f\u2028\u2029]*$

        - `is_error: optional boolean`

        - `status: optional "running" or "completed" or "failed"`

          The state of the tool call after this result. `running` keeps the call open, so that later `user` messages can send more results for it. `running` works only for a call to a custom tool that the request defines, and only when the model made that call directly, not from code execution. The request must then declare the `wait_20261101` tool. `completed` and `failed` end the call, and `failed` means the same as `is_error: true`. `status` and `is_error` cannot be sent together. Without `status`, the call ends as `failed` if `is_error` is true, and as `completed` otherwise.

          - `"running"`

          - `"completed"`

          - `"failed"`

        - `toolset_name: optional string or null`

          For a toolset member tool_result, the toolset family of the paired tool_use.

          minLength: 1, maxLength: 64, pattern: ^[a-zA-Z0-9_-]+$

      - `ServerToolUseBlockParam object`

        - `type: "server_tool_use"`

        - `id: string`

          pattern: ^srvtoolu_[a-zA-Z0-9_]+$

        - `input: map[unknown]`

        - `name: "web_search" or "web_fetch" or "code_execution" or 4 more`

          - `"web_search"`

          - `"web_fetch"`

          - `"code_execution"`

          - `"bash_code_execution"`

          - `"text_editor_code_execution"`

          - `"tool_search_tool_regex"`

          - `"tool_search_tool_bm25"`

        - `cache_control: optional CacheControlEphemeral or null`

          Create a cache control breakpoint at this content block.

        - `caller: optional DirectCaller or ServerToolCaller or ServerToolCaller20260120`

          - `DirectCaller object`

            Tool invocation directly from the model.

          - `ServerToolCaller object`

            Tool invocation generated by a server-side tool.

          - `ServerToolCaller20260120 object`

      - `WebSearchToolResultBlockParam object`

        - `type: "web_search_tool_result"`

        - `content: WebSearchToolResultBlockParamContent`

          - `WebSearchToolResultBlockItem = array of WebSearchResultBlockParam`

            - `type: "web_search_result"`

            - `encrypted_content: string`

            - `title: string`

            - `url: string`

            - `page_age: optional string or null`

          - `WebSearchToolRequestErrorObject object`

            - `type: "web_search_tool_result_error"`

            - `error_code: WebSearchToolResultErrorCode`

              - `"invalid_tool_input"`

              - `"unavailable"`

              - `"max_uses_exceeded"`

              - `"too_many_requests"`

              - `"query_too_long"`

              - `"request_too_large"`

        - `tool_use_id: string`

          pattern: ^srvtoolu_[a-zA-Z0-9_]+$

        - `cache_control: optional CacheControlEphemeral or null`

          Create a cache control breakpoint at this content block.

        - `caller: optional DirectCaller or ServerToolCaller or ServerToolCaller20260120`

          - `DirectCaller object`

            Tool invocation directly from the model.

          - `ServerToolCaller object`

            Tool invocation generated by a server-side tool.

          - `ServerToolCaller20260120 object`

      - `WebFetchToolResultBlockParam object`

        - `type: "web_fetch_tool_result"`

        - `content: WebFetchToolResultErrorBlockParam or WebFetchBlockParam`

          - `WebFetchToolResultErrorBlockParam object`

            - `type: "web_fetch_tool_result_error"`

            - `error_code: WebFetchToolResultErrorCode`

              - `"invalid_tool_input"`

              - `"url_too_long"`

              - `"url_not_allowed"`

              - `"url_not_in_prior_context"`

              - `"url_not_accessible"`

              - `"unsupported_content_type"`

              - `"too_many_requests"`

              - `"max_uses_exceeded"`

              - `"unavailable"`

              - `"content_too_large"`

          - `WebFetchBlockParam object`

            - `type: "web_fetch_result"`

            - `content: DocumentBlockParam`

            - `url: string`

              Fetched content URL

            - `retrieved_at: optional string or null`

              ISO 8601 timestamp when the content was retrieved

        - `tool_use_id: string`

          pattern: ^srvtoolu_[a-zA-Z0-9_]+$

        - `cache_control: optional CacheControlEphemeral or null`

          Create a cache control breakpoint at this content block.

        - `caller: optional DirectCaller or ServerToolCaller or ServerToolCaller20260120`

          - `DirectCaller object`

            Tool invocation directly from the model.

          - `ServerToolCaller object`

            Tool invocation generated by a server-side tool.

          - `ServerToolCaller20260120 object`

      - `CodeExecutionToolResultBlockParam object`

        - `type: "code_execution_tool_result"`

        - `content: CodeExecutionToolResultBlockParamContent`

          - `CodeExecutionToolResultErrorParam object`

            - `type: "code_execution_tool_result_error"`

            - `error_code: CodeExecutionToolResultErrorCode`

              - `"invalid_tool_input"`

              - `"unavailable"`

              - `"too_many_requests"`

              - `"execution_time_exceeded"`

          - `CodeExecutionResultBlockParam object`

            - `type: "code_execution_result"`

            - `content: array of CodeExecutionOutputBlockParam`

              - `type: "code_execution_output"`

              - `file_id: string`

            - `return_code: number`

            - `stderr: string`

            - `stdout: string`

          - `EncryptedCodeExecutionResultBlockParam object`

            The output and exit code of Python code that Claude ran with the code execution tool, with standard output in encrypted form, sent back in a later request.

            - `type: "encrypted_code_execution_result"`

            - `content: array of CodeExecutionOutputBlockParam`

              - `type: "code_execution_output"`

              - `file_id: string`

            - `encrypted_stdout: string`

            - `return_code: number`

            - `stderr: string`

        - `tool_use_id: string`

          pattern: ^srvtoolu_[a-zA-Z0-9_]+$

        - `cache_control: optional CacheControlEphemeral or null`

          Create a cache control breakpoint at this content block.

      - `BashCodeExecutionToolResultBlockParam object`

        - `type: "bash_code_execution_tool_result"`

        - `content: BashCodeExecutionToolResultErrorParam or BashCodeExecutionResultBlockParam`

          - `BashCodeExecutionToolResultErrorParam object`

            - `type: "bash_code_execution_tool_result_error"`

            - `error_code: BashCodeExecutionToolResultErrorCode`

              - `"invalid_tool_input"`

              - `"unavailable"`

              - `"too_many_requests"`

              - `"execution_time_exceeded"`

              - `"output_file_too_large"`

          - `BashCodeExecutionResultBlockParam object`

            - `type: "bash_code_execution_result"`

            - `content: array of BashCodeExecutionOutputBlockParam`

              - `type: "bash_code_execution_output"`

              - `file_id: string`

            - `return_code: number`

            - `stderr: string`

            - `stdout: string`

        - `tool_use_id: string`

          pattern: ^srvtoolu_[a-zA-Z0-9_]+$

        - `cache_control: optional CacheControlEphemeral or null`

          Create a cache control breakpoint at this content block.

      - `TextEditorCodeExecutionToolResultBlockParam object`

        - `type: "text_editor_code_execution_tool_result"`

        - `content: TextEditorCodeExecutionToolResultErrorParam or TextEditorCodeExecutionViewResultBlockParam or TextEditorCodeExecutionCreateResultBlockParam or TextEditorCodeExecutionStrReplaceResultBlockParam`

          - `TextEditorCodeExecutionToolResultErrorParam object`

            - `type: "text_editor_code_execution_tool_result_error"`

            - `error_code: TextEditorCodeExecutionToolResultErrorCode`

              - `"invalid_tool_input"`

              - `"unavailable"`

              - `"too_many_requests"`

              - `"execution_time_exceeded"`

              - `"file_not_found"`

            - `error_message: optional string or null`

          - `TextEditorCodeExecutionViewResultBlockParam object`

            - `type: "text_editor_code_execution_view_result"`

            - `content: string`

            - `file_type: "text" or "image" or "pdf"`

              - `"text"`

              - `"image"`

              - `"pdf"`

            - `num_lines: optional number or null`

            - `start_line: optional number or null`

            - `total_lines: optional number or null`

          - `TextEditorCodeExecutionCreateResultBlockParam object`

            - `type: "text_editor_code_execution_create_result"`

            - `is_file_update: boolean`

          - `TextEditorCodeExecutionStrReplaceResultBlockParam object`

            - `type: "text_editor_code_execution_str_replace_result"`

            - `lines: optional array of string or null`

            - `new_lines: optional number or null`

            - `new_start: optional number or null`

            - `old_lines: optional number or null`

            - `old_start: optional number or null`

        - `tool_use_id: string`

          pattern: ^srvtoolu_[a-zA-Z0-9_]+$

        - `cache_control: optional CacheControlEphemeral or null`

          Create a cache control breakpoint at this content block.

      - `ToolSearchToolResultBlockParam object`

        - `type: "tool_search_tool_result"`

        - `content: ToolSearchToolResultErrorParam or ToolSearchToolSearchResultBlockParam`

          - `ToolSearchToolResultErrorParam object`

            - `type: "tool_search_tool_result_error"`

            - `error_code: ToolSearchToolResultErrorCode`

              - `"invalid_tool_input"`

              - `"unavailable"`

              - `"too_many_requests"`

              - `"execution_time_exceeded"`

            - `error_message: optional string or null`

          - `ToolSearchToolSearchResultBlockParam object`

            - `type: "tool_search_tool_search_result"`

            - `tool_references: array of ToolReferenceBlockParam`

              - `type: "tool_reference"`

              - `tool_name: string`

                minLength: 1, maxLength: 256, pattern: ^[a-zA-Z0-9_-]{1,256}$

              - `cache_control: optional CacheControlEphemeral or null`

                Create a cache control breakpoint at this content block.

        - `tool_use_id: string`

          pattern: ^srvtoolu_[a-zA-Z0-9_]+$

        - `cache_control: optional CacheControlEphemeral or null`

          Create a cache control breakpoint at this content block.

      - `ContainerUploadBlockParam object`

        A content block that represents a file to be uploaded to the container
        Files uploaded via this block will be available in the container's input directory.

        - `type: "container_upload"`

        - `file_id: string`

        - `cache_control: optional CacheControlEphemeral or null`

          Create a cache control breakpoint at this content block.

  - `role: "assistant"`

### Available Tools Limit Exceeded Error Details

- `AvailableToolsLimitExceededErrorDetails object`

  - `error_code: "available_tools_limit_exceeded"`

### Base64 Image Source

- `Base64ImageSource object`

  - `type: "base64"`

  - `data: string`

    format: byte

  - `media_type: "image/jpeg" or "image/png" or "image/gif" or "image/webp"`

    - `"image/jpeg"`

    - `"image/png"`

    - `"image/gif"`

    - `"image/webp"`

### Base64 PDF Source

- `Base64PDFSource object`

  - `type: "base64"`

  - `data: string`

    format: byte

  - `media_type: "application/pdf"`

### Bash Code Execution Output Block

- `BashCodeExecutionOutputBlock object`

  - `type: "bash_code_execution_output"`

    default: bash_code_execution_output

  - `file_id: string`

### Bash Code Execution Output Block Param

- `BashCodeExecutionOutputBlockParam object`

  - `type: "bash_code_execution_output"`

  - `file_id: string`

### Bash Code Execution Result Block

- `BashCodeExecutionResultBlock object`

  - `type: "bash_code_execution_result"`

    default: bash_code_execution_result

  - `content: array of BashCodeExecutionOutputBlock`

    - `type: "bash_code_execution_output"`

      default: bash_code_execution_output

    - `file_id: string`

  - `return_code: number`

  - `stderr: string`

  - `stdout: string`

### Bash Code Execution Result Block Param

- `BashCodeExecutionResultBlockParam object`

  - `type: "bash_code_execution_result"`

  - `content: array of BashCodeExecutionOutputBlockParam`

    - `type: "bash_code_execution_output"`

    - `file_id: string`

  - `return_code: number`

  - `stderr: string`

  - `stdout: string`

### Bash Code Execution Tool Result Block

- `BashCodeExecutionToolResultBlock object`

  - `type: "bash_code_execution_tool_result"`

    default: bash_code_execution_tool_result

  - `content: BashCodeExecutionToolResultErrorObject or BashCodeExecutionResultBlock`

    - `BashCodeExecutionToolResultErrorObject object`

      - `type: "bash_code_execution_tool_result_error"`

        default: bash_code_execution_tool_result_error

      - `error_code: BashCodeExecutionToolResultErrorCode`

        - `"invalid_tool_input"`

        - `"unavailable"`

        - `"too_many_requests"`

        - `"execution_time_exceeded"`

        - `"output_file_too_large"`

    - `BashCodeExecutionResultBlock object`

      - `type: "bash_code_execution_result"`

        default: bash_code_execution_result

      - `content: array of BashCodeExecutionOutputBlock`

        - `type: "bash_code_execution_output"`

          default: bash_code_execution_output

        - `file_id: string`

      - `return_code: number`

      - `stderr: string`

      - `stdout: string`

  - `tool_use_id: string`

    pattern: ^srvtoolu_[a-zA-Z0-9_]+$

### Bash Code Execution Tool Result Block Param

- `BashCodeExecutionToolResultBlockParam object`

  - `type: "bash_code_execution_tool_result"`

  - `content: BashCodeExecutionToolResultErrorParam or BashCodeExecutionResultBlockParam`

    - `BashCodeExecutionToolResultErrorParam object`

      - `type: "bash_code_execution_tool_result_error"`

      - `error_code: BashCodeExecutionToolResultErrorCode`

        - `"invalid_tool_input"`

        - `"unavailable"`

        - `"too_many_requests"`

        - `"execution_time_exceeded"`

        - `"output_file_too_large"`

    - `BashCodeExecutionResultBlockParam object`

      - `type: "bash_code_execution_result"`

      - `content: array of BashCodeExecutionOutputBlockParam`

        - `type: "bash_code_execution_output"`

        - `file_id: string`

      - `return_code: number`

      - `stderr: string`

      - `stdout: string`

  - `tool_use_id: string`

    pattern: ^srvtoolu_[a-zA-Z0-9_]+$

  - `cache_control: optional CacheControlEphemeral or null`

    Create a cache control breakpoint at this content block.

    - `type: "ephemeral"`

    - `ttl: optional "5m" or "1h"`

      The time-to-live for the cache control breakpoint.

      This may be one the following values:

      - `5m`: 5 minutes
      - `1h`: 1 hour

      Defaults to `5m`. See [prompt caching pricing](https://platform.claude.com/docs/en/build-with-claude/prompt-caching?sdk=http) for details.

      - `"5m"`

      - `"1h"`

### Bash Code Execution Tool Result Error Code

- `BashCodeExecutionToolResultErrorCode = "invalid_tool_input" or "unavailable" or "too_many_requests" or 2 more`

  - `"invalid_tool_input"`

  - `"unavailable"`

  - `"too_many_requests"`

  - `"execution_time_exceeded"`

  - `"output_file_too_large"`

### Bash Code Execution Tool Result Error Object

- `BashCodeExecutionToolResultErrorObject object`

  - `type: "bash_code_execution_tool_result_error"`

    default: bash_code_execution_tool_result_error

  - `error_code: BashCodeExecutionToolResultErrorCode`

    - `"invalid_tool_input"`

    - `"unavailable"`

    - `"too_many_requests"`

    - `"execution_time_exceeded"`

    - `"output_file_too_large"`

### Bash Code Execution Tool Result Error Param

- `BashCodeExecutionToolResultErrorParam object`

  - `type: "bash_code_execution_tool_result_error"`

  - `error_code: BashCodeExecutionToolResultErrorCode`

    - `"invalid_tool_input"`

    - `"unavailable"`

    - `"too_many_requests"`

    - `"execution_time_exceeded"`

    - `"output_file_too_large"`

### Browser Click Target

- `BrowserClickTarget = BrowserCoordinateTarget or BrowserRefTarget`

  Where to act: either a viewport coordinate or an element reference.

  - `BrowserCoordinateTarget object`

    A point in the browser viewport, in viewport pixels (the same frame as a
    full-viewport screenshot).

    - `type: "coordinate"`

    - `x: number`

      Pixels from the left edge of the viewport.

      minimum: 0

    - `y: number`

      Pixels from the top edge of the viewport.

      minimum: 0

  - `BrowserRefTarget object`

    An element on the page, identified by a reference from a prior `read_page` or
    `find` result. References are scoped to the tab that produced them and become
    stale after navigation or a major re-render.

    - `type: "ref"`

    - `ref: string`

      An element reference (e.g. "ref_7") returned by a prior `read_page` or `find` result.

### Browser Close Tab Config

- `BrowserCloseTabConfig object`

  `close_tab`'s config overrides.

  - `defer_loading: optional boolean or null`

    Defer loading for this member. Must resolve to the same value on every enabled member of the toolset.

  - `enabled: optional boolean or null`

    Whether this member is offered to the model. Default is per member, per the toolset's documentation. A member whose enabled resolves false is withheld from the served schema.

### Browser Close Tab Input

- `BrowserCloseTabInput object`

  Close the tab with the given tab_id.

  - `tab_id: string`

    The tab to close.

### Browser Close Tab Tool Use Block

- `BrowserCloseTabToolUseBlock object`

  - `type: "tool_use"`

    default: tool_use

  - `id: string`

    pattern: ^[a-zA-Z0-9_-]+$

  - `caller: ToolUseCaller`

    Which party invoked the tool call: the model directly, or a server tool on its behalf.

    - `DirectCaller object`

      Tool invocation directly from the model.

      - `type: "direct"`

    - `ServerToolCaller object`

      Tool invocation generated by a server-side tool.

      - `type: "code_execution_20250825"`

      - `tool_id: string`

        pattern: ^srvtoolu_[a-zA-Z0-9_]+$

    - `ServerToolCaller20260120 object`

      - `type: "code_execution_20260120"`

      - `tool_id: string`

        pattern: ^srvtoolu_[a-zA-Z0-9_]+$

  - `input: BrowserCloseTabInput`

    Close the tab with the given tab_id.

    - `tab_id: string`

      The tab to close.

  - `name: "close_tab"`

  - `toolset_name: "browser"`

### Browser Coordinate Target

- `BrowserCoordinateTarget object`

  A point in the browser viewport, in viewport pixels (the same frame as a
  full-viewport screenshot).

  - `type: "coordinate"`

  - `x: number`

    Pixels from the left edge of the viewport.

    minimum: 0

  - `y: number`

    Pixels from the top edge of the viewport.

    minimum: 0

### Browser Double Click Config

- `BrowserDoubleClickConfig object`

  `double_click`'s config overrides.

  - `defer_loading: optional boolean or null`

    Defer loading for this member. Must resolve to the same value on every enabled member of the toolset.

  - `enabled: optional boolean or null`

    Whether this member is offered to the model. Default is per member, per the toolset's documentation. A member whose enabled resolves false is withheld from the served schema.

### Browser Double Click Input

- `BrowserDoubleClickInput object`

  Double left-click at a viewport coordinate or on an element by reference.

  - `target: BrowserClickTarget`

    Where to act: either a viewport coordinate or an element reference.

    - `BrowserCoordinateTarget object`

      A point in the browser viewport, in viewport pixels (the same frame as a
      full-viewport screenshot).

      - `type: "coordinate"`

      - `x: number`

        Pixels from the left edge of the viewport.

        minimum: 0

      - `y: number`

        Pixels from the top edge of the viewport.

        minimum: 0

    - `BrowserRefTarget object`

      An element on the page, identified by a reference from a prior `read_page` or
      `find` result. References are scoped to the tab that produced them and become
      stale after navigation or a major re-render.

      - `type: "ref"`

      - `ref: string`

        An element reference (e.g. "ref_7") returned by a prior `read_page` or `find` result.

  - `modifiers: optional string or null`

    Optional modifier key chord to hold for the duration of this action (e.g. "shift", "ctrl+shift", "cmd+alt").

  - `tab_id: optional string or null`

    Tab to act on. Defaults to the active tab when omitted.

### Browser Double Click Tool Use Block

- `BrowserDoubleClickToolUseBlock object`

  - `type: "tool_use"`

    default: tool_use

  - `id: string`

    pattern: ^[a-zA-Z0-9_-]+$

  - `caller: ToolUseCaller`

    Which party invoked the tool call: the model directly, or a server tool on its behalf.

    - `DirectCaller object`

      Tool invocation directly from the model.

      - `type: "direct"`

    - `ServerToolCaller object`

      Tool invocation generated by a server-side tool.

      - `type: "code_execution_20250825"`

      - `tool_id: string`

        pattern: ^srvtoolu_[a-zA-Z0-9_]+$

    - `ServerToolCaller20260120 object`

      - `type: "code_execution_20260120"`

      - `tool_id: string`

        pattern: ^srvtoolu_[a-zA-Z0-9_]+$

  - `input: BrowserDoubleClickInput`

    Double left-click at a viewport coordinate or on an element by reference.

    - `target: BrowserClickTarget`

      Where to act: either a viewport coordinate or an element reference.

      - `BrowserCoordinateTarget object`

        A point in the browser viewport, in viewport pixels (the same frame as a
        full-viewport screenshot).

        - `type: "coordinate"`

        - `x: number`

          Pixels from the left edge of the viewport.

          minimum: 0

        - `y: number`

          Pixels from the top edge of the viewport.

          minimum: 0

      - `BrowserRefTarget object`

        An element on the page, identified by a reference from a prior `read_page` or
        `find` result. References are scoped to the tab that produced them and become
        stale after navigation or a major re-render.

        - `type: "ref"`

        - `ref: string`

          An element reference (e.g. "ref_7") returned by a prior `read_page` or `find` result.

    - `modifiers: optional string or null`

      Optional modifier key chord to hold for the duration of this action (e.g. "shift", "ctrl+shift", "cmd+alt").

    - `tab_id: optional string or null`

      Tab to act on. Defaults to the active tab when omitted.

  - `name: "double_click"`

  - `toolset_name: "browser"`

### Browser File Upload Config

- `BrowserFileUploadConfig object`

  `file_upload`'s config overrides.

  - `defer_loading: optional boolean or null`

    Defer loading for this member. Must resolve to the same value on every enabled member of the toolset.

  - `enabled: optional boolean or null`

    Whether this member is offered to the model. Default is per member, per the toolset's documentation. A member whose enabled resolves false is withheld from the served schema.

### Browser File Upload Input

- `BrowserFileUploadInput object`

  Set the value of a file-input element to one or more files. The target must be an
  element reference; at least one of paths or document_ids is required.

  - `target: BrowserRefTarget`

    An element on the page, identified by a reference from a prior `read_page` or
    `find` result. References are scoped to the tab that produced them and become
    stale after navigation or a major re-render.

    - `type: "ref"`

    - `ref: string`

      An element reference (e.g. "ref_7") returned by a prior `read_page` or `find` result.

  - `document_ids: optional array of string or null`

    References to files the harness has staged, for deployments where the browser executor cannot read the caller's filesystem.

    minItems: 1

  - `paths: optional array of string or null`

    File paths on the browser executor's filesystem.

    minItems: 1

  - `tab_id: optional string or null`

    Tab to act on. Defaults to the active tab when omitted.

### Browser File Upload Tool Use Block

- `BrowserFileUploadToolUseBlock object`

  - `type: "tool_use"`

    default: tool_use

  - `id: string`

    pattern: ^[a-zA-Z0-9_-]+$

  - `caller: ToolUseCaller`

    Which party invoked the tool call: the model directly, or a server tool on its behalf.

    - `DirectCaller object`

      Tool invocation directly from the model.

      - `type: "direct"`

    - `ServerToolCaller object`

      Tool invocation generated by a server-side tool.

      - `type: "code_execution_20250825"`

      - `tool_id: string`

        pattern: ^srvtoolu_[a-zA-Z0-9_]+$

    - `ServerToolCaller20260120 object`

      - `type: "code_execution_20260120"`

      - `tool_id: string`

        pattern: ^srvtoolu_[a-zA-Z0-9_]+$

  - `input: BrowserFileUploadInput`

    Set the value of a file-input element to one or more files. The target must be an
    element reference; at least one of paths or document_ids is required.

    - `target: BrowserRefTarget`

      An element on the page, identified by a reference from a prior `read_page` or
      `find` result. References are scoped to the tab that produced them and become
      stale after navigation or a major re-render.

      - `type: "ref"`

      - `ref: string`

        An element reference (e.g. "ref_7") returned by a prior `read_page` or `find` result.

    - `document_ids: optional array of string or null`

      References to files the harness has staged, for deployments where the browser executor cannot read the caller's filesystem.

      minItems: 1

    - `paths: optional array of string or null`

      File paths on the browser executor's filesystem.

      minItems: 1

    - `tab_id: optional string or null`

      Tab to act on. Defaults to the active tab when omitted.

  - `name: "file_upload"`

  - `toolset_name: "browser"`

### Browser Find Config

- `BrowserFindConfig object`

  `find`'s config overrides.

  - `defer_loading: optional boolean or null`

    Defer loading for this member. Must resolve to the same value on every enabled member of the toolset.

  - `enabled: optional boolean or null`

    Whether this member is offered to the model. Default is per member, per the toolset's documentation. A member whose enabled resolves false is withheld from the served schema.

### Browser Find Input

- `BrowserFindInput object`

  Find elements matching a natural-language description (e.g. "search bar", "add to
  cart button") and return up to 20 matches with element references.

  - `query: string`

    Natural-language description of the element(s) to find.

  - `tab_id: optional string or null`

    Tab to act on. Defaults to the active tab when omitted.

### Browser Find Tool Use Block

- `BrowserFindToolUseBlock object`

  - `type: "tool_use"`

    default: tool_use

  - `id: string`

    pattern: ^[a-zA-Z0-9_-]+$

  - `caller: ToolUseCaller`

    Which party invoked the tool call: the model directly, or a server tool on its behalf.

    - `DirectCaller object`

      Tool invocation directly from the model.

      - `type: "direct"`

    - `ServerToolCaller object`

      Tool invocation generated by a server-side tool.

      - `type: "code_execution_20250825"`

      - `tool_id: string`

        pattern: ^srvtoolu_[a-zA-Z0-9_]+$

    - `ServerToolCaller20260120 object`

      - `type: "code_execution_20260120"`

      - `tool_id: string`

        pattern: ^srvtoolu_[a-zA-Z0-9_]+$

  - `input: BrowserFindInput`

    Find elements matching a natural-language description (e.g. "search bar", "add to
    cart button") and return up to 20 matches with element references.

    - `query: string`

      Natural-language description of the element(s) to find.

    - `tab_id: optional string or null`

      Tab to act on. Defaults to the active tab when omitted.

  - `name: "find"`

  - `toolset_name: "browser"`

### Browser Form Input Config

- `BrowserFormInputConfig object`

  `form_input`'s config overrides.

  - `defer_loading: optional boolean or null`

    Defer loading for this member. Must resolve to the same value on every enabled member of the toolset.

  - `enabled: optional boolean or null`

    Whether this member is offered to the model. Default is per member, per the toolset's documentation. A member whose enabled resolves false is withheld from the served schema.

### Browser Form Input Input

- `BrowserFormInputInput object`

  Set the value of a form element (input, textarea, select, checkbox). Use a
  boolean for checkboxes, an option value or text for selects.

  - `target: BrowserRefTarget`

    An element on the page, identified by a reference from a prior `read_page` or
    `find` result. References are scoped to the tab that produced them and become
    stale after navigation or a major re-render.

    - `type: "ref"`

    - `ref: string`

      An element reference (e.g. "ref_7") returned by a prior `read_page` or `find` result.

  - `value: BrowserFormInputValue`

    The value to set.

    - `string`

    - `number`

    - `boolean`

  - `tab_id: optional string or null`

    Tab to act on. Defaults to the active tab when omitted.

### Browser Form Input Tool Use Block

- `BrowserFormInputToolUseBlock object`

  - `type: "tool_use"`

    default: tool_use

  - `id: string`

    pattern: ^[a-zA-Z0-9_-]+$

  - `caller: ToolUseCaller`

    Which party invoked the tool call: the model directly, or a server tool on its behalf.

    - `DirectCaller object`

      Tool invocation directly from the model.

      - `type: "direct"`

    - `ServerToolCaller object`

      Tool invocation generated by a server-side tool.

      - `type: "code_execution_20250825"`

      - `tool_id: string`

        pattern: ^srvtoolu_[a-zA-Z0-9_]+$

    - `ServerToolCaller20260120 object`

      - `type: "code_execution_20260120"`

      - `tool_id: string`

        pattern: ^srvtoolu_[a-zA-Z0-9_]+$

  - `input: BrowserFormInputInput`

    Set the value of a form element (input, textarea, select, checkbox). Use a
    boolean for checkboxes, an option value or text for selects.

    - `target: BrowserRefTarget`

      An element on the page, identified by a reference from a prior `read_page` or
      `find` result. References are scoped to the tab that produced them and become
      stale after navigation or a major re-render.

      - `type: "ref"`

      - `ref: string`

        An element reference (e.g. "ref_7") returned by a prior `read_page` or `find` result.

    - `value: BrowserFormInputValue`

      The value to set.

      - `string`

      - `number`

      - `boolean`

    - `tab_id: optional string or null`

      Tab to act on. Defaults to the active tab when omitted.

  - `name: "form_input"`

  - `toolset_name: "browser"`

### Browser Form Input Value

- `BrowserFormInputValue = string or number or boolean`

  - `string`

  - `number`

  - `boolean`

### Browser Get Page Text Config

- `BrowserGetPageTextConfig object`

  `get_page_text`'s config overrides.

  - `defer_loading: optional boolean or null`

    Defer loading for this member. Must resolve to the same value on every enabled member of the toolset.

  - `enabled: optional boolean or null`

    Whether this member is offered to the model. Default is per member, per the toolset's documentation. A member whose enabled resolves false is withheld from the served schema.

### Browser Get Page Text Input

- `BrowserGetPageTextInput object`

  Return the page's visible text content as plain text, prioritizing article
  content. Suited to articles, documentation, and other text-heavy pages.

  - `tab_id: optional string or null`

    Tab to act on. Defaults to the active tab when omitted.

### Browser Get Page Text Tool Use Block

- `BrowserGetPageTextToolUseBlock object`

  - `type: "tool_use"`

    default: tool_use

  - `id: string`

    pattern: ^[a-zA-Z0-9_-]+$

  - `caller: ToolUseCaller`

    Which party invoked the tool call: the model directly, or a server tool on its behalf.

    - `DirectCaller object`

      Tool invocation directly from the model.

      - `type: "direct"`

    - `ServerToolCaller object`

      Tool invocation generated by a server-side tool.

      - `type: "code_execution_20250825"`

      - `tool_id: string`

        pattern: ^srvtoolu_[a-zA-Z0-9_]+$

    - `ServerToolCaller20260120 object`

      - `type: "code_execution_20260120"`

      - `tool_id: string`

        pattern: ^srvtoolu_[a-zA-Z0-9_]+$

  - `input: BrowserGetPageTextInput`

    Return the page's visible text content as plain text, prioritizing article
    content. Suited to articles, documentation, and other text-heavy pages.

    - `tab_id: optional string or null`

      Tab to act on. Defaults to the active tab when omitted.

  - `name: "get_page_text"`

  - `toolset_name: "browser"`

### Browser Hold Key Config

- `BrowserHoldKeyConfig object`

  `hold_key`'s config overrides.

  - `defer_loading: optional boolean or null`

    Defer loading for this member. Must resolve to the same value on every enabled member of the toolset.

  - `enabled: optional boolean or null`

    Whether this member is offered to the model. Default is per member, per the toolset's documentation. A member whose enabled resolves false is withheld from the served schema.

### Browser Hold Key Input

- `BrowserHoldKeyInput object`

  Hold a key or key chord down for a duration, then release it. Uses the same key
  names and "+" chord syntax as the key action.

  - `duration: number`

    Seconds to hold the key down (maximum 30).

    minimum: 0, maximum: 30

  - `text: string`

    The key or chord to hold.

  - `tab_id: optional string or null`

    Tab to act on. Defaults to the active tab when omitted.

### Browser Hold Key Tool Use Block

- `BrowserHoldKeyToolUseBlock object`

  - `type: "tool_use"`

    default: tool_use

  - `id: string`

    pattern: ^[a-zA-Z0-9_-]+$

  - `caller: ToolUseCaller`

    Which party invoked the tool call: the model directly, or a server tool on its behalf.

    - `DirectCaller object`

      Tool invocation directly from the model.

      - `type: "direct"`

    - `ServerToolCaller object`

      Tool invocation generated by a server-side tool.

      - `type: "code_execution_20250825"`

      - `tool_id: string`

        pattern: ^srvtoolu_[a-zA-Z0-9_]+$

    - `ServerToolCaller20260120 object`

      - `type: "code_execution_20260120"`

      - `tool_id: string`

        pattern: ^srvtoolu_[a-zA-Z0-9_]+$

  - `input: BrowserHoldKeyInput`

    Hold a key or key chord down for a duration, then release it. Uses the same key
    names and "+" chord syntax as the key action.

    - `duration: number`

      Seconds to hold the key down (maximum 30).

      minimum: 0, maximum: 30

    - `text: string`

      The key or chord to hold.

    - `tab_id: optional string or null`

      Tab to act on. Defaults to the active tab when omitted.

  - `name: "hold_key"`

  - `toolset_name: "browser"`

### Browser Hover Config

- `BrowserHoverConfig object`

  `hover`'s config overrides.

  - `defer_loading: optional boolean or null`

    Defer loading for this member. Must resolve to the same value on every enabled member of the toolset.

  - `enabled: optional boolean or null`

    Whether this member is offered to the model. Default is per member, per the toolset's documentation. A member whose enabled resolves false is withheld from the served schema.

### Browser Hover Input

- `BrowserHoverInput object`

  Move the cursor to a coordinate or element without clicking.

  - `target: BrowserClickTarget`

    Where to act: either a viewport coordinate or an element reference.

    - `BrowserCoordinateTarget object`

      A point in the browser viewport, in viewport pixels (the same frame as a
      full-viewport screenshot).

      - `type: "coordinate"`

      - `x: number`

        Pixels from the left edge of the viewport.

        minimum: 0

      - `y: number`

        Pixels from the top edge of the viewport.

        minimum: 0

    - `BrowserRefTarget object`

      An element on the page, identified by a reference from a prior `read_page` or
      `find` result. References are scoped to the tab that produced them and become
      stale after navigation or a major re-render.

      - `type: "ref"`

      - `ref: string`

        An element reference (e.g. "ref_7") returned by a prior `read_page` or `find` result.

  - `tab_id: optional string or null`

    Tab to act on. Defaults to the active tab when omitted.

### Browser Hover Tool Use Block

- `BrowserHoverToolUseBlock object`

  - `type: "tool_use"`

    default: tool_use

  - `id: string`

    pattern: ^[a-zA-Z0-9_-]+$

  - `caller: ToolUseCaller`

    Which party invoked the tool call: the model directly, or a server tool on its behalf.

    - `DirectCaller object`

      Tool invocation directly from the model.

      - `type: "direct"`

    - `ServerToolCaller object`

      Tool invocation generated by a server-side tool.

      - `type: "code_execution_20250825"`

      - `tool_id: string`

        pattern: ^srvtoolu_[a-zA-Z0-9_]+$

    - `ServerToolCaller20260120 object`

      - `type: "code_execution_20260120"`

      - `tool_id: string`

        pattern: ^srvtoolu_[a-zA-Z0-9_]+$

  - `input: BrowserHoverInput`

    Move the cursor to a coordinate or element without clicking.

    - `target: BrowserClickTarget`

      Where to act: either a viewport coordinate or an element reference.

      - `BrowserCoordinateTarget object`

        A point in the browser viewport, in viewport pixels (the same frame as a
        full-viewport screenshot).

        - `type: "coordinate"`

        - `x: number`

          Pixels from the left edge of the viewport.

          minimum: 0

        - `y: number`

          Pixels from the top edge of the viewport.

          minimum: 0

      - `BrowserRefTarget object`

        An element on the page, identified by a reference from a prior `read_page` or
        `find` result. References are scoped to the tab that produced them and become
        stale after navigation or a major re-render.

        - `type: "ref"`

        - `ref: string`

          An element reference (e.g. "ref_7") returned by a prior `read_page` or `find` result.

    - `tab_id: optional string or null`

      Tab to act on. Defaults to the active tab when omitted.

  - `name: "hover"`

  - `toolset_name: "browser"`

### Browser JavaScript Exec Config

- `BrowserJavaScriptExecConfig object`

  `javascript_exec`'s config overrides.

  - `defer_loading: optional boolean or null`

    Defer loading for this member. Must resolve to the same value on every enabled member of the toolset.

  - `enabled: optional boolean or null`

    Whether this member is offered to the model. Default is per member, per the toolset's documentation. A member whose enabled resolves false is withheld from the served schema.

### Browser JavaScript Exec Input

- `BrowserJavaScriptExecInput object`

  Execute JavaScript in the page context and return the value of the last
  expression. The code runs with access to the DOM, `window`, and page variables.
  Write the expression you want evaluated — do NOT use `return`.

  - `text: string`

    JavaScript to execute in the page context.

  - `tab_id: optional string or null`

    Tab to act on. Defaults to the active tab when omitted.

### Browser JavaScript Exec Tool Use Block

- `BrowserJavaScriptExecToolUseBlock object`

  - `type: "tool_use"`

    default: tool_use

  - `id: string`

    pattern: ^[a-zA-Z0-9_-]+$

  - `caller: ToolUseCaller`

    Which party invoked the tool call: the model directly, or a server tool on its behalf.

    - `DirectCaller object`

      Tool invocation directly from the model.

      - `type: "direct"`

    - `ServerToolCaller object`

      Tool invocation generated by a server-side tool.

      - `type: "code_execution_20250825"`

      - `tool_id: string`

        pattern: ^srvtoolu_[a-zA-Z0-9_]+$

    - `ServerToolCaller20260120 object`

      - `type: "code_execution_20260120"`

      - `tool_id: string`

        pattern: ^srvtoolu_[a-zA-Z0-9_]+$

  - `input: BrowserJavaScriptExecInput`

    Execute JavaScript in the page context and return the value of the last
    expression. The code runs with access to the DOM, `window`, and page variables.
    Write the expression you want evaluated — do NOT use `return`.

    - `text: string`

      JavaScript to execute in the page context.

    - `tab_id: optional string or null`

      Tab to act on. Defaults to the active tab when omitted.

  - `name: "javascript_exec"`

  - `toolset_name: "browser"`

### Browser Key Config

- `BrowserKeyConfig object`

  `key`'s config overrides.

  - `defer_loading: optional boolean or null`

    Defer loading for this member. Must resolve to the same value on every enabled member of the toolset.

  - `enabled: optional boolean or null`

    Whether this member is offered to the model. Default is per member, per the toolset's documentation. A member whose enabled resolves false is withheld from the served schema.

### Browser Key Input

- `BrowserKeyInput object`

  Press a key or key chord. Use "+" to combine modifiers with a key (e.g. "ctrl+a",
  "cmd+shift+p") and space to sequence presses (e.g. "Backspace Backspace Delete").
  Common names like "Return", "Tab", "Escape", "BackSpace" are supported.

  - `text: string`

    The key, chord, or space-separated sequence to press.

  - `repeat: optional number or null`

    Number of times to repeat. Default 1.

    minimum: 1, maximum: 100

  - `tab_id: optional string or null`

    Tab to act on. Defaults to the active tab when omitted.

### Browser Key Tool Use Block

- `BrowserKeyToolUseBlock object`

  - `type: "tool_use"`

    default: tool_use

  - `id: string`

    pattern: ^[a-zA-Z0-9_-]+$

  - `caller: ToolUseCaller`

    Which party invoked the tool call: the model directly, or a server tool on its behalf.

    - `DirectCaller object`

      Tool invocation directly from the model.

      - `type: "direct"`

    - `ServerToolCaller object`

      Tool invocation generated by a server-side tool.

      - `type: "code_execution_20250825"`

      - `tool_id: string`

        pattern: ^srvtoolu_[a-zA-Z0-9_]+$

    - `ServerToolCaller20260120 object`

      - `type: "code_execution_20260120"`

      - `tool_id: string`

        pattern: ^srvtoolu_[a-zA-Z0-9_]+$

  - `input: BrowserKeyInput`

    Press a key or key chord. Use "+" to combine modifiers with a key (e.g. "ctrl+a",
    "cmd+shift+p") and space to sequence presses (e.g. "Backspace Backspace Delete").
    Common names like "Return", "Tab", "Escape", "BackSpace" are supported.

    - `text: string`

      The key, chord, or space-separated sequence to press.

    - `repeat: optional number or null`

      Number of times to repeat. Default 1.

      minimum: 1, maximum: 100

    - `tab_id: optional string or null`

      Tab to act on. Defaults to the active tab when omitted.

  - `name: "key"`

  - `toolset_name: "browser"`

### Browser Left Click Config

- `BrowserLeftClickConfig object`

  `left_click`'s config overrides.

  - `defer_loading: optional boolean or null`

    Defer loading for this member. Must resolve to the same value on every enabled member of the toolset.

  - `enabled: optional boolean or null`

    Whether this member is offered to the model. Default is per member, per the toolset's documentation. A member whose enabled resolves false is withheld from the served schema.

### Browser Left Click Drag Config

- `BrowserLeftClickDragConfig object`

  `left_click_drag`'s config overrides.

  - `defer_loading: optional boolean or null`

    Defer loading for this member. Must resolve to the same value on every enabled member of the toolset.

  - `enabled: optional boolean or null`

    Whether this member is offered to the model. Default is per member, per the toolset's documentation. A member whose enabled resolves false is withheld from the served schema.

### Browser Left Click Drag Input

- `BrowserLeftClickDragInput object`

  Press at `from`, drag to `target`, release. Both must be coordinate targets.

  - `from: BrowserCoordinateTarget`

    A point in the browser viewport, in viewport pixels (the same frame as a
    full-viewport screenshot).

    - `type: "coordinate"`

    - `x: number`

      Pixels from the left edge of the viewport.

      minimum: 0

    - `y: number`

      Pixels from the top edge of the viewport.

      minimum: 0

  - `target: BrowserCoordinateTarget`

    A point in the browser viewport, in viewport pixels (the same frame as a
    full-viewport screenshot).

  - `tab_id: optional string or null`

    Tab to act on. Defaults to the active tab when omitted.

### Browser Left Click Drag Tool Use Block

- `BrowserLeftClickDragToolUseBlock object`

  - `type: "tool_use"`

    default: tool_use

  - `id: string`

    pattern: ^[a-zA-Z0-9_-]+$

  - `caller: ToolUseCaller`

    Which party invoked the tool call: the model directly, or a server tool on its behalf.

    - `DirectCaller object`

      Tool invocation directly from the model.

      - `type: "direct"`

    - `ServerToolCaller object`

      Tool invocation generated by a server-side tool.

      - `type: "code_execution_20250825"`

      - `tool_id: string`

        pattern: ^srvtoolu_[a-zA-Z0-9_]+$

    - `ServerToolCaller20260120 object`

      - `type: "code_execution_20260120"`

      - `tool_id: string`

        pattern: ^srvtoolu_[a-zA-Z0-9_]+$

  - `input: BrowserLeftClickDragInput`

    Press at `from`, drag to `target`, release. Both must be coordinate targets.

    - `from: BrowserCoordinateTarget`

      A point in the browser viewport, in viewport pixels (the same frame as a
      full-viewport screenshot).

      - `type: "coordinate"`

      - `x: number`

        Pixels from the left edge of the viewport.

        minimum: 0

      - `y: number`

        Pixels from the top edge of the viewport.

        minimum: 0

    - `target: BrowserCoordinateTarget`

      A point in the browser viewport, in viewport pixels (the same frame as a
      full-viewport screenshot).

    - `tab_id: optional string or null`

      Tab to act on. Defaults to the active tab when omitted.

  - `name: "left_click_drag"`

  - `toolset_name: "browser"`

### Browser Left Click Input

- `BrowserLeftClickInput object`

  Left-click at a viewport coordinate or on an element by reference.

  - `target: BrowserClickTarget`

    Where to act: either a viewport coordinate or an element reference.

    - `BrowserCoordinateTarget object`

      A point in the browser viewport, in viewport pixels (the same frame as a
      full-viewport screenshot).

      - `type: "coordinate"`

      - `x: number`

        Pixels from the left edge of the viewport.

        minimum: 0

      - `y: number`

        Pixels from the top edge of the viewport.

        minimum: 0

    - `BrowserRefTarget object`

      An element on the page, identified by a reference from a prior `read_page` or
      `find` result. References are scoped to the tab that produced them and become
      stale after navigation or a major re-render.

      - `type: "ref"`

      - `ref: string`

        An element reference (e.g. "ref_7") returned by a prior `read_page` or `find` result.

  - `modifiers: optional string or null`

    Optional modifier key chord to hold for the duration of this action (e.g. "shift", "ctrl+shift", "cmd+alt").

  - `tab_id: optional string or null`

    Tab to act on. Defaults to the active tab when omitted.

### Browser Left Click Tool Use Block

- `BrowserLeftClickToolUseBlock object`

  - `type: "tool_use"`

    default: tool_use

  - `id: string`

    pattern: ^[a-zA-Z0-9_-]+$

  - `caller: ToolUseCaller`

    Which party invoked the tool call: the model directly, or a server tool on its behalf.

    - `DirectCaller object`

      Tool invocation directly from the model.

      - `type: "direct"`

    - `ServerToolCaller object`

      Tool invocation generated by a server-side tool.

      - `type: "code_execution_20250825"`

      - `tool_id: string`

        pattern: ^srvtoolu_[a-zA-Z0-9_]+$

    - `ServerToolCaller20260120 object`

      - `type: "code_execution_20260120"`

      - `tool_id: string`

        pattern: ^srvtoolu_[a-zA-Z0-9_]+$

  - `input: BrowserLeftClickInput`

    Left-click at a viewport coordinate or on an element by reference.

    - `target: BrowserClickTarget`

      Where to act: either a viewport coordinate or an element reference.

      - `BrowserCoordinateTarget object`

        A point in the browser viewport, in viewport pixels (the same frame as a
        full-viewport screenshot).

        - `type: "coordinate"`

        - `x: number`

          Pixels from the left edge of the viewport.

          minimum: 0

        - `y: number`

          Pixels from the top edge of the viewport.

          minimum: 0

      - `BrowserRefTarget object`

        An element on the page, identified by a reference from a prior `read_page` or
        `find` result. References are scoped to the tab that produced them and become
        stale after navigation or a major re-render.

        - `type: "ref"`

        - `ref: string`

          An element reference (e.g. "ref_7") returned by a prior `read_page` or `find` result.

    - `modifiers: optional string or null`

      Optional modifier key chord to hold for the duration of this action (e.g. "shift", "ctrl+shift", "cmd+alt").

    - `tab_id: optional string or null`

      Tab to act on. Defaults to the active tab when omitted.

  - `name: "left_click"`

  - `toolset_name: "browser"`

### Browser Left Mouse Down Config

- `BrowserLeftMouseDownConfig object`

  `left_mouse_down`'s config overrides.

  - `defer_loading: optional boolean or null`

    Defer loading for this member. Must resolve to the same value on every enabled member of the toolset.

  - `enabled: optional boolean or null`

    Whether this member is offered to the model. Default is per member, per the toolset's documentation. A member whose enabled resolves false is withheld from the served schema.

### Browser Left Mouse Down Input

- `BrowserLeftMouseDownInput object`

  Press and hold the left mouse button at a viewport coordinate. Pair with
  left_mouse_up to perform a custom drag.

  - `target: BrowserCoordinateTarget`

    A point in the browser viewport, in viewport pixels (the same frame as a
    full-viewport screenshot).

    - `type: "coordinate"`

    - `x: number`

      Pixels from the left edge of the viewport.

      minimum: 0

    - `y: number`

      Pixels from the top edge of the viewport.

      minimum: 0

  - `tab_id: optional string or null`

    Tab to act on. Defaults to the active tab when omitted.

### Browser Left Mouse Down Tool Use Block

- `BrowserLeftMouseDownToolUseBlock object`

  - `type: "tool_use"`

    default: tool_use

  - `id: string`

    pattern: ^[a-zA-Z0-9_-]+$

  - `caller: ToolUseCaller`

    Which party invoked the tool call: the model directly, or a server tool on its behalf.

    - `DirectCaller object`

      Tool invocation directly from the model.

      - `type: "direct"`

    - `ServerToolCaller object`

      Tool invocation generated by a server-side tool.

      - `type: "code_execution_20250825"`

      - `tool_id: string`

        pattern: ^srvtoolu_[a-zA-Z0-9_]+$

    - `ServerToolCaller20260120 object`

      - `type: "code_execution_20260120"`

      - `tool_id: string`

        pattern: ^srvtoolu_[a-zA-Z0-9_]+$

  - `input: BrowserLeftMouseDownInput`

    Press and hold the left mouse button at a viewport coordinate. Pair with
    left_mouse_up to perform a custom drag.

    - `target: BrowserCoordinateTarget`

      A point in the browser viewport, in viewport pixels (the same frame as a
      full-viewport screenshot).

      - `type: "coordinate"`

      - `x: number`

        Pixels from the left edge of the viewport.

        minimum: 0

      - `y: number`

        Pixels from the top edge of the viewport.

        minimum: 0

    - `tab_id: optional string or null`

      Tab to act on. Defaults to the active tab when omitted.

  - `name: "left_mouse_down"`

  - `toolset_name: "browser"`

### Browser Left Mouse Up Config

- `BrowserLeftMouseUpConfig object`

  `left_mouse_up`'s config overrides.

  - `defer_loading: optional boolean or null`

    Defer loading for this member. Must resolve to the same value on every enabled member of the toolset.

  - `enabled: optional boolean or null`

    Whether this member is offered to the model. Default is per member, per the toolset's documentation. A member whose enabled resolves false is withheld from the served schema.

### Browser Left Mouse Up Input

- `BrowserLeftMouseUpInput object`

  Release the left mouse button at a viewport coordinate.

  - `target: BrowserCoordinateTarget`

    A point in the browser viewport, in viewport pixels (the same frame as a
    full-viewport screenshot).

    - `type: "coordinate"`

    - `x: number`

      Pixels from the left edge of the viewport.

      minimum: 0

    - `y: number`

      Pixels from the top edge of the viewport.

      minimum: 0

  - `tab_id: optional string or null`

    Tab to act on. Defaults to the active tab when omitted.

### Browser Left Mouse Up Tool Use Block

- `BrowserLeftMouseUpToolUseBlock object`

  - `type: "tool_use"`

    default: tool_use

  - `id: string`

    pattern: ^[a-zA-Z0-9_-]+$

  - `caller: ToolUseCaller`

    Which party invoked the tool call: the model directly, or a server tool on its behalf.

    - `DirectCaller object`

      Tool invocation directly from the model.

      - `type: "direct"`

    - `ServerToolCaller object`

      Tool invocation generated by a server-side tool.

      - `type: "code_execution_20250825"`

      - `tool_id: string`

        pattern: ^srvtoolu_[a-zA-Z0-9_]+$

    - `ServerToolCaller20260120 object`

      - `type: "code_execution_20260120"`

      - `tool_id: string`

        pattern: ^srvtoolu_[a-zA-Z0-9_]+$

  - `input: BrowserLeftMouseUpInput`

    Release the left mouse button at a viewport coordinate.

    - `target: BrowserCoordinateTarget`

      A point in the browser viewport, in viewport pixels (the same frame as a
      full-viewport screenshot).

      - `type: "coordinate"`

      - `x: number`

        Pixels from the left edge of the viewport.

        minimum: 0

      - `y: number`

        Pixels from the top edge of the viewport.

        minimum: 0

    - `tab_id: optional string or null`

      Tab to act on. Defaults to the active tab when omitted.

  - `name: "left_mouse_up"`

  - `toolset_name: "browser"`

### Browser List Tabs Config

- `BrowserListTabsConfig object`

  `list_tabs`'s config overrides.

  - `defer_loading: optional boolean or null`

    Defer loading for this member. Must resolve to the same value on every enabled member of the toolset.

  - `enabled: optional boolean or null`

    Whether this member is offered to the model. Default is per member, per the toolset's documentation. A member whose enabled resolves false is withheld from the served schema.

### Browser List Tabs Input

- `BrowserListTabsInput object`

  List all open tabs with each tab's tab_id, title, and URL.

### Browser List Tabs Tool Use Block

- `BrowserListTabsToolUseBlock object`

  - `type: "tool_use"`

    default: tool_use

  - `id: string`

    pattern: ^[a-zA-Z0-9_-]+$

  - `caller: ToolUseCaller`

    Which party invoked the tool call: the model directly, or a server tool on its behalf.

    - `DirectCaller object`

      Tool invocation directly from the model.

      - `type: "direct"`

    - `ServerToolCaller object`

      Tool invocation generated by a server-side tool.

      - `type: "code_execution_20250825"`

      - `tool_id: string`

        pattern: ^srvtoolu_[a-zA-Z0-9_]+$

    - `ServerToolCaller20260120 object`

      - `type: "code_execution_20260120"`

      - `tool_id: string`

        pattern: ^srvtoolu_[a-zA-Z0-9_]+$

  - `input: BrowserListTabsInput`

    List all open tabs with each tab's tab_id, title, and URL.

  - `name: "list_tabs"`

  - `toolset_name: "browser"`

### Browser Middle Click Config

- `BrowserMiddleClickConfig object`

  `middle_click`'s config overrides.

  - `defer_loading: optional boolean or null`

    Defer loading for this member. Must resolve to the same value on every enabled member of the toolset.

  - `enabled: optional boolean or null`

    Whether this member is offered to the model. Default is per member, per the toolset's documentation. A member whose enabled resolves false is withheld from the served schema.

### Browser Middle Click Input

- `BrowserMiddleClickInput object`

  Middle-click at a viewport coordinate or on an element by reference.

  - `target: BrowserClickTarget`

    Where to act: either a viewport coordinate or an element reference.

    - `BrowserCoordinateTarget object`

      A point in the browser viewport, in viewport pixels (the same frame as a
      full-viewport screenshot).

      - `type: "coordinate"`

      - `x: number`

        Pixels from the left edge of the viewport.

        minimum: 0

      - `y: number`

        Pixels from the top edge of the viewport.

        minimum: 0

    - `BrowserRefTarget object`

      An element on the page, identified by a reference from a prior `read_page` or
      `find` result. References are scoped to the tab that produced them and become
      stale after navigation or a major re-render.

      - `type: "ref"`

      - `ref: string`

        An element reference (e.g. "ref_7") returned by a prior `read_page` or `find` result.

  - `modifiers: optional string or null`

    Optional modifier key chord to hold for the duration of this action (e.g. "shift", "ctrl+shift", "cmd+alt").

  - `tab_id: optional string or null`

    Tab to act on. Defaults to the active tab when omitted.

### Browser Middle Click Tool Use Block

- `BrowserMiddleClickToolUseBlock object`

  - `type: "tool_use"`

    default: tool_use

  - `id: string`

    pattern: ^[a-zA-Z0-9_-]+$

  - `caller: ToolUseCaller`

    Which party invoked the tool call: the model directly, or a server tool on its behalf.

    - `DirectCaller object`

      Tool invocation directly from the model.

      - `type: "direct"`

    - `ServerToolCaller object`

      Tool invocation generated by a server-side tool.

      - `type: "code_execution_20250825"`

      - `tool_id: string`

        pattern: ^srvtoolu_[a-zA-Z0-9_]+$

    - `ServerToolCaller20260120 object`

      - `type: "code_execution_20260120"`

      - `tool_id: string`

        pattern: ^srvtoolu_[a-zA-Z0-9_]+$

  - `input: BrowserMiddleClickInput`

    Middle-click at a viewport coordinate or on an element by reference.

    - `target: BrowserClickTarget`

      Where to act: either a viewport coordinate or an element reference.

      - `BrowserCoordinateTarget object`

        A point in the browser viewport, in viewport pixels (the same frame as a
        full-viewport screenshot).

        - `type: "coordinate"`

        - `x: number`

          Pixels from the left edge of the viewport.

          minimum: 0

        - `y: number`

          Pixels from the top edge of the viewport.

          minimum: 0

      - `BrowserRefTarget object`

        An element on the page, identified by a reference from a prior `read_page` or
        `find` result. References are scoped to the tab that produced them and become
        stale after navigation or a major re-render.

        - `type: "ref"`

        - `ref: string`

          An element reference (e.g. "ref_7") returned by a prior `read_page` or `find` result.

    - `modifiers: optional string or null`

      Optional modifier key chord to hold for the duration of this action (e.g. "shift", "ctrl+shift", "cmd+alt").

    - `tab_id: optional string or null`

      Tab to act on. Defaults to the active tab when omitted.

  - `name: "middle_click"`

  - `toolset_name: "browser"`

### Browser Mouse Move Config

- `BrowserMouseMoveConfig object`

  `mouse_move`'s config overrides.

  - `defer_loading: optional boolean or null`

    Defer loading for this member. Must resolve to the same value on every enabled member of the toolset.

  - `enabled: optional boolean or null`

    Whether this member is offered to the model. Default is per member, per the toolset's documentation. A member whose enabled resolves false is withheld from the served schema.

### Browser Mouse Move Input

- `BrowserMouseMoveInput object`

  Move the pointer to a viewport coordinate without clicking.

  - `target: BrowserCoordinateTarget`

    A point in the browser viewport, in viewport pixels (the same frame as a
    full-viewport screenshot).

    - `type: "coordinate"`

    - `x: number`

      Pixels from the left edge of the viewport.

      minimum: 0

    - `y: number`

      Pixels from the top edge of the viewport.

      minimum: 0

  - `tab_id: optional string or null`

    Tab to act on. Defaults to the active tab when omitted.

### Browser Mouse Move Tool Use Block

- `BrowserMouseMoveToolUseBlock object`

  - `type: "tool_use"`

    default: tool_use

  - `id: string`

    pattern: ^[a-zA-Z0-9_-]+$

  - `caller: ToolUseCaller`

    Which party invoked the tool call: the model directly, or a server tool on its behalf.

    - `DirectCaller object`

      Tool invocation directly from the model.

      - `type: "direct"`

    - `ServerToolCaller object`

      Tool invocation generated by a server-side tool.

      - `type: "code_execution_20250825"`

      - `tool_id: string`

        pattern: ^srvtoolu_[a-zA-Z0-9_]+$

    - `ServerToolCaller20260120 object`

      - `type: "code_execution_20260120"`

      - `tool_id: string`

        pattern: ^srvtoolu_[a-zA-Z0-9_]+$

  - `input: BrowserMouseMoveInput`

    Move the pointer to a viewport coordinate without clicking.

    - `target: BrowserCoordinateTarget`

      A point in the browser viewport, in viewport pixels (the same frame as a
      full-viewport screenshot).

      - `type: "coordinate"`

      - `x: number`

        Pixels from the left edge of the viewport.

        minimum: 0

      - `y: number`

        Pixels from the top edge of the viewport.

        minimum: 0

    - `tab_id: optional string or null`

      Tab to act on. Defaults to the active tab when omitted.

  - `name: "mouse_move"`

  - `toolset_name: "browser"`

### Browser Navigate Config

- `BrowserNavigateConfig object`

  `navigate`'s config overrides.

  - `defer_loading: optional boolean or null`

    Defer loading for this member. Must resolve to the same value on every enabled member of the toolset.

  - `enabled: optional boolean or null`

    Whether this member is offered to the model. Default is per member, per the toolset's documentation. A member whose enabled resolves false is withheld from the served schema.

### Browser Navigate Input

- `BrowserNavigateInput object`

  Navigate to a URL, or go back/forward/reload in history. The protocol may be
  omitted (defaults to https://).

  - `url: string`

    The URL to navigate to, or "back" / "forward" / "reload" for history navigation.

  - `tab_id: optional string or null`

    Tab to act on. Defaults to the active tab when omitted.

### Browser Navigate Tool Use Block

- `BrowserNavigateToolUseBlock object`

  - `type: "tool_use"`

    default: tool_use

  - `id: string`

    pattern: ^[a-zA-Z0-9_-]+$

  - `caller: ToolUseCaller`

    Which party invoked the tool call: the model directly, or a server tool on its behalf.

    - `DirectCaller object`

      Tool invocation directly from the model.

      - `type: "direct"`

    - `ServerToolCaller object`

      Tool invocation generated by a server-side tool.

      - `type: "code_execution_20250825"`

      - `tool_id: string`

        pattern: ^srvtoolu_[a-zA-Z0-9_]+$

    - `ServerToolCaller20260120 object`

      - `type: "code_execution_20260120"`

      - `tool_id: string`

        pattern: ^srvtoolu_[a-zA-Z0-9_]+$

  - `input: BrowserNavigateInput`

    Navigate to a URL, or go back/forward/reload in history. The protocol may be
    omitted (defaults to https://).

    - `url: string`

      The URL to navigate to, or "back" / "forward" / "reload" for history navigation.

    - `tab_id: optional string or null`

      Tab to act on. Defaults to the active tab when omitted.

  - `name: "navigate"`

  - `toolset_name: "browser"`

### Browser New Tab Config

- `BrowserNewTabConfig object`

  `new_tab`'s config overrides.

  - `defer_loading: optional boolean or null`

    Defer loading for this member. Must resolve to the same value on every enabled member of the toolset.

  - `enabled: optional boolean or null`

    Whether this member is offered to the model. Default is per member, per the toolset's documentation. A member whose enabled resolves false is withheld from the served schema.

### Browser New Tab Input

- `BrowserNewTabInput object`

  Open a new empty tab and return its tab_id.

### Browser New Tab Tool Use Block

- `BrowserNewTabToolUseBlock object`

  - `type: "tool_use"`

    default: tool_use

  - `id: string`

    pattern: ^[a-zA-Z0-9_-]+$

  - `caller: ToolUseCaller`

    Which party invoked the tool call: the model directly, or a server tool on its behalf.

    - `DirectCaller object`

      Tool invocation directly from the model.

      - `type: "direct"`

    - `ServerToolCaller object`

      Tool invocation generated by a server-side tool.

      - `type: "code_execution_20250825"`

      - `tool_id: string`

        pattern: ^srvtoolu_[a-zA-Z0-9_]+$

    - `ServerToolCaller20260120 object`

      - `type: "code_execution_20260120"`

      - `tool_id: string`

        pattern: ^srvtoolu_[a-zA-Z0-9_]+$

  - `input: BrowserNewTabInput`

    Open a new empty tab and return its tab_id.

  - `name: "new_tab"`

  - `toolset_name: "browser"`

### Browser Read Console Config

- `BrowserReadConsoleConfig object`

  `read_console`'s config overrides.

  - `defer_loading: optional boolean or null`

    Defer loading for this member. Must resolve to the same value on every enabled member of the toolset.

  - `enabled: optional boolean or null`

    Whether this member is offered to the model. Default is per member, per the toolset's documentation. A member whose enabled resolves false is withheld from the served schema.

### Browser Read Console Input

- `BrowserReadConsoleInput object`

  Return console output (log entries, errors, warnings) accumulated since the
  driver attached to the tab and since the last read, one line per entry. An empty
  result does not mean no traffic for a tab that predates attach.

  - `tab_id: optional string or null`

    Tab to act on. Defaults to the active tab when omitted.

### Browser Read Console Tool Use Block

- `BrowserReadConsoleToolUseBlock object`

  - `type: "tool_use"`

    default: tool_use

  - `id: string`

    pattern: ^[a-zA-Z0-9_-]+$

  - `caller: ToolUseCaller`

    Which party invoked the tool call: the model directly, or a server tool on its behalf.

    - `DirectCaller object`

      Tool invocation directly from the model.

      - `type: "direct"`

    - `ServerToolCaller object`

      Tool invocation generated by a server-side tool.

      - `type: "code_execution_20250825"`

      - `tool_id: string`

        pattern: ^srvtoolu_[a-zA-Z0-9_]+$

    - `ServerToolCaller20260120 object`

      - `type: "code_execution_20260120"`

      - `tool_id: string`

        pattern: ^srvtoolu_[a-zA-Z0-9_]+$

  - `input: BrowserReadConsoleInput`

    Return console output (log entries, errors, warnings) accumulated since the
    driver attached to the tab and since the last read, one line per entry. An empty
    result does not mean no traffic for a tab that predates attach.

    - `tab_id: optional string or null`

      Tab to act on. Defaults to the active tab when omitted.

  - `name: "read_console"`

  - `toolset_name: "browser"`

### Browser Read Network Config

- `BrowserReadNetworkConfig object`

  `read_network`'s config overrides.

  - `defer_loading: optional boolean or null`

    Defer loading for this member. Must resolve to the same value on every enabled member of the toolset.

  - `enabled: optional boolean or null`

    Whether this member is offered to the model. Default is per member, per the toolset's documentation. A member whose enabled resolves false is withheld from the served schema.

### Browser Read Network Input

- `BrowserReadNetworkInput object`

  Return the network requests (method, URL, status, MIME type, timing) recorded
  since the driver attached to the tab and since the last read, one line per entry.
  An empty result does not mean no traffic for a tab that predates attach.

  - `tab_id: optional string or null`

    Tab to act on. Defaults to the active tab when omitted.

### Browser Read Network Tool Use Block

- `BrowserReadNetworkToolUseBlock object`

  - `type: "tool_use"`

    default: tool_use

  - `id: string`

    pattern: ^[a-zA-Z0-9_-]+$

  - `caller: ToolUseCaller`

    Which party invoked the tool call: the model directly, or a server tool on its behalf.

    - `DirectCaller object`

      Tool invocation directly from the model.

      - `type: "direct"`

    - `ServerToolCaller object`

      Tool invocation generated by a server-side tool.

      - `type: "code_execution_20250825"`

      - `tool_id: string`

        pattern: ^srvtoolu_[a-zA-Z0-9_]+$

    - `ServerToolCaller20260120 object`

      - `type: "code_execution_20260120"`

      - `tool_id: string`

        pattern: ^srvtoolu_[a-zA-Z0-9_]+$

  - `input: BrowserReadNetworkInput`

    Return the network requests (method, URL, status, MIME type, timing) recorded
    since the driver attached to the tab and since the last read, one line per entry.
    An empty result does not mean no traffic for a tab that predates attach.

    - `tab_id: optional string or null`

      Tab to act on. Defaults to the active tab when omitted.

  - `name: "read_network"`

  - `toolset_name: "browser"`

### Browser Read Page Config

- `BrowserReadPageConfig object`

  `read_page`'s config overrides.

  - `defer_loading: optional boolean or null`

    Defer loading for this member. Must resolve to the same value on every enabled member of the toolset.

  - `enabled: optional boolean or null`

    Whether this member is offered to the model. Default is per member, per the toolset's documentation. A member whose enabled resolves false is withheld from the served schema.

### Browser Read Page Filter

- `BrowserReadPageFilter = "all" or "interactive"`

  - `"all"`

  - `"interactive"`

### Browser Read Page Input

- `BrowserReadPageInput object`

  Return a structured accessibility tree of the page (or the subtree rooted at
  `ref`), with element references like [ref_7] that can be used as targets on later
  actions. Output is capped at 50,000 characters — narrow with `ref` or a smaller
  `depth` when exceeded.

  - `depth: optional number or null`

    Maximum tree depth. Default 15.

    minimum: 1

  - `filter: optional BrowserReadPageFilter or null`

    Which elements to include. Omitted: every visible element. "interactive": interactive elements only. "all": additionally includes off-viewport elements.

    - `"all"`

    - `"interactive"`

  - `ref: optional string or null`

    Element reference to read a subtree from. Omit to read from the page root.

  - `tab_id: optional string or null`

    Tab to act on. Defaults to the active tab when omitted.

### Browser Read Page Tool Use Block

- `BrowserReadPageToolUseBlock object`

  - `type: "tool_use"`

    default: tool_use

  - `id: string`

    pattern: ^[a-zA-Z0-9_-]+$

  - `caller: ToolUseCaller`

    Which party invoked the tool call: the model directly, or a server tool on its behalf.

    - `DirectCaller object`

      Tool invocation directly from the model.

      - `type: "direct"`

    - `ServerToolCaller object`

      Tool invocation generated by a server-side tool.

      - `type: "code_execution_20250825"`

      - `tool_id: string`

        pattern: ^srvtoolu_[a-zA-Z0-9_]+$

    - `ServerToolCaller20260120 object`

      - `type: "code_execution_20260120"`

      - `tool_id: string`

        pattern: ^srvtoolu_[a-zA-Z0-9_]+$

  - `input: BrowserReadPageInput`

    Return a structured accessibility tree of the page (or the subtree rooted at
    `ref`), with element references like [ref_7] that can be used as targets on later
    actions. Output is capped at 50,000 characters — narrow with `ref` or a smaller
    `depth` when exceeded.

    - `depth: optional number or null`

      Maximum tree depth. Default 15.

      minimum: 1

    - `filter: optional BrowserReadPageFilter or null`

      Which elements to include. Omitted: every visible element. "interactive": interactive elements only. "all": additionally includes off-viewport elements.

      - `"all"`

      - `"interactive"`

    - `ref: optional string or null`

      Element reference to read a subtree from. Omit to read from the page root.

    - `tab_id: optional string or null`

      Tab to act on. Defaults to the active tab when omitted.

  - `name: "read_page"`

  - `toolset_name: "browser"`

### Browser Ref Target

- `BrowserRefTarget object`

  An element on the page, identified by a reference from a prior `read_page` or
  `find` result. References are scoped to the tab that produced them and become
  stale after navigation or a major re-render.

  - `type: "ref"`

  - `ref: string`

    An element reference (e.g. "ref_7") returned by a prior `read_page` or `find` result.

### Browser Right Click Config

- `BrowserRightClickConfig object`

  `right_click`'s config overrides.

  - `defer_loading: optional boolean or null`

    Defer loading for this member. Must resolve to the same value on every enabled member of the toolset.

  - `enabled: optional boolean or null`

    Whether this member is offered to the model. Default is per member, per the toolset's documentation. A member whose enabled resolves false is withheld from the served schema.

### Browser Right Click Input

- `BrowserRightClickInput object`

  Right-click at a viewport coordinate or on an element by reference.

  - `target: BrowserClickTarget`

    Where to act: either a viewport coordinate or an element reference.

    - `BrowserCoordinateTarget object`

      A point in the browser viewport, in viewport pixels (the same frame as a
      full-viewport screenshot).

      - `type: "coordinate"`

      - `x: number`

        Pixels from the left edge of the viewport.

        minimum: 0

      - `y: number`

        Pixels from the top edge of the viewport.

        minimum: 0

    - `BrowserRefTarget object`

      An element on the page, identified by a reference from a prior `read_page` or
      `find` result. References are scoped to the tab that produced them and become
      stale after navigation or a major re-render.

      - `type: "ref"`

      - `ref: string`

        An element reference (e.g. "ref_7") returned by a prior `read_page` or `find` result.

  - `modifiers: optional string or null`

    Optional modifier key chord to hold for the duration of this action (e.g. "shift", "ctrl+shift", "cmd+alt").

  - `tab_id: optional string or null`

    Tab to act on. Defaults to the active tab when omitted.

### Browser Right Click Tool Use Block

- `BrowserRightClickToolUseBlock object`

  - `type: "tool_use"`

    default: tool_use

  - `id: string`

    pattern: ^[a-zA-Z0-9_-]+$

  - `caller: ToolUseCaller`

    Which party invoked the tool call: the model directly, or a server tool on its behalf.

    - `DirectCaller object`

      Tool invocation directly from the model.

      - `type: "direct"`

    - `ServerToolCaller object`

      Tool invocation generated by a server-side tool.

      - `type: "code_execution_20250825"`

      - `tool_id: string`

        pattern: ^srvtoolu_[a-zA-Z0-9_]+$

    - `ServerToolCaller20260120 object`

      - `type: "code_execution_20260120"`

      - `tool_id: string`

        pattern: ^srvtoolu_[a-zA-Z0-9_]+$

  - `input: BrowserRightClickInput`

    Right-click at a viewport coordinate or on an element by reference.

    - `target: BrowserClickTarget`

      Where to act: either a viewport coordinate or an element reference.

      - `BrowserCoordinateTarget object`

        A point in the browser viewport, in viewport pixels (the same frame as a
        full-viewport screenshot).

        - `type: "coordinate"`

        - `x: number`

          Pixels from the left edge of the viewport.

          minimum: 0

        - `y: number`

          Pixels from the top edge of the viewport.

          minimum: 0

      - `BrowserRefTarget object`

        An element on the page, identified by a reference from a prior `read_page` or
        `find` result. References are scoped to the tab that produced them and become
        stale after navigation or a major re-render.

        - `type: "ref"`

        - `ref: string`

          An element reference (e.g. "ref_7") returned by a prior `read_page` or `find` result.

    - `modifiers: optional string or null`

      Optional modifier key chord to hold for the duration of this action (e.g. "shift", "ctrl+shift", "cmd+alt").

    - `tab_id: optional string or null`

      Tab to act on. Defaults to the active tab when omitted.

  - `name: "right_click"`

  - `toolset_name: "browser"`

### Browser Screenshot Config

- `BrowserScreenshotConfig object`

  `screenshot`'s config overrides.

  - `defer_loading: optional boolean or null`

    Defer loading for this member. Must resolve to the same value on every enabled member of the toolset.

  - `enabled: optional boolean or null`

    Whether this member is offered to the model. Default is per member, per the toolset's documentation. A member whose enabled resolves false is withheld from the served schema.

### Browser Screenshot Input

- `BrowserScreenshotInput object`

  Capture the current browser viewport.

  - `tab_id: optional string or null`

    Tab to act on. Defaults to the active tab when omitted.

### Browser Screenshot Tool Use Block

- `BrowserScreenshotToolUseBlock object`

  - `type: "tool_use"`

    default: tool_use

  - `id: string`

    pattern: ^[a-zA-Z0-9_-]+$

  - `caller: ToolUseCaller`

    Which party invoked the tool call: the model directly, or a server tool on its behalf.

    - `DirectCaller object`

      Tool invocation directly from the model.

      - `type: "direct"`

    - `ServerToolCaller object`

      Tool invocation generated by a server-side tool.

      - `type: "code_execution_20250825"`

      - `tool_id: string`

        pattern: ^srvtoolu_[a-zA-Z0-9_]+$

    - `ServerToolCaller20260120 object`

      - `type: "code_execution_20260120"`

      - `tool_id: string`

        pattern: ^srvtoolu_[a-zA-Z0-9_]+$

  - `input: BrowserScreenshotInput`

    Capture the current browser viewport.

    - `tab_id: optional string or null`

      Tab to act on. Defaults to the active tab when omitted.

  - `name: "screenshot"`

  - `toolset_name: "browser"`

### Browser Scroll Config

- `BrowserScrollConfig object`

  `scroll`'s config overrides.

  - `defer_loading: optional boolean or null`

    Defer loading for this member. Must resolve to the same value on every enabled member of the toolset.

  - `enabled: optional boolean or null`

    Whether this member is offered to the model. Default is per member, per the toolset's documentation. A member whose enabled resolves false is withheld from the served schema.

### Browser Scroll Direction

- `BrowserScrollDirection = "up" or "down" or "left" or "right"`

  - `"up"`

  - `"down"`

  - `"left"`

  - `"right"`

### Browser Scroll Input

- `BrowserScrollInput object`

  Scroll at a viewport position. `target` must be a coordinate target.

  - `scroll_direction: BrowserScrollDirection`

    - `"up"`

    - `"down"`

    - `"left"`

    - `"right"`

  - `target: BrowserCoordinateTarget`

    A point in the browser viewport, in viewport pixels (the same frame as a
    full-viewport screenshot).

    - `type: "coordinate"`

    - `x: number`

      Pixels from the left edge of the viewport.

      minimum: 0

    - `y: number`

      Pixels from the top edge of the viewport.

      minimum: 0

  - `scroll_amount: optional number or null`

    Scroll-wheel notches (1–10). Default 3.

    minimum: 1, maximum: 10

  - `tab_id: optional string or null`

    Tab to act on. Defaults to the active tab when omitted.

### Browser Scroll To Config

- `BrowserScrollToConfig object`

  `scroll_to`'s config overrides.

  - `defer_loading: optional boolean or null`

    Defer loading for this member. Must resolve to the same value on every enabled member of the toolset.

  - `enabled: optional boolean or null`

    Whether this member is offered to the model. Default is per member, per the toolset's documentation. A member whose enabled resolves false is withheld from the served schema.

### Browser Scroll To Input

- `BrowserScrollToInput object`

  Scroll an element into view.

  - `target: BrowserRefTarget`

    An element on the page, identified by a reference from a prior `read_page` or
    `find` result. References are scoped to the tab that produced them and become
    stale after navigation or a major re-render.

    - `type: "ref"`

    - `ref: string`

      An element reference (e.g. "ref_7") returned by a prior `read_page` or `find` result.

  - `tab_id: optional string or null`

    Tab to act on. Defaults to the active tab when omitted.

### Browser Scroll To Tool Use Block

- `BrowserScrollToToolUseBlock object`

  - `type: "tool_use"`

    default: tool_use

  - `id: string`

    pattern: ^[a-zA-Z0-9_-]+$

  - `caller: ToolUseCaller`

    Which party invoked the tool call: the model directly, or a server tool on its behalf.

    - `DirectCaller object`

      Tool invocation directly from the model.

      - `type: "direct"`

    - `ServerToolCaller object`

      Tool invocation generated by a server-side tool.

      - `type: "code_execution_20250825"`

      - `tool_id: string`

        pattern: ^srvtoolu_[a-zA-Z0-9_]+$

    - `ServerToolCaller20260120 object`

      - `type: "code_execution_20260120"`

      - `tool_id: string`

        pattern: ^srvtoolu_[a-zA-Z0-9_]+$

  - `input: BrowserScrollToInput`

    Scroll an element into view.

    - `target: BrowserRefTarget`

      An element on the page, identified by a reference from a prior `read_page` or
      `find` result. References are scoped to the tab that produced them and become
      stale after navigation or a major re-render.

      - `type: "ref"`

      - `ref: string`

        An element reference (e.g. "ref_7") returned by a prior `read_page` or `find` result.

    - `tab_id: optional string or null`

      Tab to act on. Defaults to the active tab when omitted.

  - `name: "scroll_to"`

  - `toolset_name: "browser"`

### Browser Scroll Tool Use Block

- `BrowserScrollToolUseBlock object`

  - `type: "tool_use"`

    default: tool_use

  - `id: string`

    pattern: ^[a-zA-Z0-9_-]+$

  - `caller: ToolUseCaller`

    Which party invoked the tool call: the model directly, or a server tool on its behalf.

    - `DirectCaller object`

      Tool invocation directly from the model.

      - `type: "direct"`

    - `ServerToolCaller object`

      Tool invocation generated by a server-side tool.

      - `type: "code_execution_20250825"`

      - `tool_id: string`

        pattern: ^srvtoolu_[a-zA-Z0-9_]+$

    - `ServerToolCaller20260120 object`

      - `type: "code_execution_20260120"`

      - `tool_id: string`

        pattern: ^srvtoolu_[a-zA-Z0-9_]+$

  - `input: BrowserScrollInput`

    Scroll at a viewport position. `target` must be a coordinate target.

    - `scroll_direction: BrowserScrollDirection`

      - `"up"`

      - `"down"`

      - `"left"`

      - `"right"`

    - `target: BrowserCoordinateTarget`

      A point in the browser viewport, in viewport pixels (the same frame as a
      full-viewport screenshot).

      - `type: "coordinate"`

      - `x: number`

        Pixels from the left edge of the viewport.

        minimum: 0

      - `y: number`

        Pixels from the top edge of the viewport.

        minimum: 0

    - `scroll_amount: optional number or null`

      Scroll-wheel notches (1–10). Default 3.

      minimum: 1, maximum: 10

    - `tab_id: optional string or null`

      Tab to act on. Defaults to the active tab when omitted.

  - `name: "scroll"`

  - `toolset_name: "browser"`

### Browser State Block Param

- `BrowserStateBlockParam object`

  The caller's browser state after a browser toolset member call —
  the full inventory of open tabs, which tab is active, and any side
  effects (tabs opened, download state changes) the call produced.

  At most one per `tool_result`, only on a non-error result answering a
  browser toolset member `tool_use`. The server renders the
  model-visible text from it; the model never sees the raw fields.

  - `type: "browser_state"`

  - `tabs: array of BrowserStateTabEntry`

    All tabs open in the browser after this call — the full inventory, not a delta. May be empty. Whenever non-empty, exactly one entry carries `active: true`.

    maxItems: 100

    - `tab_id: string`

      The caller-assigned identifier for this tab, unique within the inventory.

      minLength: 1, maxLength: 4096, pattern: ^[^\x00-\x1f\x7f-\x9f\u2028\u2029]*$

    - `title: string`

      The title of the page the tab is showing. May be empty.

      maxLength: 4096, pattern: ^[^\x00-\x1f\x7f-\x9f\u2028\u2029]*$

    - `url: string`

      The URL of the page the tab is showing. May be empty.

      maxLength: 4096, pattern: ^[^\x00-\x1f\x7f-\x9f\u2028\u2029]*$

    - `active: optional boolean`

      Whether this tab is the active tab after this call. Whenever `tabs` is non-empty, exactly one entry is marked `active: true`.

  - `cache_control: optional CacheControlEphemeral or null`

    Create a cache control breakpoint at this content block.

    - `type: "ephemeral"`

    - `ttl: optional "5m" or "1h"`

      The time-to-live for the cache control breakpoint.

      This may be one the following values:

      - `5m`: 5 minutes
      - `1h`: 1 hour

      Defaults to `5m`. See [prompt caching pricing](https://platform.claude.com/docs/en/build-with-claude/prompt-caching?sdk=http) for details.

      - `"5m"`

      - `"1h"`

  - `state_changes: optional array of BrowserStateChange or null`

    Tabs opened and download state changes during this call. "Nothing to report" is expressed by omitting the field, never by an empty list.

    minItems: 1, maxItems: 200

    - `BrowserStateChangeTabOpened object`

      A tab this call's execution opened that remains open at its end —
      the creation delta of the `tabs` inventory, not an event log.

      Carries only the `tab_id`; the tab's `title` and `url` live on its
      `tabs` entry, which must include the same `tab_id`. A tab opened
      during a failed call gets no deferred `tab_opened`; it simply appears
      in the next result's `tabs` inventory.

      - `type: "tab_opened"`

      - `tab_id: string`

        The `tab_id` of the opened tab, present in `tabs`.

        minLength: 1, maxLength: 4096, pattern: ^[^\x00-\x1f\x7f-\x9f\u2028\u2029]*$

    - `BrowserStateChangeDownloadStarted object`

      A file download that started during this call.

      - `type: "download_started"`

      - `download_id: string`

        The caller-assigned identifier for this download, stable across the state changes reporting it.

        minLength: 1, maxLength: 4096, pattern: ^[^\x00-\x1f\x7f-\x9f\u2028\u2029]*$

      - `url: string`

        The final post-redirect URL the download was served from.

        maxLength: 4096, pattern: ^[^\x00-\x1f\x7f-\x9f\u2028\u2029]*$

    - `BrowserStateChangeDownloadCompleted object`

      A file download that finished during this call, reported with the
      same `download_id` as its `download_started` — or without a prior
      `download_started`, when the download finished during the call that
      started it (at most one state change per `download_id` per result).

      - `type: "download_completed"`

      - `download_id: string`

        The caller-assigned identifier for this download, stable across the state changes reporting it.

        minLength: 1, maxLength: 4096, pattern: ^[^\x00-\x1f\x7f-\x9f\u2028\u2029]*$

      - `url: string`

        The final post-redirect URL the download was served from.

        maxLength: 4096, pattern: ^[^\x00-\x1f\x7f-\x9f\u2028\u2029]*$

      - `path: optional string or null`

        Where the executor saved the file, on the executor's filesystem. Only included when another tool in the same environment can read the file at that path.

        maxLength: 4096, pattern: ^[^\x00-\x1f\x7f-\x9f\u2028\u2029]*$

      - `size_bytes: optional number or null`

        The completed download's size.

        minimum: 0

    - `BrowserStateChangeDownloadFailed object`

      A file download that failed — or was cancelled — during this call.

      - `type: "download_failed"`

      - `download_id: string`

        The caller-assigned identifier for this download, stable across the state changes reporting it.

        minLength: 1, maxLength: 4096, pattern: ^[^\x00-\x1f\x7f-\x9f\u2028\u2029]*$

      - `url: string`

        The final post-redirect URL the download was served from.

        maxLength: 4096, pattern: ^[^\x00-\x1f\x7f-\x9f\u2028\u2029]*$

      - `error: optional string or null`

        The failure or cancellation detail, when known.

        maxLength: 4096, pattern: ^[^\x00-\x1f\x7f-\x9f\u2028\u2029]*$

### Browser State Change

- `BrowserStateChange = BrowserStateChangeTabOpened or BrowserStateChangeDownloadStarted or BrowserStateChangeDownloadCompleted or BrowserStateChangeDownloadFailed`

  - `BrowserStateChangeTabOpened object`

    A tab this call's execution opened that remains open at its end —
    the creation delta of the `tabs` inventory, not an event log.

    Carries only the `tab_id`; the tab's `title` and `url` live on its
    `tabs` entry, which must include the same `tab_id`. A tab opened
    during a failed call gets no deferred `tab_opened`; it simply appears
    in the next result's `tabs` inventory.

    - `type: "tab_opened"`

    - `tab_id: string`

      The `tab_id` of the opened tab, present in `tabs`.

      minLength: 1, maxLength: 4096, pattern: ^[^\x00-\x1f\x7f-\x9f\u2028\u2029]*$

  - `BrowserStateChangeDownloadStarted object`

    A file download that started during this call.

    - `type: "download_started"`

    - `download_id: string`

      The caller-assigned identifier for this download, stable across the state changes reporting it.

      minLength: 1, maxLength: 4096, pattern: ^[^\x00-\x1f\x7f-\x9f\u2028\u2029]*$

    - `url: string`

      The final post-redirect URL the download was served from.

      maxLength: 4096, pattern: ^[^\x00-\x1f\x7f-\x9f\u2028\u2029]*$

  - `BrowserStateChangeDownloadCompleted object`

    A file download that finished during this call, reported with the
    same `download_id` as its `download_started` — or without a prior
    `download_started`, when the download finished during the call that
    started it (at most one state change per `download_id` per result).

    - `type: "download_completed"`

    - `download_id: string`

      The caller-assigned identifier for this download, stable across the state changes reporting it.

      minLength: 1, maxLength: 4096, pattern: ^[^\x00-\x1f\x7f-\x9f\u2028\u2029]*$

    - `url: string`

      The final post-redirect URL the download was served from.

      maxLength: 4096, pattern: ^[^\x00-\x1f\x7f-\x9f\u2028\u2029]*$

    - `path: optional string or null`

      Where the executor saved the file, on the executor's filesystem. Only included when another tool in the same environment can read the file at that path.

      maxLength: 4096, pattern: ^[^\x00-\x1f\x7f-\x9f\u2028\u2029]*$

    - `size_bytes: optional number or null`

      The completed download's size.

      minimum: 0

  - `BrowserStateChangeDownloadFailed object`

    A file download that failed — or was cancelled — during this call.

    - `type: "download_failed"`

    - `download_id: string`

      The caller-assigned identifier for this download, stable across the state changes reporting it.

      minLength: 1, maxLength: 4096, pattern: ^[^\x00-\x1f\x7f-\x9f\u2028\u2029]*$

    - `url: string`

      The final post-redirect URL the download was served from.

      maxLength: 4096, pattern: ^[^\x00-\x1f\x7f-\x9f\u2028\u2029]*$

    - `error: optional string or null`

      The failure or cancellation detail, when known.

      maxLength: 4096, pattern: ^[^\x00-\x1f\x7f-\x9f\u2028\u2029]*$

### Browser State Change Download Completed

- `BrowserStateChangeDownloadCompleted object`

  A file download that finished during this call, reported with the
  same `download_id` as its `download_started` — or without a prior
  `download_started`, when the download finished during the call that
  started it (at most one state change per `download_id` per result).

  - `type: "download_completed"`

  - `download_id: string`

    The caller-assigned identifier for this download, stable across the state changes reporting it.

    minLength: 1, maxLength: 4096, pattern: ^[^\x00-\x1f\x7f-\x9f\u2028\u2029]*$

  - `url: string`

    The final post-redirect URL the download was served from.

    maxLength: 4096, pattern: ^[^\x00-\x1f\x7f-\x9f\u2028\u2029]*$

  - `path: optional string or null`

    Where the executor saved the file, on the executor's filesystem. Only included when another tool in the same environment can read the file at that path.

    maxLength: 4096, pattern: ^[^\x00-\x1f\x7f-\x9f\u2028\u2029]*$

  - `size_bytes: optional number or null`

    The completed download's size.

    minimum: 0

### Browser State Change Download Failed

- `BrowserStateChangeDownloadFailed object`

  A file download that failed — or was cancelled — during this call.

  - `type: "download_failed"`

  - `download_id: string`

    The caller-assigned identifier for this download, stable across the state changes reporting it.

    minLength: 1, maxLength: 4096, pattern: ^[^\x00-\x1f\x7f-\x9f\u2028\u2029]*$

  - `url: string`

    The final post-redirect URL the download was served from.

    maxLength: 4096, pattern: ^[^\x00-\x1f\x7f-\x9f\u2028\u2029]*$

  - `error: optional string or null`

    The failure or cancellation detail, when known.

    maxLength: 4096, pattern: ^[^\x00-\x1f\x7f-\x9f\u2028\u2029]*$

### Browser State Change Download Started

- `BrowserStateChangeDownloadStarted object`

  A file download that started during this call.

  - `type: "download_started"`

  - `download_id: string`

    The caller-assigned identifier for this download, stable across the state changes reporting it.

    minLength: 1, maxLength: 4096, pattern: ^[^\x00-\x1f\x7f-\x9f\u2028\u2029]*$

  - `url: string`

    The final post-redirect URL the download was served from.

    maxLength: 4096, pattern: ^[^\x00-\x1f\x7f-\x9f\u2028\u2029]*$

### Browser State Change Tab Opened

- `BrowserStateChangeTabOpened object`

  A tab this call's execution opened that remains open at its end —
  the creation delta of the `tabs` inventory, not an event log.

  Carries only the `tab_id`; the tab's `title` and `url` live on its
  `tabs` entry, which must include the same `tab_id`. A tab opened
  during a failed call gets no deferred `tab_opened`; it simply appears
  in the next result's `tabs` inventory.

  - `type: "tab_opened"`

  - `tab_id: string`

    The `tab_id` of the opened tab, present in `tabs`.

    minLength: 1, maxLength: 4096, pattern: ^[^\x00-\x1f\x7f-\x9f\u2028\u2029]*$

### Browser State Tab Entry

- `BrowserStateTabEntry object`

  One open browser tab reported in a `browser_state` block's `tabs`
  inventory.

  `tab_id` is the caller-assigned identifier for the tab; `title` and
  `url` describe the page the tab is currently showing and may be empty
  strings (a blank tab legitimately has both empty). `active` marks the
  tab that is active after this call; whenever `tabs` is non-empty,
  exactly one entry is marked.

  - `tab_id: string`

    The caller-assigned identifier for this tab, unique within the inventory.

    minLength: 1, maxLength: 4096, pattern: ^[^\x00-\x1f\x7f-\x9f\u2028\u2029]*$

  - `title: string`

    The title of the page the tab is showing. May be empty.

    maxLength: 4096, pattern: ^[^\x00-\x1f\x7f-\x9f\u2028\u2029]*$

  - `url: string`

    The URL of the page the tab is showing. May be empty.

    maxLength: 4096, pattern: ^[^\x00-\x1f\x7f-\x9f\u2028\u2029]*$

  - `active: optional boolean`

    Whether this tab is the active tab after this call. Whenever `tabs` is non-empty, exactly one entry is marked `active: true`.

### Browser Switch Tab Config

- `BrowserSwitchTabConfig object`

  `switch_tab`'s config overrides.

  - `defer_loading: optional boolean or null`

    Defer loading for this member. Must resolve to the same value on every enabled member of the toolset.

  - `enabled: optional boolean or null`

    Whether this member is offered to the model. Default is per member, per the toolset's documentation. A member whose enabled resolves false is withheld from the served schema.

### Browser Switch Tab Input

- `BrowserSwitchTabInput object`

  Make the tab with the given tab_id the active tab — the tab that actions without
  a tab_id apply to.

  - `tab_id: string`

    The tab to switch to.

### Browser Switch Tab Tool Use Block

- `BrowserSwitchTabToolUseBlock object`

  - `type: "tool_use"`

    default: tool_use

  - `id: string`

    pattern: ^[a-zA-Z0-9_-]+$

  - `caller: ToolUseCaller`

    Which party invoked the tool call: the model directly, or a server tool on its behalf.

    - `DirectCaller object`

      Tool invocation directly from the model.

      - `type: "direct"`

    - `ServerToolCaller object`

      Tool invocation generated by a server-side tool.

      - `type: "code_execution_20250825"`

      - `tool_id: string`

        pattern: ^srvtoolu_[a-zA-Z0-9_]+$

    - `ServerToolCaller20260120 object`

      - `type: "code_execution_20260120"`

      - `tool_id: string`

        pattern: ^srvtoolu_[a-zA-Z0-9_]+$

  - `input: BrowserSwitchTabInput`

    Make the tab with the given tab_id the active tab — the tab that actions without
    a tab_id apply to.

    - `tab_id: string`

      The tab to switch to.

  - `name: "switch_tab"`

  - `toolset_name: "browser"`

### Browser Tool Use Block

- `BrowserToolUseBlock = BrowserNavigateToolUseBlock or BrowserListTabsToolUseBlock or BrowserNewTabToolUseBlock or 28 more`

  - `BrowserNavigateToolUseBlock object`

    - `type: "tool_use"`

      default: tool_use

    - `id: string`

      pattern: ^[a-zA-Z0-9_-]+$

    - `caller: ToolUseCaller`

      Which party invoked the tool call: the model directly, or a server tool on its behalf.

      - `DirectCaller object`

        Tool invocation directly from the model.

        - `type: "direct"`

      - `ServerToolCaller object`

        Tool invocation generated by a server-side tool.

        - `type: "code_execution_20250825"`

        - `tool_id: string`

          pattern: ^srvtoolu_[a-zA-Z0-9_]+$

      - `ServerToolCaller20260120 object`

        - `type: "code_execution_20260120"`

        - `tool_id: string`

          pattern: ^srvtoolu_[a-zA-Z0-9_]+$

    - `input: BrowserNavigateInput`

      Navigate to a URL, or go back/forward/reload in history. The protocol may be
      omitted (defaults to https://).

      - `url: string`

        The URL to navigate to, or "back" / "forward" / "reload" for history navigation.

      - `tab_id: optional string or null`

        Tab to act on. Defaults to the active tab when omitted.

    - `name: "navigate"`

    - `toolset_name: "browser"`

  - `BrowserListTabsToolUseBlock object`

    - `type: "tool_use"`

      default: tool_use

    - `id: string`

      pattern: ^[a-zA-Z0-9_-]+$

    - `caller: ToolUseCaller`

      Which party invoked the tool call: the model directly, or a server tool on its behalf.

    - `input: BrowserListTabsInput`

      List all open tabs with each tab's tab_id, title, and URL.

    - `name: "list_tabs"`

    - `toolset_name: "browser"`

  - `BrowserNewTabToolUseBlock object`

    - `type: "tool_use"`

      default: tool_use

    - `id: string`

      pattern: ^[a-zA-Z0-9_-]+$

    - `caller: ToolUseCaller`

      Which party invoked the tool call: the model directly, or a server tool on its behalf.

    - `input: BrowserNewTabInput`

      Open a new empty tab and return its tab_id.

    - `name: "new_tab"`

    - `toolset_name: "browser"`

  - `BrowserSwitchTabToolUseBlock object`

    - `type: "tool_use"`

      default: tool_use

    - `id: string`

      pattern: ^[a-zA-Z0-9_-]+$

    - `caller: ToolUseCaller`

      Which party invoked the tool call: the model directly, or a server tool on its behalf.

    - `input: BrowserSwitchTabInput`

      Make the tab with the given tab_id the active tab — the tab that actions without
      a tab_id apply to.

      - `tab_id: string`

        The tab to switch to.

    - `name: "switch_tab"`

    - `toolset_name: "browser"`

  - `BrowserCloseTabToolUseBlock object`

    - `type: "tool_use"`

      default: tool_use

    - `id: string`

      pattern: ^[a-zA-Z0-9_-]+$

    - `caller: ToolUseCaller`

      Which party invoked the tool call: the model directly, or a server tool on its behalf.

    - `input: BrowserCloseTabInput`

      Close the tab with the given tab_id.

      - `tab_id: string`

        The tab to close.

    - `name: "close_tab"`

    - `toolset_name: "browser"`

  - `BrowserReadPageToolUseBlock object`

    - `type: "tool_use"`

      default: tool_use

    - `id: string`

      pattern: ^[a-zA-Z0-9_-]+$

    - `caller: ToolUseCaller`

      Which party invoked the tool call: the model directly, or a server tool on its behalf.

    - `input: BrowserReadPageInput`

      Return a structured accessibility tree of the page (or the subtree rooted at
      `ref`), with element references like [ref_7] that can be used as targets on later
      actions. Output is capped at 50,000 characters — narrow with `ref` or a smaller
      `depth` when exceeded.

      - `depth: optional number or null`

        Maximum tree depth. Default 15.

        minimum: 1

      - `filter: optional BrowserReadPageFilter or null`

        Which elements to include. Omitted: every visible element. "interactive": interactive elements only. "all": additionally includes off-viewport elements.

        - `"all"`

        - `"interactive"`

      - `ref: optional string or null`

        Element reference to read a subtree from. Omit to read from the page root.

      - `tab_id: optional string or null`

        Tab to act on. Defaults to the active tab when omitted.

    - `name: "read_page"`

    - `toolset_name: "browser"`

  - `BrowserGetPageTextToolUseBlock object`

    - `type: "tool_use"`

      default: tool_use

    - `id: string`

      pattern: ^[a-zA-Z0-9_-]+$

    - `caller: ToolUseCaller`

      Which party invoked the tool call: the model directly, or a server tool on its behalf.

    - `input: BrowserGetPageTextInput`

      Return the page's visible text content as plain text, prioritizing article
      content. Suited to articles, documentation, and other text-heavy pages.

      - `tab_id: optional string or null`

        Tab to act on. Defaults to the active tab when omitted.

    - `name: "get_page_text"`

    - `toolset_name: "browser"`

  - `BrowserReadConsoleToolUseBlock object`

    - `type: "tool_use"`

      default: tool_use

    - `id: string`

      pattern: ^[a-zA-Z0-9_-]+$

    - `caller: ToolUseCaller`

      Which party invoked the tool call: the model directly, or a server tool on its behalf.

    - `input: BrowserReadConsoleInput`

      Return console output (log entries, errors, warnings) accumulated since the
      driver attached to the tab and since the last read, one line per entry. An empty
      result does not mean no traffic for a tab that predates attach.

      - `tab_id: optional string or null`

        Tab to act on. Defaults to the active tab when omitted.

    - `name: "read_console"`

    - `toolset_name: "browser"`

  - `BrowserReadNetworkToolUseBlock object`

    - `type: "tool_use"`

      default: tool_use

    - `id: string`

      pattern: ^[a-zA-Z0-9_-]+$

    - `caller: ToolUseCaller`

      Which party invoked the tool call: the model directly, or a server tool on its behalf.

    - `input: BrowserReadNetworkInput`

      Return the network requests (method, URL, status, MIME type, timing) recorded
      since the driver attached to the tab and since the last read, one line per entry.
      An empty result does not mean no traffic for a tab that predates attach.

      - `tab_id: optional string or null`

        Tab to act on. Defaults to the active tab when omitted.

    - `name: "read_network"`

    - `toolset_name: "browser"`

  - `BrowserFindToolUseBlock object`

    - `type: "tool_use"`

      default: tool_use

    - `id: string`

      pattern: ^[a-zA-Z0-9_-]+$

    - `caller: ToolUseCaller`

      Which party invoked the tool call: the model directly, or a server tool on its behalf.

    - `input: BrowserFindInput`

      Find elements matching a natural-language description (e.g. "search bar", "add to
      cart button") and return up to 20 matches with element references.

      - `query: string`

        Natural-language description of the element(s) to find.

      - `tab_id: optional string or null`

        Tab to act on. Defaults to the active tab when omitted.

    - `name: "find"`

    - `toolset_name: "browser"`

  - `BrowserFormInputToolUseBlock object`

    - `type: "tool_use"`

      default: tool_use

    - `id: string`

      pattern: ^[a-zA-Z0-9_-]+$

    - `caller: ToolUseCaller`

      Which party invoked the tool call: the model directly, or a server tool on its behalf.

    - `input: BrowserFormInputInput`

      Set the value of a form element (input, textarea, select, checkbox). Use a
      boolean for checkboxes, an option value or text for selects.

      - `target: BrowserRefTarget`

        An element on the page, identified by a reference from a prior `read_page` or
        `find` result. References are scoped to the tab that produced them and become
        stale after navigation or a major re-render.

        - `type: "ref"`

        - `ref: string`

          An element reference (e.g. "ref_7") returned by a prior `read_page` or `find` result.

      - `value: BrowserFormInputValue`

        The value to set.

        - `string`

        - `number`

        - `boolean`

      - `tab_id: optional string or null`

        Tab to act on. Defaults to the active tab when omitted.

    - `name: "form_input"`

    - `toolset_name: "browser"`

  - `BrowserFileUploadToolUseBlock object`

    - `type: "tool_use"`

      default: tool_use

    - `id: string`

      pattern: ^[a-zA-Z0-9_-]+$

    - `caller: ToolUseCaller`

      Which party invoked the tool call: the model directly, or a server tool on its behalf.

    - `input: BrowserFileUploadInput`

      Set the value of a file-input element to one or more files. The target must be an
      element reference; at least one of paths or document_ids is required.

      - `target: BrowserRefTarget`

        An element on the page, identified by a reference from a prior `read_page` or
        `find` result. References are scoped to the tab that produced them and become
        stale after navigation or a major re-render.

      - `document_ids: optional array of string or null`

        References to files the harness has staged, for deployments where the browser executor cannot read the caller's filesystem.

        minItems: 1

      - `paths: optional array of string or null`

        File paths on the browser executor's filesystem.

        minItems: 1

      - `tab_id: optional string or null`

        Tab to act on. Defaults to the active tab when omitted.

    - `name: "file_upload"`

    - `toolset_name: "browser"`

  - `BrowserScrollToToolUseBlock object`

    - `type: "tool_use"`

      default: tool_use

    - `id: string`

      pattern: ^[a-zA-Z0-9_-]+$

    - `caller: ToolUseCaller`

      Which party invoked the tool call: the model directly, or a server tool on its behalf.

    - `input: BrowserScrollToInput`

      Scroll an element into view.

      - `target: BrowserRefTarget`

        An element on the page, identified by a reference from a prior `read_page` or
        `find` result. References are scoped to the tab that produced them and become
        stale after navigation or a major re-render.

      - `tab_id: optional string or null`

        Tab to act on. Defaults to the active tab when omitted.

    - `name: "scroll_to"`

    - `toolset_name: "browser"`

  - `BrowserScreenshotToolUseBlock object`

    - `type: "tool_use"`

      default: tool_use

    - `id: string`

      pattern: ^[a-zA-Z0-9_-]+$

    - `caller: ToolUseCaller`

      Which party invoked the tool call: the model directly, or a server tool on its behalf.

    - `input: BrowserScreenshotInput`

      Capture the current browser viewport.

      - `tab_id: optional string or null`

        Tab to act on. Defaults to the active tab when omitted.

    - `name: "screenshot"`

    - `toolset_name: "browser"`

  - `BrowserZoomToolUseBlock object`

    - `type: "tool_use"`

      default: tool_use

    - `id: string`

      pattern: ^[a-zA-Z0-9_-]+$

    - `caller: ToolUseCaller`

      Which party invoked the tool call: the model directly, or a server tool on its behalf.

    - `input: BrowserZoomInput`

      Return a cropped screenshot of the given viewport region, scaled up for closer
      inspection — useful for small icons, buttons, or text. Coordinates are in the
      same viewport-pixel space as a full screenshot.

      - `region: array of number`

        [x0, y0, x1, y1] in viewport pixels.

        minItems: 4, maxItems: 4

      - `tab_id: optional string or null`

        Tab to act on. Defaults to the active tab when omitted.

    - `name: "zoom"`

    - `toolset_name: "browser"`

  - `BrowserLeftClickToolUseBlock object`

    - `type: "tool_use"`

      default: tool_use

    - `id: string`

      pattern: ^[a-zA-Z0-9_-]+$

    - `caller: ToolUseCaller`

      Which party invoked the tool call: the model directly, or a server tool on its behalf.

    - `input: BrowserLeftClickInput`

      Left-click at a viewport coordinate or on an element by reference.

      - `target: BrowserClickTarget`

        Where to act: either a viewport coordinate or an element reference.

        - `BrowserCoordinateTarget object`

          A point in the browser viewport, in viewport pixels (the same frame as a
          full-viewport screenshot).

          - `type: "coordinate"`

          - `x: number`

            Pixels from the left edge of the viewport.

            minimum: 0

          - `y: number`

            Pixels from the top edge of the viewport.

            minimum: 0

        - `BrowserRefTarget object`

          An element on the page, identified by a reference from a prior `read_page` or
          `find` result. References are scoped to the tab that produced them and become
          stale after navigation or a major re-render.

      - `modifiers: optional string or null`

        Optional modifier key chord to hold for the duration of this action (e.g. "shift", "ctrl+shift", "cmd+alt").

      - `tab_id: optional string or null`

        Tab to act on. Defaults to the active tab when omitted.

    - `name: "left_click"`

    - `toolset_name: "browser"`

  - `BrowserRightClickToolUseBlock object`

    - `type: "tool_use"`

      default: tool_use

    - `id: string`

      pattern: ^[a-zA-Z0-9_-]+$

    - `caller: ToolUseCaller`

      Which party invoked the tool call: the model directly, or a server tool on its behalf.

    - `input: BrowserRightClickInput`

      Right-click at a viewport coordinate or on an element by reference.

      - `target: BrowserClickTarget`

        Where to act: either a viewport coordinate or an element reference.

      - `modifiers: optional string or null`

        Optional modifier key chord to hold for the duration of this action (e.g. "shift", "ctrl+shift", "cmd+alt").

      - `tab_id: optional string or null`

        Tab to act on. Defaults to the active tab when omitted.

    - `name: "right_click"`

    - `toolset_name: "browser"`

  - `BrowserMiddleClickToolUseBlock object`

    - `type: "tool_use"`

      default: tool_use

    - `id: string`

      pattern: ^[a-zA-Z0-9_-]+$

    - `caller: ToolUseCaller`

      Which party invoked the tool call: the model directly, or a server tool on its behalf.

    - `input: BrowserMiddleClickInput`

      Middle-click at a viewport coordinate or on an element by reference.

      - `target: BrowserClickTarget`

        Where to act: either a viewport coordinate or an element reference.

      - `modifiers: optional string or null`

        Optional modifier key chord to hold for the duration of this action (e.g. "shift", "ctrl+shift", "cmd+alt").

      - `tab_id: optional string or null`

        Tab to act on. Defaults to the active tab when omitted.

    - `name: "middle_click"`

    - `toolset_name: "browser"`

  - `BrowserDoubleClickToolUseBlock object`

    - `type: "tool_use"`

      default: tool_use

    - `id: string`

      pattern: ^[a-zA-Z0-9_-]+$

    - `caller: ToolUseCaller`

      Which party invoked the tool call: the model directly, or a server tool on its behalf.

    - `input: BrowserDoubleClickInput`

      Double left-click at a viewport coordinate or on an element by reference.

      - `target: BrowserClickTarget`

        Where to act: either a viewport coordinate or an element reference.

      - `modifiers: optional string or null`

        Optional modifier key chord to hold for the duration of this action (e.g. "shift", "ctrl+shift", "cmd+alt").

      - `tab_id: optional string or null`

        Tab to act on. Defaults to the active tab when omitted.

    - `name: "double_click"`

    - `toolset_name: "browser"`

  - `BrowserTripleClickToolUseBlock object`

    - `type: "tool_use"`

      default: tool_use

    - `id: string`

      pattern: ^[a-zA-Z0-9_-]+$

    - `caller: ToolUseCaller`

      Which party invoked the tool call: the model directly, or a server tool on its behalf.

    - `input: BrowserTripleClickInput`

      Triple left-click at a viewport coordinate or on an element by reference
      (typically selects a line or paragraph).

      - `target: BrowserClickTarget`

        Where to act: either a viewport coordinate or an element reference.

      - `modifiers: optional string or null`

        Optional modifier key chord to hold for the duration of this action (e.g. "shift", "ctrl+shift", "cmd+alt").

      - `tab_id: optional string or null`

        Tab to act on. Defaults to the active tab when omitted.

    - `name: "triple_click"`

    - `toolset_name: "browser"`

  - `BrowserHoverToolUseBlock object`

    - `type: "tool_use"`

      default: tool_use

    - `id: string`

      pattern: ^[a-zA-Z0-9_-]+$

    - `caller: ToolUseCaller`

      Which party invoked the tool call: the model directly, or a server tool on its behalf.

    - `input: BrowserHoverInput`

      Move the cursor to a coordinate or element without clicking.

      - `target: BrowserClickTarget`

        Where to act: either a viewport coordinate or an element reference.

      - `tab_id: optional string or null`

        Tab to act on. Defaults to the active tab when omitted.

    - `name: "hover"`

    - `toolset_name: "browser"`

  - `BrowserLeftClickDragToolUseBlock object`

    - `type: "tool_use"`

      default: tool_use

    - `id: string`

      pattern: ^[a-zA-Z0-9_-]+$

    - `caller: ToolUseCaller`

      Which party invoked the tool call: the model directly, or a server tool on its behalf.

    - `input: BrowserLeftClickDragInput`

      Press at `from`, drag to `target`, release. Both must be coordinate targets.

      - `from: BrowserCoordinateTarget`

        A point in the browser viewport, in viewport pixels (the same frame as a
        full-viewport screenshot).

      - `target: BrowserCoordinateTarget`

        A point in the browser viewport, in viewport pixels (the same frame as a
        full-viewport screenshot).

      - `tab_id: optional string or null`

        Tab to act on. Defaults to the active tab when omitted.

    - `name: "left_click_drag"`

    - `toolset_name: "browser"`

  - `BrowserLeftMouseDownToolUseBlock object`

    - `type: "tool_use"`

      default: tool_use

    - `id: string`

      pattern: ^[a-zA-Z0-9_-]+$

    - `caller: ToolUseCaller`

      Which party invoked the tool call: the model directly, or a server tool on its behalf.

    - `input: BrowserLeftMouseDownInput`

      Press and hold the left mouse button at a viewport coordinate. Pair with
      left_mouse_up to perform a custom drag.

      - `target: BrowserCoordinateTarget`

        A point in the browser viewport, in viewport pixels (the same frame as a
        full-viewport screenshot).

      - `tab_id: optional string or null`

        Tab to act on. Defaults to the active tab when omitted.

    - `name: "left_mouse_down"`

    - `toolset_name: "browser"`

  - `BrowserLeftMouseUpToolUseBlock object`

    - `type: "tool_use"`

      default: tool_use

    - `id: string`

      pattern: ^[a-zA-Z0-9_-]+$

    - `caller: ToolUseCaller`

      Which party invoked the tool call: the model directly, or a server tool on its behalf.

    - `input: BrowserLeftMouseUpInput`

      Release the left mouse button at a viewport coordinate.

      - `target: BrowserCoordinateTarget`

        A point in the browser viewport, in viewport pixels (the same frame as a
        full-viewport screenshot).

      - `tab_id: optional string or null`

        Tab to act on. Defaults to the active tab when omitted.

    - `name: "left_mouse_up"`

    - `toolset_name: "browser"`

  - `BrowserMouseMoveToolUseBlock object`

    - `type: "tool_use"`

      default: tool_use

    - `id: string`

      pattern: ^[a-zA-Z0-9_-]+$

    - `caller: ToolUseCaller`

      Which party invoked the tool call: the model directly, or a server tool on its behalf.

    - `input: BrowserMouseMoveInput`

      Move the pointer to a viewport coordinate without clicking.

      - `target: BrowserCoordinateTarget`

        A point in the browser viewport, in viewport pixels (the same frame as a
        full-viewport screenshot).

      - `tab_id: optional string or null`

        Tab to act on. Defaults to the active tab when omitted.

    - `name: "mouse_move"`

    - `toolset_name: "browser"`

  - `BrowserScrollToolUseBlock object`

    - `type: "tool_use"`

      default: tool_use

    - `id: string`

      pattern: ^[a-zA-Z0-9_-]+$

    - `caller: ToolUseCaller`

      Which party invoked the tool call: the model directly, or a server tool on its behalf.

    - `input: BrowserScrollInput`

      Scroll at a viewport position. `target` must be a coordinate target.

      - `scroll_direction: BrowserScrollDirection`

        - `"up"`

        - `"down"`

        - `"left"`

        - `"right"`

      - `target: BrowserCoordinateTarget`

        A point in the browser viewport, in viewport pixels (the same frame as a
        full-viewport screenshot).

      - `scroll_amount: optional number or null`

        Scroll-wheel notches (1–10). Default 3.

        minimum: 1, maximum: 10

      - `tab_id: optional string or null`

        Tab to act on. Defaults to the active tab when omitted.

    - `name: "scroll"`

    - `toolset_name: "browser"`

  - `BrowserTypeToolUseBlock object`

    - `type: "tool_use"`

      default: tool_use

    - `id: string`

      pattern: ^[a-zA-Z0-9_-]+$

    - `caller: ToolUseCaller`

      Which party invoked the tool call: the model directly, or a server tool on its behalf.

    - `input: BrowserTypeInput`

      Type a literal string at the current focus.

      - `text: string`

        The text to type.

      - `tab_id: optional string or null`

        Tab to act on. Defaults to the active tab when omitted.

    - `name: "type"`

    - `toolset_name: "browser"`

  - `BrowserKeyToolUseBlock object`

    - `type: "tool_use"`

      default: tool_use

    - `id: string`

      pattern: ^[a-zA-Z0-9_-]+$

    - `caller: ToolUseCaller`

      Which party invoked the tool call: the model directly, or a server tool on its behalf.

    - `input: BrowserKeyInput`

      Press a key or key chord. Use "+" to combine modifiers with a key (e.g. "ctrl+a",
      "cmd+shift+p") and space to sequence presses (e.g. "Backspace Backspace Delete").
      Common names like "Return", "Tab", "Escape", "BackSpace" are supported.

      - `text: string`

        The key, chord, or space-separated sequence to press.

      - `repeat: optional number or null`

        Number of times to repeat. Default 1.

        minimum: 1, maximum: 100

      - `tab_id: optional string or null`

        Tab to act on. Defaults to the active tab when omitted.

    - `name: "key"`

    - `toolset_name: "browser"`

  - `BrowserHoldKeyToolUseBlock object`

    - `type: "tool_use"`

      default: tool_use

    - `id: string`

      pattern: ^[a-zA-Z0-9_-]+$

    - `caller: ToolUseCaller`

      Which party invoked the tool call: the model directly, or a server tool on its behalf.

    - `input: BrowserHoldKeyInput`

      Hold a key or key chord down for a duration, then release it. Uses the same key
      names and "+" chord syntax as the key action.

      - `duration: number`

        Seconds to hold the key down (maximum 30).

        minimum: 0, maximum: 30

      - `text: string`

        The key or chord to hold.

      - `tab_id: optional string or null`

        Tab to act on. Defaults to the active tab when omitted.

    - `name: "hold_key"`

    - `toolset_name: "browser"`

  - `BrowserWaitToolUseBlock object`

    - `type: "tool_use"`

      default: tool_use

    - `id: string`

      pattern: ^[a-zA-Z0-9_-]+$

    - `caller: ToolUseCaller`

      Which party invoked the tool call: the model directly, or a server tool on its behalf.

    - `input: BrowserWaitInput`

      Pause for the given duration.

      - `duration: number`

        Seconds to wait (maximum 30).

        minimum: 0, maximum: 30

      - `tab_id: optional string or null`

        Tab to act on. Defaults to the active tab when omitted.

    - `name: "wait"`

    - `toolset_name: "browser"`

  - `BrowserJavaScriptExecToolUseBlock object`

    - `type: "tool_use"`

      default: tool_use

    - `id: string`

      pattern: ^[a-zA-Z0-9_-]+$

    - `caller: ToolUseCaller`

      Which party invoked the tool call: the model directly, or a server tool on its behalf.

    - `input: BrowserJavaScriptExecInput`

      Execute JavaScript in the page context and return the value of the last
      expression. The code runs with access to the DOM, `window`, and page variables.
      Write the expression you want evaluated — do NOT use `return`.

      - `text: string`

        JavaScript to execute in the page context.

      - `tab_id: optional string or null`

        Tab to act on. Defaults to the active tab when omitted.

    - `name: "javascript_exec"`

    - `toolset_name: "browser"`

### Browser Toolset 20260801

- `BrowserToolset20260801 object`

  The browser toolset: a single `tools[]` entry (carrying no
  `name`) that declares the browser tool family. The model is served
  the family's tool with any members disabled via `configs` removed
  from its schema.

  - `type: "browser_toolset_20260801"`

  - `cache_control: optional CacheControlEphemeral or null`

    Create a cache control breakpoint at this content block.

    - `type: "ephemeral"`

    - `ttl: optional "5m" or "1h"`

      The time-to-live for the cache control breakpoint.

      This may be one the following values:

      - `5m`: 5 minutes
      - `1h`: 1 hour

      Defaults to `5m`. See [prompt caching pricing](https://platform.claude.com/docs/en/build-with-claude/prompt-caching?sdk=http) for details.

      - `"5m"`

      - `"1h"`

  - `configs: optional BrowserToolsetConfigs or null`

    Sparse per-member overrides, keyed by member name. Absent, null, and {} are equivalent; a member's defaults apply wherever its key is absent.

    - `type: optional BrowserTypeConfig or null`

      `type`'s config overrides.

      - `defer_loading: optional boolean or null`

        Defer loading for this member. Must resolve to the same value on every enabled member of the toolset.

      - `enabled: optional boolean or null`

        Whether this member is offered to the model. Default is per member, per the toolset's documentation. A member whose enabled resolves false is withheld from the served schema.

    - `close_tab: optional BrowserCloseTabConfig or null`

      `close_tab`'s config overrides.

      - `defer_loading: optional boolean or null`

        Defer loading for this member. Must resolve to the same value on every enabled member of the toolset.

      - `enabled: optional boolean or null`

        Whether this member is offered to the model. Default is per member, per the toolset's documentation. A member whose enabled resolves false is withheld from the served schema.

    - `double_click: optional BrowserDoubleClickConfig or null`

      `double_click`'s config overrides.

      - `defer_loading: optional boolean or null`

        Defer loading for this member. Must resolve to the same value on every enabled member of the toolset.

      - `enabled: optional boolean or null`

        Whether this member is offered to the model. Default is per member, per the toolset's documentation. A member whose enabled resolves false is withheld from the served schema.

    - `file_upload: optional BrowserFileUploadConfig or null`

      `file_upload`'s config overrides.

      - `defer_loading: optional boolean or null`

        Defer loading for this member. Must resolve to the same value on every enabled member of the toolset.

      - `enabled: optional boolean or null`

        Whether this member is offered to the model. Default is per member, per the toolset's documentation. A member whose enabled resolves false is withheld from the served schema.

    - `find: optional BrowserFindConfig or null`

      `find`'s config overrides.

      - `defer_loading: optional boolean or null`

        Defer loading for this member. Must resolve to the same value on every enabled member of the toolset.

      - `enabled: optional boolean or null`

        Whether this member is offered to the model. Default is per member, per the toolset's documentation. A member whose enabled resolves false is withheld from the served schema.

    - `form_input: optional BrowserFormInputConfig or null`

      `form_input`'s config overrides.

      - `defer_loading: optional boolean or null`

        Defer loading for this member. Must resolve to the same value on every enabled member of the toolset.

      - `enabled: optional boolean or null`

        Whether this member is offered to the model. Default is per member, per the toolset's documentation. A member whose enabled resolves false is withheld from the served schema.

    - `get_page_text: optional BrowserGetPageTextConfig or null`

      `get_page_text`'s config overrides.

      - `defer_loading: optional boolean or null`

        Defer loading for this member. Must resolve to the same value on every enabled member of the toolset.

      - `enabled: optional boolean or null`

        Whether this member is offered to the model. Default is per member, per the toolset's documentation. A member whose enabled resolves false is withheld from the served schema.

    - `hold_key: optional BrowserHoldKeyConfig or null`

      `hold_key`'s config overrides.

      - `defer_loading: optional boolean or null`

        Defer loading for this member. Must resolve to the same value on every enabled member of the toolset.

      - `enabled: optional boolean or null`

        Whether this member is offered to the model. Default is per member, per the toolset's documentation. A member whose enabled resolves false is withheld from the served schema.

    - `hover: optional BrowserHoverConfig or null`

      `hover`'s config overrides.

      - `defer_loading: optional boolean or null`

        Defer loading for this member. Must resolve to the same value on every enabled member of the toolset.

      - `enabled: optional boolean or null`

        Whether this member is offered to the model. Default is per member, per the toolset's documentation. A member whose enabled resolves false is withheld from the served schema.

    - `javascript_exec: optional BrowserJavaScriptExecConfig or null`

      `javascript_exec`'s config overrides.

      - `defer_loading: optional boolean or null`

        Defer loading for this member. Must resolve to the same value on every enabled member of the toolset.

      - `enabled: optional boolean or null`

        Whether this member is offered to the model. Default is per member, per the toolset's documentation. A member whose enabled resolves false is withheld from the served schema.

    - `key: optional BrowserKeyConfig or null`

      `key`'s config overrides.

      - `defer_loading: optional boolean or null`

        Defer loading for this member. Must resolve to the same value on every enabled member of the toolset.

      - `enabled: optional boolean or null`

        Whether this member is offered to the model. Default is per member, per the toolset's documentation. A member whose enabled resolves false is withheld from the served schema.

    - `left_click: optional BrowserLeftClickConfig or null`

      `left_click`'s config overrides.

      - `defer_loading: optional boolean or null`

        Defer loading for this member. Must resolve to the same value on every enabled member of the toolset.

      - `enabled: optional boolean or null`

        Whether this member is offered to the model. Default is per member, per the toolset's documentation. A member whose enabled resolves false is withheld from the served schema.

    - `left_click_drag: optional BrowserLeftClickDragConfig or null`

      `left_click_drag`'s config overrides.

      - `defer_loading: optional boolean or null`

        Defer loading for this member. Must resolve to the same value on every enabled member of the toolset.

      - `enabled: optional boolean or null`

        Whether this member is offered to the model. Default is per member, per the toolset's documentation. A member whose enabled resolves false is withheld from the served schema.

    - `left_mouse_down: optional BrowserLeftMouseDownConfig or null`

      `left_mouse_down`'s config overrides.

      - `defer_loading: optional boolean or null`

        Defer loading for this member. Must resolve to the same value on every enabled member of the toolset.

      - `enabled: optional boolean or null`

        Whether this member is offered to the model. Default is per member, per the toolset's documentation. A member whose enabled resolves false is withheld from the served schema.

    - `left_mouse_up: optional BrowserLeftMouseUpConfig or null`

      `left_mouse_up`'s config overrides.

      - `defer_loading: optional boolean or null`

        Defer loading for this member. Must resolve to the same value on every enabled member of the toolset.

      - `enabled: optional boolean or null`

        Whether this member is offered to the model. Default is per member, per the toolset's documentation. A member whose enabled resolves false is withheld from the served schema.

    - `list_tabs: optional BrowserListTabsConfig or null`

      `list_tabs`'s config overrides.

      - `defer_loading: optional boolean or null`

        Defer loading for this member. Must resolve to the same value on every enabled member of the toolset.

      - `enabled: optional boolean or null`

        Whether this member is offered to the model. Default is per member, per the toolset's documentation. A member whose enabled resolves false is withheld from the served schema.

    - `middle_click: optional BrowserMiddleClickConfig or null`

      `middle_click`'s config overrides.

      - `defer_loading: optional boolean or null`

        Defer loading for this member. Must resolve to the same value on every enabled member of the toolset.

      - `enabled: optional boolean or null`

        Whether this member is offered to the model. Default is per member, per the toolset's documentation. A member whose enabled resolves false is withheld from the served schema.

    - `mouse_move: optional BrowserMouseMoveConfig or null`

      `mouse_move`'s config overrides.

      - `defer_loading: optional boolean or null`

        Defer loading for this member. Must resolve to the same value on every enabled member of the toolset.

      - `enabled: optional boolean or null`

        Whether this member is offered to the model. Default is per member, per the toolset's documentation. A member whose enabled resolves false is withheld from the served schema.

    - `navigate: optional BrowserNavigateConfig or null`

      `navigate`'s config overrides.

      - `defer_loading: optional boolean or null`

        Defer loading for this member. Must resolve to the same value on every enabled member of the toolset.

      - `enabled: optional boolean or null`

        Whether this member is offered to the model. Default is per member, per the toolset's documentation. A member whose enabled resolves false is withheld from the served schema.

    - `new_tab: optional BrowserNewTabConfig or null`

      `new_tab`'s config overrides.

      - `defer_loading: optional boolean or null`

        Defer loading for this member. Must resolve to the same value on every enabled member of the toolset.

      - `enabled: optional boolean or null`

        Whether this member is offered to the model. Default is per member, per the toolset's documentation. A member whose enabled resolves false is withheld from the served schema.

    - `read_console: optional BrowserReadConsoleConfig or null`

      `read_console`'s config overrides.

      - `defer_loading: optional boolean or null`

        Defer loading for this member. Must resolve to the same value on every enabled member of the toolset.

      - `enabled: optional boolean or null`

        Whether this member is offered to the model. Default is per member, per the toolset's documentation. A member whose enabled resolves false is withheld from the served schema.

    - `read_network: optional BrowserReadNetworkConfig or null`

      `read_network`'s config overrides.

      - `defer_loading: optional boolean or null`

        Defer loading for this member. Must resolve to the same value on every enabled member of the toolset.

      - `enabled: optional boolean or null`

        Whether this member is offered to the model. Default is per member, per the toolset's documentation. A member whose enabled resolves false is withheld from the served schema.

    - `read_page: optional BrowserReadPageConfig or null`

      `read_page`'s config overrides.

      - `defer_loading: optional boolean or null`

        Defer loading for this member. Must resolve to the same value on every enabled member of the toolset.

      - `enabled: optional boolean or null`

        Whether this member is offered to the model. Default is per member, per the toolset's documentation. A member whose enabled resolves false is withheld from the served schema.

    - `right_click: optional BrowserRightClickConfig or null`

      `right_click`'s config overrides.

      - `defer_loading: optional boolean or null`

        Defer loading for this member. Must resolve to the same value on every enabled member of the toolset.

      - `enabled: optional boolean or null`

        Whether this member is offered to the model. Default is per member, per the toolset's documentation. A member whose enabled resolves false is withheld from the served schema.

    - `screenshot: optional BrowserScreenshotConfig or null`

      `screenshot`'s config overrides.

      - `defer_loading: optional boolean or null`

        Defer loading for this member. Must resolve to the same value on every enabled member of the toolset.

      - `enabled: optional boolean or null`

        Whether this member is offered to the model. Default is per member, per the toolset's documentation. A member whose enabled resolves false is withheld from the served schema.

    - `scroll: optional BrowserScrollConfig or null`

      `scroll`'s config overrides.

      - `defer_loading: optional boolean or null`

        Defer loading for this member. Must resolve to the same value on every enabled member of the toolset.

      - `enabled: optional boolean or null`

        Whether this member is offered to the model. Default is per member, per the toolset's documentation. A member whose enabled resolves false is withheld from the served schema.

    - `scroll_to: optional BrowserScrollToConfig or null`

      `scroll_to`'s config overrides.

      - `defer_loading: optional boolean or null`

        Defer loading for this member. Must resolve to the same value on every enabled member of the toolset.

      - `enabled: optional boolean or null`

        Whether this member is offered to the model. Default is per member, per the toolset's documentation. A member whose enabled resolves false is withheld from the served schema.

    - `switch_tab: optional BrowserSwitchTabConfig or null`

      `switch_tab`'s config overrides.

      - `defer_loading: optional boolean or null`

        Defer loading for this member. Must resolve to the same value on every enabled member of the toolset.

      - `enabled: optional boolean or null`

        Whether this member is offered to the model. Default is per member, per the toolset's documentation. A member whose enabled resolves false is withheld from the served schema.

    - `triple_click: optional BrowserTripleClickConfig or null`

      `triple_click`'s config overrides.

      - `defer_loading: optional boolean or null`

        Defer loading for this member. Must resolve to the same value on every enabled member of the toolset.

      - `enabled: optional boolean or null`

        Whether this member is offered to the model. Default is per member, per the toolset's documentation. A member whose enabled resolves false is withheld from the served schema.

    - `wait: optional BrowserWaitConfig or null`

      `wait`'s config overrides.

      - `defer_loading: optional boolean or null`

        Defer loading for this member. Must resolve to the same value on every enabled member of the toolset.

      - `enabled: optional boolean or null`

        Whether this member is offered to the model. Default is per member, per the toolset's documentation. A member whose enabled resolves false is withheld from the served schema.

    - `zoom: optional BrowserZoomConfig or null`

      `zoom`'s config overrides.

      - `defer_loading: optional boolean or null`

        Defer loading for this member. Must resolve to the same value on every enabled member of the toolset.

      - `enabled: optional boolean or null`

        Whether this member is offered to the model. Default is per member, per the toolset's documentation. A member whose enabled resolves false is withheld from the served schema.

### Browser Toolset Configs

- `BrowserToolsetConfigs object`

  Per-member configuration for `browser_toolset_20260801`: one
  optional field per member tool, keyed by the member name — the same
  name the member's `tool_use` blocks carry. Every member is an
  accepted key, and a member's defaults apply wherever its key is
  absent. Unknown keys are rejected: the field set is this toolset
  version's complete member set.

  - `type: optional BrowserTypeConfig or null`

    `type`'s config overrides.

    - `defer_loading: optional boolean or null`

      Defer loading for this member. Must resolve to the same value on every enabled member of the toolset.

    - `enabled: optional boolean or null`

      Whether this member is offered to the model. Default is per member, per the toolset's documentation. A member whose enabled resolves false is withheld from the served schema.

  - `close_tab: optional BrowserCloseTabConfig or null`

    `close_tab`'s config overrides.

    - `defer_loading: optional boolean or null`

      Defer loading for this member. Must resolve to the same value on every enabled member of the toolset.

    - `enabled: optional boolean or null`

      Whether this member is offered to the model. Default is per member, per the toolset's documentation. A member whose enabled resolves false is withheld from the served schema.

  - `double_click: optional BrowserDoubleClickConfig or null`

    `double_click`'s config overrides.

    - `defer_loading: optional boolean or null`

      Defer loading for this member. Must resolve to the same value on every enabled member of the toolset.

    - `enabled: optional boolean or null`

      Whether this member is offered to the model. Default is per member, per the toolset's documentation. A member whose enabled resolves false is withheld from the served schema.

  - `file_upload: optional BrowserFileUploadConfig or null`

    `file_upload`'s config overrides.

    - `defer_loading: optional boolean or null`

      Defer loading for this member. Must resolve to the same value on every enabled member of the toolset.

    - `enabled: optional boolean or null`

      Whether this member is offered to the model. Default is per member, per the toolset's documentation. A member whose enabled resolves false is withheld from the served schema.

  - `find: optional BrowserFindConfig or null`

    `find`'s config overrides.

    - `defer_loading: optional boolean or null`

      Defer loading for this member. Must resolve to the same value on every enabled member of the toolset.

    - `enabled: optional boolean or null`

      Whether this member is offered to the model. Default is per member, per the toolset's documentation. A member whose enabled resolves false is withheld from the served schema.

  - `form_input: optional BrowserFormInputConfig or null`

    `form_input`'s config overrides.

    - `defer_loading: optional boolean or null`

      Defer loading for this member. Must resolve to the same value on every enabled member of the toolset.

    - `enabled: optional boolean or null`

      Whether this member is offered to the model. Default is per member, per the toolset's documentation. A member whose enabled resolves false is withheld from the served schema.

  - `get_page_text: optional BrowserGetPageTextConfig or null`

    `get_page_text`'s config overrides.

    - `defer_loading: optional boolean or null`

      Defer loading for this member. Must resolve to the same value on every enabled member of the toolset.

    - `enabled: optional boolean or null`

      Whether this member is offered to the model. Default is per member, per the toolset's documentation. A member whose enabled resolves false is withheld from the served schema.

  - `hold_key: optional BrowserHoldKeyConfig or null`

    `hold_key`'s config overrides.

    - `defer_loading: optional boolean or null`

      Defer loading for this member. Must resolve to the same value on every enabled member of the toolset.

    - `enabled: optional boolean or null`

      Whether this member is offered to the model. Default is per member, per the toolset's documentation. A member whose enabled resolves false is withheld from the served schema.

  - `hover: optional BrowserHoverConfig or null`

    `hover`'s config overrides.

    - `defer_loading: optional boolean or null`

      Defer loading for this member. Must resolve to the same value on every enabled member of the toolset.

    - `enabled: optional boolean or null`

      Whether this member is offered to the model. Default is per member, per the toolset's documentation. A member whose enabled resolves false is withheld from the served schema.

  - `javascript_exec: optional BrowserJavaScriptExecConfig or null`

    `javascript_exec`'s config overrides.

    - `defer_loading: optional boolean or null`

      Defer loading for this member. Must resolve to the same value on every enabled member of the toolset.

    - `enabled: optional boolean or null`

      Whether this member is offered to the model. Default is per member, per the toolset's documentation. A member whose enabled resolves false is withheld from the served schema.

  - `key: optional BrowserKeyConfig or null`

    `key`'s config overrides.

    - `defer_loading: optional boolean or null`

      Defer loading for this member. Must resolve to the same value on every enabled member of the toolset.

    - `enabled: optional boolean or null`

      Whether this member is offered to the model. Default is per member, per the toolset's documentation. A member whose enabled resolves false is withheld from the served schema.

  - `left_click: optional BrowserLeftClickConfig or null`

    `left_click`'s config overrides.

    - `defer_loading: optional boolean or null`

      Defer loading for this member. Must resolve to the same value on every enabled member of the toolset.

    - `enabled: optional boolean or null`

      Whether this member is offered to the model. Default is per member, per the toolset's documentation. A member whose enabled resolves false is withheld from the served schema.

  - `left_click_drag: optional BrowserLeftClickDragConfig or null`

    `left_click_drag`'s config overrides.

    - `defer_loading: optional boolean or null`

      Defer loading for this member. Must resolve to the same value on every enabled member of the toolset.

    - `enabled: optional boolean or null`

      Whether this member is offered to the model. Default is per member, per the toolset's documentation. A member whose enabled resolves false is withheld from the served schema.

  - `left_mouse_down: optional BrowserLeftMouseDownConfig or null`

    `left_mouse_down`'s config overrides.

    - `defer_loading: optional boolean or null`

      Defer loading for this member. Must resolve to the same value on every enabled member of the toolset.

    - `enabled: optional boolean or null`

      Whether this member is offered to the model. Default is per member, per the toolset's documentation. A member whose enabled resolves false is withheld from the served schema.

  - `left_mouse_up: optional BrowserLeftMouseUpConfig or null`

    `left_mouse_up`'s config overrides.

    - `defer_loading: optional boolean or null`

      Defer loading for this member. Must resolve to the same value on every enabled member of the toolset.

    - `enabled: optional boolean or null`

      Whether this member is offered to the model. Default is per member, per the toolset's documentation. A member whose enabled resolves false is withheld from the served schema.

  - `list_tabs: optional BrowserListTabsConfig or null`

    `list_tabs`'s config overrides.

    - `defer_loading: optional boolean or null`

      Defer loading for this member. Must resolve to the same value on every enabled member of the toolset.

    - `enabled: optional boolean or null`

      Whether this member is offered to the model. Default is per member, per the toolset's documentation. A member whose enabled resolves false is withheld from the served schema.

  - `middle_click: optional BrowserMiddleClickConfig or null`

    `middle_click`'s config overrides.

    - `defer_loading: optional boolean or null`

      Defer loading for this member. Must resolve to the same value on every enabled member of the toolset.

    - `enabled: optional boolean or null`

      Whether this member is offered to the model. Default is per member, per the toolset's documentation. A member whose enabled resolves false is withheld from the served schema.

  - `mouse_move: optional BrowserMouseMoveConfig or null`

    `mouse_move`'s config overrides.

    - `defer_loading: optional boolean or null`

      Defer loading for this member. Must resolve to the same value on every enabled member of the toolset.

    - `enabled: optional boolean or null`

      Whether this member is offered to the model. Default is per member, per the toolset's documentation. A member whose enabled resolves false is withheld from the served schema.

  - `navigate: optional BrowserNavigateConfig or null`

    `navigate`'s config overrides.

    - `defer_loading: optional boolean or null`

      Defer loading for this member. Must resolve to the same value on every enabled member of the toolset.

    - `enabled: optional boolean or null`

      Whether this member is offered to the model. Default is per member, per the toolset's documentation. A member whose enabled resolves false is withheld from the served schema.

  - `new_tab: optional BrowserNewTabConfig or null`

    `new_tab`'s config overrides.

    - `defer_loading: optional boolean or null`

      Defer loading for this member. Must resolve to the same value on every enabled member of the toolset.

    - `enabled: optional boolean or null`

      Whether this member is offered to the model. Default is per member, per the toolset's documentation. A member whose enabled resolves false is withheld from the served schema.

  - `read_console: optional BrowserReadConsoleConfig or null`

    `read_console`'s config overrides.

    - `defer_loading: optional boolean or null`

      Defer loading for this member. Must resolve to the same value on every enabled member of the toolset.

    - `enabled: optional boolean or null`

      Whether this member is offered to the model. Default is per member, per the toolset's documentation. A member whose enabled resolves false is withheld from the served schema.

  - `read_network: optional BrowserReadNetworkConfig or null`

    `read_network`'s config overrides.

    - `defer_loading: optional boolean or null`

      Defer loading for this member. Must resolve to the same value on every enabled member of the toolset.

    - `enabled: optional boolean or null`

      Whether this member is offered to the model. Default is per member, per the toolset's documentation. A member whose enabled resolves false is withheld from the served schema.

  - `read_page: optional BrowserReadPageConfig or null`

    `read_page`'s config overrides.

    - `defer_loading: optional boolean or null`

      Defer loading for this member. Must resolve to the same value on every enabled member of the toolset.

    - `enabled: optional boolean or null`

      Whether this member is offered to the model. Default is per member, per the toolset's documentation. A member whose enabled resolves false is withheld from the served schema.

  - `right_click: optional BrowserRightClickConfig or null`

    `right_click`'s config overrides.

    - `defer_loading: optional boolean or null`

      Defer loading for this member. Must resolve to the same value on every enabled member of the toolset.

    - `enabled: optional boolean or null`

      Whether this member is offered to the model. Default is per member, per the toolset's documentation. A member whose enabled resolves false is withheld from the served schema.

  - `screenshot: optional BrowserScreenshotConfig or null`

    `screenshot`'s config overrides.

    - `defer_loading: optional boolean or null`

      Defer loading for this member. Must resolve to the same value on every enabled member of the toolset.

    - `enabled: optional boolean or null`

      Whether this member is offered to the model. Default is per member, per the toolset's documentation. A member whose enabled resolves false is withheld from the served schema.

  - `scroll: optional BrowserScrollConfig or null`

    `scroll`'s config overrides.

    - `defer_loading: optional boolean or null`

      Defer loading for this member. Must resolve to the same value on every enabled member of the toolset.

    - `enabled: optional boolean or null`

      Whether this member is offered to the model. Default is per member, per the toolset's documentation. A member whose enabled resolves false is withheld from the served schema.

  - `scroll_to: optional BrowserScrollToConfig or null`

    `scroll_to`'s config overrides.

    - `defer_loading: optional boolean or null`

      Defer loading for this member. Must resolve to the same value on every enabled member of the toolset.

    - `enabled: optional boolean or null`

      Whether this member is offered to the model. Default is per member, per the toolset's documentation. A member whose enabled resolves false is withheld from the served schema.

  - `switch_tab: optional BrowserSwitchTabConfig or null`

    `switch_tab`'s config overrides.

    - `defer_loading: optional boolean or null`

      Defer loading for this member. Must resolve to the same value on every enabled member of the toolset.

    - `enabled: optional boolean or null`

      Whether this member is offered to the model. Default is per member, per the toolset's documentation. A member whose enabled resolves false is withheld from the served schema.

  - `triple_click: optional BrowserTripleClickConfig or null`

    `triple_click`'s config overrides.

    - `defer_loading: optional boolean or null`

      Defer loading for this member. Must resolve to the same value on every enabled member of the toolset.

    - `enabled: optional boolean or null`

      Whether this member is offered to the model. Default is per member, per the toolset's documentation. A member whose enabled resolves false is withheld from the served schema.

  - `wait: optional BrowserWaitConfig or null`

    `wait`'s config overrides.

    - `defer_loading: optional boolean or null`

      Defer loading for this member. Must resolve to the same value on every enabled member of the toolset.

    - `enabled: optional boolean or null`

      Whether this member is offered to the model. Default is per member, per the toolset's documentation. A member whose enabled resolves false is withheld from the served schema.

  - `zoom: optional BrowserZoomConfig or null`

    `zoom`'s config overrides.

    - `defer_loading: optional boolean or null`

      Defer loading for this member. Must resolve to the same value on every enabled member of the toolset.

    - `enabled: optional boolean or null`

      Whether this member is offered to the model. Default is per member, per the toolset's documentation. A member whose enabled resolves false is withheld from the served schema.

### Browser Triple Click Config

- `BrowserTripleClickConfig object`

  `triple_click`'s config overrides.

  - `defer_loading: optional boolean or null`

    Defer loading for this member. Must resolve to the same value on every enabled member of the toolset.

  - `enabled: optional boolean or null`

    Whether this member is offered to the model. Default is per member, per the toolset's documentation. A member whose enabled resolves false is withheld from the served schema.

### Browser Triple Click Input

- `BrowserTripleClickInput object`

  Triple left-click at a viewport coordinate or on an element by reference
  (typically selects a line or paragraph).

  - `target: BrowserClickTarget`

    Where to act: either a viewport coordinate or an element reference.

    - `BrowserCoordinateTarget object`

      A point in the browser viewport, in viewport pixels (the same frame as a
      full-viewport screenshot).

      - `type: "coordinate"`

      - `x: number`

        Pixels from the left edge of the viewport.

        minimum: 0

      - `y: number`

        Pixels from the top edge of the viewport.

        minimum: 0

    - `BrowserRefTarget object`

      An element on the page, identified by a reference from a prior `read_page` or
      `find` result. References are scoped to the tab that produced them and become
      stale after navigation or a major re-render.

      - `type: "ref"`

      - `ref: string`

        An element reference (e.g. "ref_7") returned by a prior `read_page` or `find` result.

  - `modifiers: optional string or null`

    Optional modifier key chord to hold for the duration of this action (e.g. "shift", "ctrl+shift", "cmd+alt").

  - `tab_id: optional string or null`

    Tab to act on. Defaults to the active tab when omitted.

### Browser Triple Click Tool Use Block

- `BrowserTripleClickToolUseBlock object`

  - `type: "tool_use"`

    default: tool_use

  - `id: string`

    pattern: ^[a-zA-Z0-9_-]+$

  - `caller: ToolUseCaller`

    Which party invoked the tool call: the model directly, or a server tool on its behalf.

    - `DirectCaller object`

      Tool invocation directly from the model.

      - `type: "direct"`

    - `ServerToolCaller object`

      Tool invocation generated by a server-side tool.

      - `type: "code_execution_20250825"`

      - `tool_id: string`

        pattern: ^srvtoolu_[a-zA-Z0-9_]+$

    - `ServerToolCaller20260120 object`

      - `type: "code_execution_20260120"`

      - `tool_id: string`

        pattern: ^srvtoolu_[a-zA-Z0-9_]+$

  - `input: BrowserTripleClickInput`

    Triple left-click at a viewport coordinate or on an element by reference
    (typically selects a line or paragraph).

    - `target: BrowserClickTarget`

      Where to act: either a viewport coordinate or an element reference.

      - `BrowserCoordinateTarget object`

        A point in the browser viewport, in viewport pixels (the same frame as a
        full-viewport screenshot).

        - `type: "coordinate"`

        - `x: number`

          Pixels from the left edge of the viewport.

          minimum: 0

        - `y: number`

          Pixels from the top edge of the viewport.

          minimum: 0

      - `BrowserRefTarget object`

        An element on the page, identified by a reference from a prior `read_page` or
        `find` result. References are scoped to the tab that produced them and become
        stale after navigation or a major re-render.

        - `type: "ref"`

        - `ref: string`

          An element reference (e.g. "ref_7") returned by a prior `read_page` or `find` result.

    - `modifiers: optional string or null`

      Optional modifier key chord to hold for the duration of this action (e.g. "shift", "ctrl+shift", "cmd+alt").

    - `tab_id: optional string or null`

      Tab to act on. Defaults to the active tab when omitted.

  - `name: "triple_click"`

  - `toolset_name: "browser"`

### Browser Type Config

- `BrowserTypeConfig object`

  `type`'s config overrides.

  - `defer_loading: optional boolean or null`

    Defer loading for this member. Must resolve to the same value on every enabled member of the toolset.

  - `enabled: optional boolean or null`

    Whether this member is offered to the model. Default is per member, per the toolset's documentation. A member whose enabled resolves false is withheld from the served schema.

### Browser Type Input

- `BrowserTypeInput object`

  Type a literal string at the current focus.

  - `text: string`

    The text to type.

  - `tab_id: optional string or null`

    Tab to act on. Defaults to the active tab when omitted.

### Browser Type Tool Use Block

- `BrowserTypeToolUseBlock object`

  - `type: "tool_use"`

    default: tool_use

  - `id: string`

    pattern: ^[a-zA-Z0-9_-]+$

  - `caller: ToolUseCaller`

    Which party invoked the tool call: the model directly, or a server tool on its behalf.

    - `DirectCaller object`

      Tool invocation directly from the model.

      - `type: "direct"`

    - `ServerToolCaller object`

      Tool invocation generated by a server-side tool.

      - `type: "code_execution_20250825"`

      - `tool_id: string`

        pattern: ^srvtoolu_[a-zA-Z0-9_]+$

    - `ServerToolCaller20260120 object`

      - `type: "code_execution_20260120"`

      - `tool_id: string`

        pattern: ^srvtoolu_[a-zA-Z0-9_]+$

  - `input: BrowserTypeInput`

    Type a literal string at the current focus.

    - `text: string`

      The text to type.

    - `tab_id: optional string or null`

      Tab to act on. Defaults to the active tab when omitted.

  - `name: "type"`

  - `toolset_name: "browser"`

### Browser Wait Config

- `BrowserWaitConfig object`

  `wait`'s config overrides.

  - `defer_loading: optional boolean or null`

    Defer loading for this member. Must resolve to the same value on every enabled member of the toolset.

  - `enabled: optional boolean or null`

    Whether this member is offered to the model. Default is per member, per the toolset's documentation. A member whose enabled resolves false is withheld from the served schema.

### Browser Wait Input

- `BrowserWaitInput object`

  Pause for the given duration.

  - `duration: number`

    Seconds to wait (maximum 30).

    minimum: 0, maximum: 30

  - `tab_id: optional string or null`

    Tab to act on. Defaults to the active tab when omitted.

### Browser Wait Tool Use Block

- `BrowserWaitToolUseBlock object`

  - `type: "tool_use"`

    default: tool_use

  - `id: string`

    pattern: ^[a-zA-Z0-9_-]+$

  - `caller: ToolUseCaller`

    Which party invoked the tool call: the model directly, or a server tool on its behalf.

    - `DirectCaller object`

      Tool invocation directly from the model.

      - `type: "direct"`

    - `ServerToolCaller object`

      Tool invocation generated by a server-side tool.

      - `type: "code_execution_20250825"`

      - `tool_id: string`

        pattern: ^srvtoolu_[a-zA-Z0-9_]+$

    - `ServerToolCaller20260120 object`

      - `type: "code_execution_20260120"`

      - `tool_id: string`

        pattern: ^srvtoolu_[a-zA-Z0-9_]+$

  - `input: BrowserWaitInput`

    Pause for the given duration.

    - `duration: number`

      Seconds to wait (maximum 30).

      minimum: 0, maximum: 30

    - `tab_id: optional string or null`

      Tab to act on. Defaults to the active tab when omitted.

  - `name: "wait"`

  - `toolset_name: "browser"`

### Browser Zoom Config

- `BrowserZoomConfig object`

  `zoom`'s config overrides.

  - `defer_loading: optional boolean or null`

    Defer loading for this member. Must resolve to the same value on every enabled member of the toolset.

  - `enabled: optional boolean or null`

    Whether this member is offered to the model. Default is per member, per the toolset's documentation. A member whose enabled resolves false is withheld from the served schema.

### Browser Zoom Input

- `BrowserZoomInput object`

  Return a cropped screenshot of the given viewport region, scaled up for closer
  inspection — useful for small icons, buttons, or text. Coordinates are in the
  same viewport-pixel space as a full screenshot.

  - `region: array of number`

    [x0, y0, x1, y1] in viewport pixels.

    minItems: 4, maxItems: 4

  - `tab_id: optional string or null`

    Tab to act on. Defaults to the active tab when omitted.

### Browser Zoom Tool Use Block

- `BrowserZoomToolUseBlock object`

  - `type: "tool_use"`

    default: tool_use

  - `id: string`

    pattern: ^[a-zA-Z0-9_-]+$

  - `caller: ToolUseCaller`

    Which party invoked the tool call: the model directly, or a server tool on its behalf.

    - `DirectCaller object`

      Tool invocation directly from the model.

      - `type: "direct"`

    - `ServerToolCaller object`

      Tool invocation generated by a server-side tool.

      - `type: "code_execution_20250825"`

      - `tool_id: string`

        pattern: ^srvtoolu_[a-zA-Z0-9_]+$

    - `ServerToolCaller20260120 object`

      - `type: "code_execution_20260120"`

      - `tool_id: string`

        pattern: ^srvtoolu_[a-zA-Z0-9_]+$

  - `input: BrowserZoomInput`

    Return a cropped screenshot of the given viewport region, scaled up for closer
    inspection — useful for small icons, buttons, or text. Coordinates are in the
    same viewport-pixel space as a full screenshot.

    - `region: array of number`

      [x0, y0, x1, y1] in viewport pixels.

      minItems: 4, maxItems: 4

    - `tab_id: optional string or null`

      Tab to act on. Defaults to the active tab when omitted.

  - `name: "zoom"`

  - `toolset_name: "browser"`

### Cache Control Ephemeral

- `CacheControlEphemeral object`

  - `type: "ephemeral"`

  - `ttl: optional "5m" or "1h"`

    The time-to-live for the cache control breakpoint.

    This may be one the following values:

    - `5m`: 5 minutes
    - `1h`: 1 hour

    Defaults to `5m`. See [prompt caching pricing](https://platform.claude.com/docs/en/build-with-claude/prompt-caching?sdk=http) for details.

    - `"5m"`

    - `"1h"`

### Cache Creation

- `CacheCreation object`

  - `ephemeral_1h_input_tokens: number`

    The number of input tokens used to create the 1 hour cache entry.

    default: 0, minimum: 0

  - `ephemeral_5m_input_tokens: number`

    The number of input tokens used to create the 5 minute cache entry.

    default: 0, minimum: 0

### Cache Miss Messages Changed

- `CacheMissMessagesChanged object`

  A `cache_miss_reason` for a request whose `messages` differ from the previous request's in an earlier entry, instead of only having entries appended. The `model`, `system`, and `tools` match.

  See the [cache diagnostics guide](https://platform.claude.com/docs/en/build-with-claude/cache-diagnostics?sdk=http#cache-miss-reason-types) to learn what to change for each reason.

  - `type: "messages_changed"`

    default: messages_changed

  - `cache_missed_input_tokens: number`

    Approximate number of input tokens that would have been read from cache had the prefix matched the previous request.

### Cache Miss Model Changed

- `CacheMissModelChanged object`

  A `cache_miss_reason` for a request whose `model` or `speed` differs from the previous request's.

  See the [cache diagnostics guide](https://platform.claude.com/docs/en/build-with-claude/cache-diagnostics?sdk=http#cache-miss-reason-types) to learn what to change for each reason.

  - `type: "model_changed"`

    default: model_changed

  - `cache_missed_input_tokens: number`

    Approximate number of input tokens that would have been read from cache had the prefix matched the previous request.

### Cache Miss Previous Message Not Found

- `CacheMissPreviousMessageNotFound object`

  A `cache_miss_reason` for when the API doesn't have a stored record of the request that `diagnostics.previous_message_id` references.

  This doesn't mean that this request changed.

  See the [cache diagnostics guide](https://platform.claude.com/docs/en/build-with-claude/cache-diagnostics?sdk=http#cache-miss-reason-types) to learn what to change for each reason.

  - `type: "previous_message_not_found"`

    default: previous_message_not_found

### Cache Miss Reason

- `CacheMissReason = CacheMissModelChanged or CacheMissSystemChanged or CacheMissToolsChanged or 3 more`

  - `CacheMissModelChanged object`

    A `cache_miss_reason` for a request whose `model` or `speed` differs from the previous request's.

    See the [cache diagnostics guide](https://platform.claude.com/docs/en/build-with-claude/cache-diagnostics?sdk=http#cache-miss-reason-types) to learn what to change for each reason.

    - `type: "model_changed"`

      default: model_changed

    - `cache_missed_input_tokens: number`

      Approximate number of input tokens that would have been read from cache had the prefix matched the previous request.

  - `CacheMissSystemChanged object`

    A `cache_miss_reason` for a request whose `system` differs from the previous request's.

    See the [cache diagnostics guide](https://platform.claude.com/docs/en/build-with-claude/cache-diagnostics?sdk=http#cache-miss-reason-types) to learn what to change for each reason.

    - `type: "system_changed"`

      default: system_changed

    - `cache_missed_input_tokens: number`

      Approximate number of input tokens that would have been read from cache had the prefix matched the previous request.

  - `CacheMissToolsChanged object`

    A `cache_miss_reason` for a request whose `tools` differ from the previous request's, for example because tools were added, removed, or reordered.

    See the [cache diagnostics guide](https://platform.claude.com/docs/en/build-with-claude/cache-diagnostics?sdk=http#cache-miss-reason-types) to learn what to change for each reason.

    - `type: "tools_changed"`

      default: tools_changed

    - `cache_missed_input_tokens: number`

      Approximate number of input tokens that would have been read from cache had the prefix matched the previous request.

  - `CacheMissMessagesChanged object`

    A `cache_miss_reason` for a request whose `messages` differ from the previous request's in an earlier entry, instead of only having entries appended. The `model`, `system`, and `tools` match.

    See the [cache diagnostics guide](https://platform.claude.com/docs/en/build-with-claude/cache-diagnostics?sdk=http#cache-miss-reason-types) to learn what to change for each reason.

    - `type: "messages_changed"`

      default: messages_changed

    - `cache_missed_input_tokens: number`

      Approximate number of input tokens that would have been read from cache had the prefix matched the previous request.

  - `CacheMissPreviousMessageNotFound object`

    A `cache_miss_reason` for when the API doesn't have a stored record of the request that `diagnostics.previous_message_id` references.

    This doesn't mean that this request changed.

    See the [cache diagnostics guide](https://platform.claude.com/docs/en/build-with-claude/cache-diagnostics?sdk=http#cache-miss-reason-types) to learn what to change for each reason.

    - `type: "previous_message_not_found"`

      default: previous_message_not_found

  - `CacheMissUnavailable object`

    A `cache_miss_reason` for when the API can't give a diagnosis. The request itself was processed normally.

    This includes a request whose `model`, `system`, and `tools` match the previous request's but whose other prompt-affecting parameters, such as `thinking` or `tool_choice`, differ.

    See the [cache diagnostics guide](https://platform.claude.com/docs/en/build-with-claude/cache-diagnostics?sdk=http#cache-miss-reason-types) to learn what to change for each reason.

    - `type: "unavailable"`

      default: unavailable

### Cache Miss System Changed

- `CacheMissSystemChanged object`

  A `cache_miss_reason` for a request whose `system` differs from the previous request's.

  See the [cache diagnostics guide](https://platform.claude.com/docs/en/build-with-claude/cache-diagnostics?sdk=http#cache-miss-reason-types) to learn what to change for each reason.

  - `type: "system_changed"`

    default: system_changed

  - `cache_missed_input_tokens: number`

    Approximate number of input tokens that would have been read from cache had the prefix matched the previous request.

### Cache Miss Tools Changed

- `CacheMissToolsChanged object`

  A `cache_miss_reason` for a request whose `tools` differ from the previous request's, for example because tools were added, removed, or reordered.

  See the [cache diagnostics guide](https://platform.claude.com/docs/en/build-with-claude/cache-diagnostics?sdk=http#cache-miss-reason-types) to learn what to change for each reason.

  - `type: "tools_changed"`

    default: tools_changed

  - `cache_missed_input_tokens: number`

    Approximate number of input tokens that would have been read from cache had the prefix matched the previous request.

### Cache Miss Unavailable

- `CacheMissUnavailable object`

  A `cache_miss_reason` for when the API can't give a diagnosis. The request itself was processed normally.

  This includes a request whose `model`, `system`, and `tools` match the previous request's but whose other prompt-affecting parameters, such as `thinking` or `tool_choice`, differ.

  See the [cache diagnostics guide](https://platform.claude.com/docs/en/build-with-claude/cache-diagnostics?sdk=http#cache-miss-reason-types) to learn what to change for each reason.

  - `type: "unavailable"`

    default: unavailable

### Citation Char Location

- `CitationCharLocation object`

  - `type: "char_location"`

    default: char_location

  - `cited_text: string`

  - `document_index: number`

    minimum: 0

  - `document_title: string or null`

  - `end_char_index: number`

  - `file_id: string or null`

  - `start_char_index: number`

    minimum: 0

### Citation Char Location Param

- `CitationCharLocationParam object`

  - `type: "char_location"`

  - `cited_text: string`

  - `document_index: number`

    minimum: 0

  - `document_title: string or null`

    minLength: 1, maxLength: 500

  - `end_char_index: number`

  - `start_char_index: number`

    minimum: 0

### Citation Content Block Location

- `CitationContentBlockLocation object`

  - `type: "content_block_location"`

    default: content_block_location

  - `cited_text: string`

    The full text of the cited block range, concatenated.

    Always equals the contents of `content[start_block_index:end_block_index]` joined together. The text block is the minimal citable unit; this field is never a substring of a single block. Not counted toward output tokens, and not counted toward input tokens when sent back in subsequent turns.

  - `document_index: number`

    minimum: 0

  - `document_title: string or null`

  - `end_block_index: number`

    Exclusive 0-based end index of the cited block range in the source's `content` array.

    Always greater than `start_block_index`; a single-block citation has `end_block_index = start_block_index + 1`.

  - `file_id: string or null`

  - `start_block_index: number`

    0-based index of the first cited block in the source's `content` array.

    minimum: 0

### Citation Content Block Location Param

- `CitationContentBlockLocationParam object`

  - `type: "content_block_location"`

  - `cited_text: string`

    The full text of the cited block range, concatenated.

    Always equals the contents of `content[start_block_index:end_block_index]` joined together. The text block is the minimal citable unit; this field is never a substring of a single block. Not counted toward output tokens, and not counted toward input tokens when sent back in subsequent turns.

  - `document_index: number`

    minimum: 0

  - `document_title: string or null`

    minLength: 1, maxLength: 500

  - `end_block_index: number`

    Exclusive 0-based end index of the cited block range in the source's `content` array.

    Always greater than `start_block_index`; a single-block citation has `end_block_index = start_block_index + 1`.

  - `start_block_index: number`

    0-based index of the first cited block in the source's `content` array.

    minimum: 0

### Citation Page Location

- `CitationPageLocation object`

  - `type: "page_location"`

    default: page_location

  - `cited_text: string`

  - `document_index: number`

    minimum: 0

  - `document_title: string or null`

  - `end_page_number: number`

  - `file_id: string or null`

  - `start_page_number: number`

    minimum: 1

### Citation Page Location Param

- `CitationPageLocationParam object`

  - `type: "page_location"`

  - `cited_text: string`

  - `document_index: number`

    minimum: 0

  - `document_title: string or null`

    minLength: 1, maxLength: 500

  - `end_page_number: number`

  - `start_page_number: number`

    minimum: 1

### Citation Search Result Location Param

- `CitationSearchResultLocationParam object`

  - `type: "search_result_location"`

  - `cited_text: string`

    The full text of the cited block range, concatenated.

    Always equals the contents of `content[start_block_index:end_block_index]` joined together. The text block is the minimal citable unit; this field is never a substring of a single block. Not counted toward output tokens, and not counted toward input tokens when sent back in subsequent turns.

  - `end_block_index: number`

    Exclusive 0-based end index of the cited block range in the source's `content` array.

    Always greater than `start_block_index`; a single-block citation has `end_block_index = start_block_index + 1`.

  - `search_result_index: number`

    0-based index of the cited search result among all `search_result` content blocks in the request, in the order they appear across messages and tool results.

    Counted separately from `document_index`; server-side web search results are not included in this count.

    minimum: 0

  - `source: string`

  - `start_block_index: number`

    0-based index of the first cited block in the source's `content` array.

    minimum: 0

  - `title: string or null`

### Citation Web Search Result Location Param

- `CitationWebSearchResultLocationParam object`

  - `type: "web_search_result_location"`

  - `cited_text: string`

  - `encrypted_index: string`

  - `title: string or null`

    minLength: 1, maxLength: 512

  - `url: string`

    minLength: 1

### Citations Config

- `CitationsConfig object`

  - `enabled: boolean`

    default: false

### Citations Config Param

- `CitationsConfigParam object`

  - `enabled: optional boolean`

### Citations Delta

- `CitationsDelta object`

  - `type: "citations_delta"`

    default: citations_delta

  - `citation: CitationCharLocation or CitationPageLocation or CitationContentBlockLocation or 2 more`

    - `CitationCharLocation object`

      - `type: "char_location"`

        default: char_location

      - `cited_text: string`

      - `document_index: number`

        minimum: 0

      - `document_title: string or null`

      - `end_char_index: number`

      - `file_id: string or null`

      - `start_char_index: number`

        minimum: 0

    - `CitationPageLocation object`

      - `type: "page_location"`

        default: page_location

      - `cited_text: string`

      - `document_index: number`

        minimum: 0

      - `document_title: string or null`

      - `end_page_number: number`

      - `file_id: string or null`

      - `start_page_number: number`

        minimum: 1

    - `CitationContentBlockLocation object`

      - `type: "content_block_location"`

        default: content_block_location

      - `cited_text: string`

        The full text of the cited block range, concatenated.

        Always equals the contents of `content[start_block_index:end_block_index]` joined together. The text block is the minimal citable unit; this field is never a substring of a single block. Not counted toward output tokens, and not counted toward input tokens when sent back in subsequent turns.

      - `document_index: number`

        minimum: 0

      - `document_title: string or null`

      - `end_block_index: number`

        Exclusive 0-based end index of the cited block range in the source's `content` array.

        Always greater than `start_block_index`; a single-block citation has `end_block_index = start_block_index + 1`.

      - `file_id: string or null`

      - `start_block_index: number`

        0-based index of the first cited block in the source's `content` array.

        minimum: 0

    - `CitationsWebSearchResultLocation object`

      - `type: "web_search_result_location"`

        default: web_search_result_location

      - `cited_text: string`

      - `encrypted_index: string`

      - `title: string or null`

        maxLength: 512

      - `url: string`

    - `CitationsSearchResultLocation object`

      - `type: "search_result_location"`

        default: search_result_location

      - `cited_text: string`

        The full text of the cited block range, concatenated.

        Always equals the contents of `content[start_block_index:end_block_index]` joined together. The text block is the minimal citable unit; this field is never a substring of a single block. Not counted toward output tokens, and not counted toward input tokens when sent back in subsequent turns.

      - `end_block_index: number`

        Exclusive 0-based end index of the cited block range in the source's `content` array.

        Always greater than `start_block_index`; a single-block citation has `end_block_index = start_block_index + 1`.

      - `search_result_index: number`

        0-based index of the cited search result among all `search_result` content blocks in the request, in the order they appear across messages and tool results.

        Counted separately from `document_index`; server-side web search results are not included in this count.

        minimum: 0

      - `source: string`

      - `start_block_index: number`

        0-based index of the first cited block in the source's `content` array.

        minimum: 0

      - `title: string or null`

### Citations Search Result Location

- `CitationsSearchResultLocation object`

  - `type: "search_result_location"`

    default: search_result_location

  - `cited_text: string`

    The full text of the cited block range, concatenated.

    Always equals the contents of `content[start_block_index:end_block_index]` joined together. The text block is the minimal citable unit; this field is never a substring of a single block. Not counted toward output tokens, and not counted toward input tokens when sent back in subsequent turns.

  - `end_block_index: number`

    Exclusive 0-based end index of the cited block range in the source's `content` array.

    Always greater than `start_block_index`; a single-block citation has `end_block_index = start_block_index + 1`.

  - `search_result_index: number`

    0-based index of the cited search result among all `search_result` content blocks in the request, in the order they appear across messages and tool results.

    Counted separately from `document_index`; server-side web search results are not included in this count.

    minimum: 0

  - `source: string`

  - `start_block_index: number`

    0-based index of the first cited block in the source's `content` array.

    minimum: 0

  - `title: string or null`

### Citations Web Search Result Location

- `CitationsWebSearchResultLocation object`

  - `type: "web_search_result_location"`

    default: web_search_result_location

  - `cited_text: string`

  - `encrypted_index: string`

  - `title: string or null`

    maxLength: 512

  - `url: string`

### Code Execution Output Block

- `CodeExecutionOutputBlock object`

  - `type: "code_execution_output"`

    default: code_execution_output

  - `file_id: string`

### Code Execution Output Block Param

- `CodeExecutionOutputBlockParam object`

  - `type: "code_execution_output"`

  - `file_id: string`

### Code Execution Result Block

- `CodeExecutionResultBlock object`

  - `type: "code_execution_result"`

    default: code_execution_result

  - `content: array of CodeExecutionOutputBlock`

    - `type: "code_execution_output"`

      default: code_execution_output

    - `file_id: string`

  - `return_code: number`

  - `stderr: string`

  - `stdout: string`

### Code Execution Result Block Param

- `CodeExecutionResultBlockParam object`

  - `type: "code_execution_result"`

  - `content: array of CodeExecutionOutputBlockParam`

    - `type: "code_execution_output"`

    - `file_id: string`

  - `return_code: number`

  - `stderr: string`

  - `stdout: string`

### Code Execution Tool 20250522

- `CodeExecutionTool20250522 object`

  - `type: "code_execution_20250522"`

  - `name: "code_execution"`

    Name of the tool.

    This is how the tool will be called by the model and in `tool_use` blocks.

  - `allowed_callers: optional array of "direct" or "code_execution_20250825" or "code_execution_20260120" or "code_execution_20260521"`

    - `"direct"`

    - `"code_execution_20250825"`

    - `"code_execution_20260120"`

    - `"code_execution_20260521"`

  - `cache_control: optional CacheControlEphemeral or null`

    Create a cache control breakpoint at this content block.

    - `type: "ephemeral"`

    - `ttl: optional "5m" or "1h"`

      The time-to-live for the cache control breakpoint.

      This may be one the following values:

      - `5m`: 5 minutes
      - `1h`: 1 hour

      Defaults to `5m`. See [prompt caching pricing](https://platform.claude.com/docs/en/build-with-claude/prompt-caching?sdk=http) for details.

      - `"5m"`

      - `"1h"`

  - `defer_loading: optional boolean`

    If true, tool will not be included in initial system prompt. Only loaded when returned via tool_reference from tool search.

  - `strict: optional boolean`

    When true, guarantees schema validation on tool names and inputs

### Code Execution Tool 20250825

- `CodeExecutionTool20250825 object`

  - `type: "code_execution_20250825"`

  - `name: "code_execution"`

    Name of the tool.

    This is how the tool will be called by the model and in `tool_use` blocks.

  - `allowed_callers: optional array of "direct" or "code_execution_20250825" or "code_execution_20260120" or "code_execution_20260521"`

    - `"direct"`

    - `"code_execution_20250825"`

    - `"code_execution_20260120"`

    - `"code_execution_20260521"`

  - `cache_control: optional CacheControlEphemeral or null`

    Create a cache control breakpoint at this content block.

    - `type: "ephemeral"`

    - `ttl: optional "5m" or "1h"`

      The time-to-live for the cache control breakpoint.

      This may be one the following values:

      - `5m`: 5 minutes
      - `1h`: 1 hour

      Defaults to `5m`. See [prompt caching pricing](https://platform.claude.com/docs/en/build-with-claude/prompt-caching?sdk=http) for details.

      - `"5m"`

      - `"1h"`

  - `defer_loading: optional boolean`

    If true, tool will not be included in initial system prompt. Only loaded when returned via tool_reference from tool search.

  - `strict: optional boolean`

    When true, guarantees schema validation on tool names and inputs

### Code Execution Tool 20260120

- `CodeExecutionTool20260120 object`

  A `tools` entry for the code execution tool, version `code_execution_20260120`. It adds REPL state persistence to version `code_execution_20250825`.

  REPL state persistence applies with programmatic tool calling. With it, the Python interpreter state, such as variable bindings, persists across requests that reuse the container.

  See the [code execution tool guide](https://platform.claude.com/docs/en/agents-and-tools/tool-use/code-execution-tool?sdk=http#tool-versions) to learn what each tool version adds.

  - `type: "code_execution_20260120"`

  - `name: "code_execution"`

    Name of the tool.

    This is how the tool will be called by the model and in `tool_use` blocks.

  - `allowed_callers: optional array of "direct" or "code_execution_20250825" or "code_execution_20260120" or "code_execution_20260521"`

    - `"direct"`

    - `"code_execution_20250825"`

    - `"code_execution_20260120"`

    - `"code_execution_20260521"`

  - `cache_control: optional CacheControlEphemeral or null`

    Create a cache control breakpoint at this content block.

    - `type: "ephemeral"`

    - `ttl: optional "5m" or "1h"`

      The time-to-live for the cache control breakpoint.

      This may be one the following values:

      - `5m`: 5 minutes
      - `1h`: 1 hour

      Defaults to `5m`. See [prompt caching pricing](https://platform.claude.com/docs/en/build-with-claude/prompt-caching?sdk=http) for details.

      - `"5m"`

      - `"1h"`

  - `defer_loading: optional boolean`

    If true, tool will not be included in initial system prompt. Only loaded when returned via tool_reference from tool search.

  - `strict: optional boolean`

    When true, guarantees schema validation on tool names and inputs

### Code Execution Tool 20260521

- `CodeExecutionTool20260521 object`

  Code execution tool with REPL state persistence.

  - `type: "code_execution_20260521"`

  - `name: "code_execution"`

    Name of the tool.

    This is how the tool will be called by the model and in `tool_use` blocks.

  - `allowed_callers: optional array of "direct" or "code_execution_20250825" or "code_execution_20260120" or "code_execution_20260521"`

    - `"direct"`

    - `"code_execution_20250825"`

    - `"code_execution_20260120"`

    - `"code_execution_20260521"`

  - `cache_control: optional CacheControlEphemeral or null`

    Create a cache control breakpoint at this content block.

    - `type: "ephemeral"`

    - `ttl: optional "5m" or "1h"`

      The time-to-live for the cache control breakpoint.

      This may be one the following values:

      - `5m`: 5 minutes
      - `1h`: 1 hour

      Defaults to `5m`. See [prompt caching pricing](https://platform.claude.com/docs/en/build-with-claude/prompt-caching?sdk=http) for details.

      - `"5m"`

      - `"1h"`

  - `defer_loading: optional boolean`

    If true, tool will not be included in initial system prompt. Only loaded when returned via tool_reference from tool search.

  - `strict: optional boolean`

    When true, guarantees schema validation on tool names and inputs

### Code Execution Tool Result Block

- `CodeExecutionToolResultBlock object`

  - `type: "code_execution_tool_result"`

    default: code_execution_tool_result

  - `content: CodeExecutionToolResultBlockContent`

    - `CodeExecutionToolResultErrorObject object`

      - `type: "code_execution_tool_result_error"`

        default: code_execution_tool_result_error

      - `error_code: CodeExecutionToolResultErrorCode`

        - `"invalid_tool_input"`

        - `"unavailable"`

        - `"too_many_requests"`

        - `"execution_time_exceeded"`

    - `CodeExecutionResultBlock object`

      - `type: "code_execution_result"`

        default: code_execution_result

      - `content: array of CodeExecutionOutputBlock`

        - `type: "code_execution_output"`

          default: code_execution_output

        - `file_id: string`

      - `return_code: number`

      - `stderr: string`

      - `stdout: string`

    - `EncryptedCodeExecutionResultBlock object`

      The output and exit code of Python code that Claude ran with the code execution tool, with standard output in encrypted form.

      The API returns this block in place of `code_execution_result` when the code called the web search tool.

      See the [programmatic tool calling guide](https://platform.claude.com/docs/en/agents-and-tools/tool-use/programmatic-tool-calling?sdk=http) to learn more about programmatic tool calling.

      - `type: "encrypted_code_execution_result"`

        default: encrypted_code_execution_result

      - `content: array of CodeExecutionOutputBlock`

        - `type: "code_execution_output"`

          default: code_execution_output

        - `file_id: string`

      - `encrypted_stdout: string`

      - `return_code: number`

      - `stderr: string`

  - `tool_use_id: string`

    pattern: ^srvtoolu_[a-zA-Z0-9_]+$

### Code Execution Tool Result Block Content

- `CodeExecutionToolResultBlockContent = CodeExecutionToolResultErrorObject or CodeExecutionResultBlock or EncryptedCodeExecutionResultBlock`

  - `CodeExecutionToolResultErrorObject object`

    - `type: "code_execution_tool_result_error"`

      default: code_execution_tool_result_error

    - `error_code: CodeExecutionToolResultErrorCode`

      - `"invalid_tool_input"`

      - `"unavailable"`

      - `"too_many_requests"`

      - `"execution_time_exceeded"`

  - `CodeExecutionResultBlock object`

    - `type: "code_execution_result"`

      default: code_execution_result

    - `content: array of CodeExecutionOutputBlock`

      - `type: "code_execution_output"`

        default: code_execution_output

      - `file_id: string`

    - `return_code: number`

    - `stderr: string`

    - `stdout: string`

  - `EncryptedCodeExecutionResultBlock object`

    The output and exit code of Python code that Claude ran with the code execution tool, with standard output in encrypted form.

    The API returns this block in place of `code_execution_result` when the code called the web search tool.

    See the [programmatic tool calling guide](https://platform.claude.com/docs/en/agents-and-tools/tool-use/programmatic-tool-calling?sdk=http) to learn more about programmatic tool calling.

    - `type: "encrypted_code_execution_result"`

      default: encrypted_code_execution_result

    - `content: array of CodeExecutionOutputBlock`

      - `type: "code_execution_output"`

        default: code_execution_output

      - `file_id: string`

    - `encrypted_stdout: string`

    - `return_code: number`

    - `stderr: string`

### Code Execution Tool Result Block Param

- `CodeExecutionToolResultBlockParam object`

  - `type: "code_execution_tool_result"`

  - `content: CodeExecutionToolResultBlockParamContent`

    - `CodeExecutionToolResultErrorParam object`

      - `type: "code_execution_tool_result_error"`

      - `error_code: CodeExecutionToolResultErrorCode`

        - `"invalid_tool_input"`

        - `"unavailable"`

        - `"too_many_requests"`

        - `"execution_time_exceeded"`

    - `CodeExecutionResultBlockParam object`

      - `type: "code_execution_result"`

      - `content: array of CodeExecutionOutputBlockParam`

        - `type: "code_execution_output"`

        - `file_id: string`

      - `return_code: number`

      - `stderr: string`

      - `stdout: string`

    - `EncryptedCodeExecutionResultBlockParam object`

      The output and exit code of Python code that Claude ran with the code execution tool, with standard output in encrypted form, sent back in a later request.

      - `type: "encrypted_code_execution_result"`

      - `content: array of CodeExecutionOutputBlockParam`

        - `type: "code_execution_output"`

        - `file_id: string`

      - `encrypted_stdout: string`

      - `return_code: number`

      - `stderr: string`

  - `tool_use_id: string`

    pattern: ^srvtoolu_[a-zA-Z0-9_]+$

  - `cache_control: optional CacheControlEphemeral or null`

    Create a cache control breakpoint at this content block.

    - `type: "ephemeral"`

    - `ttl: optional "5m" or "1h"`

      The time-to-live for the cache control breakpoint.

      This may be one the following values:

      - `5m`: 5 minutes
      - `1h`: 1 hour

      Defaults to `5m`. See [prompt caching pricing](https://platform.claude.com/docs/en/build-with-claude/prompt-caching?sdk=http) for details.

      - `"5m"`

      - `"1h"`

### Code Execution Tool Result Block Param Content

- `CodeExecutionToolResultBlockParamContent = CodeExecutionToolResultErrorParam or CodeExecutionResultBlockParam or EncryptedCodeExecutionResultBlockParam`

  - `CodeExecutionToolResultErrorParam object`

    - `type: "code_execution_tool_result_error"`

    - `error_code: CodeExecutionToolResultErrorCode`

      - `"invalid_tool_input"`

      - `"unavailable"`

      - `"too_many_requests"`

      - `"execution_time_exceeded"`

  - `CodeExecutionResultBlockParam object`

    - `type: "code_execution_result"`

    - `content: array of CodeExecutionOutputBlockParam`

      - `type: "code_execution_output"`

      - `file_id: string`

    - `return_code: number`

    - `stderr: string`

    - `stdout: string`

  - `EncryptedCodeExecutionResultBlockParam object`

    The output and exit code of Python code that Claude ran with the code execution tool, with standard output in encrypted form, sent back in a later request.

    - `type: "encrypted_code_execution_result"`

    - `content: array of CodeExecutionOutputBlockParam`

      - `type: "code_execution_output"`

      - `file_id: string`

    - `encrypted_stdout: string`

    - `return_code: number`

    - `stderr: string`

### Code Execution Tool Result Error Code

- `CodeExecutionToolResultErrorCode = "invalid_tool_input" or "unavailable" or "too_many_requests" or "execution_time_exceeded"`

  - `"invalid_tool_input"`

  - `"unavailable"`

  - `"too_many_requests"`

  - `"execution_time_exceeded"`

### Code Execution Tool Result Error Object

- `CodeExecutionToolResultErrorObject object`

  - `type: "code_execution_tool_result_error"`

    default: code_execution_tool_result_error

  - `error_code: CodeExecutionToolResultErrorCode`

    - `"invalid_tool_input"`

    - `"unavailable"`

    - `"too_many_requests"`

    - `"execution_time_exceeded"`

### Code Execution Tool Result Error Param

- `CodeExecutionToolResultErrorParam object`

  - `type: "code_execution_tool_result_error"`

  - `error_code: CodeExecutionToolResultErrorCode`

    - `"invalid_tool_input"`

    - `"unavailable"`

    - `"too_many_requests"`

    - `"execution_time_exceeded"`

### Compaction Block Ambiguous Error Details

- `CompactionBlockAmbiguousErrorDetails object`

  - `error_code: "compaction_block_ambiguous"`

### Compaction Block Misplaced Error Details

- `CompactionBlockMisplacedErrorDetails object`

  - `error_code: "compaction_block_misplaced"`

### Compaction Content Mismatch Error Details

- `CompactionContentMismatchErrorDetails object`

  - `error_code: "compaction_content_mismatch"`

### Compaction Incomplete Turn Error Details

- `CompactionIncompleteTurnErrorDetails object`

  - `error_code: "compaction_incomplete_turn"`

### Compaction Nothing To Summarize Error Details

- `CompactionNothingToSummarizeErrorDetails object`

  - `error_code: "compaction_nothing_to_summarize"`

### Compaction Signature Invalid Error Details

- `CompactionSignatureInvalidErrorDetails object`

  - `error_code: "compaction_signature_invalid"`

### Compaction Too Many Tool References Error Details

- `CompactionTooManyToolReferencesErrorDetails object`

  - `error_code: "compaction_too_many_tool_references"`

### Compaction Tool Changes Mismatch Error Details

- `CompactionToolChangesMismatchErrorDetails object`

  - `error_code: "compaction_tool_changes_mismatch"`

### Compaction Unavailable Error Details

- `CompactionUnavailableErrorDetails object`

  - `error_code: "compaction_unavailable"`

### Computer Cursor Position Config

- `ComputerCursorPositionConfig object`

  `cursor_position`'s config overrides.

  - `defer_loading: optional boolean or null`

    Defer loading for this member. Must resolve to the same value on every enabled member of the toolset.

  - `enabled: optional boolean or null`

    Whether this member is offered to the model. Default is per member, per the toolset's documentation. A member whose enabled resolves false is withheld from the served schema.

### Computer Cursor Position Input

- `ComputerCursorPositionInput object`

  Get the current (x, y) pixel coordinate of the cursor.

### Computer Cursor Position Tool Use Block

- `ComputerCursorPositionToolUseBlock object`

  - `type: "tool_use"`

    default: tool_use

  - `id: string`

    pattern: ^[a-zA-Z0-9_-]+$

  - `caller: ToolUseCaller`

    Which party invoked the tool call: the model directly, or a server tool on its behalf.

    - `DirectCaller object`

      Tool invocation directly from the model.

      - `type: "direct"`

    - `ServerToolCaller object`

      Tool invocation generated by a server-side tool.

      - `type: "code_execution_20250825"`

      - `tool_id: string`

        pattern: ^srvtoolu_[a-zA-Z0-9_]+$

    - `ServerToolCaller20260120 object`

      - `type: "code_execution_20260120"`

      - `tool_id: string`

        pattern: ^srvtoolu_[a-zA-Z0-9_]+$

  - `input: ComputerCursorPositionInput`

    Get the current (x, y) pixel coordinate of the cursor.

  - `name: "cursor_position"`

  - `toolset_name: "computer"`

### Computer Double Click Config

- `ComputerDoubleClickConfig object`

  `double_click`'s config overrides.

  - `defer_loading: optional boolean or null`

    Defer loading for this member. Must resolve to the same value on every enabled member of the toolset.

  - `enabled: optional boolean or null`

    Whether this member is offered to the model. Default is per member, per the toolset's documentation. A member whose enabled resolves false is withheld from the served schema.

### Computer Double Click Input

- `ComputerDoubleClickInput object`

  Double-click the left mouse button at the specified (x, y) pixel coordinate, or
  the current cursor position if `coordinate` is omitted.

  - `coordinate: optional array of number or null`

    (x, y): x pixels from the left edge, y pixels from the top edge.

    minItems: 2, maxItems: 2

  - `text: optional string or null`

    Optional key combination to hold down during this action (e.g. "ctrl", "shift", "ctrl+shift").

### Computer Double Click Tool Use Block

- `ComputerDoubleClickToolUseBlock object`

  - `type: "tool_use"`

    default: tool_use

  - `id: string`

    pattern: ^[a-zA-Z0-9_-]+$

  - `caller: ToolUseCaller`

    Which party invoked the tool call: the model directly, or a server tool on its behalf.

    - `DirectCaller object`

      Tool invocation directly from the model.

      - `type: "direct"`

    - `ServerToolCaller object`

      Tool invocation generated by a server-side tool.

      - `type: "code_execution_20250825"`

      - `tool_id: string`

        pattern: ^srvtoolu_[a-zA-Z0-9_]+$

    - `ServerToolCaller20260120 object`

      - `type: "code_execution_20260120"`

      - `tool_id: string`

        pattern: ^srvtoolu_[a-zA-Z0-9_]+$

  - `input: ComputerDoubleClickInput`

    Double-click the left mouse button at the specified (x, y) pixel coordinate, or
    the current cursor position if `coordinate` is omitted.

    - `coordinate: optional array of number or null`

      (x, y): x pixels from the left edge, y pixels from the top edge.

      minItems: 2, maxItems: 2

    - `text: optional string or null`

      Optional key combination to hold down during this action (e.g. "ctrl", "shift", "ctrl+shift").

  - `name: "double_click"`

  - `toolset_name: "computer"`

### Computer Hold Key Config

- `ComputerHoldKeyConfig object`

  `hold_key`'s config overrides.

  - `defer_loading: optional boolean or null`

    Defer loading for this member. Must resolve to the same value on every enabled member of the toolset.

  - `enabled: optional boolean or null`

    Whether this member is offered to the model. Default is per member, per the toolset's documentation. A member whose enabled resolves false is withheld from the served schema.

### Computer Hold Key Input

- `ComputerHoldKeyInput object`

  Hold down a key or key-combination for a specified duration. Uses the same key
  syntax as `key`.

  - `duration: number`

    Duration to hold the key, in seconds.

    maximum: 300

  - `text: string`

    The key or key-combination to hold.

### Computer Hold Key Tool Use Block

- `ComputerHoldKeyToolUseBlock object`

  - `type: "tool_use"`

    default: tool_use

  - `id: string`

    pattern: ^[a-zA-Z0-9_-]+$

  - `caller: ToolUseCaller`

    Which party invoked the tool call: the model directly, or a server tool on its behalf.

    - `DirectCaller object`

      Tool invocation directly from the model.

      - `type: "direct"`

    - `ServerToolCaller object`

      Tool invocation generated by a server-side tool.

      - `type: "code_execution_20250825"`

      - `tool_id: string`

        pattern: ^srvtoolu_[a-zA-Z0-9_]+$

    - `ServerToolCaller20260120 object`

      - `type: "code_execution_20260120"`

      - `tool_id: string`

        pattern: ^srvtoolu_[a-zA-Z0-9_]+$

  - `input: ComputerHoldKeyInput`

    Hold down a key or key-combination for a specified duration. Uses the same key
    syntax as `key`.

    - `duration: number`

      Duration to hold the key, in seconds.

      maximum: 300

    - `text: string`

      The key or key-combination to hold.

  - `name: "hold_key"`

  - `toolset_name: "computer"`

### Computer Key Config

- `ComputerKeyConfig object`

  `key`'s config overrides.

  - `defer_loading: optional boolean or null`

    Defer loading for this member. Must resolve to the same value on every enabled member of the toolset.

  - `enabled: optional boolean or null`

    Whether this member is offered to the model. Default is per member, per the toolset's documentation. A member whose enabled resolves false is withheld from the served schema.

### Computer Key Input

- `ComputerKeyInput object`

  Press a key or key-combination on the keyboard. Use "+" to combine modifiers with
  a key (e.g. "ctrl+s", "alt+Tab", "ctrl+shift+Escape"). Key names are
  case-insensitive; common names like "Return", "Tab", "Escape", "Up", "Down",
  "Left", "Right", "Home", "End", "Page_Up", "Page_Down", "Delete", "BackSpace" are
  supported.

  - `text: string`

    The key or key-combination to press.

  - `repeat: optional number or null`

    Number of times to repeat the key press. Default is 1.

    minimum: 1, maximum: 100

### Computer Key Tool Use Block

- `ComputerKeyToolUseBlock object`

  - `type: "tool_use"`

    default: tool_use

  - `id: string`

    pattern: ^[a-zA-Z0-9_-]+$

  - `caller: ToolUseCaller`

    Which party invoked the tool call: the model directly, or a server tool on its behalf.

    - `DirectCaller object`

      Tool invocation directly from the model.

      - `type: "direct"`

    - `ServerToolCaller object`

      Tool invocation generated by a server-side tool.

      - `type: "code_execution_20250825"`

      - `tool_id: string`

        pattern: ^srvtoolu_[a-zA-Z0-9_]+$

    - `ServerToolCaller20260120 object`

      - `type: "code_execution_20260120"`

      - `tool_id: string`

        pattern: ^srvtoolu_[a-zA-Z0-9_]+$

  - `input: ComputerKeyInput`

    Press a key or key-combination on the keyboard. Use "+" to combine modifiers with
    a key (e.g. "ctrl+s", "alt+Tab", "ctrl+shift+Escape"). Key names are
    case-insensitive; common names like "Return", "Tab", "Escape", "Up", "Down",
    "Left", "Right", "Home", "End", "Page_Up", "Page_Down", "Delete", "BackSpace" are
    supported.

    - `text: string`

      The key or key-combination to press.

    - `repeat: optional number or null`

      Number of times to repeat the key press. Default is 1.

      minimum: 1, maximum: 100

  - `name: "key"`

  - `toolset_name: "computer"`

### Computer Left Click Config

- `ComputerLeftClickConfig object`

  `left_click`'s config overrides.

  - `defer_loading: optional boolean or null`

    Defer loading for this member. Must resolve to the same value on every enabled member of the toolset.

  - `enabled: optional boolean or null`

    Whether this member is offered to the model. Default is per member, per the toolset's documentation. A member whose enabled resolves false is withheld from the served schema.

### Computer Left Click Drag Config

- `ComputerLeftClickDragConfig object`

  `left_click_drag`'s config overrides.

  - `defer_loading: optional boolean or null`

    Defer loading for this member. Must resolve to the same value on every enabled member of the toolset.

  - `enabled: optional boolean or null`

    Whether this member is offered to the model. Default is per member, per the toolset's documentation. A member whose enabled resolves false is withheld from the served schema.

### Computer Left Click Drag Input

- `ComputerLeftClickDragInput object`

  Click and drag the cursor from `start_coordinate` to `coordinate`.

  - `coordinate: array of number`

    (x, y): x pixels from the left edge, y pixels from the top edge.

    minItems: 2, maxItems: 2

  - `start_coordinate: array of number`

    (x, y): x pixels from the left edge, y pixels from the top edge.

    minItems: 2, maxItems: 2

  - `text: optional string or null`

    Optional key combination to hold down during this action (e.g. "ctrl", "shift", "ctrl+shift").

### Computer Left Click Drag Tool Use Block

- `ComputerLeftClickDragToolUseBlock object`

  - `type: "tool_use"`

    default: tool_use

  - `id: string`

    pattern: ^[a-zA-Z0-9_-]+$

  - `caller: ToolUseCaller`

    Which party invoked the tool call: the model directly, or a server tool on its behalf.

    - `DirectCaller object`

      Tool invocation directly from the model.

      - `type: "direct"`

    - `ServerToolCaller object`

      Tool invocation generated by a server-side tool.

      - `type: "code_execution_20250825"`

      - `tool_id: string`

        pattern: ^srvtoolu_[a-zA-Z0-9_]+$

    - `ServerToolCaller20260120 object`

      - `type: "code_execution_20260120"`

      - `tool_id: string`

        pattern: ^srvtoolu_[a-zA-Z0-9_]+$

  - `input: ComputerLeftClickDragInput`

    Click and drag the cursor from `start_coordinate` to `coordinate`.

    - `coordinate: array of number`

      (x, y): x pixels from the left edge, y pixels from the top edge.

      minItems: 2, maxItems: 2

    - `start_coordinate: array of number`

      (x, y): x pixels from the left edge, y pixels from the top edge.

      minItems: 2, maxItems: 2

    - `text: optional string or null`

      Optional key combination to hold down during this action (e.g. "ctrl", "shift", "ctrl+shift").

  - `name: "left_click_drag"`

  - `toolset_name: "computer"`

### Computer Left Click Input

- `ComputerLeftClickInput object`

  Click the left mouse button at the specified (x, y) pixel coordinate, or the
  current cursor position if `coordinate` is omitted.

  - `coordinate: optional array of number or null`

    (x, y): x pixels from the left edge, y pixels from the top edge.

    minItems: 2, maxItems: 2

  - `text: optional string or null`

    Optional key combination to hold down during this action (e.g. "ctrl", "shift", "ctrl+shift").

### Computer Left Click Tool Use Block

- `ComputerLeftClickToolUseBlock object`

  - `type: "tool_use"`

    default: tool_use

  - `id: string`

    pattern: ^[a-zA-Z0-9_-]+$

  - `caller: ToolUseCaller`

    Which party invoked the tool call: the model directly, or a server tool on its behalf.

    - `DirectCaller object`

      Tool invocation directly from the model.

      - `type: "direct"`

    - `ServerToolCaller object`

      Tool invocation generated by a server-side tool.

      - `type: "code_execution_20250825"`

      - `tool_id: string`

        pattern: ^srvtoolu_[a-zA-Z0-9_]+$

    - `ServerToolCaller20260120 object`

      - `type: "code_execution_20260120"`

      - `tool_id: string`

        pattern: ^srvtoolu_[a-zA-Z0-9_]+$

  - `input: ComputerLeftClickInput`

    Click the left mouse button at the specified (x, y) pixel coordinate, or the
    current cursor position if `coordinate` is omitted.

    - `coordinate: optional array of number or null`

      (x, y): x pixels from the left edge, y pixels from the top edge.

      minItems: 2, maxItems: 2

    - `text: optional string or null`

      Optional key combination to hold down during this action (e.g. "ctrl", "shift", "ctrl+shift").

  - `name: "left_click"`

  - `toolset_name: "computer"`

### Computer Left Mouse Down Config

- `ComputerLeftMouseDownConfig object`

  `left_mouse_down`'s config overrides.

  - `defer_loading: optional boolean or null`

    Defer loading for this member. Must resolve to the same value on every enabled member of the toolset.

  - `enabled: optional boolean or null`

    Whether this member is offered to the model. Default is per member, per the toolset's documentation. A member whose enabled resolves false is withheld from the served schema.

### Computer Left Mouse Down Input

- `ComputerLeftMouseDownInput object`

  Press and hold the left mouse button at the current cursor position.

### Computer Left Mouse Down Tool Use Block

- `ComputerLeftMouseDownToolUseBlock object`

  - `type: "tool_use"`

    default: tool_use

  - `id: string`

    pattern: ^[a-zA-Z0-9_-]+$

  - `caller: ToolUseCaller`

    Which party invoked the tool call: the model directly, or a server tool on its behalf.

    - `DirectCaller object`

      Tool invocation directly from the model.

      - `type: "direct"`

    - `ServerToolCaller object`

      Tool invocation generated by a server-side tool.

      - `type: "code_execution_20250825"`

      - `tool_id: string`

        pattern: ^srvtoolu_[a-zA-Z0-9_]+$

    - `ServerToolCaller20260120 object`

      - `type: "code_execution_20260120"`

      - `tool_id: string`

        pattern: ^srvtoolu_[a-zA-Z0-9_]+$

  - `input: ComputerLeftMouseDownInput`

    Press and hold the left mouse button at the current cursor position.

  - `name: "left_mouse_down"`

  - `toolset_name: "computer"`

### Computer Left Mouse Up Config

- `ComputerLeftMouseUpConfig object`

  `left_mouse_up`'s config overrides.

  - `defer_loading: optional boolean or null`

    Defer loading for this member. Must resolve to the same value on every enabled member of the toolset.

  - `enabled: optional boolean or null`

    Whether this member is offered to the model. Default is per member, per the toolset's documentation. A member whose enabled resolves false is withheld from the served schema.

### Computer Left Mouse Up Input

- `ComputerLeftMouseUpInput object`

  Release the left mouse button.

### Computer Left Mouse Up Tool Use Block

- `ComputerLeftMouseUpToolUseBlock object`

  - `type: "tool_use"`

    default: tool_use

  - `id: string`

    pattern: ^[a-zA-Z0-9_-]+$

  - `caller: ToolUseCaller`

    Which party invoked the tool call: the model directly, or a server tool on its behalf.

    - `DirectCaller object`

      Tool invocation directly from the model.

      - `type: "direct"`

    - `ServerToolCaller object`

      Tool invocation generated by a server-side tool.

      - `type: "code_execution_20250825"`

      - `tool_id: string`

        pattern: ^srvtoolu_[a-zA-Z0-9_]+$

    - `ServerToolCaller20260120 object`

      - `type: "code_execution_20260120"`

      - `tool_id: string`

        pattern: ^srvtoolu_[a-zA-Z0-9_]+$

  - `input: ComputerLeftMouseUpInput`

    Release the left mouse button.

  - `name: "left_mouse_up"`

  - `toolset_name: "computer"`

### Computer Middle Click Config

- `ComputerMiddleClickConfig object`

  `middle_click`'s config overrides.

  - `defer_loading: optional boolean or null`

    Defer loading for this member. Must resolve to the same value on every enabled member of the toolset.

  - `enabled: optional boolean or null`

    Whether this member is offered to the model. Default is per member, per the toolset's documentation. A member whose enabled resolves false is withheld from the served schema.

### Computer Middle Click Input

- `ComputerMiddleClickInput object`

  Click the middle mouse button at the specified (x, y) pixel coordinate, or the
  current cursor position if `coordinate` is omitted.

  - `coordinate: optional array of number or null`

    (x, y): x pixels from the left edge, y pixels from the top edge.

    minItems: 2, maxItems: 2

  - `text: optional string or null`

    Optional key combination to hold down during this action (e.g. "ctrl", "shift", "ctrl+shift").

### Computer Middle Click Tool Use Block

- `ComputerMiddleClickToolUseBlock object`

  - `type: "tool_use"`

    default: tool_use

  - `id: string`

    pattern: ^[a-zA-Z0-9_-]+$

  - `caller: ToolUseCaller`

    Which party invoked the tool call: the model directly, or a server tool on its behalf.

    - `DirectCaller object`

      Tool invocation directly from the model.

      - `type: "direct"`

    - `ServerToolCaller object`

      Tool invocation generated by a server-side tool.

      - `type: "code_execution_20250825"`

      - `tool_id: string`

        pattern: ^srvtoolu_[a-zA-Z0-9_]+$

    - `ServerToolCaller20260120 object`

      - `type: "code_execution_20260120"`

      - `tool_id: string`

        pattern: ^srvtoolu_[a-zA-Z0-9_]+$

  - `input: ComputerMiddleClickInput`

    Click the middle mouse button at the specified (x, y) pixel coordinate, or the
    current cursor position if `coordinate` is omitted.

    - `coordinate: optional array of number or null`

      (x, y): x pixels from the left edge, y pixels from the top edge.

      minItems: 2, maxItems: 2

    - `text: optional string or null`

      Optional key combination to hold down during this action (e.g. "ctrl", "shift", "ctrl+shift").

  - `name: "middle_click"`

  - `toolset_name: "computer"`

### Computer Mouse Move Config

- `ComputerMouseMoveConfig object`

  `mouse_move`'s config overrides.

  - `defer_loading: optional boolean or null`

    Defer loading for this member. Must resolve to the same value on every enabled member of the toolset.

  - `enabled: optional boolean or null`

    Whether this member is offered to the model. Default is per member, per the toolset's documentation. A member whose enabled resolves false is withheld from the served schema.

### Computer Mouse Move Input

- `ComputerMouseMoveInput object`

  Move the cursor to a specified (x, y) pixel coordinate. Use this ONLY to hover
  without clicking; otherwise use a click action directly.

  - `coordinate: array of number`

    (x, y): x pixels from the left edge, y pixels from the top edge.

    minItems: 2, maxItems: 2

### Computer Mouse Move Tool Use Block

- `ComputerMouseMoveToolUseBlock object`

  - `type: "tool_use"`

    default: tool_use

  - `id: string`

    pattern: ^[a-zA-Z0-9_-]+$

  - `caller: ToolUseCaller`

    Which party invoked the tool call: the model directly, or a server tool on its behalf.

    - `DirectCaller object`

      Tool invocation directly from the model.

      - `type: "direct"`

    - `ServerToolCaller object`

      Tool invocation generated by a server-side tool.

      - `type: "code_execution_20250825"`

      - `tool_id: string`

        pattern: ^srvtoolu_[a-zA-Z0-9_]+$

    - `ServerToolCaller20260120 object`

      - `type: "code_execution_20260120"`

      - `tool_id: string`

        pattern: ^srvtoolu_[a-zA-Z0-9_]+$

  - `input: ComputerMouseMoveInput`

    Move the cursor to a specified (x, y) pixel coordinate. Use this ONLY to hover
    without clicking; otherwise use a click action directly.

    - `coordinate: array of number`

      (x, y): x pixels from the left edge, y pixels from the top edge.

      minItems: 2, maxItems: 2

  - `name: "mouse_move"`

  - `toolset_name: "computer"`

### Computer Right Click Config

- `ComputerRightClickConfig object`

  `right_click`'s config overrides.

  - `defer_loading: optional boolean or null`

    Defer loading for this member. Must resolve to the same value on every enabled member of the toolset.

  - `enabled: optional boolean or null`

    Whether this member is offered to the model. Default is per member, per the toolset's documentation. A member whose enabled resolves false is withheld from the served schema.

### Computer Right Click Input

- `ComputerRightClickInput object`

  Click the right mouse button at the specified (x, y) pixel coordinate, or the
  current cursor position if `coordinate` is omitted.

  - `coordinate: optional array of number or null`

    (x, y): x pixels from the left edge, y pixels from the top edge.

    minItems: 2, maxItems: 2

  - `text: optional string or null`

    Optional key combination to hold down during this action (e.g. "ctrl", "shift", "ctrl+shift").

### Computer Right Click Tool Use Block

- `ComputerRightClickToolUseBlock object`

  - `type: "tool_use"`

    default: tool_use

  - `id: string`

    pattern: ^[a-zA-Z0-9_-]+$

  - `caller: ToolUseCaller`

    Which party invoked the tool call: the model directly, or a server tool on its behalf.

    - `DirectCaller object`

      Tool invocation directly from the model.

      - `type: "direct"`

    - `ServerToolCaller object`

      Tool invocation generated by a server-side tool.

      - `type: "code_execution_20250825"`

      - `tool_id: string`

        pattern: ^srvtoolu_[a-zA-Z0-9_]+$

    - `ServerToolCaller20260120 object`

      - `type: "code_execution_20260120"`

      - `tool_id: string`

        pattern: ^srvtoolu_[a-zA-Z0-9_]+$

  - `input: ComputerRightClickInput`

    Click the right mouse button at the specified (x, y) pixel coordinate, or the
    current cursor position if `coordinate` is omitted.

    - `coordinate: optional array of number or null`

      (x, y): x pixels from the left edge, y pixels from the top edge.

      minItems: 2, maxItems: 2

    - `text: optional string or null`

      Optional key combination to hold down during this action (e.g. "ctrl", "shift", "ctrl+shift").

  - `name: "right_click"`

  - `toolset_name: "computer"`

### Computer Screenshot Config

- `ComputerScreenshotConfig object`

  `screenshot`'s config overrides.

  - `defer_loading: optional boolean or null`

    Defer loading for this member. Must resolve to the same value on every enabled member of the toolset.

  - `enabled: optional boolean or null`

    Whether this member is offered to the model. Default is per member, per the toolset's documentation. A member whose enabled resolves false is withheld from the served schema.

### Computer Screenshot Input

- `ComputerScreenshotInput object`

  Take a screenshot of the screen.

### Computer Screenshot Tool Use Block

- `ComputerScreenshotToolUseBlock object`

  - `type: "tool_use"`

    default: tool_use

  - `id: string`

    pattern: ^[a-zA-Z0-9_-]+$

  - `caller: ToolUseCaller`

    Which party invoked the tool call: the model directly, or a server tool on its behalf.

    - `DirectCaller object`

      Tool invocation directly from the model.

      - `type: "direct"`

    - `ServerToolCaller object`

      Tool invocation generated by a server-side tool.

      - `type: "code_execution_20250825"`

      - `tool_id: string`

        pattern: ^srvtoolu_[a-zA-Z0-9_]+$

    - `ServerToolCaller20260120 object`

      - `type: "code_execution_20260120"`

      - `tool_id: string`

        pattern: ^srvtoolu_[a-zA-Z0-9_]+$

  - `input: ComputerScreenshotInput`

    Take a screenshot of the screen.

  - `name: "screenshot"`

  - `toolset_name: "computer"`

### Computer Scroll Config

- `ComputerScrollConfig object`

  `scroll`'s config overrides.

  - `defer_loading: optional boolean or null`

    Defer loading for this member. Must resolve to the same value on every enabled member of the toolset.

  - `enabled: optional boolean or null`

    Whether this member is offered to the model. Default is per member, per the toolset's documentation. A member whose enabled resolves false is withheld from the served schema.

### Computer Scroll Direction

- `ComputerScrollDirection = "up" or "down" or "left" or "right"`

  - `"up"`

  - `"down"`

  - `"left"`

  - `"right"`

### Computer Scroll Input

- `ComputerScrollInput object`

  Scroll the screen at the specified (x, y) pixel coordinate, or the current cursor
  position if `coordinate` is omitted. Do NOT use PageUp/PageDown to scroll.

  - `scroll_amount: number`

    Number of 'clicks' of the scroll wheel.

  - `scroll_direction: ComputerScrollDirection`

    - `"up"`

    - `"down"`

    - `"left"`

    - `"right"`

  - `coordinate: optional array of number or null`

    (x, y): x pixels from the left edge, y pixels from the top edge.

    minItems: 2, maxItems: 2

  - `text: optional string or null`

    Optional key combination to hold down during this action (e.g. "ctrl", "shift", "ctrl+shift").

### Computer Scroll Tool Use Block

- `ComputerScrollToolUseBlock object`

  - `type: "tool_use"`

    default: tool_use

  - `id: string`

    pattern: ^[a-zA-Z0-9_-]+$

  - `caller: ToolUseCaller`

    Which party invoked the tool call: the model directly, or a server tool on its behalf.

    - `DirectCaller object`

      Tool invocation directly from the model.

      - `type: "direct"`

    - `ServerToolCaller object`

      Tool invocation generated by a server-side tool.

      - `type: "code_execution_20250825"`

      - `tool_id: string`

        pattern: ^srvtoolu_[a-zA-Z0-9_]+$

    - `ServerToolCaller20260120 object`

      - `type: "code_execution_20260120"`

      - `tool_id: string`

        pattern: ^srvtoolu_[a-zA-Z0-9_]+$

  - `input: ComputerScrollInput`

    Scroll the screen at the specified (x, y) pixel coordinate, or the current cursor
    position if `coordinate` is omitted. Do NOT use PageUp/PageDown to scroll.

    - `scroll_amount: number`

      Number of 'clicks' of the scroll wheel.

    - `scroll_direction: ComputerScrollDirection`

      - `"up"`

      - `"down"`

      - `"left"`

      - `"right"`

    - `coordinate: optional array of number or null`

      (x, y): x pixels from the left edge, y pixels from the top edge.

      minItems: 2, maxItems: 2

    - `text: optional string or null`

      Optional key combination to hold down during this action (e.g. "ctrl", "shift", "ctrl+shift").

  - `name: "scroll"`

  - `toolset_name: "computer"`

### Computer Tool Use Block

- `ComputerToolUseBlock = ComputerKeyToolUseBlock or ComputerHoldKeyToolUseBlock or ComputerTypeToolUseBlock or 14 more`

  - `ComputerKeyToolUseBlock object`

    - `type: "tool_use"`

      default: tool_use

    - `id: string`

      pattern: ^[a-zA-Z0-9_-]+$

    - `caller: ToolUseCaller`

      Which party invoked the tool call: the model directly, or a server tool on its behalf.

      - `DirectCaller object`

        Tool invocation directly from the model.

        - `type: "direct"`

      - `ServerToolCaller object`

        Tool invocation generated by a server-side tool.

        - `type: "code_execution_20250825"`

        - `tool_id: string`

          pattern: ^srvtoolu_[a-zA-Z0-9_]+$

      - `ServerToolCaller20260120 object`

        - `type: "code_execution_20260120"`

        - `tool_id: string`

          pattern: ^srvtoolu_[a-zA-Z0-9_]+$

    - `input: ComputerKeyInput`

      Press a key or key-combination on the keyboard. Use "+" to combine modifiers with
      a key (e.g. "ctrl+s", "alt+Tab", "ctrl+shift+Escape"). Key names are
      case-insensitive; common names like "Return", "Tab", "Escape", "Up", "Down",
      "Left", "Right", "Home", "End", "Page_Up", "Page_Down", "Delete", "BackSpace" are
      supported.

      - `text: string`

        The key or key-combination to press.

      - `repeat: optional number or null`

        Number of times to repeat the key press. Default is 1.

        minimum: 1, maximum: 100

    - `name: "key"`

    - `toolset_name: "computer"`

  - `ComputerHoldKeyToolUseBlock object`

    - `type: "tool_use"`

      default: tool_use

    - `id: string`

      pattern: ^[a-zA-Z0-9_-]+$

    - `caller: ToolUseCaller`

      Which party invoked the tool call: the model directly, or a server tool on its behalf.

    - `input: ComputerHoldKeyInput`

      Hold down a key or key-combination for a specified duration. Uses the same key
      syntax as `key`.

      - `duration: number`

        Duration to hold the key, in seconds.

        maximum: 300

      - `text: string`

        The key or key-combination to hold.

    - `name: "hold_key"`

    - `toolset_name: "computer"`

  - `ComputerTypeToolUseBlock object`

    - `type: "tool_use"`

      default: tool_use

    - `id: string`

      pattern: ^[a-zA-Z0-9_-]+$

    - `caller: ToolUseCaller`

      Which party invoked the tool call: the model directly, or a server tool on its behalf.

    - `input: ComputerTypeInput`

      Type a string of text on the keyboard.

      - `text: string`

        The text to type.

    - `name: "type"`

    - `toolset_name: "computer"`

  - `ComputerCursorPositionToolUseBlock object`

    - `type: "tool_use"`

      default: tool_use

    - `id: string`

      pattern: ^[a-zA-Z0-9_-]+$

    - `caller: ToolUseCaller`

      Which party invoked the tool call: the model directly, or a server tool on its behalf.

    - `input: ComputerCursorPositionInput`

      Get the current (x, y) pixel coordinate of the cursor.

    - `name: "cursor_position"`

    - `toolset_name: "computer"`

  - `ComputerMouseMoveToolUseBlock object`

    - `type: "tool_use"`

      default: tool_use

    - `id: string`

      pattern: ^[a-zA-Z0-9_-]+$

    - `caller: ToolUseCaller`

      Which party invoked the tool call: the model directly, or a server tool on its behalf.

    - `input: ComputerMouseMoveInput`

      Move the cursor to a specified (x, y) pixel coordinate. Use this ONLY to hover
      without clicking; otherwise use a click action directly.

      - `coordinate: array of number`

        (x, y): x pixels from the left edge, y pixels from the top edge.

        minItems: 2, maxItems: 2

    - `name: "mouse_move"`

    - `toolset_name: "computer"`

  - `ComputerLeftMouseDownToolUseBlock object`

    - `type: "tool_use"`

      default: tool_use

    - `id: string`

      pattern: ^[a-zA-Z0-9_-]+$

    - `caller: ToolUseCaller`

      Which party invoked the tool call: the model directly, or a server tool on its behalf.

    - `input: ComputerLeftMouseDownInput`

      Press and hold the left mouse button at the current cursor position.

    - `name: "left_mouse_down"`

    - `toolset_name: "computer"`

  - `ComputerLeftMouseUpToolUseBlock object`

    - `type: "tool_use"`

      default: tool_use

    - `id: string`

      pattern: ^[a-zA-Z0-9_-]+$

    - `caller: ToolUseCaller`

      Which party invoked the tool call: the model directly, or a server tool on its behalf.

    - `input: ComputerLeftMouseUpInput`

      Release the left mouse button.

    - `name: "left_mouse_up"`

    - `toolset_name: "computer"`

  - `ComputerLeftClickToolUseBlock object`

    - `type: "tool_use"`

      default: tool_use

    - `id: string`

      pattern: ^[a-zA-Z0-9_-]+$

    - `caller: ToolUseCaller`

      Which party invoked the tool call: the model directly, or a server tool on its behalf.

    - `input: ComputerLeftClickInput`

      Click the left mouse button at the specified (x, y) pixel coordinate, or the
      current cursor position if `coordinate` is omitted.

      - `coordinate: optional array of number or null`

        (x, y): x pixels from the left edge, y pixels from the top edge.

        minItems: 2, maxItems: 2

      - `text: optional string or null`

        Optional key combination to hold down during this action (e.g. "ctrl", "shift", "ctrl+shift").

    - `name: "left_click"`

    - `toolset_name: "computer"`

  - `ComputerLeftClickDragToolUseBlock object`

    - `type: "tool_use"`

      default: tool_use

    - `id: string`

      pattern: ^[a-zA-Z0-9_-]+$

    - `caller: ToolUseCaller`

      Which party invoked the tool call: the model directly, or a server tool on its behalf.

    - `input: ComputerLeftClickDragInput`

      Click and drag the cursor from `start_coordinate` to `coordinate`.

      - `coordinate: array of number`

        (x, y): x pixels from the left edge, y pixels from the top edge.

        minItems: 2, maxItems: 2

      - `start_coordinate: array of number`

        (x, y): x pixels from the left edge, y pixels from the top edge.

        minItems: 2, maxItems: 2

      - `text: optional string or null`

        Optional key combination to hold down during this action (e.g. "ctrl", "shift", "ctrl+shift").

    - `name: "left_click_drag"`

    - `toolset_name: "computer"`

  - `ComputerRightClickToolUseBlock object`

    - `type: "tool_use"`

      default: tool_use

    - `id: string`

      pattern: ^[a-zA-Z0-9_-]+$

    - `caller: ToolUseCaller`

      Which party invoked the tool call: the model directly, or a server tool on its behalf.

    - `input: ComputerRightClickInput`

      Click the right mouse button at the specified (x, y) pixel coordinate, or the
      current cursor position if `coordinate` is omitted.

      - `coordinate: optional array of number or null`

        (x, y): x pixels from the left edge, y pixels from the top edge.

        minItems: 2, maxItems: 2

      - `text: optional string or null`

        Optional key combination to hold down during this action (e.g. "ctrl", "shift", "ctrl+shift").

    - `name: "right_click"`

    - `toolset_name: "computer"`

  - `ComputerMiddleClickToolUseBlock object`

    - `type: "tool_use"`

      default: tool_use

    - `id: string`

      pattern: ^[a-zA-Z0-9_-]+$

    - `caller: ToolUseCaller`

      Which party invoked the tool call: the model directly, or a server tool on its behalf.

    - `input: ComputerMiddleClickInput`

      Click the middle mouse button at the specified (x, y) pixel coordinate, or the
      current cursor position if `coordinate` is omitted.

      - `coordinate: optional array of number or null`

        (x, y): x pixels from the left edge, y pixels from the top edge.

        minItems: 2, maxItems: 2

      - `text: optional string or null`

        Optional key combination to hold down during this action (e.g. "ctrl", "shift", "ctrl+shift").

    - `name: "middle_click"`

    - `toolset_name: "computer"`

  - `ComputerDoubleClickToolUseBlock object`

    - `type: "tool_use"`

      default: tool_use

    - `id: string`

      pattern: ^[a-zA-Z0-9_-]+$

    - `caller: ToolUseCaller`

      Which party invoked the tool call: the model directly, or a server tool on its behalf.

    - `input: ComputerDoubleClickInput`

      Double-click the left mouse button at the specified (x, y) pixel coordinate, or
      the current cursor position if `coordinate` is omitted.

      - `coordinate: optional array of number or null`

        (x, y): x pixels from the left edge, y pixels from the top edge.

        minItems: 2, maxItems: 2

      - `text: optional string or null`

        Optional key combination to hold down during this action (e.g. "ctrl", "shift", "ctrl+shift").

    - `name: "double_click"`

    - `toolset_name: "computer"`

  - `ComputerTripleClickToolUseBlock object`

    - `type: "tool_use"`

      default: tool_use

    - `id: string`

      pattern: ^[a-zA-Z0-9_-]+$

    - `caller: ToolUseCaller`

      Which party invoked the tool call: the model directly, or a server tool on its behalf.

    - `input: ComputerTripleClickInput`

      Triple-click the left mouse button at the specified (x, y) pixel coordinate, or
      the current cursor position if `coordinate` is omitted.

      - `coordinate: optional array of number or null`

        (x, y): x pixels from the left edge, y pixels from the top edge.

        minItems: 2, maxItems: 2

      - `text: optional string or null`

        Optional key combination to hold down during this action (e.g. "ctrl", "shift", "ctrl+shift").

    - `name: "triple_click"`

    - `toolset_name: "computer"`

  - `ComputerScrollToolUseBlock object`

    - `type: "tool_use"`

      default: tool_use

    - `id: string`

      pattern: ^[a-zA-Z0-9_-]+$

    - `caller: ToolUseCaller`

      Which party invoked the tool call: the model directly, or a server tool on its behalf.

    - `input: ComputerScrollInput`

      Scroll the screen at the specified (x, y) pixel coordinate, or the current cursor
      position if `coordinate` is omitted. Do NOT use PageUp/PageDown to scroll.

      - `scroll_amount: number`

        Number of 'clicks' of the scroll wheel.

      - `scroll_direction: ComputerScrollDirection`

        - `"up"`

        - `"down"`

        - `"left"`

        - `"right"`

      - `coordinate: optional array of number or null`

        (x, y): x pixels from the left edge, y pixels from the top edge.

        minItems: 2, maxItems: 2

      - `text: optional string or null`

        Optional key combination to hold down during this action (e.g. "ctrl", "shift", "ctrl+shift").

    - `name: "scroll"`

    - `toolset_name: "computer"`

  - `ComputerWaitToolUseBlock object`

    - `type: "tool_use"`

      default: tool_use

    - `id: string`

      pattern: ^[a-zA-Z0-9_-]+$

    - `caller: ToolUseCaller`

      Which party invoked the tool call: the model directly, or a server tool on its behalf.

    - `input: ComputerWaitInput`

      Wait for a specified duration.

      - `duration: number`

        Duration to wait, in seconds.

        maximum: 300

    - `name: "wait"`

    - `toolset_name: "computer"`

  - `ComputerScreenshotToolUseBlock object`

    - `type: "tool_use"`

      default: tool_use

    - `id: string`

      pattern: ^[a-zA-Z0-9_-]+$

    - `caller: ToolUseCaller`

      Which party invoked the tool call: the model directly, or a server tool on its behalf.

    - `input: ComputerScreenshotInput`

      Take a screenshot of the screen.

    - `name: "screenshot"`

    - `toolset_name: "computer"`

  - `ComputerZoomToolUseBlock object`

    - `type: "tool_use"`

      default: tool_use

    - `id: string`

      pattern: ^[a-zA-Z0-9_-]+$

    - `caller: ToolUseCaller`

      Which party invoked the tool call: the model directly, or a server tool on its behalf.

    - `input: ComputerZoomInput`

      Take a screenshot of a rectangular region. Region coordinates are in the
      full-screenshot space (not physical display pixels). The crop is scaled up to
      fill the image budget so fine details become legible.

      - `region: array of number`

        (x0, y0, x1, y1): The region to capture.

        minItems: 4, maxItems: 4

    - `name: "zoom"`

    - `toolset_name: "computer"`

### Computer Toolset 20260801

- `ComputerToolset20260801 object`

  The computer toolset: a single `tools[]` entry (carrying no
  `name`) that declares the computer tool family. The model is
  served the family's tool with any members disabled via `configs`
  removed from its schema. Every member is enabled by default, zoom
  included. The single-tool options `display_number` and
  `enable_zoom` are not fields of a toolset entry — it carries only
  `type`, `configs`, and `cache_control`; zoom is controlled
  via `configs.zoom.enabled`.

  - `type: "computer_toolset_20260801"`

  - `cache_control: optional CacheControlEphemeral or null`

    Create a cache control breakpoint at this content block.

    - `type: "ephemeral"`

    - `ttl: optional "5m" or "1h"`

      The time-to-live for the cache control breakpoint.

      This may be one the following values:

      - `5m`: 5 minutes
      - `1h`: 1 hour

      Defaults to `5m`. See [prompt caching pricing](https://platform.claude.com/docs/en/build-with-claude/prompt-caching?sdk=http) for details.

      - `"5m"`

      - `"1h"`

  - `configs: optional ComputerToolsetConfigs or null`

    Sparse per-member overrides, keyed by member name. Absent, null, and {} are equivalent; a member's defaults apply wherever its key is absent.

    - `type: optional ComputerTypeConfig or null`

      `type`'s config overrides.

      - `defer_loading: optional boolean or null`

        Defer loading for this member. Must resolve to the same value on every enabled member of the toolset.

      - `enabled: optional boolean or null`

        Whether this member is offered to the model. Default is per member, per the toolset's documentation. A member whose enabled resolves false is withheld from the served schema.

    - `cursor_position: optional ComputerCursorPositionConfig or null`

      `cursor_position`'s config overrides.

      - `defer_loading: optional boolean or null`

        Defer loading for this member. Must resolve to the same value on every enabled member of the toolset.

      - `enabled: optional boolean or null`

        Whether this member is offered to the model. Default is per member, per the toolset's documentation. A member whose enabled resolves false is withheld from the served schema.

    - `double_click: optional ComputerDoubleClickConfig or null`

      `double_click`'s config overrides.

      - `defer_loading: optional boolean or null`

        Defer loading for this member. Must resolve to the same value on every enabled member of the toolset.

      - `enabled: optional boolean or null`

        Whether this member is offered to the model. Default is per member, per the toolset's documentation. A member whose enabled resolves false is withheld from the served schema.

    - `hold_key: optional ComputerHoldKeyConfig or null`

      `hold_key`'s config overrides.

      - `defer_loading: optional boolean or null`

        Defer loading for this member. Must resolve to the same value on every enabled member of the toolset.

      - `enabled: optional boolean or null`

        Whether this member is offered to the model. Default is per member, per the toolset's documentation. A member whose enabled resolves false is withheld from the served schema.

    - `key: optional ComputerKeyConfig or null`

      `key`'s config overrides.

      - `defer_loading: optional boolean or null`

        Defer loading for this member. Must resolve to the same value on every enabled member of the toolset.

      - `enabled: optional boolean or null`

        Whether this member is offered to the model. Default is per member, per the toolset's documentation. A member whose enabled resolves false is withheld from the served schema.

    - `left_click: optional ComputerLeftClickConfig or null`

      `left_click`'s config overrides.

      - `defer_loading: optional boolean or null`

        Defer loading for this member. Must resolve to the same value on every enabled member of the toolset.

      - `enabled: optional boolean or null`

        Whether this member is offered to the model. Default is per member, per the toolset's documentation. A member whose enabled resolves false is withheld from the served schema.

    - `left_click_drag: optional ComputerLeftClickDragConfig or null`

      `left_click_drag`'s config overrides.

      - `defer_loading: optional boolean or null`

        Defer loading for this member. Must resolve to the same value on every enabled member of the toolset.

      - `enabled: optional boolean or null`

        Whether this member is offered to the model. Default is per member, per the toolset's documentation. A member whose enabled resolves false is withheld from the served schema.

    - `left_mouse_down: optional ComputerLeftMouseDownConfig or null`

      `left_mouse_down`'s config overrides.

      - `defer_loading: optional boolean or null`

        Defer loading for this member. Must resolve to the same value on every enabled member of the toolset.

      - `enabled: optional boolean or null`

        Whether this member is offered to the model. Default is per member, per the toolset's documentation. A member whose enabled resolves false is withheld from the served schema.

    - `left_mouse_up: optional ComputerLeftMouseUpConfig or null`

      `left_mouse_up`'s config overrides.

      - `defer_loading: optional boolean or null`

        Defer loading for this member. Must resolve to the same value on every enabled member of the toolset.

      - `enabled: optional boolean or null`

        Whether this member is offered to the model. Default is per member, per the toolset's documentation. A member whose enabled resolves false is withheld from the served schema.

    - `middle_click: optional ComputerMiddleClickConfig or null`

      `middle_click`'s config overrides.

      - `defer_loading: optional boolean or null`

        Defer loading for this member. Must resolve to the same value on every enabled member of the toolset.

      - `enabled: optional boolean or null`

        Whether this member is offered to the model. Default is per member, per the toolset's documentation. A member whose enabled resolves false is withheld from the served schema.

    - `mouse_move: optional ComputerMouseMoveConfig or null`

      `mouse_move`'s config overrides.

      - `defer_loading: optional boolean or null`

        Defer loading for this member. Must resolve to the same value on every enabled member of the toolset.

      - `enabled: optional boolean or null`

        Whether this member is offered to the model. Default is per member, per the toolset's documentation. A member whose enabled resolves false is withheld from the served schema.

    - `right_click: optional ComputerRightClickConfig or null`

      `right_click`'s config overrides.

      - `defer_loading: optional boolean or null`

        Defer loading for this member. Must resolve to the same value on every enabled member of the toolset.

      - `enabled: optional boolean or null`

        Whether this member is offered to the model. Default is per member, per the toolset's documentation. A member whose enabled resolves false is withheld from the served schema.

    - `screenshot: optional ComputerScreenshotConfig or null`

      `screenshot`'s config overrides.

      - `defer_loading: optional boolean or null`

        Defer loading for this member. Must resolve to the same value on every enabled member of the toolset.

      - `enabled: optional boolean or null`

        Whether this member is offered to the model. Default is per member, per the toolset's documentation. A member whose enabled resolves false is withheld from the served schema.

    - `scroll: optional ComputerScrollConfig or null`

      `scroll`'s config overrides.

      - `defer_loading: optional boolean or null`

        Defer loading for this member. Must resolve to the same value on every enabled member of the toolset.

      - `enabled: optional boolean or null`

        Whether this member is offered to the model. Default is per member, per the toolset's documentation. A member whose enabled resolves false is withheld from the served schema.

    - `triple_click: optional ComputerTripleClickConfig or null`

      `triple_click`'s config overrides.

      - `defer_loading: optional boolean or null`

        Defer loading for this member. Must resolve to the same value on every enabled member of the toolset.

      - `enabled: optional boolean or null`

        Whether this member is offered to the model. Default is per member, per the toolset's documentation. A member whose enabled resolves false is withheld from the served schema.

    - `wait: optional ComputerWaitConfig or null`

      `wait`'s config overrides.

      - `defer_loading: optional boolean or null`

        Defer loading for this member. Must resolve to the same value on every enabled member of the toolset.

      - `enabled: optional boolean or null`

        Whether this member is offered to the model. Default is per member, per the toolset's documentation. A member whose enabled resolves false is withheld from the served schema.

    - `zoom: optional ComputerZoomConfig or null`

      `zoom`'s config overrides.

      - `defer_loading: optional boolean or null`

        Defer loading for this member. Must resolve to the same value on every enabled member of the toolset.

      - `enabled: optional boolean or null`

        Whether this member is offered to the model. Default is per member, per the toolset's documentation. A member whose enabled resolves false is withheld from the served schema.

### Computer Toolset Configs

- `ComputerToolsetConfigs object`

  Per-member configuration for `computer_toolset_20260801`: one
  optional field per member tool, keyed by the member name — the same
  name the member's `tool_use` blocks carry. Every member is an
  accepted key, and a member's defaults apply wherever its key is
  absent. Unknown keys are rejected: the field set is this toolset
  version's complete member set.

  - `type: optional ComputerTypeConfig or null`

    `type`'s config overrides.

    - `defer_loading: optional boolean or null`

      Defer loading for this member. Must resolve to the same value on every enabled member of the toolset.

    - `enabled: optional boolean or null`

      Whether this member is offered to the model. Default is per member, per the toolset's documentation. A member whose enabled resolves false is withheld from the served schema.

  - `cursor_position: optional ComputerCursorPositionConfig or null`

    `cursor_position`'s config overrides.

    - `defer_loading: optional boolean or null`

      Defer loading for this member. Must resolve to the same value on every enabled member of the toolset.

    - `enabled: optional boolean or null`

      Whether this member is offered to the model. Default is per member, per the toolset's documentation. A member whose enabled resolves false is withheld from the served schema.

  - `double_click: optional ComputerDoubleClickConfig or null`

    `double_click`'s config overrides.

    - `defer_loading: optional boolean or null`

      Defer loading for this member. Must resolve to the same value on every enabled member of the toolset.

    - `enabled: optional boolean or null`

      Whether this member is offered to the model. Default is per member, per the toolset's documentation. A member whose enabled resolves false is withheld from the served schema.

  - `hold_key: optional ComputerHoldKeyConfig or null`

    `hold_key`'s config overrides.

    - `defer_loading: optional boolean or null`

      Defer loading for this member. Must resolve to the same value on every enabled member of the toolset.

    - `enabled: optional boolean or null`

      Whether this member is offered to the model. Default is per member, per the toolset's documentation. A member whose enabled resolves false is withheld from the served schema.

  - `key: optional ComputerKeyConfig or null`

    `key`'s config overrides.

    - `defer_loading: optional boolean or null`

      Defer loading for this member. Must resolve to the same value on every enabled member of the toolset.

    - `enabled: optional boolean or null`

      Whether this member is offered to the model. Default is per member, per the toolset's documentation. A member whose enabled resolves false is withheld from the served schema.

  - `left_click: optional ComputerLeftClickConfig or null`

    `left_click`'s config overrides.

    - `defer_loading: optional boolean or null`

      Defer loading for this member. Must resolve to the same value on every enabled member of the toolset.

    - `enabled: optional boolean or null`

      Whether this member is offered to the model. Default is per member, per the toolset's documentation. A member whose enabled resolves false is withheld from the served schema.

  - `left_click_drag: optional ComputerLeftClickDragConfig or null`

    `left_click_drag`'s config overrides.

    - `defer_loading: optional boolean or null`

      Defer loading for this member. Must resolve to the same value on every enabled member of the toolset.

    - `enabled: optional boolean or null`

      Whether this member is offered to the model. Default is per member, per the toolset's documentation. A member whose enabled resolves false is withheld from the served schema.

  - `left_mouse_down: optional ComputerLeftMouseDownConfig or null`

    `left_mouse_down`'s config overrides.

    - `defer_loading: optional boolean or null`

      Defer loading for this member. Must resolve to the same value on every enabled member of the toolset.

    - `enabled: optional boolean or null`

      Whether this member is offered to the model. Default is per member, per the toolset's documentation. A member whose enabled resolves false is withheld from the served schema.

  - `left_mouse_up: optional ComputerLeftMouseUpConfig or null`

    `left_mouse_up`'s config overrides.

    - `defer_loading: optional boolean or null`

      Defer loading for this member. Must resolve to the same value on every enabled member of the toolset.

    - `enabled: optional boolean or null`

      Whether this member is offered to the model. Default is per member, per the toolset's documentation. A member whose enabled resolves false is withheld from the served schema.

  - `middle_click: optional ComputerMiddleClickConfig or null`

    `middle_click`'s config overrides.

    - `defer_loading: optional boolean or null`

      Defer loading for this member. Must resolve to the same value on every enabled member of the toolset.

    - `enabled: optional boolean or null`

      Whether this member is offered to the model. Default is per member, per the toolset's documentation. A member whose enabled resolves false is withheld from the served schema.

  - `mouse_move: optional ComputerMouseMoveConfig or null`

    `mouse_move`'s config overrides.

    - `defer_loading: optional boolean or null`

      Defer loading for this member. Must resolve to the same value on every enabled member of the toolset.

    - `enabled: optional boolean or null`

      Whether this member is offered to the model. Default is per member, per the toolset's documentation. A member whose enabled resolves false is withheld from the served schema.

  - `right_click: optional ComputerRightClickConfig or null`

    `right_click`'s config overrides.

    - `defer_loading: optional boolean or null`

      Defer loading for this member. Must resolve to the same value on every enabled member of the toolset.

    - `enabled: optional boolean or null`

      Whether this member is offered to the model. Default is per member, per the toolset's documentation. A member whose enabled resolves false is withheld from the served schema.

  - `screenshot: optional ComputerScreenshotConfig or null`

    `screenshot`'s config overrides.

    - `defer_loading: optional boolean or null`

      Defer loading for this member. Must resolve to the same value on every enabled member of the toolset.

    - `enabled: optional boolean or null`

      Whether this member is offered to the model. Default is per member, per the toolset's documentation. A member whose enabled resolves false is withheld from the served schema.

  - `scroll: optional ComputerScrollConfig or null`

    `scroll`'s config overrides.

    - `defer_loading: optional boolean or null`

      Defer loading for this member. Must resolve to the same value on every enabled member of the toolset.

    - `enabled: optional boolean or null`

      Whether this member is offered to the model. Default is per member, per the toolset's documentation. A member whose enabled resolves false is withheld from the served schema.

  - `triple_click: optional ComputerTripleClickConfig or null`

    `triple_click`'s config overrides.

    - `defer_loading: optional boolean or null`

      Defer loading for this member. Must resolve to the same value on every enabled member of the toolset.

    - `enabled: optional boolean or null`

      Whether this member is offered to the model. Default is per member, per the toolset's documentation. A member whose enabled resolves false is withheld from the served schema.

  - `wait: optional ComputerWaitConfig or null`

    `wait`'s config overrides.

    - `defer_loading: optional boolean or null`

      Defer loading for this member. Must resolve to the same value on every enabled member of the toolset.

    - `enabled: optional boolean or null`

      Whether this member is offered to the model. Default is per member, per the toolset's documentation. A member whose enabled resolves false is withheld from the served schema.

  - `zoom: optional ComputerZoomConfig or null`

    `zoom`'s config overrides.

    - `defer_loading: optional boolean or null`

      Defer loading for this member. Must resolve to the same value on every enabled member of the toolset.

    - `enabled: optional boolean or null`

      Whether this member is offered to the model. Default is per member, per the toolset's documentation. A member whose enabled resolves false is withheld from the served schema.

### Computer Triple Click Config

- `ComputerTripleClickConfig object`

  `triple_click`'s config overrides.

  - `defer_loading: optional boolean or null`

    Defer loading for this member. Must resolve to the same value on every enabled member of the toolset.

  - `enabled: optional boolean or null`

    Whether this member is offered to the model. Default is per member, per the toolset's documentation. A member whose enabled resolves false is withheld from the served schema.

### Computer Triple Click Input

- `ComputerTripleClickInput object`

  Triple-click the left mouse button at the specified (x, y) pixel coordinate, or
  the current cursor position if `coordinate` is omitted.

  - `coordinate: optional array of number or null`

    (x, y): x pixels from the left edge, y pixels from the top edge.

    minItems: 2, maxItems: 2

  - `text: optional string or null`

    Optional key combination to hold down during this action (e.g. "ctrl", "shift", "ctrl+shift").

### Computer Triple Click Tool Use Block

- `ComputerTripleClickToolUseBlock object`

  - `type: "tool_use"`

    default: tool_use

  - `id: string`

    pattern: ^[a-zA-Z0-9_-]+$

  - `caller: ToolUseCaller`

    Which party invoked the tool call: the model directly, or a server tool on its behalf.

    - `DirectCaller object`

      Tool invocation directly from the model.

      - `type: "direct"`

    - `ServerToolCaller object`

      Tool invocation generated by a server-side tool.

      - `type: "code_execution_20250825"`

      - `tool_id: string`

        pattern: ^srvtoolu_[a-zA-Z0-9_]+$

    - `ServerToolCaller20260120 object`

      - `type: "code_execution_20260120"`

      - `tool_id: string`

        pattern: ^srvtoolu_[a-zA-Z0-9_]+$

  - `input: ComputerTripleClickInput`

    Triple-click the left mouse button at the specified (x, y) pixel coordinate, or
    the current cursor position if `coordinate` is omitted.

    - `coordinate: optional array of number or null`

      (x, y): x pixels from the left edge, y pixels from the top edge.

      minItems: 2, maxItems: 2

    - `text: optional string or null`

      Optional key combination to hold down during this action (e.g. "ctrl", "shift", "ctrl+shift").

  - `name: "triple_click"`

  - `toolset_name: "computer"`

### Computer Type Config

- `ComputerTypeConfig object`

  `type`'s config overrides.

  - `defer_loading: optional boolean or null`

    Defer loading for this member. Must resolve to the same value on every enabled member of the toolset.

  - `enabled: optional boolean or null`

    Whether this member is offered to the model. Default is per member, per the toolset's documentation. A member whose enabled resolves false is withheld from the served schema.

### Computer Type Input

- `ComputerTypeInput object`

  Type a string of text on the keyboard.

  - `text: string`

    The text to type.

### Computer Type Tool Use Block

- `ComputerTypeToolUseBlock object`

  - `type: "tool_use"`

    default: tool_use

  - `id: string`

    pattern: ^[a-zA-Z0-9_-]+$

  - `caller: ToolUseCaller`

    Which party invoked the tool call: the model directly, or a server tool on its behalf.

    - `DirectCaller object`

      Tool invocation directly from the model.

      - `type: "direct"`

    - `ServerToolCaller object`

      Tool invocation generated by a server-side tool.

      - `type: "code_execution_20250825"`

      - `tool_id: string`

        pattern: ^srvtoolu_[a-zA-Z0-9_]+$

    - `ServerToolCaller20260120 object`

      - `type: "code_execution_20260120"`

      - `tool_id: string`

        pattern: ^srvtoolu_[a-zA-Z0-9_]+$

  - `input: ComputerTypeInput`

    Type a string of text on the keyboard.

    - `text: string`

      The text to type.

  - `name: "type"`

  - `toolset_name: "computer"`

### Computer Wait Config

- `ComputerWaitConfig object`

  `wait`'s config overrides.

  - `defer_loading: optional boolean or null`

    Defer loading for this member. Must resolve to the same value on every enabled member of the toolset.

  - `enabled: optional boolean or null`

    Whether this member is offered to the model. Default is per member, per the toolset's documentation. A member whose enabled resolves false is withheld from the served schema.

### Computer Wait Input

- `ComputerWaitInput object`

  Wait for a specified duration.

  - `duration: number`

    Duration to wait, in seconds.

    maximum: 300

### Computer Wait Tool Use Block

- `ComputerWaitToolUseBlock object`

  - `type: "tool_use"`

    default: tool_use

  - `id: string`

    pattern: ^[a-zA-Z0-9_-]+$

  - `caller: ToolUseCaller`

    Which party invoked the tool call: the model directly, or a server tool on its behalf.

    - `DirectCaller object`

      Tool invocation directly from the model.

      - `type: "direct"`

    - `ServerToolCaller object`

      Tool invocation generated by a server-side tool.

      - `type: "code_execution_20250825"`

      - `tool_id: string`

        pattern: ^srvtoolu_[a-zA-Z0-9_]+$

    - `ServerToolCaller20260120 object`

      - `type: "code_execution_20260120"`

      - `tool_id: string`

        pattern: ^srvtoolu_[a-zA-Z0-9_]+$

  - `input: ComputerWaitInput`

    Wait for a specified duration.

    - `duration: number`

      Duration to wait, in seconds.

      maximum: 300

  - `name: "wait"`

  - `toolset_name: "computer"`

### Computer Zoom Config

- `ComputerZoomConfig object`

  `zoom`'s config overrides.

  - `defer_loading: optional boolean or null`

    Defer loading for this member. Must resolve to the same value on every enabled member of the toolset.

  - `enabled: optional boolean or null`

    Whether this member is offered to the model. Default is per member, per the toolset's documentation. A member whose enabled resolves false is withheld from the served schema.

### Computer Zoom Input

- `ComputerZoomInput object`

  Take a screenshot of a rectangular region. Region coordinates are in the
  full-screenshot space (not physical display pixels). The crop is scaled up to
  fill the image budget so fine details become legible.

  - `region: array of number`

    (x0, y0, x1, y1): The region to capture.

    minItems: 4, maxItems: 4

### Computer Zoom Tool Use Block

- `ComputerZoomToolUseBlock object`

  - `type: "tool_use"`

    default: tool_use

  - `id: string`

    pattern: ^[a-zA-Z0-9_-]+$

  - `caller: ToolUseCaller`

    Which party invoked the tool call: the model directly, or a server tool on its behalf.

    - `DirectCaller object`

      Tool invocation directly from the model.

      - `type: "direct"`

    - `ServerToolCaller object`

      Tool invocation generated by a server-side tool.

      - `type: "code_execution_20250825"`

      - `tool_id: string`

        pattern: ^srvtoolu_[a-zA-Z0-9_]+$

    - `ServerToolCaller20260120 object`

      - `type: "code_execution_20260120"`

      - `tool_id: string`

        pattern: ^srvtoolu_[a-zA-Z0-9_]+$

  - `input: ComputerZoomInput`

    Take a screenshot of a rectangular region. Region coordinates are in the
    full-screenshot space (not physical display pixels). The crop is scaled up to
    fill the image budget so fine details become legible.

    - `region: array of number`

      (x0, y0, x1, y1): The region to capture.

      minItems: 4, maxItems: 4

  - `name: "zoom"`

  - `toolset_name: "computer"`

### Container

- `Container object`

  Information about the container used in the request (for the code execution tool)

  - `id: string`

    Identifier for the container used in this request

  - `expires_at: string`

    The time at which the container will expire.

    format: date-time

  - `skills: array of ContainerSkill or null`

    Skills loaded in the container

    - `type: "anthropic" or "custom"`

      Type of skill - either 'anthropic' (built-in) or 'custom' (user-defined)

      - `"anthropic"`

      - `"custom"`

    - `skill_id: string`

      Skill ID

      minLength: 1, maxLength: 64

    - `version: string`

      The resolved version: a skill version ID for custom skills.

      minLength: 1, maxLength: 64

### Container Params

- `ContainerParams object`

  Container parameters with skills to be loaded.

  - `id: optional string or null`

    Container id

  - `skills: optional array of SkillParams or null`

    List of skills to load in the container

    maxItems: 20

    - `type: "anthropic" or "custom"`

      Type of skill - either 'anthropic' (built-in) or 'custom' (user-defined)

      - `"anthropic"`

      - `"custom"`

    - `skill_id: string`

      Skill ID

      minLength: 1, maxLength: 64

    - `version: optional string`

      Skill version or 'latest' for most recent version

      minLength: 1, maxLength: 64

### Container Skill

- `ContainerSkill object`

  A skill that was loaded in a container (response model).

  - `type: "anthropic" or "custom"`

    Type of skill - either 'anthropic' (built-in) or 'custom' (user-defined)

    - `"anthropic"`

    - `"custom"`

  - `skill_id: string`

    Skill ID

    minLength: 1, maxLength: 64

  - `version: string`

    The resolved version: a skill version ID for custom skills.

    minLength: 1, maxLength: 64

### Container Upload Block

- `ContainerUploadBlock object`

  Response model for a file uploaded to the container.

  - `type: "container_upload"`

    default: container_upload

  - `file_id: string`

### Container Upload Block Param

- `ContainerUploadBlockParam object`

  A content block that represents a file to be uploaded to the container
  Files uploaded via this block will be available in the container's input directory.

  - `type: "container_upload"`

  - `file_id: string`

  - `cache_control: optional CacheControlEphemeral or null`

    Create a cache control breakpoint at this content block.

    - `type: "ephemeral"`

    - `ttl: optional "5m" or "1h"`

      The time-to-live for the cache control breakpoint.

      This may be one the following values:

      - `5m`: 5 minutes
      - `1h`: 1 hour

      Defaults to `5m`. See [prompt caching pricing](https://platform.claude.com/docs/en/build-with-claude/prompt-caching?sdk=http) for details.

      - `"5m"`

      - `"1h"`

### Content Block

- `ContentBlock = TextBlock or ThinkingBlock or RedactedThinkingBlock or 9 more`

  - `TextBlock object`

    - `type: "text"`

      default: text

    - `citations: array of TextCitation or null`

      Citations supporting the text block.

      The type of citation returned will depend on the type of document being cited. Citing a PDF results in `page_location`, plain text results in `char_location`, and content document results in `content_block_location`.

      - `CitationCharLocation object`

        - `type: "char_location"`

          default: char_location

        - `cited_text: string`

        - `document_index: number`

          minimum: 0

        - `document_title: string or null`

        - `end_char_index: number`

        - `file_id: string or null`

        - `start_char_index: number`

          minimum: 0

      - `CitationPageLocation object`

        - `type: "page_location"`

          default: page_location

        - `cited_text: string`

        - `document_index: number`

          minimum: 0

        - `document_title: string or null`

        - `end_page_number: number`

        - `file_id: string or null`

        - `start_page_number: number`

          minimum: 1

      - `CitationContentBlockLocation object`

        - `type: "content_block_location"`

          default: content_block_location

        - `cited_text: string`

          The full text of the cited block range, concatenated.

          Always equals the contents of `content[start_block_index:end_block_index]` joined together. The text block is the minimal citable unit; this field is never a substring of a single block. Not counted toward output tokens, and not counted toward input tokens when sent back in subsequent turns.

        - `document_index: number`

          minimum: 0

        - `document_title: string or null`

        - `end_block_index: number`

          Exclusive 0-based end index of the cited block range in the source's `content` array.

          Always greater than `start_block_index`; a single-block citation has `end_block_index = start_block_index + 1`.

        - `file_id: string or null`

        - `start_block_index: number`

          0-based index of the first cited block in the source's `content` array.

          minimum: 0

      - `CitationsWebSearchResultLocation object`

        - `type: "web_search_result_location"`

          default: web_search_result_location

        - `cited_text: string`

        - `encrypted_index: string`

        - `title: string or null`

          maxLength: 512

        - `url: string`

      - `CitationsSearchResultLocation object`

        - `type: "search_result_location"`

          default: search_result_location

        - `cited_text: string`

          The full text of the cited block range, concatenated.

          Always equals the contents of `content[start_block_index:end_block_index]` joined together. The text block is the minimal citable unit; this field is never a substring of a single block. Not counted toward output tokens, and not counted toward input tokens when sent back in subsequent turns.

        - `end_block_index: number`

          Exclusive 0-based end index of the cited block range in the source's `content` array.

          Always greater than `start_block_index`; a single-block citation has `end_block_index = start_block_index + 1`.

        - `search_result_index: number`

          0-based index of the cited search result among all `search_result` content blocks in the request, in the order they appear across messages and tool results.

          Counted separately from `document_index`; server-side web search results are not included in this count.

          minimum: 0

        - `source: string`

        - `start_block_index: number`

          0-based index of the first cited block in the source's `content` array.

          minimum: 0

        - `title: string or null`

    - `text: string`

  - `ThinkingBlock object`

    - `type: "thinking"`

      default: thinking

    - `signature: string`

      A value used to verify that this thinking block was generated by Claude when it is passed back to the API.

      This is an opaque field and should not be interpreted or parsed. When passing thinking blocks back to the API (required when using tools with extended thinking), pass them back exactly as received, with this field intact.

      See [extended thinking](https://platform.claude.com/docs/en/build-with-claude/extended-thinking?sdk=http) for details.

    - `thinking: string`

      The text of Claude's thinking process for this block.

  - `RedactedThinkingBlock object`

    - `type: "redacted_thinking"`

      default: redacted_thinking

    - `data: string`

      The contents of this redacted thinking block, returned when portions of the model's thinking were safety-redacted. This field is opaque and encrypted, with no readable content.

      Pass `redacted_thinking` blocks back to the API unchanged when continuing a multi-turn conversation.

      See [extended thinking](https://platform.claude.com/docs/en/build-with-claude/extended-thinking?sdk=http#redacted-thinking-blocks) for details.

  - `ToolUseBlock object`

    - `type: "tool_use"`

      default: tool_use

    - `id: string`

      pattern: ^[a-zA-Z0-9_-]+$

    - `caller: DirectCaller or ServerToolCaller or ServerToolCaller20260120`

      default: {"type":"direct"}

      - `DirectCaller object`

        Tool invocation directly from the model.

        - `type: "direct"`

      - `ServerToolCaller object`

        Tool invocation generated by a server-side tool.

        - `type: "code_execution_20250825"`

        - `tool_id: string`

          pattern: ^srvtoolu_[a-zA-Z0-9_]+$

      - `ServerToolCaller20260120 object`

        - `type: "code_execution_20260120"`

        - `tool_id: string`

          pattern: ^srvtoolu_[a-zA-Z0-9_]+$

    - `input: map[unknown]`

    - `name: string`

      minLength: 1

    - `toolset_name: optional string or null`

      For a toolset member tool_use, the toolset family.

      minLength: 1, maxLength: 64, pattern: ^[a-zA-Z0-9_-]+$

  - `ServerToolUseBlock object`

    - `type: "server_tool_use"`

      default: server_tool_use

    - `id: string`

      pattern: ^srvtoolu_[a-zA-Z0-9_]+$

    - `caller: DirectCaller or ServerToolCaller or ServerToolCaller20260120`

      default: {"type":"direct"}

      - `DirectCaller object`

        Tool invocation directly from the model.

      - `ServerToolCaller object`

        Tool invocation generated by a server-side tool.

      - `ServerToolCaller20260120 object`

    - `input: map[unknown]`

    - `name: "web_search" or "web_fetch" or "code_execution" or 4 more`

      - `"web_search"`

      - `"web_fetch"`

      - `"code_execution"`

      - `"bash_code_execution"`

      - `"text_editor_code_execution"`

      - `"tool_search_tool_regex"`

      - `"tool_search_tool_bm25"`

  - `WebSearchToolResultBlock object`

    - `type: "web_search_tool_result"`

      default: web_search_tool_result

    - `caller: DirectCaller or ServerToolCaller or ServerToolCaller20260120`

      default: {"type":"direct"}

      - `DirectCaller object`

        Tool invocation directly from the model.

      - `ServerToolCaller object`

        Tool invocation generated by a server-side tool.

      - `ServerToolCaller20260120 object`

    - `content: WebSearchToolResultBlockContent`

      - `WebSearchToolResultErrorObject object`

        - `type: "web_search_tool_result_error"`

          default: web_search_tool_result_error

        - `error_code: WebSearchToolResultErrorCode`

          - `"invalid_tool_input"`

          - `"unavailable"`

          - `"max_uses_exceeded"`

          - `"too_many_requests"`

          - `"query_too_long"`

          - `"request_too_large"`

      - `array of WebSearchResultBlock`

        - `type: "web_search_result"`

          default: web_search_result

        - `encrypted_content: string`

        - `page_age: string or null`

        - `title: string`

        - `url: string`

    - `tool_use_id: string`

      pattern: ^srvtoolu_[a-zA-Z0-9_]+$

  - `WebFetchToolResultBlock object`

    - `type: "web_fetch_tool_result"`

      default: web_fetch_tool_result

    - `caller: DirectCaller or ServerToolCaller or ServerToolCaller20260120`

      default: {"type":"direct"}

      - `DirectCaller object`

        Tool invocation directly from the model.

      - `ServerToolCaller object`

        Tool invocation generated by a server-side tool.

      - `ServerToolCaller20260120 object`

    - `content: WebFetchToolResultErrorBlock or WebFetchBlock`

      - `WebFetchToolResultErrorBlock object`

        - `type: "web_fetch_tool_result_error"`

          default: web_fetch_tool_result_error

        - `error_code: WebFetchToolResultErrorCode`

          - `"invalid_tool_input"`

          - `"url_too_long"`

          - `"url_not_allowed"`

          - `"url_not_in_prior_context"`

          - `"url_not_accessible"`

          - `"unsupported_content_type"`

          - `"too_many_requests"`

          - `"max_uses_exceeded"`

          - `"unavailable"`

          - `"content_too_large"`

      - `WebFetchBlock object`

        - `type: "web_fetch_result"`

          default: web_fetch_result

        - `content: DocumentBlock`

          - `type: "document"`

            default: document

          - `citations: CitationsConfig or null`

            Citation configuration for the document

            - `enabled: boolean`

              default: false

          - `source: Base64PDFSource or PlainTextSource`

            - `Base64PDFSource object`

              - `type: "base64"`

              - `data: string`

                format: byte

              - `media_type: "application/pdf"`

            - `PlainTextSource object`

              - `type: "text"`

              - `data: string`

              - `media_type: "text/plain"`

          - `title: string or null`

            The title of the document

        - `retrieved_at: string or null`

          ISO 8601 timestamp when the content was retrieved

        - `url: string`

          Fetched content URL

    - `tool_use_id: string`

      pattern: ^srvtoolu_[a-zA-Z0-9_]+$

  - `CodeExecutionToolResultBlock object`

    - `type: "code_execution_tool_result"`

      default: code_execution_tool_result

    - `content: CodeExecutionToolResultBlockContent`

      - `CodeExecutionToolResultErrorObject object`

        - `type: "code_execution_tool_result_error"`

          default: code_execution_tool_result_error

        - `error_code: CodeExecutionToolResultErrorCode`

          - `"invalid_tool_input"`

          - `"unavailable"`

          - `"too_many_requests"`

          - `"execution_time_exceeded"`

      - `CodeExecutionResultBlock object`

        - `type: "code_execution_result"`

          default: code_execution_result

        - `content: array of CodeExecutionOutputBlock`

          - `type: "code_execution_output"`

            default: code_execution_output

          - `file_id: string`

        - `return_code: number`

        - `stderr: string`

        - `stdout: string`

      - `EncryptedCodeExecutionResultBlock object`

        The output and exit code of Python code that Claude ran with the code execution tool, with standard output in encrypted form.

        The API returns this block in place of `code_execution_result` when the code called the web search tool.

        See the [programmatic tool calling guide](https://platform.claude.com/docs/en/agents-and-tools/tool-use/programmatic-tool-calling?sdk=http) to learn more about programmatic tool calling.

        - `type: "encrypted_code_execution_result"`

          default: encrypted_code_execution_result

        - `content: array of CodeExecutionOutputBlock`

          - `type: "code_execution_output"`

            default: code_execution_output

          - `file_id: string`

        - `encrypted_stdout: string`

        - `return_code: number`

        - `stderr: string`

    - `tool_use_id: string`

      pattern: ^srvtoolu_[a-zA-Z0-9_]+$

  - `BashCodeExecutionToolResultBlock object`

    - `type: "bash_code_execution_tool_result"`

      default: bash_code_execution_tool_result

    - `content: BashCodeExecutionToolResultErrorObject or BashCodeExecutionResultBlock`

      - `BashCodeExecutionToolResultErrorObject object`

        - `type: "bash_code_execution_tool_result_error"`

          default: bash_code_execution_tool_result_error

        - `error_code: BashCodeExecutionToolResultErrorCode`

          - `"invalid_tool_input"`

          - `"unavailable"`

          - `"too_many_requests"`

          - `"execution_time_exceeded"`

          - `"output_file_too_large"`

      - `BashCodeExecutionResultBlock object`

        - `type: "bash_code_execution_result"`

          default: bash_code_execution_result

        - `content: array of BashCodeExecutionOutputBlock`

          - `type: "bash_code_execution_output"`

            default: bash_code_execution_output

          - `file_id: string`

        - `return_code: number`

        - `stderr: string`

        - `stdout: string`

    - `tool_use_id: string`

      pattern: ^srvtoolu_[a-zA-Z0-9_]+$

  - `TextEditorCodeExecutionToolResultBlock object`

    - `type: "text_editor_code_execution_tool_result"`

      default: text_editor_code_execution_tool_result

    - `content: TextEditorCodeExecutionToolResultErrorObject or TextEditorCodeExecutionViewResultBlock or TextEditorCodeExecutionCreateResultBlock or TextEditorCodeExecutionStrReplaceResultBlock`

      - `TextEditorCodeExecutionToolResultErrorObject object`

        - `type: "text_editor_code_execution_tool_result_error"`

          default: text_editor_code_execution_tool_result_error

        - `error_code: TextEditorCodeExecutionToolResultErrorCode`

          - `"invalid_tool_input"`

          - `"unavailable"`

          - `"too_many_requests"`

          - `"execution_time_exceeded"`

          - `"file_not_found"`

        - `error_message: string or null`

      - `TextEditorCodeExecutionViewResultBlock object`

        - `type: "text_editor_code_execution_view_result"`

          default: text_editor_code_execution_view_result

        - `content: string`

        - `file_type: "text" or "image" or "pdf"`

          - `"text"`

          - `"image"`

          - `"pdf"`

        - `num_lines: number or null`

        - `start_line: number or null`

        - `total_lines: number or null`

      - `TextEditorCodeExecutionCreateResultBlock object`

        - `type: "text_editor_code_execution_create_result"`

          default: text_editor_code_execution_create_result

        - `is_file_update: boolean`

      - `TextEditorCodeExecutionStrReplaceResultBlock object`

        - `type: "text_editor_code_execution_str_replace_result"`

          default: text_editor_code_execution_str_replace_result

        - `lines: array of string or null`

        - `new_lines: number or null`

        - `new_start: number or null`

        - `old_lines: number or null`

        - `old_start: number or null`

    - `tool_use_id: string`

      pattern: ^srvtoolu_[a-zA-Z0-9_]+$

  - `ToolSearchToolResultBlock object`

    - `type: "tool_search_tool_result"`

      default: tool_search_tool_result

    - `content: ToolSearchToolResultErrorObject or ToolSearchToolSearchResultBlock`

      - `ToolSearchToolResultErrorObject object`

        - `type: "tool_search_tool_result_error"`

          default: tool_search_tool_result_error

        - `error_code: ToolSearchToolResultErrorCode`

          - `"invalid_tool_input"`

          - `"unavailable"`

          - `"too_many_requests"`

          - `"execution_time_exceeded"`

        - `error_message: string or null`

      - `ToolSearchToolSearchResultBlock object`

        - `type: "tool_search_tool_search_result"`

          default: tool_search_tool_search_result

        - `tool_references: array of ToolReferenceBlock`

          - `type: "tool_reference"`

            default: tool_reference

          - `tool_name: string`

            minLength: 1, maxLength: 256, pattern: ^[a-zA-Z0-9_-]{1,256}$

    - `tool_use_id: string`

      pattern: ^srvtoolu_[a-zA-Z0-9_]+$

  - `ContainerUploadBlock object`

    Response model for a file uploaded to the container.

    - `type: "container_upload"`

      default: container_upload

    - `file_id: string`

### Content Block Param

- `ContentBlockParam = TextBlockParam or ImageBlockParam or DocumentBlockParam or 13 more`

  - `TextBlockParam object`

    - `type: "text"`

    - `text: string`

      minLength: 1

    - `cache_control: optional CacheControlEphemeral or null`

      Create a cache control breakpoint at this content block.

      - `type: "ephemeral"`

      - `ttl: optional "5m" or "1h"`

        The time-to-live for the cache control breakpoint.

        This may be one the following values:

        - `5m`: 5 minutes
        - `1h`: 1 hour

        Defaults to `5m`. See [prompt caching pricing](https://platform.claude.com/docs/en/build-with-claude/prompt-caching?sdk=http) for details.

        - `"5m"`

        - `"1h"`

    - `citations: optional array of TextCitationParam or null`

      - `CitationCharLocationParam object`

        - `type: "char_location"`

        - `cited_text: string`

        - `document_index: number`

          minimum: 0

        - `document_title: string or null`

          minLength: 1, maxLength: 500

        - `end_char_index: number`

        - `start_char_index: number`

          minimum: 0

      - `CitationPageLocationParam object`

        - `type: "page_location"`

        - `cited_text: string`

        - `document_index: number`

          minimum: 0

        - `document_title: string or null`

          minLength: 1, maxLength: 500

        - `end_page_number: number`

        - `start_page_number: number`

          minimum: 1

      - `CitationContentBlockLocationParam object`

        - `type: "content_block_location"`

        - `cited_text: string`

          The full text of the cited block range, concatenated.

          Always equals the contents of `content[start_block_index:end_block_index]` joined together. The text block is the minimal citable unit; this field is never a substring of a single block. Not counted toward output tokens, and not counted toward input tokens when sent back in subsequent turns.

        - `document_index: number`

          minimum: 0

        - `document_title: string or null`

          minLength: 1, maxLength: 500

        - `end_block_index: number`

          Exclusive 0-based end index of the cited block range in the source's `content` array.

          Always greater than `start_block_index`; a single-block citation has `end_block_index = start_block_index + 1`.

        - `start_block_index: number`

          0-based index of the first cited block in the source's `content` array.

          minimum: 0

      - `CitationWebSearchResultLocationParam object`

        - `type: "web_search_result_location"`

        - `cited_text: string`

        - `encrypted_index: string`

        - `title: string or null`

          minLength: 1, maxLength: 512

        - `url: string`

          minLength: 1

      - `CitationSearchResultLocationParam object`

        - `type: "search_result_location"`

        - `cited_text: string`

          The full text of the cited block range, concatenated.

          Always equals the contents of `content[start_block_index:end_block_index]` joined together. The text block is the minimal citable unit; this field is never a substring of a single block. Not counted toward output tokens, and not counted toward input tokens when sent back in subsequent turns.

        - `end_block_index: number`

          Exclusive 0-based end index of the cited block range in the source's `content` array.

          Always greater than `start_block_index`; a single-block citation has `end_block_index = start_block_index + 1`.

        - `search_result_index: number`

          0-based index of the cited search result among all `search_result` content blocks in the request, in the order they appear across messages and tool results.

          Counted separately from `document_index`; server-side web search results are not included in this count.

          minimum: 0

        - `source: string`

        - `start_block_index: number`

          0-based index of the first cited block in the source's `content` array.

          minimum: 0

        - `title: string or null`

  - `ImageBlockParam object`

    - `type: "image"`

    - `source: Base64ImageSource or URLImageSource or FileImageSource`

      - `Base64ImageSource object`

        - `type: "base64"`

        - `data: string`

          format: byte

        - `media_type: "image/jpeg" or "image/png" or "image/gif" or "image/webp"`

          - `"image/jpeg"`

          - `"image/png"`

          - `"image/gif"`

          - `"image/webp"`

      - `URLImageSource object`

        - `type: "url"`

        - `url: string`

      - `FileImageSource object`

        - `type: "file"`

        - `file_id: string`

    - `cache_control: optional CacheControlEphemeral or null`

      Create a cache control breakpoint at this content block.

    - `transformations: optional ImageTransformationsParam or null`

      Configures the transformations the server applies to this image before the model observes it. Each key names a condition the server transforms images for; its value selects the transformation applied. Omitted keys keep their default behavior, and an empty object is equivalent to omitting the field.

      - `oversized_image: optional "downsize" or "error"`

        What the server does when this image exceeds the model's maximum image size. `"downsize"` (the default) scales the image down to fit, which changes the dimensions the model observes without telling you. `"error"` instead rejects the request with a 400 error naming the image's dimensions and the largest dimensions that fit, so you can scale the image deliberately — your image is never silently scaled down.

        - `"downsize"`

        - `"error"`

  - `DocumentBlockParam object`

    - `type: "document"`

    - `source: Base64PDFSource or PlainTextSource or ContentBlockSource or 2 more`

      - `Base64PDFSource object`

        - `type: "base64"`

        - `data: string`

          format: byte

        - `media_type: "application/pdf"`

      - `PlainTextSource object`

        - `type: "text"`

        - `data: string`

        - `media_type: "text/plain"`

      - `ContentBlockSource object`

        - `type: "content"`

        - `content: string or array of ContentBlockSourceContent`

          - `string`

          - `ContentBlockSourceContent = array of ContentBlockSourceContent`

            - `TextBlockParam object`

            - `ImageBlockParam object`

      - `URLPDFSource object`

        - `type: "url"`

        - `url: string`

      - `FileDocumentSource object`

        - `type: "file"`

        - `file_id: string`

    - `cache_control: optional CacheControlEphemeral or null`

      Create a cache control breakpoint at this content block.

    - `citations: optional CitationsConfigParam or null`

      - `enabled: optional boolean`

    - `context: optional string or null`

      minLength: 1

    - `title: optional string or null`

      minLength: 1, maxLength: 500

  - `SearchResultBlockParam object`

    - `type: "search_result"`

    - `content: array of TextBlockParam`

      - `type: "text"`

      - `text: string`

        minLength: 1

      - `cache_control: optional CacheControlEphemeral or null`

        Create a cache control breakpoint at this content block.

      - `citations: optional array of TextCitationParam or null`

    - `source: string`

    - `title: string`

    - `cache_control: optional CacheControlEphemeral or null`

      Create a cache control breakpoint at this content block.

    - `citations: optional CitationsConfigParam`

  - `ThinkingBlockParam object`

    - `type: "thinking"`

    - `signature: string`

      The `signature` value of this thinking block, exactly as returned by the API in a previous response. Used to verify that the block was generated by Claude.

      Thinking blocks must be passed back unmodified and in their original order; a modified block results in a 400 `invalid_request_error`.

    - `thinking: string`

      The `thinking` text of this block as returned by the API.

  - `RedactedThinkingBlockParam object`

    - `type: "redacted_thinking"`

    - `data: string`

      The `data` value of this redacted thinking block, exactly as returned by the API in a previous response. Opaque and encrypted; pass it back unchanged.

  - `ToolUseBlockParam object`

    - `type: "tool_use"`

    - `id: string`

      pattern: ^[a-zA-Z0-9_-]+$

    - `input: map[unknown]`

    - `name: string`

      minLength: 1, maxLength: 200

    - `cache_control: optional CacheControlEphemeral or null`

      Create a cache control breakpoint at this content block.

    - `caller: optional DirectCaller or ServerToolCaller or ServerToolCaller20260120`

      - `DirectCaller object`

        Tool invocation directly from the model.

        - `type: "direct"`

      - `ServerToolCaller object`

        Tool invocation generated by a server-side tool.

        - `type: "code_execution_20250825"`

        - `tool_id: string`

          pattern: ^srvtoolu_[a-zA-Z0-9_]+$

      - `ServerToolCaller20260120 object`

        - `type: "code_execution_20260120"`

        - `tool_id: string`

          pattern: ^srvtoolu_[a-zA-Z0-9_]+$

    - `toolset_name: optional string or null`

      For a toolset member tool_use, the toolset family this member belongs to.

      minLength: 1, maxLength: 64, pattern: ^[a-zA-Z0-9_-]+$

  - `ToolResultBlockParam object`

    - `type: "tool_result"`

    - `tool_use_id: string`

      pattern: ^[a-zA-Z0-9_-]+$

    - `cache_control: optional CacheControlEphemeral or null`

      Create a cache control breakpoint at this content block.

    - `content: optional string or array of TextBlockParam or ImageBlockParam or SearchResultBlockParam or 3 more`

      - `string`

      - `array of TextBlockParam or ImageBlockParam or SearchResultBlockParam or 3 more`

        - `TextBlockParam object`

        - `ImageBlockParam object`

        - `SearchResultBlockParam object`

        - `DocumentBlockParam object`

        - `ToolReferenceBlockParam object`

          Tool reference block that can be included in tool_result content.

          - `type: "tool_reference"`

          - `tool_name: string`

            minLength: 1, maxLength: 256, pattern: ^[a-zA-Z0-9_-]{1,256}$

          - `cache_control: optional CacheControlEphemeral or null`

            Create a cache control breakpoint at this content block.

        - `BrowserStateBlockParam object`

          The caller's browser state after a browser toolset member call —
          the full inventory of open tabs, which tab is active, and any side
          effects (tabs opened, download state changes) the call produced.

          At most one per `tool_result`, only on a non-error result answering a
          browser toolset member `tool_use`. The server renders the
          model-visible text from it; the model never sees the raw fields.

          - `type: "browser_state"`

          - `tabs: array of BrowserStateTabEntry`

            All tabs open in the browser after this call — the full inventory, not a delta. May be empty. Whenever non-empty, exactly one entry carries `active: true`.

            maxItems: 100

            - `tab_id: string`

              The caller-assigned identifier for this tab, unique within the inventory.

              minLength: 1, maxLength: 4096, pattern: ^[^\x00-\x1f\x7f-\x9f\u2028\u2029]*$

            - `title: string`

              The title of the page the tab is showing. May be empty.

              maxLength: 4096, pattern: ^[^\x00-\x1f\x7f-\x9f\u2028\u2029]*$

            - `url: string`

              The URL of the page the tab is showing. May be empty.

              maxLength: 4096, pattern: ^[^\x00-\x1f\x7f-\x9f\u2028\u2029]*$

            - `active: optional boolean`

              Whether this tab is the active tab after this call. Whenever `tabs` is non-empty, exactly one entry is marked `active: true`.

          - `cache_control: optional CacheControlEphemeral or null`

            Create a cache control breakpoint at this content block.

          - `state_changes: optional array of BrowserStateChange or null`

            Tabs opened and download state changes during this call. "Nothing to report" is expressed by omitting the field, never by an empty list.

            minItems: 1, maxItems: 200

            - `BrowserStateChangeTabOpened object`

              A tab this call's execution opened that remains open at its end —
              the creation delta of the `tabs` inventory, not an event log.

              Carries only the `tab_id`; the tab's `title` and `url` live on its
              `tabs` entry, which must include the same `tab_id`. A tab opened
              during a failed call gets no deferred `tab_opened`; it simply appears
              in the next result's `tabs` inventory.

              - `type: "tab_opened"`

              - `tab_id: string`

                The `tab_id` of the opened tab, present in `tabs`.

                minLength: 1, maxLength: 4096, pattern: ^[^\x00-\x1f\x7f-\x9f\u2028\u2029]*$

            - `BrowserStateChangeDownloadStarted object`

              A file download that started during this call.

              - `type: "download_started"`

              - `download_id: string`

                The caller-assigned identifier for this download, stable across the state changes reporting it.

                minLength: 1, maxLength: 4096, pattern: ^[^\x00-\x1f\x7f-\x9f\u2028\u2029]*$

              - `url: string`

                The final post-redirect URL the download was served from.

                maxLength: 4096, pattern: ^[^\x00-\x1f\x7f-\x9f\u2028\u2029]*$

            - `BrowserStateChangeDownloadCompleted object`

              A file download that finished during this call, reported with the
              same `download_id` as its `download_started` — or without a prior
              `download_started`, when the download finished during the call that
              started it (at most one state change per `download_id` per result).

              - `type: "download_completed"`

              - `download_id: string`

                The caller-assigned identifier for this download, stable across the state changes reporting it.

                minLength: 1, maxLength: 4096, pattern: ^[^\x00-\x1f\x7f-\x9f\u2028\u2029]*$

              - `url: string`

                The final post-redirect URL the download was served from.

                maxLength: 4096, pattern: ^[^\x00-\x1f\x7f-\x9f\u2028\u2029]*$

              - `path: optional string or null`

                Where the executor saved the file, on the executor's filesystem. Only included when another tool in the same environment can read the file at that path.

                maxLength: 4096, pattern: ^[^\x00-\x1f\x7f-\x9f\u2028\u2029]*$

              - `size_bytes: optional number or null`

                The completed download's size.

                minimum: 0

            - `BrowserStateChangeDownloadFailed object`

              A file download that failed — or was cancelled — during this call.

              - `type: "download_failed"`

              - `download_id: string`

                The caller-assigned identifier for this download, stable across the state changes reporting it.

                minLength: 1, maxLength: 4096, pattern: ^[^\x00-\x1f\x7f-\x9f\u2028\u2029]*$

              - `url: string`

                The final post-redirect URL the download was served from.

                maxLength: 4096, pattern: ^[^\x00-\x1f\x7f-\x9f\u2028\u2029]*$

              - `error: optional string or null`

                The failure or cancellation detail, when known.

                maxLength: 4096, pattern: ^[^\x00-\x1f\x7f-\x9f\u2028\u2029]*$

    - `is_error: optional boolean`

    - `status: optional "running" or "completed" or "failed"`

      The state of the tool call after this result. `running` keeps the call open, so that later `user` messages can send more results for it. `running` works only for a call to a custom tool that the request defines, and only when the model made that call directly, not from code execution. The request must then declare the `wait_20261101` tool. `completed` and `failed` end the call, and `failed` means the same as `is_error: true`. `status` and `is_error` cannot be sent together. Without `status`, the call ends as `failed` if `is_error` is true, and as `completed` otherwise.

      - `"running"`

      - `"completed"`

      - `"failed"`

    - `toolset_name: optional string or null`

      For a toolset member tool_result, the toolset family of the paired tool_use.

      minLength: 1, maxLength: 64, pattern: ^[a-zA-Z0-9_-]+$

  - `ServerToolUseBlockParam object`

    - `type: "server_tool_use"`

    - `id: string`

      pattern: ^srvtoolu_[a-zA-Z0-9_]+$

    - `input: map[unknown]`

    - `name: "web_search" or "web_fetch" or "code_execution" or 4 more`

      - `"web_search"`

      - `"web_fetch"`

      - `"code_execution"`

      - `"bash_code_execution"`

      - `"text_editor_code_execution"`

      - `"tool_search_tool_regex"`

      - `"tool_search_tool_bm25"`

    - `cache_control: optional CacheControlEphemeral or null`

      Create a cache control breakpoint at this content block.

    - `caller: optional DirectCaller or ServerToolCaller or ServerToolCaller20260120`

      - `DirectCaller object`

        Tool invocation directly from the model.

      - `ServerToolCaller object`

        Tool invocation generated by a server-side tool.

      - `ServerToolCaller20260120 object`

  - `WebSearchToolResultBlockParam object`

    - `type: "web_search_tool_result"`

    - `content: WebSearchToolResultBlockParamContent`

      - `WebSearchToolResultBlockItem = array of WebSearchResultBlockParam`

        - `type: "web_search_result"`

        - `encrypted_content: string`

        - `title: string`

        - `url: string`

        - `page_age: optional string or null`

      - `WebSearchToolRequestErrorObject object`

        - `type: "web_search_tool_result_error"`

        - `error_code: WebSearchToolResultErrorCode`

          - `"invalid_tool_input"`

          - `"unavailable"`

          - `"max_uses_exceeded"`

          - `"too_many_requests"`

          - `"query_too_long"`

          - `"request_too_large"`

    - `tool_use_id: string`

      pattern: ^srvtoolu_[a-zA-Z0-9_]+$

    - `cache_control: optional CacheControlEphemeral or null`

      Create a cache control breakpoint at this content block.

    - `caller: optional DirectCaller or ServerToolCaller or ServerToolCaller20260120`

      - `DirectCaller object`

        Tool invocation directly from the model.

      - `ServerToolCaller object`

        Tool invocation generated by a server-side tool.

      - `ServerToolCaller20260120 object`

  - `WebFetchToolResultBlockParam object`

    - `type: "web_fetch_tool_result"`

    - `content: WebFetchToolResultErrorBlockParam or WebFetchBlockParam`

      - `WebFetchToolResultErrorBlockParam object`

        - `type: "web_fetch_tool_result_error"`

        - `error_code: WebFetchToolResultErrorCode`

          - `"invalid_tool_input"`

          - `"url_too_long"`

          - `"url_not_allowed"`

          - `"url_not_in_prior_context"`

          - `"url_not_accessible"`

          - `"unsupported_content_type"`

          - `"too_many_requests"`

          - `"max_uses_exceeded"`

          - `"unavailable"`

          - `"content_too_large"`

      - `WebFetchBlockParam object`

        - `type: "web_fetch_result"`

        - `content: DocumentBlockParam`

        - `url: string`

          Fetched content URL

        - `retrieved_at: optional string or null`

          ISO 8601 timestamp when the content was retrieved

    - `tool_use_id: string`

      pattern: ^srvtoolu_[a-zA-Z0-9_]+$

    - `cache_control: optional CacheControlEphemeral or null`

      Create a cache control breakpoint at this content block.

    - `caller: optional DirectCaller or ServerToolCaller or ServerToolCaller20260120`

      - `DirectCaller object`

        Tool invocation directly from the model.

      - `ServerToolCaller object`

        Tool invocation generated by a server-side tool.

      - `ServerToolCaller20260120 object`

  - `CodeExecutionToolResultBlockParam object`

    - `type: "code_execution_tool_result"`

    - `content: CodeExecutionToolResultBlockParamContent`

      - `CodeExecutionToolResultErrorParam object`

        - `type: "code_execution_tool_result_error"`

        - `error_code: CodeExecutionToolResultErrorCode`

          - `"invalid_tool_input"`

          - `"unavailable"`

          - `"too_many_requests"`

          - `"execution_time_exceeded"`

      - `CodeExecutionResultBlockParam object`

        - `type: "code_execution_result"`

        - `content: array of CodeExecutionOutputBlockParam`

          - `type: "code_execution_output"`

          - `file_id: string`

        - `return_code: number`

        - `stderr: string`

        - `stdout: string`

      - `EncryptedCodeExecutionResultBlockParam object`

        The output and exit code of Python code that Claude ran with the code execution tool, with standard output in encrypted form, sent back in a later request.

        - `type: "encrypted_code_execution_result"`

        - `content: array of CodeExecutionOutputBlockParam`

          - `type: "code_execution_output"`

          - `file_id: string`

        - `encrypted_stdout: string`

        - `return_code: number`

        - `stderr: string`

    - `tool_use_id: string`

      pattern: ^srvtoolu_[a-zA-Z0-9_]+$

    - `cache_control: optional CacheControlEphemeral or null`

      Create a cache control breakpoint at this content block.

  - `BashCodeExecutionToolResultBlockParam object`

    - `type: "bash_code_execution_tool_result"`

    - `content: BashCodeExecutionToolResultErrorParam or BashCodeExecutionResultBlockParam`

      - `BashCodeExecutionToolResultErrorParam object`

        - `type: "bash_code_execution_tool_result_error"`

        - `error_code: BashCodeExecutionToolResultErrorCode`

          - `"invalid_tool_input"`

          - `"unavailable"`

          - `"too_many_requests"`

          - `"execution_time_exceeded"`

          - `"output_file_too_large"`

      - `BashCodeExecutionResultBlockParam object`

        - `type: "bash_code_execution_result"`

        - `content: array of BashCodeExecutionOutputBlockParam`

          - `type: "bash_code_execution_output"`

          - `file_id: string`

        - `return_code: number`

        - `stderr: string`

        - `stdout: string`

    - `tool_use_id: string`

      pattern: ^srvtoolu_[a-zA-Z0-9_]+$

    - `cache_control: optional CacheControlEphemeral or null`

      Create a cache control breakpoint at this content block.

  - `TextEditorCodeExecutionToolResultBlockParam object`

    - `type: "text_editor_code_execution_tool_result"`

    - `content: TextEditorCodeExecutionToolResultErrorParam or TextEditorCodeExecutionViewResultBlockParam or TextEditorCodeExecutionCreateResultBlockParam or TextEditorCodeExecutionStrReplaceResultBlockParam`

      - `TextEditorCodeExecutionToolResultErrorParam object`

        - `type: "text_editor_code_execution_tool_result_error"`

        - `error_code: TextEditorCodeExecutionToolResultErrorCode`

          - `"invalid_tool_input"`

          - `"unavailable"`

          - `"too_many_requests"`

          - `"execution_time_exceeded"`

          - `"file_not_found"`

        - `error_message: optional string or null`

      - `TextEditorCodeExecutionViewResultBlockParam object`

        - `type: "text_editor_code_execution_view_result"`

        - `content: string`

        - `file_type: "text" or "image" or "pdf"`

          - `"text"`

          - `"image"`

          - `"pdf"`

        - `num_lines: optional number or null`

        - `start_line: optional number or null`

        - `total_lines: optional number or null`

      - `TextEditorCodeExecutionCreateResultBlockParam object`

        - `type: "text_editor_code_execution_create_result"`

        - `is_file_update: boolean`

      - `TextEditorCodeExecutionStrReplaceResultBlockParam object`

        - `type: "text_editor_code_execution_str_replace_result"`

        - `lines: optional array of string or null`

        - `new_lines: optional number or null`

        - `new_start: optional number or null`

        - `old_lines: optional number or null`

        - `old_start: optional number or null`

    - `tool_use_id: string`

      pattern: ^srvtoolu_[a-zA-Z0-9_]+$

    - `cache_control: optional CacheControlEphemeral or null`

      Create a cache control breakpoint at this content block.

  - `ToolSearchToolResultBlockParam object`

    - `type: "tool_search_tool_result"`

    - `content: ToolSearchToolResultErrorParam or ToolSearchToolSearchResultBlockParam`

      - `ToolSearchToolResultErrorParam object`

        - `type: "tool_search_tool_result_error"`

        - `error_code: ToolSearchToolResultErrorCode`

          - `"invalid_tool_input"`

          - `"unavailable"`

          - `"too_many_requests"`

          - `"execution_time_exceeded"`

        - `error_message: optional string or null`

      - `ToolSearchToolSearchResultBlockParam object`

        - `type: "tool_search_tool_search_result"`

        - `tool_references: array of ToolReferenceBlockParam`

          - `type: "tool_reference"`

          - `tool_name: string`

            minLength: 1, maxLength: 256, pattern: ^[a-zA-Z0-9_-]{1,256}$

          - `cache_control: optional CacheControlEphemeral or null`

            Create a cache control breakpoint at this content block.

    - `tool_use_id: string`

      pattern: ^srvtoolu_[a-zA-Z0-9_]+$

    - `cache_control: optional CacheControlEphemeral or null`

      Create a cache control breakpoint at this content block.

  - `ContainerUploadBlockParam object`

    A content block that represents a file to be uploaded to the container
    Files uploaded via this block will be available in the container's input directory.

    - `type: "container_upload"`

    - `file_id: string`

    - `cache_control: optional CacheControlEphemeral or null`

      Create a cache control breakpoint at this content block.

### Content Block Source

- `ContentBlockSource object`

  - `type: "content"`

  - `content: string or array of ContentBlockSourceContent`

    - `string`

    - `ContentBlockSourceContent = array of ContentBlockSourceContent`

      - `TextBlockParam object`

        - `type: "text"`

        - `text: string`

          minLength: 1

        - `cache_control: optional CacheControlEphemeral or null`

          Create a cache control breakpoint at this content block.

          - `type: "ephemeral"`

          - `ttl: optional "5m" or "1h"`

            The time-to-live for the cache control breakpoint.

            This may be one the following values:

            - `5m`: 5 minutes
            - `1h`: 1 hour

            Defaults to `5m`. See [prompt caching pricing](https://platform.claude.com/docs/en/build-with-claude/prompt-caching?sdk=http) for details.

            - `"5m"`

            - `"1h"`

        - `citations: optional array of TextCitationParam or null`

          - `CitationCharLocationParam object`

            - `type: "char_location"`

            - `cited_text: string`

            - `document_index: number`

              minimum: 0

            - `document_title: string or null`

              minLength: 1, maxLength: 500

            - `end_char_index: number`

            - `start_char_index: number`

              minimum: 0

          - `CitationPageLocationParam object`

            - `type: "page_location"`

            - `cited_text: string`

            - `document_index: number`

              minimum: 0

            - `document_title: string or null`

              minLength: 1, maxLength: 500

            - `end_page_number: number`

            - `start_page_number: number`

              minimum: 1

          - `CitationContentBlockLocationParam object`

            - `type: "content_block_location"`

            - `cited_text: string`

              The full text of the cited block range, concatenated.

              Always equals the contents of `content[start_block_index:end_block_index]` joined together. The text block is the minimal citable unit; this field is never a substring of a single block. Not counted toward output tokens, and not counted toward input tokens when sent back in subsequent turns.

            - `document_index: number`

              minimum: 0

            - `document_title: string or null`

              minLength: 1, maxLength: 500

            - `end_block_index: number`

              Exclusive 0-based end index of the cited block range in the source's `content` array.

              Always greater than `start_block_index`; a single-block citation has `end_block_index = start_block_index + 1`.

            - `start_block_index: number`

              0-based index of the first cited block in the source's `content` array.

              minimum: 0

          - `CitationWebSearchResultLocationParam object`

            - `type: "web_search_result_location"`

            - `cited_text: string`

            - `encrypted_index: string`

            - `title: string or null`

              minLength: 1, maxLength: 512

            - `url: string`

              minLength: 1

          - `CitationSearchResultLocationParam object`

            - `type: "search_result_location"`

            - `cited_text: string`

              The full text of the cited block range, concatenated.

              Always equals the contents of `content[start_block_index:end_block_index]` joined together. The text block is the minimal citable unit; this field is never a substring of a single block. Not counted toward output tokens, and not counted toward input tokens when sent back in subsequent turns.

            - `end_block_index: number`

              Exclusive 0-based end index of the cited block range in the source's `content` array.

              Always greater than `start_block_index`; a single-block citation has `end_block_index = start_block_index + 1`.

            - `search_result_index: number`

              0-based index of the cited search result among all `search_result` content blocks in the request, in the order they appear across messages and tool results.

              Counted separately from `document_index`; server-side web search results are not included in this count.

              minimum: 0

            - `source: string`

            - `start_block_index: number`

              0-based index of the first cited block in the source's `content` array.

              minimum: 0

            - `title: string or null`

      - `ImageBlockParam object`

        - `type: "image"`

        - `source: Base64ImageSource or URLImageSource or FileImageSource`

          - `Base64ImageSource object`

            - `type: "base64"`

            - `data: string`

              format: byte

            - `media_type: "image/jpeg" or "image/png" or "image/gif" or "image/webp"`

              - `"image/jpeg"`

              - `"image/png"`

              - `"image/gif"`

              - `"image/webp"`

          - `URLImageSource object`

            - `type: "url"`

            - `url: string`

          - `FileImageSource object`

            - `type: "file"`

            - `file_id: string`

        - `cache_control: optional CacheControlEphemeral or null`

          Create a cache control breakpoint at this content block.

        - `transformations: optional ImageTransformationsParam or null`

          Configures the transformations the server applies to this image before the model observes it. Each key names a condition the server transforms images for; its value selects the transformation applied. Omitted keys keep their default behavior, and an empty object is equivalent to omitting the field.

          - `oversized_image: optional "downsize" or "error"`

            What the server does when this image exceeds the model's maximum image size. `"downsize"` (the default) scales the image down to fit, which changes the dimensions the model observes without telling you. `"error"` instead rejects the request with a 400 error naming the image's dimensions and the largest dimensions that fit, so you can scale the image deliberately — your image is never silently scaled down.

            - `"downsize"`

            - `"error"`

### Content Block Source Content

- `ContentBlockSourceContent = TextBlockParam or ImageBlockParam`

  - `TextBlockParam object`

    - `type: "text"`

    - `text: string`

      minLength: 1

    - `cache_control: optional CacheControlEphemeral or null`

      Create a cache control breakpoint at this content block.

      - `type: "ephemeral"`

      - `ttl: optional "5m" or "1h"`

        The time-to-live for the cache control breakpoint.

        This may be one the following values:

        - `5m`: 5 minutes
        - `1h`: 1 hour

        Defaults to `5m`. See [prompt caching pricing](https://platform.claude.com/docs/en/build-with-claude/prompt-caching?sdk=http) for details.

        - `"5m"`

        - `"1h"`

    - `citations: optional array of TextCitationParam or null`

      - `CitationCharLocationParam object`

        - `type: "char_location"`

        - `cited_text: string`

        - `document_index: number`

          minimum: 0

        - `document_title: string or null`

          minLength: 1, maxLength: 500

        - `end_char_index: number`

        - `start_char_index: number`

          minimum: 0

      - `CitationPageLocationParam object`

        - `type: "page_location"`

        - `cited_text: string`

        - `document_index: number`

          minimum: 0

        - `document_title: string or null`

          minLength: 1, maxLength: 500

        - `end_page_number: number`

        - `start_page_number: number`

          minimum: 1

      - `CitationContentBlockLocationParam object`

        - `type: "content_block_location"`

        - `cited_text: string`

          The full text of the cited block range, concatenated.

          Always equals the contents of `content[start_block_index:end_block_index]` joined together. The text block is the minimal citable unit; this field is never a substring of a single block. Not counted toward output tokens, and not counted toward input tokens when sent back in subsequent turns.

        - `document_index: number`

          minimum: 0

        - `document_title: string or null`

          minLength: 1, maxLength: 500

        - `end_block_index: number`

          Exclusive 0-based end index of the cited block range in the source's `content` array.

          Always greater than `start_block_index`; a single-block citation has `end_block_index = start_block_index + 1`.

        - `start_block_index: number`

          0-based index of the first cited block in the source's `content` array.

          minimum: 0

      - `CitationWebSearchResultLocationParam object`

        - `type: "web_search_result_location"`

        - `cited_text: string`

        - `encrypted_index: string`

        - `title: string or null`

          minLength: 1, maxLength: 512

        - `url: string`

          minLength: 1

      - `CitationSearchResultLocationParam object`

        - `type: "search_result_location"`

        - `cited_text: string`

          The full text of the cited block range, concatenated.

          Always equals the contents of `content[start_block_index:end_block_index]` joined together. The text block is the minimal citable unit; this field is never a substring of a single block. Not counted toward output tokens, and not counted toward input tokens when sent back in subsequent turns.

        - `end_block_index: number`

          Exclusive 0-based end index of the cited block range in the source's `content` array.

          Always greater than `start_block_index`; a single-block citation has `end_block_index = start_block_index + 1`.

        - `search_result_index: number`

          0-based index of the cited search result among all `search_result` content blocks in the request, in the order they appear across messages and tool results.

          Counted separately from `document_index`; server-side web search results are not included in this count.

          minimum: 0

        - `source: string`

        - `start_block_index: number`

          0-based index of the first cited block in the source's `content` array.

          minimum: 0

        - `title: string or null`

  - `ImageBlockParam object`

    - `type: "image"`

    - `source: Base64ImageSource or URLImageSource or FileImageSource`

      - `Base64ImageSource object`

        - `type: "base64"`

        - `data: string`

          format: byte

        - `media_type: "image/jpeg" or "image/png" or "image/gif" or "image/webp"`

          - `"image/jpeg"`

          - `"image/png"`

          - `"image/gif"`

          - `"image/webp"`

      - `URLImageSource object`

        - `type: "url"`

        - `url: string`

      - `FileImageSource object`

        - `type: "file"`

        - `file_id: string`

    - `cache_control: optional CacheControlEphemeral or null`

      Create a cache control breakpoint at this content block.

    - `transformations: optional ImageTransformationsParam or null`

      Configures the transformations the server applies to this image before the model observes it. Each key names a condition the server transforms images for; its value selects the transformation applied. Omitted keys keep their default behavior, and an empty object is equivalent to omitting the field.

      - `oversized_image: optional "downsize" or "error"`

        What the server does when this image exceeds the model's maximum image size. `"downsize"` (the default) scales the image down to fit, which changes the dimensions the model observes without telling you. `"error"` instead rejects the request with a 400 error naming the image's dimensions and the largest dimensions that fit, so you can scale the image deliberately — your image is never silently scaled down.

        - `"downsize"`

        - `"error"`

### Diagnostics

- `Diagnostics object`

  Request-level diagnostics: why the prompt cache could not fully reuse
  the prefix of the request named by `diagnostics.previous_message_id`.

  - `cache_miss_reason: CacheMissReason or null`

    Explains why the prompt cache could not fully reuse the prefix from the request identified by `diagnostics.previous_message_id`. `null` means diagnosis is still pending — the response was serialized before the background comparison completed.

    - `CacheMissModelChanged object`

      A `cache_miss_reason` for a request whose `model` or `speed` differs from the previous request's.

      See the [cache diagnostics guide](https://platform.claude.com/docs/en/build-with-claude/cache-diagnostics?sdk=http#cache-miss-reason-types) to learn what to change for each reason.

      - `type: "model_changed"`

        default: model_changed

      - `cache_missed_input_tokens: number`

        Approximate number of input tokens that would have been read from cache had the prefix matched the previous request.

    - `CacheMissSystemChanged object`

      A `cache_miss_reason` for a request whose `system` differs from the previous request's.

      See the [cache diagnostics guide](https://platform.claude.com/docs/en/build-with-claude/cache-diagnostics?sdk=http#cache-miss-reason-types) to learn what to change for each reason.

      - `type: "system_changed"`

        default: system_changed

      - `cache_missed_input_tokens: number`

        Approximate number of input tokens that would have been read from cache had the prefix matched the previous request.

    - `CacheMissToolsChanged object`

      A `cache_miss_reason` for a request whose `tools` differ from the previous request's, for example because tools were added, removed, or reordered.

      See the [cache diagnostics guide](https://platform.claude.com/docs/en/build-with-claude/cache-diagnostics?sdk=http#cache-miss-reason-types) to learn what to change for each reason.

      - `type: "tools_changed"`

        default: tools_changed

      - `cache_missed_input_tokens: number`

        Approximate number of input tokens that would have been read from cache had the prefix matched the previous request.

    - `CacheMissMessagesChanged object`

      A `cache_miss_reason` for a request whose `messages` differ from the previous request's in an earlier entry, instead of only having entries appended. The `model`, `system`, and `tools` match.

      See the [cache diagnostics guide](https://platform.claude.com/docs/en/build-with-claude/cache-diagnostics?sdk=http#cache-miss-reason-types) to learn what to change for each reason.

      - `type: "messages_changed"`

        default: messages_changed

      - `cache_missed_input_tokens: number`

        Approximate number of input tokens that would have been read from cache had the prefix matched the previous request.

    - `CacheMissPreviousMessageNotFound object`

      A `cache_miss_reason` for when the API doesn't have a stored record of the request that `diagnostics.previous_message_id` references.

      This doesn't mean that this request changed.

      See the [cache diagnostics guide](https://platform.claude.com/docs/en/build-with-claude/cache-diagnostics?sdk=http#cache-miss-reason-types) to learn what to change for each reason.

      - `type: "previous_message_not_found"`

        default: previous_message_not_found

    - `CacheMissUnavailable object`

      A `cache_miss_reason` for when the API can't give a diagnosis. The request itself was processed normally.

      This includes a request whose `model`, `system`, and `tools` match the previous request's but whose other prompt-affecting parameters, such as `thinking` or `tool_choice`, differ.

      See the [cache diagnostics guide](https://platform.claude.com/docs/en/build-with-claude/cache-diagnostics?sdk=http#cache-miss-reason-types) to learn what to change for each reason.

      - `type: "unavailable"`

        default: unavailable

### Diagnostics Param

- `DiagnosticsParam object`

  Request-level diagnostics. Currently carries the previous response
  id for prompt-cache divergence reporting.

  - `previous_message_id: optional string or null`

    The `id` (`msg_...`) from this client's previous /v1/messages response. The server compares that request's prompt fingerprint against this one and returns `diagnostics.cache_miss_reason` when the prompt-cache prefix could not be reused. Pass `null` on the first turn to opt in without a prior message to compare.

    maxLength: 256

### Direct Caller

- `DirectCaller object`

  Tool invocation directly from the model.

  - `type: "direct"`

### Document Block

- `DocumentBlock object`

  - `type: "document"`

    default: document

  - `citations: CitationsConfig or null`

    Citation configuration for the document

    - `enabled: boolean`

      default: false

  - `source: Base64PDFSource or PlainTextSource`

    - `Base64PDFSource object`

      - `type: "base64"`

      - `data: string`

        format: byte

      - `media_type: "application/pdf"`

    - `PlainTextSource object`

      - `type: "text"`

      - `data: string`

      - `media_type: "text/plain"`

  - `title: string or null`

    The title of the document

### Document Block Param

- `DocumentBlockParam object`

  - `type: "document"`

  - `source: Base64PDFSource or PlainTextSource or ContentBlockSource or 2 more`

    - `Base64PDFSource object`

      - `type: "base64"`

      - `data: string`

        format: byte

      - `media_type: "application/pdf"`

    - `PlainTextSource object`

      - `type: "text"`

      - `data: string`

      - `media_type: "text/plain"`

    - `ContentBlockSource object`

      - `type: "content"`

      - `content: string or array of ContentBlockSourceContent`

        - `string`

        - `ContentBlockSourceContent = array of ContentBlockSourceContent`

          - `TextBlockParam object`

            - `type: "text"`

            - `text: string`

              minLength: 1

            - `cache_control: optional CacheControlEphemeral or null`

              Create a cache control breakpoint at this content block.

              - `type: "ephemeral"`

              - `ttl: optional "5m" or "1h"`

                The time-to-live for the cache control breakpoint.

                This may be one the following values:

                - `5m`: 5 minutes
                - `1h`: 1 hour

                Defaults to `5m`. See [prompt caching pricing](https://platform.claude.com/docs/en/build-with-claude/prompt-caching?sdk=http) for details.

                - `"5m"`

                - `"1h"`

            - `citations: optional array of TextCitationParam or null`

              - `CitationCharLocationParam object`

                - `type: "char_location"`

                - `cited_text: string`

                - `document_index: number`

                  minimum: 0

                - `document_title: string or null`

                  minLength: 1, maxLength: 500

                - `end_char_index: number`

                - `start_char_index: number`

                  minimum: 0

              - `CitationPageLocationParam object`

                - `type: "page_location"`

                - `cited_text: string`

                - `document_index: number`

                  minimum: 0

                - `document_title: string or null`

                  minLength: 1, maxLength: 500

                - `end_page_number: number`

                - `start_page_number: number`

                  minimum: 1

              - `CitationContentBlockLocationParam object`

                - `type: "content_block_location"`

                - `cited_text: string`

                  The full text of the cited block range, concatenated.

                  Always equals the contents of `content[start_block_index:end_block_index]` joined together. The text block is the minimal citable unit; this field is never a substring of a single block. Not counted toward output tokens, and not counted toward input tokens when sent back in subsequent turns.

                - `document_index: number`

                  minimum: 0

                - `document_title: string or null`

                  minLength: 1, maxLength: 500

                - `end_block_index: number`

                  Exclusive 0-based end index of the cited block range in the source's `content` array.

                  Always greater than `start_block_index`; a single-block citation has `end_block_index = start_block_index + 1`.

                - `start_block_index: number`

                  0-based index of the first cited block in the source's `content` array.

                  minimum: 0

              - `CitationWebSearchResultLocationParam object`

                - `type: "web_search_result_location"`

                - `cited_text: string`

                - `encrypted_index: string`

                - `title: string or null`

                  minLength: 1, maxLength: 512

                - `url: string`

                  minLength: 1

              - `CitationSearchResultLocationParam object`

                - `type: "search_result_location"`

                - `cited_text: string`

                  The full text of the cited block range, concatenated.

                  Always equals the contents of `content[start_block_index:end_block_index]` joined together. The text block is the minimal citable unit; this field is never a substring of a single block. Not counted toward output tokens, and not counted toward input tokens when sent back in subsequent turns.

                - `end_block_index: number`

                  Exclusive 0-based end index of the cited block range in the source's `content` array.

                  Always greater than `start_block_index`; a single-block citation has `end_block_index = start_block_index + 1`.

                - `search_result_index: number`

                  0-based index of the cited search result among all `search_result` content blocks in the request, in the order they appear across messages and tool results.

                  Counted separately from `document_index`; server-side web search results are not included in this count.

                  minimum: 0

                - `source: string`

                - `start_block_index: number`

                  0-based index of the first cited block in the source's `content` array.

                  minimum: 0

                - `title: string or null`

          - `ImageBlockParam object`

            - `type: "image"`

            - `source: Base64ImageSource or URLImageSource or FileImageSource`

              - `Base64ImageSource object`

                - `type: "base64"`

                - `data: string`

                  format: byte

                - `media_type: "image/jpeg" or "image/png" or "image/gif" or "image/webp"`

                  - `"image/jpeg"`

                  - `"image/png"`

                  - `"image/gif"`

                  - `"image/webp"`

              - `URLImageSource object`

                - `type: "url"`

                - `url: string`

              - `FileImageSource object`

                - `type: "file"`

                - `file_id: string`

            - `cache_control: optional CacheControlEphemeral or null`

              Create a cache control breakpoint at this content block.

            - `transformations: optional ImageTransformationsParam or null`

              Configures the transformations the server applies to this image before the model observes it. Each key names a condition the server transforms images for; its value selects the transformation applied. Omitted keys keep their default behavior, and an empty object is equivalent to omitting the field.

              - `oversized_image: optional "downsize" or "error"`

                What the server does when this image exceeds the model's maximum image size. `"downsize"` (the default) scales the image down to fit, which changes the dimensions the model observes without telling you. `"error"` instead rejects the request with a 400 error naming the image's dimensions and the largest dimensions that fit, so you can scale the image deliberately — your image is never silently scaled down.

                - `"downsize"`

                - `"error"`

    - `URLPDFSource object`

      - `type: "url"`

      - `url: string`

    - `FileDocumentSource object`

      - `type: "file"`

      - `file_id: string`

  - `cache_control: optional CacheControlEphemeral or null`

    Create a cache control breakpoint at this content block.

  - `citations: optional CitationsConfigParam or null`

    - `enabled: optional boolean`

  - `context: optional string or null`

    minLength: 1

  - `title: optional string or null`

    minLength: 1, maxLength: 500

### Document Text Limit Exceeded Error Details

- `DocumentTextLimitExceededErrorDetails object`

  - `error_code: "document_text_limit_exceeded"`

### Encrypted Code Execution Result Block

- `EncryptedCodeExecutionResultBlock object`

  The output and exit code of Python code that Claude ran with the code execution tool, with standard output in encrypted form.

  The API returns this block in place of `code_execution_result` when the code called the web search tool.

  See the [programmatic tool calling guide](https://platform.claude.com/docs/en/agents-and-tools/tool-use/programmatic-tool-calling?sdk=http) to learn more about programmatic tool calling.

  - `type: "encrypted_code_execution_result"`

    default: encrypted_code_execution_result

  - `content: array of CodeExecutionOutputBlock`

    - `type: "code_execution_output"`

      default: code_execution_output

    - `file_id: string`

  - `encrypted_stdout: string`

  - `return_code: number`

  - `stderr: string`

### Encrypted Code Execution Result Block Param

- `EncryptedCodeExecutionResultBlockParam object`

  The output and exit code of Python code that Claude ran with the code execution tool, with standard output in encrypted form, sent back in a later request.

  - `type: "encrypted_code_execution_result"`

  - `content: array of CodeExecutionOutputBlockParam`

    - `type: "code_execution_output"`

    - `file_id: string`

  - `encrypted_stdout: string`

  - `return_code: number`

  - `stderr: string`

### File Document Source

- `FileDocumentSource object`

  - `type: "file"`

  - `file_id: string`

### File Image Source

- `FileImageSource object`

  - `type: "file"`

  - `file_id: string`

### Image Block Param

- `ImageBlockParam object`

  - `type: "image"`

  - `source: Base64ImageSource or URLImageSource or FileImageSource`

    - `Base64ImageSource object`

      - `type: "base64"`

      - `data: string`

        format: byte

      - `media_type: "image/jpeg" or "image/png" or "image/gif" or "image/webp"`

        - `"image/jpeg"`

        - `"image/png"`

        - `"image/gif"`

        - `"image/webp"`

    - `URLImageSource object`

      - `type: "url"`

      - `url: string`

    - `FileImageSource object`

      - `type: "file"`

      - `file_id: string`

  - `cache_control: optional CacheControlEphemeral or null`

    Create a cache control breakpoint at this content block.

    - `type: "ephemeral"`

    - `ttl: optional "5m" or "1h"`

      The time-to-live for the cache control breakpoint.

      This may be one the following values:

      - `5m`: 5 minutes
      - `1h`: 1 hour

      Defaults to `5m`. See [prompt caching pricing](https://platform.claude.com/docs/en/build-with-claude/prompt-caching?sdk=http) for details.

      - `"5m"`

      - `"1h"`

  - `transformations: optional ImageTransformationsParam or null`

    Configures the transformations the server applies to this image before the model observes it. Each key names a condition the server transforms images for; its value selects the transformation applied. Omitted keys keep their default behavior, and an empty object is equivalent to omitting the field.

    - `oversized_image: optional "downsize" or "error"`

      What the server does when this image exceeds the model's maximum image size. `"downsize"` (the default) scales the image down to fit, which changes the dimensions the model observes without telling you. `"error"` instead rejects the request with a 400 error naming the image's dimensions and the largest dimensions that fit, so you can scale the image deliberately — your image is never silently scaled down.

      - `"downsize"`

      - `"error"`

### Image Dimensions Too Large Error Details

- `ImageDimensionsTooLargeErrorDetails object`

  - `error_code: "image_dimensions_too_large"`

  - `max_side_length_pixels: number`

    The limit the images exceeded: the largest width or height, in pixels, that an image on this request may have.

  - `paths: array of string`

    The position of every image over the limit, in the order you sent them, nested blocks included, such as `messages.0.content.1`, or `messages.0.content.1.content.0` for an image in a `tool_result` block.

### Image Transformations Param

- `ImageTransformationsParam object`

  Configures the transformations the server applies to this image before the model observes it. Each key names a condition the server transforms images for; its value selects the transformation applied. Omitted keys keep their default behavior, and an empty object is equivalent to omitting the field.

  - `oversized_image: optional "downsize" or "error"`

    What the server does when this image exceeds the model's maximum image size. `"downsize"` (the default) scales the image down to fit, which changes the dimensions the model observes without telling you. `"error"` instead rejects the request with a 400 error naming the image's dimensions and the largest dimensions that fit, so you can scale the image deliberately — your image is never silently scaled down.

    - `"downsize"`

    - `"error"`

### Input JSON Delta

- `InputJSONDelta object`

  - `type: "input_json_delta"`

    default: input_json_delta

  - `partial_json: string`

### JSON Output Format

- `JSONOutputFormat object`

  - `type: "json_schema"`

  - `schema: map[unknown]`

    The JSON schema of the format

### Media Download Failed Error Details

- `MediaDownloadFailedErrorDetails object`

  - `error_code: "media_download_failed"`

  - `paths: array of string`

    The position of every image or document block you sent that failed with this code, in the order you sent them, nested blocks included, such as `messages.0.content.1`, or `messages.0.content.1.content.0` for a block in a `tool_result` block.

### Media Processing Failed Error Details

- `MediaProcessingFailedErrorDetails object`

  - `error_code: "media_processing_failed"`

  - `paths: array of string`

    The position of every image or document block you sent that failed with this code, in the order you sent them, nested blocks included, such as `messages.0.content.1`, or `messages.0.content.1.content.0` for a block in a `tool_result` block.

### Memory Tool 20250818

- `MemoryTool20250818 object`

  - `type: "memory_20250818"`

  - `name: "memory"`

    Name of the tool.

    This is how the tool will be called by the model and in `tool_use` blocks.

  - `allowed_callers: optional array of "direct" or "code_execution_20250825" or "code_execution_20260120" or "code_execution_20260521"`

    - `"direct"`

    - `"code_execution_20250825"`

    - `"code_execution_20260120"`

    - `"code_execution_20260521"`

  - `cache_control: optional CacheControlEphemeral or null`

    Create a cache control breakpoint at this content block.

    - `type: "ephemeral"`

    - `ttl: optional "5m" or "1h"`

      The time-to-live for the cache control breakpoint.

      This may be one the following values:

      - `5m`: 5 minutes
      - `1h`: 1 hour

      Defaults to `5m`. See [prompt caching pricing](https://platform.claude.com/docs/en/build-with-claude/prompt-caching?sdk=http) for details.

      - `"5m"`

      - `"1h"`

  - `defer_loading: optional boolean`

    If true, tool will not be included in initial system prompt. Only loaded when returned via tool_reference from tool search.

  - `input_examples: optional array of map[unknown]`

  - `strict: optional boolean`

    When true, guarantees schema validation on tool names and inputs

### Message

- `Message object`

  - `type: "message"`

    Object type.

    For Messages, this is always `"message"`.

    default: message

  - `id: string`

    Unique object identifier.

    The format and length of IDs may change over time.

  - `container: Container or null`

    Information about the container used in this request.

    This will be non-null if a container tool (e.g. code execution) was used.

    - `id: string`

      Identifier for the container used in this request

    - `expires_at: string`

      The time at which the container will expire.

      format: date-time

    - `skills: array of ContainerSkill or null`

      Skills loaded in the container

      - `type: "anthropic" or "custom"`

        Type of skill - either 'anthropic' (built-in) or 'custom' (user-defined)

        - `"anthropic"`

        - `"custom"`

      - `skill_id: string`

        Skill ID

        minLength: 1, maxLength: 64

      - `version: string`

        The resolved version: a skill version ID for custom skills.

        minLength: 1, maxLength: 64

  - `content: array of ContentBlock`

    Content generated by the model.

    This is an array of content blocks, each of which has a `type` that determines its shape.

    Example:

    ```json
    [{"type": "text", "text": "Hi, I'm Claude."}]
    ```

    If the request input `messages` ended with an `assistant` turn, then the response `content` will continue directly from that last turn. You can use this to constrain the model's output.

    For example, if the input `messages` were:

    ```json
    [
      {"role": "user", "content": "What's the Greek name for Sun? (A) Sol (B) Helios (C) Sun"},
      {"role": "assistant", "content": "The best answer is ("}
    ]
    ```

    Then the response `content` might be:

    ```json
    [{"type": "text", "text": "B)"}]
    ```

    - `TextBlock object`

      - `type: "text"`

        default: text

      - `citations: array of TextCitation or null`

        Citations supporting the text block.

        The type of citation returned will depend on the type of document being cited. Citing a PDF results in `page_location`, plain text results in `char_location`, and content document results in `content_block_location`.

        - `CitationCharLocation object`

          - `type: "char_location"`

            default: char_location

          - `cited_text: string`

          - `document_index: number`

            minimum: 0

          - `document_title: string or null`

          - `end_char_index: number`

          - `file_id: string or null`

          - `start_char_index: number`

            minimum: 0

        - `CitationPageLocation object`

          - `type: "page_location"`

            default: page_location

          - `cited_text: string`

          - `document_index: number`

            minimum: 0

          - `document_title: string or null`

          - `end_page_number: number`

          - `file_id: string or null`

          - `start_page_number: number`

            minimum: 1

        - `CitationContentBlockLocation object`

          - `type: "content_block_location"`

            default: content_block_location

          - `cited_text: string`

            The full text of the cited block range, concatenated.

            Always equals the contents of `content[start_block_index:end_block_index]` joined together. The text block is the minimal citable unit; this field is never a substring of a single block. Not counted toward output tokens, and not counted toward input tokens when sent back in subsequent turns.

          - `document_index: number`

            minimum: 0

          - `document_title: string or null`

          - `end_block_index: number`

            Exclusive 0-based end index of the cited block range in the source's `content` array.

            Always greater than `start_block_index`; a single-block citation has `end_block_index = start_block_index + 1`.

          - `file_id: string or null`

          - `start_block_index: number`

            0-based index of the first cited block in the source's `content` array.

            minimum: 0

        - `CitationsWebSearchResultLocation object`

          - `type: "web_search_result_location"`

            default: web_search_result_location

          - `cited_text: string`

          - `encrypted_index: string`

          - `title: string or null`

            maxLength: 512

          - `url: string`

        - `CitationsSearchResultLocation object`

          - `type: "search_result_location"`

            default: search_result_location

          - `cited_text: string`

            The full text of the cited block range, concatenated.

            Always equals the contents of `content[start_block_index:end_block_index]` joined together. The text block is the minimal citable unit; this field is never a substring of a single block. Not counted toward output tokens, and not counted toward input tokens when sent back in subsequent turns.

          - `end_block_index: number`

            Exclusive 0-based end index of the cited block range in the source's `content` array.

            Always greater than `start_block_index`; a single-block citation has `end_block_index = start_block_index + 1`.

          - `search_result_index: number`

            0-based index of the cited search result among all `search_result` content blocks in the request, in the order they appear across messages and tool results.

            Counted separately from `document_index`; server-side web search results are not included in this count.

            minimum: 0

          - `source: string`

          - `start_block_index: number`

            0-based index of the first cited block in the source's `content` array.

            minimum: 0

          - `title: string or null`

      - `text: string`

    - `ThinkingBlock object`

      - `type: "thinking"`

        default: thinking

      - `signature: string`

        A value used to verify that this thinking block was generated by Claude when it is passed back to the API.

        This is an opaque field and should not be interpreted or parsed. When passing thinking blocks back to the API (required when using tools with extended thinking), pass them back exactly as received, with this field intact.

        See [extended thinking](https://platform.claude.com/docs/en/build-with-claude/extended-thinking?sdk=http) for details.

      - `thinking: string`

        The text of Claude's thinking process for this block.

    - `RedactedThinkingBlock object`

      - `type: "redacted_thinking"`

        default: redacted_thinking

      - `data: string`

        The contents of this redacted thinking block, returned when portions of the model's thinking were safety-redacted. This field is opaque and encrypted, with no readable content.

        Pass `redacted_thinking` blocks back to the API unchanged when continuing a multi-turn conversation.

        See [extended thinking](https://platform.claude.com/docs/en/build-with-claude/extended-thinking?sdk=http#redacted-thinking-blocks) for details.

    - `ToolUseBlock object`

      - `type: "tool_use"`

        default: tool_use

      - `id: string`

        pattern: ^[a-zA-Z0-9_-]+$

      - `caller: DirectCaller or ServerToolCaller or ServerToolCaller20260120`

        default: {"type":"direct"}

        - `DirectCaller object`

          Tool invocation directly from the model.

          - `type: "direct"`

        - `ServerToolCaller object`

          Tool invocation generated by a server-side tool.

          - `type: "code_execution_20250825"`

          - `tool_id: string`

            pattern: ^srvtoolu_[a-zA-Z0-9_]+$

        - `ServerToolCaller20260120 object`

          - `type: "code_execution_20260120"`

          - `tool_id: string`

            pattern: ^srvtoolu_[a-zA-Z0-9_]+$

      - `input: map[unknown]`

      - `name: string`

        minLength: 1

      - `toolset_name: optional string or null`

        For a toolset member tool_use, the toolset family.

        minLength: 1, maxLength: 64, pattern: ^[a-zA-Z0-9_-]+$

    - `ServerToolUseBlock object`

      - `type: "server_tool_use"`

        default: server_tool_use

      - `id: string`

        pattern: ^srvtoolu_[a-zA-Z0-9_]+$

      - `caller: DirectCaller or ServerToolCaller or ServerToolCaller20260120`

        default: {"type":"direct"}

        - `DirectCaller object`

          Tool invocation directly from the model.

        - `ServerToolCaller object`

          Tool invocation generated by a server-side tool.

        - `ServerToolCaller20260120 object`

      - `input: map[unknown]`

      - `name: "web_search" or "web_fetch" or "code_execution" or 4 more`

        - `"web_search"`

        - `"web_fetch"`

        - `"code_execution"`

        - `"bash_code_execution"`

        - `"text_editor_code_execution"`

        - `"tool_search_tool_regex"`

        - `"tool_search_tool_bm25"`

    - `WebSearchToolResultBlock object`

      - `type: "web_search_tool_result"`

        default: web_search_tool_result

      - `caller: DirectCaller or ServerToolCaller or ServerToolCaller20260120`

        default: {"type":"direct"}

        - `DirectCaller object`

          Tool invocation directly from the model.

        - `ServerToolCaller object`

          Tool invocation generated by a server-side tool.

        - `ServerToolCaller20260120 object`

      - `content: WebSearchToolResultBlockContent`

        - `WebSearchToolResultErrorObject object`

          - `type: "web_search_tool_result_error"`

            default: web_search_tool_result_error

          - `error_code: WebSearchToolResultErrorCode`

            - `"invalid_tool_input"`

            - `"unavailable"`

            - `"max_uses_exceeded"`

            - `"too_many_requests"`

            - `"query_too_long"`

            - `"request_too_large"`

        - `array of WebSearchResultBlock`

          - `type: "web_search_result"`

            default: web_search_result

          - `encrypted_content: string`

          - `page_age: string or null`

          - `title: string`

          - `url: string`

      - `tool_use_id: string`

        pattern: ^srvtoolu_[a-zA-Z0-9_]+$

    - `WebFetchToolResultBlock object`

      - `type: "web_fetch_tool_result"`

        default: web_fetch_tool_result

      - `caller: DirectCaller or ServerToolCaller or ServerToolCaller20260120`

        default: {"type":"direct"}

        - `DirectCaller object`

          Tool invocation directly from the model.

        - `ServerToolCaller object`

          Tool invocation generated by a server-side tool.

        - `ServerToolCaller20260120 object`

      - `content: WebFetchToolResultErrorBlock or WebFetchBlock`

        - `WebFetchToolResultErrorBlock object`

          - `type: "web_fetch_tool_result_error"`

            default: web_fetch_tool_result_error

          - `error_code: WebFetchToolResultErrorCode`

            - `"invalid_tool_input"`

            - `"url_too_long"`

            - `"url_not_allowed"`

            - `"url_not_in_prior_context"`

            - `"url_not_accessible"`

            - `"unsupported_content_type"`

            - `"too_many_requests"`

            - `"max_uses_exceeded"`

            - `"unavailable"`

            - `"content_too_large"`

        - `WebFetchBlock object`

          - `type: "web_fetch_result"`

            default: web_fetch_result

          - `content: DocumentBlock`

            - `type: "document"`

              default: document

            - `citations: CitationsConfig or null`

              Citation configuration for the document

              - `enabled: boolean`

                default: false

            - `source: Base64PDFSource or PlainTextSource`

              - `Base64PDFSource object`

                - `type: "base64"`

                - `data: string`

                  format: byte

                - `media_type: "application/pdf"`

              - `PlainTextSource object`

                - `type: "text"`

                - `data: string`

                - `media_type: "text/plain"`

            - `title: string or null`

              The title of the document

          - `retrieved_at: string or null`

            ISO 8601 timestamp when the content was retrieved

          - `url: string`

            Fetched content URL

      - `tool_use_id: string`

        pattern: ^srvtoolu_[a-zA-Z0-9_]+$

    - `CodeExecutionToolResultBlock object`

      - `type: "code_execution_tool_result"`

        default: code_execution_tool_result

      - `content: CodeExecutionToolResultBlockContent`

        - `CodeExecutionToolResultErrorObject object`

          - `type: "code_execution_tool_result_error"`

            default: code_execution_tool_result_error

          - `error_code: CodeExecutionToolResultErrorCode`

            - `"invalid_tool_input"`

            - `"unavailable"`

            - `"too_many_requests"`

            - `"execution_time_exceeded"`

        - `CodeExecutionResultBlock object`

          - `type: "code_execution_result"`

            default: code_execution_result

          - `content: array of CodeExecutionOutputBlock`

            - `type: "code_execution_output"`

              default: code_execution_output

            - `file_id: string`

          - `return_code: number`

          - `stderr: string`

          - `stdout: string`

        - `EncryptedCodeExecutionResultBlock object`

          The output and exit code of Python code that Claude ran with the code execution tool, with standard output in encrypted form.

          The API returns this block in place of `code_execution_result` when the code called the web search tool.

          See the [programmatic tool calling guide](https://platform.claude.com/docs/en/agents-and-tools/tool-use/programmatic-tool-calling?sdk=http) to learn more about programmatic tool calling.

          - `type: "encrypted_code_execution_result"`

            default: encrypted_code_execution_result

          - `content: array of CodeExecutionOutputBlock`

            - `type: "code_execution_output"`

              default: code_execution_output

            - `file_id: string`

          - `encrypted_stdout: string`

          - `return_code: number`

          - `stderr: string`

      - `tool_use_id: string`

        pattern: ^srvtoolu_[a-zA-Z0-9_]+$

    - `BashCodeExecutionToolResultBlock object`

      - `type: "bash_code_execution_tool_result"`

        default: bash_code_execution_tool_result

      - `content: BashCodeExecutionToolResultErrorObject or BashCodeExecutionResultBlock`

        - `BashCodeExecutionToolResultErrorObject object`

          - `type: "bash_code_execution_tool_result_error"`

            default: bash_code_execution_tool_result_error

          - `error_code: BashCodeExecutionToolResultErrorCode`

            - `"invalid_tool_input"`

            - `"unavailable"`

            - `"too_many_requests"`

            - `"execution_time_exceeded"`

            - `"output_file_too_large"`

        - `BashCodeExecutionResultBlock object`

          - `type: "bash_code_execution_result"`

            default: bash_code_execution_result

          - `content: array of BashCodeExecutionOutputBlock`

            - `type: "bash_code_execution_output"`

              default: bash_code_execution_output

            - `file_id: string`

          - `return_code: number`

          - `stderr: string`

          - `stdout: string`

      - `tool_use_id: string`

        pattern: ^srvtoolu_[a-zA-Z0-9_]+$

    - `TextEditorCodeExecutionToolResultBlock object`

      - `type: "text_editor_code_execution_tool_result"`

        default: text_editor_code_execution_tool_result

      - `content: TextEditorCodeExecutionToolResultErrorObject or TextEditorCodeExecutionViewResultBlock or TextEditorCodeExecutionCreateResultBlock or TextEditorCodeExecutionStrReplaceResultBlock`

        - `TextEditorCodeExecutionToolResultErrorObject object`

          - `type: "text_editor_code_execution_tool_result_error"`

            default: text_editor_code_execution_tool_result_error

          - `error_code: TextEditorCodeExecutionToolResultErrorCode`

            - `"invalid_tool_input"`

            - `"unavailable"`

            - `"too_many_requests"`

            - `"execution_time_exceeded"`

            - `"file_not_found"`

          - `error_message: string or null`

        - `TextEditorCodeExecutionViewResultBlock object`

          - `type: "text_editor_code_execution_view_result"`

            default: text_editor_code_execution_view_result

          - `content: string`

          - `file_type: "text" or "image" or "pdf"`

            - `"text"`

            - `"image"`

            - `"pdf"`

          - `num_lines: number or null`

          - `start_line: number or null`

          - `total_lines: number or null`

        - `TextEditorCodeExecutionCreateResultBlock object`

          - `type: "text_editor_code_execution_create_result"`

            default: text_editor_code_execution_create_result

          - `is_file_update: boolean`

        - `TextEditorCodeExecutionStrReplaceResultBlock object`

          - `type: "text_editor_code_execution_str_replace_result"`

            default: text_editor_code_execution_str_replace_result

          - `lines: array of string or null`

          - `new_lines: number or null`

          - `new_start: number or null`

          - `old_lines: number or null`

          - `old_start: number or null`

      - `tool_use_id: string`

        pattern: ^srvtoolu_[a-zA-Z0-9_]+$

    - `ToolSearchToolResultBlock object`

      - `type: "tool_search_tool_result"`

        default: tool_search_tool_result

      - `content: ToolSearchToolResultErrorObject or ToolSearchToolSearchResultBlock`

        - `ToolSearchToolResultErrorObject object`

          - `type: "tool_search_tool_result_error"`

            default: tool_search_tool_result_error

          - `error_code: ToolSearchToolResultErrorCode`

            - `"invalid_tool_input"`

            - `"unavailable"`

            - `"too_many_requests"`

            - `"execution_time_exceeded"`

          - `error_message: string or null`

        - `ToolSearchToolSearchResultBlock object`

          - `type: "tool_search_tool_search_result"`

            default: tool_search_tool_search_result

          - `tool_references: array of ToolReferenceBlock`

            - `type: "tool_reference"`

              default: tool_reference

            - `tool_name: string`

              minLength: 1, maxLength: 256, pattern: ^[a-zA-Z0-9_-]{1,256}$

      - `tool_use_id: string`

        pattern: ^srvtoolu_[a-zA-Z0-9_]+$

    - `ContainerUploadBlock object`

      Response model for a file uploaded to the container.

      - `type: "container_upload"`

        default: container_upload

      - `file_id: string`

  - `diagnostics: Diagnostics or null`

    Request-level diagnostics. `null` when the request did not supply `diagnostics`, or when it did and no prompt-cache divergence was detected.

    - `cache_miss_reason: CacheMissReason or null`

      Explains why the prompt cache could not fully reuse the prefix from the request identified by `diagnostics.previous_message_id`. `null` means diagnosis is still pending — the response was serialized before the background comparison completed.

      - `CacheMissModelChanged object`

        A `cache_miss_reason` for a request whose `model` or `speed` differs from the previous request's.

        See the [cache diagnostics guide](https://platform.claude.com/docs/en/build-with-claude/cache-diagnostics?sdk=http#cache-miss-reason-types) to learn what to change for each reason.

        - `type: "model_changed"`

          default: model_changed

        - `cache_missed_input_tokens: number`

          Approximate number of input tokens that would have been read from cache had the prefix matched the previous request.

      - `CacheMissSystemChanged object`

        A `cache_miss_reason` for a request whose `system` differs from the previous request's.

        See the [cache diagnostics guide](https://platform.claude.com/docs/en/build-with-claude/cache-diagnostics?sdk=http#cache-miss-reason-types) to learn what to change for each reason.

        - `type: "system_changed"`

          default: system_changed

        - `cache_missed_input_tokens: number`

          Approximate number of input tokens that would have been read from cache had the prefix matched the previous request.

      - `CacheMissToolsChanged object`

        A `cache_miss_reason` for a request whose `tools` differ from the previous request's, for example because tools were added, removed, or reordered.

        See the [cache diagnostics guide](https://platform.claude.com/docs/en/build-with-claude/cache-diagnostics?sdk=http#cache-miss-reason-types) to learn what to change for each reason.

        - `type: "tools_changed"`

          default: tools_changed

        - `cache_missed_input_tokens: number`

          Approximate number of input tokens that would have been read from cache had the prefix matched the previous request.

      - `CacheMissMessagesChanged object`

        A `cache_miss_reason` for a request whose `messages` differ from the previous request's in an earlier entry, instead of only having entries appended. The `model`, `system`, and `tools` match.

        See the [cache diagnostics guide](https://platform.claude.com/docs/en/build-with-claude/cache-diagnostics?sdk=http#cache-miss-reason-types) to learn what to change for each reason.

        - `type: "messages_changed"`

          default: messages_changed

        - `cache_missed_input_tokens: number`

          Approximate number of input tokens that would have been read from cache had the prefix matched the previous request.

      - `CacheMissPreviousMessageNotFound object`

        A `cache_miss_reason` for when the API doesn't have a stored record of the request that `diagnostics.previous_message_id` references.

        This doesn't mean that this request changed.

        See the [cache diagnostics guide](https://platform.claude.com/docs/en/build-with-claude/cache-diagnostics?sdk=http#cache-miss-reason-types) to learn what to change for each reason.

        - `type: "previous_message_not_found"`

          default: previous_message_not_found

      - `CacheMissUnavailable object`

        A `cache_miss_reason` for when the API can't give a diagnosis. The request itself was processed normally.

        This includes a request whose `model`, `system`, and `tools` match the previous request's but whose other prompt-affecting parameters, such as `thinking` or `tool_choice`, differ.

        See the [cache diagnostics guide](https://platform.claude.com/docs/en/build-with-claude/cache-diagnostics?sdk=http#cache-miss-reason-types) to learn what to change for each reason.

        - `type: "unavailable"`

          default: unavailable

  - `model: Model`

    The model that will complete your prompt.

    See [models](https://docs.anthropic.com/en/docs/models-overview) for additional details and options.

    - `"claude-opus-5-6"`

      Powerful intelligence for coding, knowledge work, and long-running agents

    - `"claude-sonnet-5-6"`

      Efficient model for coding and agents

    - `"claude-fable-5-2"`

      Built for the most ambitious work in coding, enterprise workflows, and the sciences

    - `"claude-mythos-5-2"`

      Built for the most demanding cybersecurity and life sciences research, available through verification programs

    - `"claude-haiku-5-5"`

      Fastest model for high-volume, real-time tasks

    - `"claude-sonnet-5-5"`

      Efficient model for coding and agents

    - `"claude-fable-5-1"`

      Frontier intelligence for ambitious tasks across coding, scientific discovery, and enterprise workflows

    - `"claude-opus-5-5"`

      Powerful intelligence for coding, knowledge work, and long-running agents

    - `"claude-mythos-5-1"`

      Our most capable model for cybersecurity and biology research, available through trusted access programs

    - `"claude-sonnet-5"`

      Efficient model for coding and agents

    - `"claude-fable-5"`

      Next generation of intelligence for the hardest knowledge work and coding problems

    - `"claude-mythos-5"`

      Most capable model for cybersecurity and biology research

    - `"claude-opus-5"`

      Powerful intelligence for long-running agents and coding

    - `"claude-opus-4-8"`

      Powerful intelligence for long-running agents and coding

    - `"claude-opus-4-7"`

      Powerful intelligence for long-running agents and coding

    - `"claude-opus-4-6"`

      Powerful intelligence for long-running agents and coding

    - `"claude-sonnet-4-6"`

      Best combination of speed and intelligence

    - `"claude-haiku-4-5"`

    - `"claude-haiku-4-5-20251001"`

    - `"claude-opus-4-5"`

      **Deprecated**: Will reach end-of-life on January 22, 2027. Please migrate to claude-opus-5-5. Visit https://docs.anthropic.com/en/docs/resources/model-deprecations for more information.

      Powerful intelligence for long-running agents and coding

    - `"claude-opus-4-5-20251101"`

      **Deprecated**: Will reach end-of-life on January 22, 2027. Please migrate to claude-opus-5-5. Visit https://docs.anthropic.com/en/docs/resources/model-deprecations for more information.

      Powerful intelligence for long-running agents and coding

    - `string`

  - `role: "assistant"`

    Conversational role of the generated message.

    This will always be `"assistant"`.

    default: assistant

  - `stop_details: RefusalStopDetails or null`

    Structured information about why model output stopped.

    This is `null` when the `stop_reason` has no additional detail to report.

    - `type: "refusal"`

      default: refusal

    - `category: "cyber" or "bio" or "frontier_llm" or 3 more or null`

      The policy category that triggered the refusal.

      `null` when the refusal doesn't map to a named category.

      - `"cyber"`

        The request could enable cyber harm, such as malware or exploit development. Benign cybersecurity work can also trigger this category.

      - `"bio"`

        The request could enable biological harm, such as dangerous lab methods. Beneficial life sciences work can also trigger this category.

      - `"frontier_llm"`

        The request may involve work that could speed up frontier AI development. Adjacent AI research work can also trigger this category.

      - `"reasoning_extraction"`

        The request asks the model to reproduce its internal reasoning in the response text. To get reasoning in a structured form instead, use [adaptive thinking](https://platform.claude.com/docs/en/build-with-claude/adaptive-thinking?sdk=http).

      - `"general_harms"`

        The request could be related to an area that was determined as harmful. Benign work might sometimes trigger this category.

      - `"cryptanalysis"`

        The request could help with research aimed at breaking widely used cryptography deployed in real-world systems, including legacy or deprecated schemes, or at solving the math problems that this cryptography relies on. Benign math and cybersecurity work can also trigger this category.

    - `explanation: string or null`

      Human-readable explanation of the refusal.

      This text is not guaranteed to be stable. `null` when no explanation is available for the category.

  - `stop_reason: StopReason or null`

    The reason the response stopped.

    Possible values:

    * `"end_turn"`: The model reached a natural stopping point.
    * `"max_tokens"`: The response reached your `max_tokens` limit or the model's maximum.
    * `"stop_sequence"`: The model generated one of your `stop_sequences`.
    * `"tool_use"`: The model called one or more tools.
    * `"pause_turn"`: The API paused a long-running turn. To continue, send the response back as-is in another request.
    * `"refusal"`: Streaming classifiers intervened to handle a possible policy violation.
    * `"model_context_window_exceeded"`: The model reached its context window limit.
    * `"schema_enforcement_failed"`: The model's output didn't match the schema of your output format or strict tool. Discard the response, and don't run its tool calls.

    This value is null only in the `message_start` event of a streaming response.

    - `"end_turn"`

    - `"max_tokens"`

    - `"stop_sequence"`

    - `"tool_use"`

    - `"pause_turn"`

    - `"refusal"`

    - `"model_context_window_exceeded"`

    - `"schema_enforcement_failed"`

  - `stop_sequence: string or null`

    Which custom stop sequence was generated, if any.

    This value will be a non-null string if one of your custom stop sequences was generated.

  - `usage: Usage`

    Billing and rate-limit usage.

    Anthropic's API bills and rate-limits by token counts, as tokens represent the underlying cost to our systems.

    Under the hood, the API transforms requests into a format suitable for the model. The model's output then goes through a parsing stage before becoming an API response. As a result, the token counts in `usage` will not match one-to-one with the exact visible content of an API request or response.

    For example, `output_tokens` will be non-zero, even for an empty string response from Claude.

    Total input tokens in a request is the summation of `input_tokens`, `cache_creation_input_tokens`, and `cache_read_input_tokens`.

    - `cache_creation: CacheCreation or null`

      Breakdown of cached tokens by TTL

      - `ephemeral_1h_input_tokens: number`

        The number of input tokens used to create the 1 hour cache entry.

        default: 0, minimum: 0

      - `ephemeral_5m_input_tokens: number`

        The number of input tokens used to create the 5 minute cache entry.

        default: 0, minimum: 0

    - `cache_creation_input_tokens: number or null`

      The number of input tokens used to create the cache entry.

      minimum: 0

    - `cache_read_input_tokens: number or null`

      The number of input tokens read from the cache.

      minimum: 0

    - `inference_geo: string or null`

      The geographic region where inference was performed for this request.

    - `input_tokens: number`

      The number of input tokens which were used.

      minimum: 0

    - `output_tokens: number`

      The number of output tokens which were used.

      minimum: 0

    - `output_tokens_details: OutputTokensDetails or null`

      Breakdown of output tokens by category.

      `output_tokens` remains the inclusive, authoritative total used for billing.
      This object provides a read-only decomposition for observability — for example,
      how many of the billed output tokens were spent on internal reasoning that may
      have been summarized before being returned to you.

      - `thinking_tokens: number`

        Number of output tokens the model generated as internal reasoning, including
        the thinking-block delimiter tokens.

        Reflects the raw reasoning the model produced, not the (possibly shorter)
        summarized thinking text returned in the response body. It may differ from the model's exact
        generation count by a small number of tokens. Always ≤ `output_tokens`;
        `output_tokens - thinking_tokens` approximates the non-reasoning output.

        default: 0, minimum: 0

    - `server_tool_use: ServerToolUsage or null`

      The number of server tool requests.

      - `web_fetch_requests: number`

        The number of web fetch tool requests.

        default: 0, minimum: 0

      - `web_search_requests: number`

        The number of web search tool requests.

        default: 0, minimum: 0

    - `service_tier: "standard" or "priority" or "batch" or null`

      If the request used the priority, standard, or batch tier.

      - `"standard"`

      - `"priority"`

      - `"batch"`

    - `speed: "standard" or "fast" or null`

      The inference speed mode used for this request.

      - `"standard"`

      - `"fast"`

### Message Content Param

- `MessageContentParam = string or array of ContentBlockParam`

  - `string`

  - `array of ContentBlockParam`

    - `TextBlockParam object`

      - `type: "text"`

      - `text: string`

        minLength: 1

      - `cache_control: optional CacheControlEphemeral or null`

        Create a cache control breakpoint at this content block.

        - `type: "ephemeral"`

        - `ttl: optional "5m" or "1h"`

          The time-to-live for the cache control breakpoint.

          This may be one the following values:

          - `5m`: 5 minutes
          - `1h`: 1 hour

          Defaults to `5m`. See [prompt caching pricing](https://platform.claude.com/docs/en/build-with-claude/prompt-caching?sdk=http) for details.

          - `"5m"`

          - `"1h"`

      - `citations: optional array of TextCitationParam or null`

        - `CitationCharLocationParam object`

          - `type: "char_location"`

          - `cited_text: string`

          - `document_index: number`

            minimum: 0

          - `document_title: string or null`

            minLength: 1, maxLength: 500

          - `end_char_index: number`

          - `start_char_index: number`

            minimum: 0

        - `CitationPageLocationParam object`

          - `type: "page_location"`

          - `cited_text: string`

          - `document_index: number`

            minimum: 0

          - `document_title: string or null`

            minLength: 1, maxLength: 500

          - `end_page_number: number`

          - `start_page_number: number`

            minimum: 1

        - `CitationContentBlockLocationParam object`

          - `type: "content_block_location"`

          - `cited_text: string`

            The full text of the cited block range, concatenated.

            Always equals the contents of `content[start_block_index:end_block_index]` joined together. The text block is the minimal citable unit; this field is never a substring of a single block. Not counted toward output tokens, and not counted toward input tokens when sent back in subsequent turns.

          - `document_index: number`

            minimum: 0

          - `document_title: string or null`

            minLength: 1, maxLength: 500

          - `end_block_index: number`

            Exclusive 0-based end index of the cited block range in the source's `content` array.

            Always greater than `start_block_index`; a single-block citation has `end_block_index = start_block_index + 1`.

          - `start_block_index: number`

            0-based index of the first cited block in the source's `content` array.

            minimum: 0

        - `CitationWebSearchResultLocationParam object`

          - `type: "web_search_result_location"`

          - `cited_text: string`

          - `encrypted_index: string`

          - `title: string or null`

            minLength: 1, maxLength: 512

          - `url: string`

            minLength: 1

        - `CitationSearchResultLocationParam object`

          - `type: "search_result_location"`

          - `cited_text: string`

            The full text of the cited block range, concatenated.

            Always equals the contents of `content[start_block_index:end_block_index]` joined together. The text block is the minimal citable unit; this field is never a substring of a single block. Not counted toward output tokens, and not counted toward input tokens when sent back in subsequent turns.

          - `end_block_index: number`

            Exclusive 0-based end index of the cited block range in the source's `content` array.

            Always greater than `start_block_index`; a single-block citation has `end_block_index = start_block_index + 1`.

          - `search_result_index: number`

            0-based index of the cited search result among all `search_result` content blocks in the request, in the order they appear across messages and tool results.

            Counted separately from `document_index`; server-side web search results are not included in this count.

            minimum: 0

          - `source: string`

          - `start_block_index: number`

            0-based index of the first cited block in the source's `content` array.

            minimum: 0

          - `title: string or null`

    - `ImageBlockParam object`

      - `type: "image"`

      - `source: Base64ImageSource or URLImageSource or FileImageSource`

        - `Base64ImageSource object`

          - `type: "base64"`

          - `data: string`

            format: byte

          - `media_type: "image/jpeg" or "image/png" or "image/gif" or "image/webp"`

            - `"image/jpeg"`

            - `"image/png"`

            - `"image/gif"`

            - `"image/webp"`

        - `URLImageSource object`

          - `type: "url"`

          - `url: string`

        - `FileImageSource object`

          - `type: "file"`

          - `file_id: string`

      - `cache_control: optional CacheControlEphemeral or null`

        Create a cache control breakpoint at this content block.

      - `transformations: optional ImageTransformationsParam or null`

        Configures the transformations the server applies to this image before the model observes it. Each key names a condition the server transforms images for; its value selects the transformation applied. Omitted keys keep their default behavior, and an empty object is equivalent to omitting the field.

        - `oversized_image: optional "downsize" or "error"`

          What the server does when this image exceeds the model's maximum image size. `"downsize"` (the default) scales the image down to fit, which changes the dimensions the model observes without telling you. `"error"` instead rejects the request with a 400 error naming the image's dimensions and the largest dimensions that fit, so you can scale the image deliberately — your image is never silently scaled down.

          - `"downsize"`

          - `"error"`

    - `DocumentBlockParam object`

      - `type: "document"`

      - `source: Base64PDFSource or PlainTextSource or ContentBlockSource or 2 more`

        - `Base64PDFSource object`

          - `type: "base64"`

          - `data: string`

            format: byte

          - `media_type: "application/pdf"`

        - `PlainTextSource object`

          - `type: "text"`

          - `data: string`

          - `media_type: "text/plain"`

        - `ContentBlockSource object`

          - `type: "content"`

          - `content: string or array of ContentBlockSourceContent`

            - `string`

            - `ContentBlockSourceContent = array of ContentBlockSourceContent`

              - `TextBlockParam object`

              - `ImageBlockParam object`

        - `URLPDFSource object`

          - `type: "url"`

          - `url: string`

        - `FileDocumentSource object`

          - `type: "file"`

          - `file_id: string`

      - `cache_control: optional CacheControlEphemeral or null`

        Create a cache control breakpoint at this content block.

      - `citations: optional CitationsConfigParam or null`

        - `enabled: optional boolean`

      - `context: optional string or null`

        minLength: 1

      - `title: optional string or null`

        minLength: 1, maxLength: 500

    - `SearchResultBlockParam object`

      - `type: "search_result"`

      - `content: array of TextBlockParam`

        - `type: "text"`

        - `text: string`

          minLength: 1

        - `cache_control: optional CacheControlEphemeral or null`

          Create a cache control breakpoint at this content block.

        - `citations: optional array of TextCitationParam or null`

      - `source: string`

      - `title: string`

      - `cache_control: optional CacheControlEphemeral or null`

        Create a cache control breakpoint at this content block.

      - `citations: optional CitationsConfigParam`

    - `ThinkingBlockParam object`

      - `type: "thinking"`

      - `signature: string`

        The `signature` value of this thinking block, exactly as returned by the API in a previous response. Used to verify that the block was generated by Claude.

        Thinking blocks must be passed back unmodified and in their original order; a modified block results in a 400 `invalid_request_error`.

      - `thinking: string`

        The `thinking` text of this block as returned by the API.

    - `RedactedThinkingBlockParam object`

      - `type: "redacted_thinking"`

      - `data: string`

        The `data` value of this redacted thinking block, exactly as returned by the API in a previous response. Opaque and encrypted; pass it back unchanged.

    - `ToolUseBlockParam object`

      - `type: "tool_use"`

      - `id: string`

        pattern: ^[a-zA-Z0-9_-]+$

      - `input: map[unknown]`

      - `name: string`

        minLength: 1, maxLength: 200

      - `cache_control: optional CacheControlEphemeral or null`

        Create a cache control breakpoint at this content block.

      - `caller: optional DirectCaller or ServerToolCaller or ServerToolCaller20260120`

        - `DirectCaller object`

          Tool invocation directly from the model.

          - `type: "direct"`

        - `ServerToolCaller object`

          Tool invocation generated by a server-side tool.

          - `type: "code_execution_20250825"`

          - `tool_id: string`

            pattern: ^srvtoolu_[a-zA-Z0-9_]+$

        - `ServerToolCaller20260120 object`

          - `type: "code_execution_20260120"`

          - `tool_id: string`

            pattern: ^srvtoolu_[a-zA-Z0-9_]+$

      - `toolset_name: optional string or null`

        For a toolset member tool_use, the toolset family this member belongs to.

        minLength: 1, maxLength: 64, pattern: ^[a-zA-Z0-9_-]+$

    - `ToolResultBlockParam object`

      - `type: "tool_result"`

      - `tool_use_id: string`

        pattern: ^[a-zA-Z0-9_-]+$

      - `cache_control: optional CacheControlEphemeral or null`

        Create a cache control breakpoint at this content block.

      - `content: optional string or array of TextBlockParam or ImageBlockParam or SearchResultBlockParam or 3 more`

        - `string`

        - `array of TextBlockParam or ImageBlockParam or SearchResultBlockParam or 3 more`

          - `TextBlockParam object`

          - `ImageBlockParam object`

          - `SearchResultBlockParam object`

          - `DocumentBlockParam object`

          - `ToolReferenceBlockParam object`

            Tool reference block that can be included in tool_result content.

            - `type: "tool_reference"`

            - `tool_name: string`

              minLength: 1, maxLength: 256, pattern: ^[a-zA-Z0-9_-]{1,256}$

            - `cache_control: optional CacheControlEphemeral or null`

              Create a cache control breakpoint at this content block.

          - `BrowserStateBlockParam object`

            The caller's browser state after a browser toolset member call —
            the full inventory of open tabs, which tab is active, and any side
            effects (tabs opened, download state changes) the call produced.

            At most one per `tool_result`, only on a non-error result answering a
            browser toolset member `tool_use`. The server renders the
            model-visible text from it; the model never sees the raw fields.

            - `type: "browser_state"`

            - `tabs: array of BrowserStateTabEntry`

              All tabs open in the browser after this call — the full inventory, not a delta. May be empty. Whenever non-empty, exactly one entry carries `active: true`.

              maxItems: 100

              - `tab_id: string`

                The caller-assigned identifier for this tab, unique within the inventory.

                minLength: 1, maxLength: 4096, pattern: ^[^\x00-\x1f\x7f-\x9f\u2028\u2029]*$

              - `title: string`

                The title of the page the tab is showing. May be empty.

                maxLength: 4096, pattern: ^[^\x00-\x1f\x7f-\x9f\u2028\u2029]*$

              - `url: string`

                The URL of the page the tab is showing. May be empty.

                maxLength: 4096, pattern: ^[^\x00-\x1f\x7f-\x9f\u2028\u2029]*$

              - `active: optional boolean`

                Whether this tab is the active tab after this call. Whenever `tabs` is non-empty, exactly one entry is marked `active: true`.

            - `cache_control: optional CacheControlEphemeral or null`

              Create a cache control breakpoint at this content block.

            - `state_changes: optional array of BrowserStateChange or null`

              Tabs opened and download state changes during this call. "Nothing to report" is expressed by omitting the field, never by an empty list.

              minItems: 1, maxItems: 200

              - `BrowserStateChangeTabOpened object`

                A tab this call's execution opened that remains open at its end —
                the creation delta of the `tabs` inventory, not an event log.

                Carries only the `tab_id`; the tab's `title` and `url` live on its
                `tabs` entry, which must include the same `tab_id`. A tab opened
                during a failed call gets no deferred `tab_opened`; it simply appears
                in the next result's `tabs` inventory.

                - `type: "tab_opened"`

                - `tab_id: string`

                  The `tab_id` of the opened tab, present in `tabs`.

                  minLength: 1, maxLength: 4096, pattern: ^[^\x00-\x1f\x7f-\x9f\u2028\u2029]*$

              - `BrowserStateChangeDownloadStarted object`

                A file download that started during this call.

                - `type: "download_started"`

                - `download_id: string`

                  The caller-assigned identifier for this download, stable across the state changes reporting it.

                  minLength: 1, maxLength: 4096, pattern: ^[^\x00-\x1f\x7f-\x9f\u2028\u2029]*$

                - `url: string`

                  The final post-redirect URL the download was served from.

                  maxLength: 4096, pattern: ^[^\x00-\x1f\x7f-\x9f\u2028\u2029]*$

              - `BrowserStateChangeDownloadCompleted object`

                A file download that finished during this call, reported with the
                same `download_id` as its `download_started` — or without a prior
                `download_started`, when the download finished during the call that
                started it (at most one state change per `download_id` per result).

                - `type: "download_completed"`

                - `download_id: string`

                  The caller-assigned identifier for this download, stable across the state changes reporting it.

                  minLength: 1, maxLength: 4096, pattern: ^[^\x00-\x1f\x7f-\x9f\u2028\u2029]*$

                - `url: string`

                  The final post-redirect URL the download was served from.

                  maxLength: 4096, pattern: ^[^\x00-\x1f\x7f-\x9f\u2028\u2029]*$

                - `path: optional string or null`

                  Where the executor saved the file, on the executor's filesystem. Only included when another tool in the same environment can read the file at that path.

                  maxLength: 4096, pattern: ^[^\x00-\x1f\x7f-\x9f\u2028\u2029]*$

                - `size_bytes: optional number or null`

                  The completed download's size.

                  minimum: 0

              - `BrowserStateChangeDownloadFailed object`

                A file download that failed — or was cancelled — during this call.

                - `type: "download_failed"`

                - `download_id: string`

                  The caller-assigned identifier for this download, stable across the state changes reporting it.

                  minLength: 1, maxLength: 4096, pattern: ^[^\x00-\x1f\x7f-\x9f\u2028\u2029]*$

                - `url: string`

                  The final post-redirect URL the download was served from.

                  maxLength: 4096, pattern: ^[^\x00-\x1f\x7f-\x9f\u2028\u2029]*$

                - `error: optional string or null`

                  The failure or cancellation detail, when known.

                  maxLength: 4096, pattern: ^[^\x00-\x1f\x7f-\x9f\u2028\u2029]*$

      - `is_error: optional boolean`

      - `status: optional "running" or "completed" or "failed"`

        The state of the tool call after this result. `running` keeps the call open, so that later `user` messages can send more results for it. `running` works only for a call to a custom tool that the request defines, and only when the model made that call directly, not from code execution. The request must then declare the `wait_20261101` tool. `completed` and `failed` end the call, and `failed` means the same as `is_error: true`. `status` and `is_error` cannot be sent together. Without `status`, the call ends as `failed` if `is_error` is true, and as `completed` otherwise.

        - `"running"`

        - `"completed"`

        - `"failed"`

      - `toolset_name: optional string or null`

        For a toolset member tool_result, the toolset family of the paired tool_use.

        minLength: 1, maxLength: 64, pattern: ^[a-zA-Z0-9_-]+$

    - `ServerToolUseBlockParam object`

      - `type: "server_tool_use"`

      - `id: string`

        pattern: ^srvtoolu_[a-zA-Z0-9_]+$

      - `input: map[unknown]`

      - `name: "web_search" or "web_fetch" or "code_execution" or 4 more`

        - `"web_search"`

        - `"web_fetch"`

        - `"code_execution"`

        - `"bash_code_execution"`

        - `"text_editor_code_execution"`

        - `"tool_search_tool_regex"`

        - `"tool_search_tool_bm25"`

      - `cache_control: optional CacheControlEphemeral or null`

        Create a cache control breakpoint at this content block.

      - `caller: optional DirectCaller or ServerToolCaller or ServerToolCaller20260120`

        - `DirectCaller object`

          Tool invocation directly from the model.

        - `ServerToolCaller object`

          Tool invocation generated by a server-side tool.

        - `ServerToolCaller20260120 object`

    - `WebSearchToolResultBlockParam object`

      - `type: "web_search_tool_result"`

      - `content: WebSearchToolResultBlockParamContent`

        - `WebSearchToolResultBlockItem = array of WebSearchResultBlockParam`

          - `type: "web_search_result"`

          - `encrypted_content: string`

          - `title: string`

          - `url: string`

          - `page_age: optional string or null`

        - `WebSearchToolRequestErrorObject object`

          - `type: "web_search_tool_result_error"`

          - `error_code: WebSearchToolResultErrorCode`

            - `"invalid_tool_input"`

            - `"unavailable"`

            - `"max_uses_exceeded"`

            - `"too_many_requests"`

            - `"query_too_long"`

            - `"request_too_large"`

      - `tool_use_id: string`

        pattern: ^srvtoolu_[a-zA-Z0-9_]+$

      - `cache_control: optional CacheControlEphemeral or null`

        Create a cache control breakpoint at this content block.

      - `caller: optional DirectCaller or ServerToolCaller or ServerToolCaller20260120`

        - `DirectCaller object`

          Tool invocation directly from the model.

        - `ServerToolCaller object`

          Tool invocation generated by a server-side tool.

        - `ServerToolCaller20260120 object`

    - `WebFetchToolResultBlockParam object`

      - `type: "web_fetch_tool_result"`

      - `content: WebFetchToolResultErrorBlockParam or WebFetchBlockParam`

        - `WebFetchToolResultErrorBlockParam object`

          - `type: "web_fetch_tool_result_error"`

          - `error_code: WebFetchToolResultErrorCode`

            - `"invalid_tool_input"`

            - `"url_too_long"`

            - `"url_not_allowed"`

            - `"url_not_in_prior_context"`

            - `"url_not_accessible"`

            - `"unsupported_content_type"`

            - `"too_many_requests"`

            - `"max_uses_exceeded"`

            - `"unavailable"`

            - `"content_too_large"`

        - `WebFetchBlockParam object`

          - `type: "web_fetch_result"`

          - `content: DocumentBlockParam`

          - `url: string`

            Fetched content URL

          - `retrieved_at: optional string or null`

            ISO 8601 timestamp when the content was retrieved

      - `tool_use_id: string`

        pattern: ^srvtoolu_[a-zA-Z0-9_]+$

      - `cache_control: optional CacheControlEphemeral or null`

        Create a cache control breakpoint at this content block.

      - `caller: optional DirectCaller or ServerToolCaller or ServerToolCaller20260120`

        - `DirectCaller object`

          Tool invocation directly from the model.

        - `ServerToolCaller object`

          Tool invocation generated by a server-side tool.

        - `ServerToolCaller20260120 object`

    - `CodeExecutionToolResultBlockParam object`

      - `type: "code_execution_tool_result"`

      - `content: CodeExecutionToolResultBlockParamContent`

        - `CodeExecutionToolResultErrorParam object`

          - `type: "code_execution_tool_result_error"`

          - `error_code: CodeExecutionToolResultErrorCode`

            - `"invalid_tool_input"`

            - `"unavailable"`

            - `"too_many_requests"`

            - `"execution_time_exceeded"`

        - `CodeExecutionResultBlockParam object`

          - `type: "code_execution_result"`

          - `content: array of CodeExecutionOutputBlockParam`

            - `type: "code_execution_output"`

            - `file_id: string`

          - `return_code: number`

          - `stderr: string`

          - `stdout: string`

        - `EncryptedCodeExecutionResultBlockParam object`

          The output and exit code of Python code that Claude ran with the code execution tool, with standard output in encrypted form, sent back in a later request.

          - `type: "encrypted_code_execution_result"`

          - `content: array of CodeExecutionOutputBlockParam`

            - `type: "code_execution_output"`

            - `file_id: string`

          - `encrypted_stdout: string`

          - `return_code: number`

          - `stderr: string`

      - `tool_use_id: string`

        pattern: ^srvtoolu_[a-zA-Z0-9_]+$

      - `cache_control: optional CacheControlEphemeral or null`

        Create a cache control breakpoint at this content block.

    - `BashCodeExecutionToolResultBlockParam object`

      - `type: "bash_code_execution_tool_result"`

      - `content: BashCodeExecutionToolResultErrorParam or BashCodeExecutionResultBlockParam`

        - `BashCodeExecutionToolResultErrorParam object`

          - `type: "bash_code_execution_tool_result_error"`

          - `error_code: BashCodeExecutionToolResultErrorCode`

            - `"invalid_tool_input"`

            - `"unavailable"`

            - `"too_many_requests"`

            - `"execution_time_exceeded"`

            - `"output_file_too_large"`

        - `BashCodeExecutionResultBlockParam object`

          - `type: "bash_code_execution_result"`

          - `content: array of BashCodeExecutionOutputBlockParam`

            - `type: "bash_code_execution_output"`

            - `file_id: string`

          - `return_code: number`

          - `stderr: string`

          - `stdout: string`

      - `tool_use_id: string`

        pattern: ^srvtoolu_[a-zA-Z0-9_]+$

      - `cache_control: optional CacheControlEphemeral or null`

        Create a cache control breakpoint at this content block.

    - `TextEditorCodeExecutionToolResultBlockParam object`

      - `type: "text_editor_code_execution_tool_result"`

      - `content: TextEditorCodeExecutionToolResultErrorParam or TextEditorCodeExecutionViewResultBlockParam or TextEditorCodeExecutionCreateResultBlockParam or TextEditorCodeExecutionStrReplaceResultBlockParam`

        - `TextEditorCodeExecutionToolResultErrorParam object`

          - `type: "text_editor_code_execution_tool_result_error"`

          - `error_code: TextEditorCodeExecutionToolResultErrorCode`

            - `"invalid_tool_input"`

            - `"unavailable"`

            - `"too_many_requests"`

            - `"execution_time_exceeded"`

            - `"file_not_found"`

          - `error_message: optional string or null`

        - `TextEditorCodeExecutionViewResultBlockParam object`

          - `type: "text_editor_code_execution_view_result"`

          - `content: string`

          - `file_type: "text" or "image" or "pdf"`

            - `"text"`

            - `"image"`

            - `"pdf"`

          - `num_lines: optional number or null`

          - `start_line: optional number or null`

          - `total_lines: optional number or null`

        - `TextEditorCodeExecutionCreateResultBlockParam object`

          - `type: "text_editor_code_execution_create_result"`

          - `is_file_update: boolean`

        - `TextEditorCodeExecutionStrReplaceResultBlockParam object`

          - `type: "text_editor_code_execution_str_replace_result"`

          - `lines: optional array of string or null`

          - `new_lines: optional number or null`

          - `new_start: optional number or null`

          - `old_lines: optional number or null`

          - `old_start: optional number or null`

      - `tool_use_id: string`

        pattern: ^srvtoolu_[a-zA-Z0-9_]+$

      - `cache_control: optional CacheControlEphemeral or null`

        Create a cache control breakpoint at this content block.

    - `ToolSearchToolResultBlockParam object`

      - `type: "tool_search_tool_result"`

      - `content: ToolSearchToolResultErrorParam or ToolSearchToolSearchResultBlockParam`

        - `ToolSearchToolResultErrorParam object`

          - `type: "tool_search_tool_result_error"`

          - `error_code: ToolSearchToolResultErrorCode`

            - `"invalid_tool_input"`

            - `"unavailable"`

            - `"too_many_requests"`

            - `"execution_time_exceeded"`

          - `error_message: optional string or null`

        - `ToolSearchToolSearchResultBlockParam object`

          - `type: "tool_search_tool_search_result"`

          - `tool_references: array of ToolReferenceBlockParam`

            - `type: "tool_reference"`

            - `tool_name: string`

              minLength: 1, maxLength: 256, pattern: ^[a-zA-Z0-9_-]{1,256}$

            - `cache_control: optional CacheControlEphemeral or null`

              Create a cache control breakpoint at this content block.

      - `tool_use_id: string`

        pattern: ^srvtoolu_[a-zA-Z0-9_]+$

      - `cache_control: optional CacheControlEphemeral or null`

        Create a cache control breakpoint at this content block.

    - `ContainerUploadBlockParam object`

      A content block that represents a file to be uploaded to the container
      Files uploaded via this block will be available in the container's input directory.

      - `type: "container_upload"`

      - `file_id: string`

      - `cache_control: optional CacheControlEphemeral or null`

        Create a cache control breakpoint at this content block.

### Message Count Tokens Tool

- `MessageCountTokensTool = Tool or ToolBash20250124 or CodeExecutionTool20250522 or 19 more`

  - `Tool object`

    - `type: optional "custom" or null`

    - `input_schema: object`

      [JSON schema](https://json-schema.org/draft/2020-12) for this tool's input.

      This defines the shape of the `input` that your tool accepts and that the model will produce.

      - `type: "object"`

      - `properties: optional map[unknown] or null`

      - `required: optional array of string or null`

    - `name: string`

      Name of the tool.

      This is how the tool will be called by the model and in `tool_use` blocks.

      minLength: 1, maxLength: 128, pattern: ^[a-zA-Z0-9_-]{1,128}$

    - `allowed_callers: optional array of "direct" or "code_execution_20250825" or "code_execution_20260120" or "code_execution_20260521"`

      - `"direct"`

      - `"code_execution_20250825"`

      - `"code_execution_20260120"`

      - `"code_execution_20260521"`

    - `cache_control: optional CacheControlEphemeral or null`

      Create a cache control breakpoint at this content block.

      - `type: "ephemeral"`

      - `ttl: optional "5m" or "1h"`

        The time-to-live for the cache control breakpoint.

        This may be one the following values:

        - `5m`: 5 minutes
        - `1h`: 1 hour

        Defaults to `5m`. See [prompt caching pricing](https://platform.claude.com/docs/en/build-with-claude/prompt-caching?sdk=http) for details.

        - `"5m"`

        - `"1h"`

    - `defer_loading: optional boolean`

      If true, tool will not be included in initial system prompt. Only loaded when returned via tool_reference from tool search.

    - `description: optional string`

      Description of what this tool does.

      Tool descriptions should be as detailed as possible. The more information that the model has about what the tool is and how to use it, the better it will perform. You can use natural language descriptions to reinforce important aspects of the tool input JSON schema.

    - `eager_input_streaming: optional boolean or null`

      Enable eager input streaming for this tool. When true, tool input parameters will be streamed incrementally as they are generated, and types will be inferred on-the-fly rather than buffering the full JSON output. When false, streaming is disabled for this tool even if the fine-grained-tool-streaming beta is active. When null (default), uses the default behavior based on beta headers.

    - `input_examples: optional array of map[unknown]`

    - `strict: optional boolean`

      When true, guarantees schema validation on tool names and inputs

  - `ToolBash20250124 object`

    - `type: "bash_20250124"`

    - `name: "bash"`

      Name of the tool.

      This is how the tool will be called by the model and in `tool_use` blocks.

    - `allowed_callers: optional array of "direct" or "code_execution_20250825" or "code_execution_20260120" or "code_execution_20260521"`

      - `"direct"`

      - `"code_execution_20250825"`

      - `"code_execution_20260120"`

      - `"code_execution_20260521"`

    - `cache_control: optional CacheControlEphemeral or null`

      Create a cache control breakpoint at this content block.

    - `defer_loading: optional boolean`

      If true, tool will not be included in initial system prompt. Only loaded when returned via tool_reference from tool search.

    - `input_examples: optional array of map[unknown]`

    - `strict: optional boolean`

      When true, guarantees schema validation on tool names and inputs

  - `CodeExecutionTool20250522 object`

    - `type: "code_execution_20250522"`

    - `name: "code_execution"`

      Name of the tool.

      This is how the tool will be called by the model and in `tool_use` blocks.

    - `allowed_callers: optional array of "direct" or "code_execution_20250825" or "code_execution_20260120" or "code_execution_20260521"`

      - `"direct"`

      - `"code_execution_20250825"`

      - `"code_execution_20260120"`

      - `"code_execution_20260521"`

    - `cache_control: optional CacheControlEphemeral or null`

      Create a cache control breakpoint at this content block.

    - `defer_loading: optional boolean`

      If true, tool will not be included in initial system prompt. Only loaded when returned via tool_reference from tool search.

    - `strict: optional boolean`

      When true, guarantees schema validation on tool names and inputs

  - `CodeExecutionTool20250825 object`

    - `type: "code_execution_20250825"`

    - `name: "code_execution"`

      Name of the tool.

      This is how the tool will be called by the model and in `tool_use` blocks.

    - `allowed_callers: optional array of "direct" or "code_execution_20250825" or "code_execution_20260120" or "code_execution_20260521"`

      - `"direct"`

      - `"code_execution_20250825"`

      - `"code_execution_20260120"`

      - `"code_execution_20260521"`

    - `cache_control: optional CacheControlEphemeral or null`

      Create a cache control breakpoint at this content block.

    - `defer_loading: optional boolean`

      If true, tool will not be included in initial system prompt. Only loaded when returned via tool_reference from tool search.

    - `strict: optional boolean`

      When true, guarantees schema validation on tool names and inputs

  - `CodeExecutionTool20260120 object`

    A `tools` entry for the code execution tool, version `code_execution_20260120`. It adds REPL state persistence to version `code_execution_20250825`.

    REPL state persistence applies with programmatic tool calling. With it, the Python interpreter state, such as variable bindings, persists across requests that reuse the container.

    See the [code execution tool guide](https://platform.claude.com/docs/en/agents-and-tools/tool-use/code-execution-tool?sdk=http#tool-versions) to learn what each tool version adds.

    - `type: "code_execution_20260120"`

    - `name: "code_execution"`

      Name of the tool.

      This is how the tool will be called by the model and in `tool_use` blocks.

    - `allowed_callers: optional array of "direct" or "code_execution_20250825" or "code_execution_20260120" or "code_execution_20260521"`

      - `"direct"`

      - `"code_execution_20250825"`

      - `"code_execution_20260120"`

      - `"code_execution_20260521"`

    - `cache_control: optional CacheControlEphemeral or null`

      Create a cache control breakpoint at this content block.

    - `defer_loading: optional boolean`

      If true, tool will not be included in initial system prompt. Only loaded when returned via tool_reference from tool search.

    - `strict: optional boolean`

      When true, guarantees schema validation on tool names and inputs

  - `CodeExecutionTool20260521 object`

    Code execution tool with REPL state persistence.

    - `type: "code_execution_20260521"`

    - `name: "code_execution"`

      Name of the tool.

      This is how the tool will be called by the model and in `tool_use` blocks.

    - `allowed_callers: optional array of "direct" or "code_execution_20250825" or "code_execution_20260120" or "code_execution_20260521"`

      - `"direct"`

      - `"code_execution_20250825"`

      - `"code_execution_20260120"`

      - `"code_execution_20260521"`

    - `cache_control: optional CacheControlEphemeral or null`

      Create a cache control breakpoint at this content block.

    - `defer_loading: optional boolean`

      If true, tool will not be included in initial system prompt. Only loaded when returned via tool_reference from tool search.

    - `strict: optional boolean`

      When true, guarantees schema validation on tool names and inputs

  - `BrowserToolset20260801 object`

    The browser toolset: a single `tools[]` entry (carrying no
    `name`) that declares the browser tool family. The model is served
    the family's tool with any members disabled via `configs` removed
    from its schema.

    - `type: "browser_toolset_20260801"`

    - `cache_control: optional CacheControlEphemeral or null`

      Create a cache control breakpoint at this content block.

    - `configs: optional BrowserToolsetConfigs or null`

      Sparse per-member overrides, keyed by member name. Absent, null, and {} are equivalent; a member's defaults apply wherever its key is absent.

      - `type: optional BrowserTypeConfig or null`

        `type`'s config overrides.

        - `defer_loading: optional boolean or null`

          Defer loading for this member. Must resolve to the same value on every enabled member of the toolset.

        - `enabled: optional boolean or null`

          Whether this member is offered to the model. Default is per member, per the toolset's documentation. A member whose enabled resolves false is withheld from the served schema.

      - `close_tab: optional BrowserCloseTabConfig or null`

        `close_tab`'s config overrides.

        - `defer_loading: optional boolean or null`

          Defer loading for this member. Must resolve to the same value on every enabled member of the toolset.

        - `enabled: optional boolean or null`

          Whether this member is offered to the model. Default is per member, per the toolset's documentation. A member whose enabled resolves false is withheld from the served schema.

      - `double_click: optional BrowserDoubleClickConfig or null`

        `double_click`'s config overrides.

        - `defer_loading: optional boolean or null`

          Defer loading for this member. Must resolve to the same value on every enabled member of the toolset.

        - `enabled: optional boolean or null`

          Whether this member is offered to the model. Default is per member, per the toolset's documentation. A member whose enabled resolves false is withheld from the served schema.

      - `file_upload: optional BrowserFileUploadConfig or null`

        `file_upload`'s config overrides.

        - `defer_loading: optional boolean or null`

          Defer loading for this member. Must resolve to the same value on every enabled member of the toolset.

        - `enabled: optional boolean or null`

          Whether this member is offered to the model. Default is per member, per the toolset's documentation. A member whose enabled resolves false is withheld from the served schema.

      - `find: optional BrowserFindConfig or null`

        `find`'s config overrides.

        - `defer_loading: optional boolean or null`

          Defer loading for this member. Must resolve to the same value on every enabled member of the toolset.

        - `enabled: optional boolean or null`

          Whether this member is offered to the model. Default is per member, per the toolset's documentation. A member whose enabled resolves false is withheld from the served schema.

      - `form_input: optional BrowserFormInputConfig or null`

        `form_input`'s config overrides.

        - `defer_loading: optional boolean or null`

          Defer loading for this member. Must resolve to the same value on every enabled member of the toolset.

        - `enabled: optional boolean or null`

          Whether this member is offered to the model. Default is per member, per the toolset's documentation. A member whose enabled resolves false is withheld from the served schema.

      - `get_page_text: optional BrowserGetPageTextConfig or null`

        `get_page_text`'s config overrides.

        - `defer_loading: optional boolean or null`

          Defer loading for this member. Must resolve to the same value on every enabled member of the toolset.

        - `enabled: optional boolean or null`

          Whether this member is offered to the model. Default is per member, per the toolset's documentation. A member whose enabled resolves false is withheld from the served schema.

      - `hold_key: optional BrowserHoldKeyConfig or null`

        `hold_key`'s config overrides.

        - `defer_loading: optional boolean or null`

          Defer loading for this member. Must resolve to the same value on every enabled member of the toolset.

        - `enabled: optional boolean or null`

          Whether this member is offered to the model. Default is per member, per the toolset's documentation. A member whose enabled resolves false is withheld from the served schema.

      - `hover: optional BrowserHoverConfig or null`

        `hover`'s config overrides.

        - `defer_loading: optional boolean or null`

          Defer loading for this member. Must resolve to the same value on every enabled member of the toolset.

        - `enabled: optional boolean or null`

          Whether this member is offered to the model. Default is per member, per the toolset's documentation. A member whose enabled resolves false is withheld from the served schema.

      - `javascript_exec: optional BrowserJavaScriptExecConfig or null`

        `javascript_exec`'s config overrides.

        - `defer_loading: optional boolean or null`

          Defer loading for this member. Must resolve to the same value on every enabled member of the toolset.

        - `enabled: optional boolean or null`

          Whether this member is offered to the model. Default is per member, per the toolset's documentation. A member whose enabled resolves false is withheld from the served schema.

      - `key: optional BrowserKeyConfig or null`

        `key`'s config overrides.

        - `defer_loading: optional boolean or null`

          Defer loading for this member. Must resolve to the same value on every enabled member of the toolset.

        - `enabled: optional boolean or null`

          Whether this member is offered to the model. Default is per member, per the toolset's documentation. A member whose enabled resolves false is withheld from the served schema.

      - `left_click: optional BrowserLeftClickConfig or null`

        `left_click`'s config overrides.

        - `defer_loading: optional boolean or null`

          Defer loading for this member. Must resolve to the same value on every enabled member of the toolset.

        - `enabled: optional boolean or null`

          Whether this member is offered to the model. Default is per member, per the toolset's documentation. A member whose enabled resolves false is withheld from the served schema.

      - `left_click_drag: optional BrowserLeftClickDragConfig or null`

        `left_click_drag`'s config overrides.

        - `defer_loading: optional boolean or null`

          Defer loading for this member. Must resolve to the same value on every enabled member of the toolset.

        - `enabled: optional boolean or null`

          Whether this member is offered to the model. Default is per member, per the toolset's documentation. A member whose enabled resolves false is withheld from the served schema.

      - `left_mouse_down: optional BrowserLeftMouseDownConfig or null`

        `left_mouse_down`'s config overrides.

        - `defer_loading: optional boolean or null`

          Defer loading for this member. Must resolve to the same value on every enabled member of the toolset.

        - `enabled: optional boolean or null`

          Whether this member is offered to the model. Default is per member, per the toolset's documentation. A member whose enabled resolves false is withheld from the served schema.

      - `left_mouse_up: optional BrowserLeftMouseUpConfig or null`

        `left_mouse_up`'s config overrides.

        - `defer_loading: optional boolean or null`

          Defer loading for this member. Must resolve to the same value on every enabled member of the toolset.

        - `enabled: optional boolean or null`

          Whether this member is offered to the model. Default is per member, per the toolset's documentation. A member whose enabled resolves false is withheld from the served schema.

      - `list_tabs: optional BrowserListTabsConfig or null`

        `list_tabs`'s config overrides.

        - `defer_loading: optional boolean or null`

          Defer loading for this member. Must resolve to the same value on every enabled member of the toolset.

        - `enabled: optional boolean or null`

          Whether this member is offered to the model. Default is per member, per the toolset's documentation. A member whose enabled resolves false is withheld from the served schema.

      - `middle_click: optional BrowserMiddleClickConfig or null`

        `middle_click`'s config overrides.

        - `defer_loading: optional boolean or null`

          Defer loading for this member. Must resolve to the same value on every enabled member of the toolset.

        - `enabled: optional boolean or null`

          Whether this member is offered to the model. Default is per member, per the toolset's documentation. A member whose enabled resolves false is withheld from the served schema.

      - `mouse_move: optional BrowserMouseMoveConfig or null`

        `mouse_move`'s config overrides.

        - `defer_loading: optional boolean or null`

          Defer loading for this member. Must resolve to the same value on every enabled member of the toolset.

        - `enabled: optional boolean or null`

          Whether this member is offered to the model. Default is per member, per the toolset's documentation. A member whose enabled resolves false is withheld from the served schema.

      - `navigate: optional BrowserNavigateConfig or null`

        `navigate`'s config overrides.

        - `defer_loading: optional boolean or null`

          Defer loading for this member. Must resolve to the same value on every enabled member of the toolset.

        - `enabled: optional boolean or null`

          Whether this member is offered to the model. Default is per member, per the toolset's documentation. A member whose enabled resolves false is withheld from the served schema.

      - `new_tab: optional BrowserNewTabConfig or null`

        `new_tab`'s config overrides.

        - `defer_loading: optional boolean or null`

          Defer loading for this member. Must resolve to the same value on every enabled member of the toolset.

        - `enabled: optional boolean or null`

          Whether this member is offered to the model. Default is per member, per the toolset's documentation. A member whose enabled resolves false is withheld from the served schema.

      - `read_console: optional BrowserReadConsoleConfig or null`

        `read_console`'s config overrides.

        - `defer_loading: optional boolean or null`

          Defer loading for this member. Must resolve to the same value on every enabled member of the toolset.

        - `enabled: optional boolean or null`

          Whether this member is offered to the model. Default is per member, per the toolset's documentation. A member whose enabled resolves false is withheld from the served schema.

      - `read_network: optional BrowserReadNetworkConfig or null`

        `read_network`'s config overrides.

        - `defer_loading: optional boolean or null`

          Defer loading for this member. Must resolve to the same value on every enabled member of the toolset.

        - `enabled: optional boolean or null`

          Whether this member is offered to the model. Default is per member, per the toolset's documentation. A member whose enabled resolves false is withheld from the served schema.

      - `read_page: optional BrowserReadPageConfig or null`

        `read_page`'s config overrides.

        - `defer_loading: optional boolean or null`

          Defer loading for this member. Must resolve to the same value on every enabled member of the toolset.

        - `enabled: optional boolean or null`

          Whether this member is offered to the model. Default is per member, per the toolset's documentation. A member whose enabled resolves false is withheld from the served schema.

      - `right_click: optional BrowserRightClickConfig or null`

        `right_click`'s config overrides.

        - `defer_loading: optional boolean or null`

          Defer loading for this member. Must resolve to the same value on every enabled member of the toolset.

        - `enabled: optional boolean or null`

          Whether this member is offered to the model. Default is per member, per the toolset's documentation. A member whose enabled resolves false is withheld from the served schema.

      - `screenshot: optional BrowserScreenshotConfig or null`

        `screenshot`'s config overrides.

        - `defer_loading: optional boolean or null`

          Defer loading for this member. Must resolve to the same value on every enabled member of the toolset.

        - `enabled: optional boolean or null`

          Whether this member is offered to the model. Default is per member, per the toolset's documentation. A member whose enabled resolves false is withheld from the served schema.

      - `scroll: optional BrowserScrollConfig or null`

        `scroll`'s config overrides.

        - `defer_loading: optional boolean or null`

          Defer loading for this member. Must resolve to the same value on every enabled member of the toolset.

        - `enabled: optional boolean or null`

          Whether this member is offered to the model. Default is per member, per the toolset's documentation. A member whose enabled resolves false is withheld from the served schema.

      - `scroll_to: optional BrowserScrollToConfig or null`

        `scroll_to`'s config overrides.

        - `defer_loading: optional boolean or null`

          Defer loading for this member. Must resolve to the same value on every enabled member of the toolset.

        - `enabled: optional boolean or null`

          Whether this member is offered to the model. Default is per member, per the toolset's documentation. A member whose enabled resolves false is withheld from the served schema.

      - `switch_tab: optional BrowserSwitchTabConfig or null`

        `switch_tab`'s config overrides.

        - `defer_loading: optional boolean or null`

          Defer loading for this member. Must resolve to the same value on every enabled member of the toolset.

        - `enabled: optional boolean or null`

          Whether this member is offered to the model. Default is per member, per the toolset's documentation. A member whose enabled resolves false is withheld from the served schema.

      - `triple_click: optional BrowserTripleClickConfig or null`

        `triple_click`'s config overrides.

        - `defer_loading: optional boolean or null`

          Defer loading for this member. Must resolve to the same value on every enabled member of the toolset.

        - `enabled: optional boolean or null`

          Whether this member is offered to the model. Default is per member, per the toolset's documentation. A member whose enabled resolves false is withheld from the served schema.

      - `wait: optional BrowserWaitConfig or null`

        `wait`'s config overrides.

        - `defer_loading: optional boolean or null`

          Defer loading for this member. Must resolve to the same value on every enabled member of the toolset.

        - `enabled: optional boolean or null`

          Whether this member is offered to the model. Default is per member, per the toolset's documentation. A member whose enabled resolves false is withheld from the served schema.

      - `zoom: optional BrowserZoomConfig or null`

        `zoom`'s config overrides.

        - `defer_loading: optional boolean or null`

          Defer loading for this member. Must resolve to the same value on every enabled member of the toolset.

        - `enabled: optional boolean or null`

          Whether this member is offered to the model. Default is per member, per the toolset's documentation. A member whose enabled resolves false is withheld from the served schema.

  - `MemoryTool20250818 object`

    - `type: "memory_20250818"`

    - `name: "memory"`

      Name of the tool.

      This is how the tool will be called by the model and in `tool_use` blocks.

    - `allowed_callers: optional array of "direct" or "code_execution_20250825" or "code_execution_20260120" or "code_execution_20260521"`

      - `"direct"`

      - `"code_execution_20250825"`

      - `"code_execution_20260120"`

      - `"code_execution_20260521"`

    - `cache_control: optional CacheControlEphemeral or null`

      Create a cache control breakpoint at this content block.

    - `defer_loading: optional boolean`

      If true, tool will not be included in initial system prompt. Only loaded when returned via tool_reference from tool search.

    - `input_examples: optional array of map[unknown]`

    - `strict: optional boolean`

      When true, guarantees schema validation on tool names and inputs

  - `ComputerToolset20260801 object`

    The computer toolset: a single `tools[]` entry (carrying no
    `name`) that declares the computer tool family. The model is
    served the family's tool with any members disabled via `configs`
    removed from its schema. Every member is enabled by default, zoom
    included. The single-tool options `display_number` and
    `enable_zoom` are not fields of a toolset entry — it carries only
    `type`, `configs`, and `cache_control`; zoom is controlled
    via `configs.zoom.enabled`.

    - `type: "computer_toolset_20260801"`

    - `cache_control: optional CacheControlEphemeral or null`

      Create a cache control breakpoint at this content block.

    - `configs: optional ComputerToolsetConfigs or null`

      Sparse per-member overrides, keyed by member name. Absent, null, and {} are equivalent; a member's defaults apply wherever its key is absent.

      - `type: optional ComputerTypeConfig or null`

        `type`'s config overrides.

        - `defer_loading: optional boolean or null`

          Defer loading for this member. Must resolve to the same value on every enabled member of the toolset.

        - `enabled: optional boolean or null`

          Whether this member is offered to the model. Default is per member, per the toolset's documentation. A member whose enabled resolves false is withheld from the served schema.

      - `cursor_position: optional ComputerCursorPositionConfig or null`

        `cursor_position`'s config overrides.

        - `defer_loading: optional boolean or null`

          Defer loading for this member. Must resolve to the same value on every enabled member of the toolset.

        - `enabled: optional boolean or null`

          Whether this member is offered to the model. Default is per member, per the toolset's documentation. A member whose enabled resolves false is withheld from the served schema.

      - `double_click: optional ComputerDoubleClickConfig or null`

        `double_click`'s config overrides.

        - `defer_loading: optional boolean or null`

          Defer loading for this member. Must resolve to the same value on every enabled member of the toolset.

        - `enabled: optional boolean or null`

          Whether this member is offered to the model. Default is per member, per the toolset's documentation. A member whose enabled resolves false is withheld from the served schema.

      - `hold_key: optional ComputerHoldKeyConfig or null`

        `hold_key`'s config overrides.

        - `defer_loading: optional boolean or null`

          Defer loading for this member. Must resolve to the same value on every enabled member of the toolset.

        - `enabled: optional boolean or null`

          Whether this member is offered to the model. Default is per member, per the toolset's documentation. A member whose enabled resolves false is withheld from the served schema.

      - `key: optional ComputerKeyConfig or null`

        `key`'s config overrides.

        - `defer_loading: optional boolean or null`

          Defer loading for this member. Must resolve to the same value on every enabled member of the toolset.

        - `enabled: optional boolean or null`

          Whether this member is offered to the model. Default is per member, per the toolset's documentation. A member whose enabled resolves false is withheld from the served schema.

      - `left_click: optional ComputerLeftClickConfig or null`

        `left_click`'s config overrides.

        - `defer_loading: optional boolean or null`

          Defer loading for this member. Must resolve to the same value on every enabled member of the toolset.

        - `enabled: optional boolean or null`

          Whether this member is offered to the model. Default is per member, per the toolset's documentation. A member whose enabled resolves false is withheld from the served schema.

      - `left_click_drag: optional ComputerLeftClickDragConfig or null`

        `left_click_drag`'s config overrides.

        - `defer_loading: optional boolean or null`

          Defer loading for this member. Must resolve to the same value on every enabled member of the toolset.

        - `enabled: optional boolean or null`

          Whether this member is offered to the model. Default is per member, per the toolset's documentation. A member whose enabled resolves false is withheld from the served schema.

      - `left_mouse_down: optional ComputerLeftMouseDownConfig or null`

        `left_mouse_down`'s config overrides.

        - `defer_loading: optional boolean or null`

          Defer loading for this member. Must resolve to the same value on every enabled member of the toolset.

        - `enabled: optional boolean or null`

          Whether this member is offered to the model. Default is per member, per the toolset's documentation. A member whose enabled resolves false is withheld from the served schema.

      - `left_mouse_up: optional ComputerLeftMouseUpConfig or null`

        `left_mouse_up`'s config overrides.

        - `defer_loading: optional boolean or null`

          Defer loading for this member. Must resolve to the same value on every enabled member of the toolset.

        - `enabled: optional boolean or null`

          Whether this member is offered to the model. Default is per member, per the toolset's documentation. A member whose enabled resolves false is withheld from the served schema.

      - `middle_click: optional ComputerMiddleClickConfig or null`

        `middle_click`'s config overrides.

        - `defer_loading: optional boolean or null`

          Defer loading for this member. Must resolve to the same value on every enabled member of the toolset.

        - `enabled: optional boolean or null`

          Whether this member is offered to the model. Default is per member, per the toolset's documentation. A member whose enabled resolves false is withheld from the served schema.

      - `mouse_move: optional ComputerMouseMoveConfig or null`

        `mouse_move`'s config overrides.

        - `defer_loading: optional boolean or null`

          Defer loading for this member. Must resolve to the same value on every enabled member of the toolset.

        - `enabled: optional boolean or null`

          Whether this member is offered to the model. Default is per member, per the toolset's documentation. A member whose enabled resolves false is withheld from the served schema.

      - `right_click: optional ComputerRightClickConfig or null`

        `right_click`'s config overrides.

        - `defer_loading: optional boolean or null`

          Defer loading for this member. Must resolve to the same value on every enabled member of the toolset.

        - `enabled: optional boolean or null`

          Whether this member is offered to the model. Default is per member, per the toolset's documentation. A member whose enabled resolves false is withheld from the served schema.

      - `screenshot: optional ComputerScreenshotConfig or null`

        `screenshot`'s config overrides.

        - `defer_loading: optional boolean or null`

          Defer loading for this member. Must resolve to the same value on every enabled member of the toolset.

        - `enabled: optional boolean or null`

          Whether this member is offered to the model. Default is per member, per the toolset's documentation. A member whose enabled resolves false is withheld from the served schema.

      - `scroll: optional ComputerScrollConfig or null`

        `scroll`'s config overrides.

        - `defer_loading: optional boolean or null`

          Defer loading for this member. Must resolve to the same value on every enabled member of the toolset.

        - `enabled: optional boolean or null`

          Whether this member is offered to the model. Default is per member, per the toolset's documentation. A member whose enabled resolves false is withheld from the served schema.

      - `triple_click: optional ComputerTripleClickConfig or null`

        `triple_click`'s config overrides.

        - `defer_loading: optional boolean or null`

          Defer loading for this member. Must resolve to the same value on every enabled member of the toolset.

        - `enabled: optional boolean or null`

          Whether this member is offered to the model. Default is per member, per the toolset's documentation. A member whose enabled resolves false is withheld from the served schema.

      - `wait: optional ComputerWaitConfig or null`

        `wait`'s config overrides.

        - `defer_loading: optional boolean or null`

          Defer loading for this member. Must resolve to the same value on every enabled member of the toolset.

        - `enabled: optional boolean or null`

          Whether this member is offered to the model. Default is per member, per the toolset's documentation. A member whose enabled resolves false is withheld from the served schema.

      - `zoom: optional ComputerZoomConfig or null`

        `zoom`'s config overrides.

        - `defer_loading: optional boolean or null`

          Defer loading for this member. Must resolve to the same value on every enabled member of the toolset.

        - `enabled: optional boolean or null`

          Whether this member is offered to the model. Default is per member, per the toolset's documentation. A member whose enabled resolves false is withheld from the served schema.

  - `ToolTextEditor20250124 object`

    - `type: "text_editor_20250124"`

    - `name: "str_replace_editor"`

      Name of the tool.

      This is how the tool will be called by the model and in `tool_use` blocks.

    - `allowed_callers: optional array of "direct" or "code_execution_20250825" or "code_execution_20260120" or "code_execution_20260521"`

      - `"direct"`

      - `"code_execution_20250825"`

      - `"code_execution_20260120"`

      - `"code_execution_20260521"`

    - `cache_control: optional CacheControlEphemeral or null`

      Create a cache control breakpoint at this content block.

    - `defer_loading: optional boolean`

      If true, tool will not be included in initial system prompt. Only loaded when returned via tool_reference from tool search.

    - `input_examples: optional array of map[unknown]`

    - `strict: optional boolean`

      When true, guarantees schema validation on tool names and inputs

  - `ToolTextEditor20250429 object`

    - `type: "text_editor_20250429"`

    - `name: "str_replace_based_edit_tool"`

      Name of the tool.

      This is how the tool will be called by the model and in `tool_use` blocks.

    - `allowed_callers: optional array of "direct" or "code_execution_20250825" or "code_execution_20260120" or "code_execution_20260521"`

      - `"direct"`

      - `"code_execution_20250825"`

      - `"code_execution_20260120"`

      - `"code_execution_20260521"`

    - `cache_control: optional CacheControlEphemeral or null`

      Create a cache control breakpoint at this content block.

    - `defer_loading: optional boolean`

      If true, tool will not be included in initial system prompt. Only loaded when returned via tool_reference from tool search.

    - `input_examples: optional array of map[unknown]`

    - `strict: optional boolean`

      When true, guarantees schema validation on tool names and inputs

  - `ToolTextEditor20250728 object`

    - `type: "text_editor_20250728"`

    - `name: "str_replace_based_edit_tool"`

      Name of the tool.

      This is how the tool will be called by the model and in `tool_use` blocks.

    - `allowed_callers: optional array of "direct" or "code_execution_20250825" or "code_execution_20260120" or "code_execution_20260521"`

      - `"direct"`

      - `"code_execution_20250825"`

      - `"code_execution_20260120"`

      - `"code_execution_20260521"`

    - `cache_control: optional CacheControlEphemeral or null`

      Create a cache control breakpoint at this content block.

    - `defer_loading: optional boolean`

      If true, tool will not be included in initial system prompt. Only loaded when returned via tool_reference from tool search.

    - `input_examples: optional array of map[unknown]`

    - `max_characters: optional number or null`

      Maximum number of characters to display when viewing a file. If not specified, defaults to displaying the full file.

      minimum: 1

    - `strict: optional boolean`

      When true, guarantees schema validation on tool names and inputs

  - `WebSearchTool20250305 object`

    - `type: "web_search_20250305"`

    - `name: "web_search"`

      Name of the tool.

      This is how the tool will be called by the model and in `tool_use` blocks.

    - `allowed_callers: optional array of "direct" or "code_execution_20250825" or "code_execution_20260120" or "code_execution_20260521"`

      - `"direct"`

      - `"code_execution_20250825"`

      - `"code_execution_20260120"`

      - `"code_execution_20260521"`

    - `allowed_domains: optional array of string or null`

      If provided, only these domains will be included in results. Cannot be used alongside `blocked_domains`.

    - `blocked_domains: optional array of string or null`

      If provided, these domains will never appear in results. Cannot be used alongside `allowed_domains`.

    - `cache_control: optional CacheControlEphemeral or null`

      Create a cache control breakpoint at this content block.

    - `defer_loading: optional boolean`

      If true, tool will not be included in initial system prompt. Only loaded when returned via tool_reference from tool search.

    - `max_uses: optional number or null`

      Maximum number of times the tool can be used in the API request.

      minimum: 1

    - `strict: optional boolean`

      When true, guarantees schema validation on tool names and inputs

    - `user_location: optional UserLocation or null`

      Parameters for the user's location. Used to provide more relevant search results.

      - `type: "approximate"`

      - `city: optional string or null`

        The city of the user.

        minLength: 1, maxLength: 255

      - `country: optional string or null`

        The two letter [ISO country code](https://en.wikipedia.org/wiki/ISO_3166-1_alpha-2) of the user.

        minLength: 2, maxLength: 2

      - `region: optional string or null`

        The region of the user.

        minLength: 1, maxLength: 255

      - `timezone: optional string or null`

        The [IANA timezone](https://nodatime.org/TimeZones) of the user.

        minLength: 1, maxLength: 255

  - `WebFetchTool20250910 object`

    - `type: "web_fetch_20250910"`

    - `name: "web_fetch"`

      Name of the tool.

      This is how the tool will be called by the model and in `tool_use` blocks.

    - `allowed_callers: optional array of "direct" or "code_execution_20250825" or "code_execution_20260120" or "code_execution_20260521"`

      - `"direct"`

      - `"code_execution_20250825"`

      - `"code_execution_20260120"`

      - `"code_execution_20260521"`

    - `allowed_domains: optional array of string or null`

      List of domains to allow fetching from

    - `blocked_domains: optional array of string or null`

      List of domains to block fetching from

    - `cache_control: optional CacheControlEphemeral or null`

      Create a cache control breakpoint at this content block.

    - `citations: optional CitationsConfigParam or null`

      Citations configuration for fetched documents. Citations are disabled by default.

      - `enabled: optional boolean`

    - `defer_loading: optional boolean`

      If true, tool will not be included in initial system prompt. Only loaded when returned via tool_reference from tool search.

    - `max_content_tokens: optional number or null`

      Maximum number of tokens used by including web page text content in the context. The limit is approximate and does not apply to binary content such as PDFs.

      minimum: 1

    - `max_uses: optional number or null`

      Maximum number of times the tool can be used in the API request.

      minimum: 1

    - `strict: optional boolean`

      When true, guarantees schema validation on tool names and inputs

    - `url_sources: optional WebFetchURLSources or null`

      Which sources contribute to the set of URLs the tool may fetch. Omitted means every source.

      - `client_tool_results: optional WebFetchURLSourceAll or WebFetchURLSourceNone or WebFetchURLSourceOnly or WebFetchURLSourceExcept`

        Which client tools' results contribute fetchable URLs: "all", "none", or an only or except list of client tool names from tools[].

        - `WebFetchURLSourceAll object`

          The `url_sources` variant under which a source contributes in
          full: every result of the tool filter's source, or all user input.

          - `type: "all"`

        - `WebFetchURLSourceNone object`

          The `url_sources` variant under which a source contributes nothing:
          no result of the tool filter's source, or no user input.

          - `type: "none"`

        - `WebFetchURLSourceOnly object`

          The tool filter variant under which only the named tools' results
          contribute.

          - `type: "only"`

          - `tools: array of WebFetchURLSourceToolReference`

            - `type: "tool_reference"`

            - `name: string`

        - `WebFetchURLSourceExcept object`

          The tool filter variant under which every result but the named
          tools' contributes.

          - `type: "except"`

          - `tools: array of WebFetchURLSourceToolReference`

            - `type: "tool_reference"`

            - `name: string`

      - `server_tool_results: optional WebFetchURLSourceAll or WebFetchURLSourceNone or WebFetchURLSourceOnly or WebFetchURLSourceExcept`

        Which server tools' results contribute fetchable URLs: "all", "none", or an only or except list of server tool names from tools[]; only web_search and web_fetch results ever contribute.

        - `WebFetchURLSourceAll object`

          The `url_sources` variant under which a source contributes in
          full: every result of the tool filter's source, or all user input.

        - `WebFetchURLSourceNone object`

          The `url_sources` variant under which a source contributes nothing:
          no result of the tool filter's source, or no user input.

        - `WebFetchURLSourceOnly object`

          The tool filter variant under which only the named tools' results
          contribute.

        - `WebFetchURLSourceExcept object`

          The tool filter variant under which every result but the named
          tools' contributes.

      - `user_input: optional WebFetchURLSourceAll or WebFetchURLSourceNone`

        Whether URLs in user messages are fetchable: "all" or "none".

        - `WebFetchURLSourceAll object`

          The `url_sources` variant under which a source contributes in
          full: every result of the tool filter's source, or all user input.

        - `WebFetchURLSourceNone object`

          The `url_sources` variant under which a source contributes nothing:
          no result of the tool filter's source, or no user input.

  - `WebSearchTool20260209 object`

    - `type: "web_search_20260209"`

    - `name: "web_search"`

      Name of the tool.

      This is how the tool will be called by the model and in `tool_use` blocks.

    - `allowed_callers: optional array of "direct" or "code_execution_20250825" or "code_execution_20260120" or "code_execution_20260521"`

      - `"direct"`

      - `"code_execution_20250825"`

      - `"code_execution_20260120"`

      - `"code_execution_20260521"`

    - `allowed_domains: optional array of string or null`

      If provided, only these domains will be included in results. Cannot be used alongside `blocked_domains`.

    - `blocked_domains: optional array of string or null`

      If provided, these domains will never appear in results. Cannot be used alongside `allowed_domains`.

    - `cache_control: optional CacheControlEphemeral or null`

      Create a cache control breakpoint at this content block.

    - `defer_loading: optional boolean`

      If true, tool will not be included in initial system prompt. Only loaded when returned via tool_reference from tool search.

    - `max_uses: optional number or null`

      Maximum number of times the tool can be used in the API request.

      minimum: 1

    - `strict: optional boolean`

      When true, guarantees schema validation on tool names and inputs

    - `user_location: optional UserLocation or null`

      Parameters for the user's location. Used to provide more relevant search results.

  - `WebFetchTool20260209 object`

    - `type: "web_fetch_20260209"`

    - `name: "web_fetch"`

      Name of the tool.

      This is how the tool will be called by the model and in `tool_use` blocks.

    - `allowed_callers: optional array of "direct" or "code_execution_20250825" or "code_execution_20260120" or "code_execution_20260521"`

      - `"direct"`

      - `"code_execution_20250825"`

      - `"code_execution_20260120"`

      - `"code_execution_20260521"`

    - `allowed_domains: optional array of string or null`

      List of domains to allow fetching from

    - `blocked_domains: optional array of string or null`

      List of domains to block fetching from

    - `cache_control: optional CacheControlEphemeral or null`

      Create a cache control breakpoint at this content block.

    - `citations: optional CitationsConfigParam or null`

      Citations configuration for fetched documents. Citations are disabled by default.

    - `defer_loading: optional boolean`

      If true, tool will not be included in initial system prompt. Only loaded when returned via tool_reference from tool search.

    - `max_content_tokens: optional number or null`

      Maximum number of tokens used by including web page text content in the context. The limit is approximate and does not apply to binary content such as PDFs.

      minimum: 1

    - `max_uses: optional number or null`

      Maximum number of times the tool can be used in the API request.

      minimum: 1

    - `strict: optional boolean`

      When true, guarantees schema validation on tool names and inputs

    - `url_sources: optional WebFetchURLSources or null`

      Which sources contribute to the set of URLs the tool may fetch. Omitted means every source.

  - `WebFetchTool20260309 object`

    Web fetch tool with use_cache parameter for bypassing cached content.

    - `type: "web_fetch_20260309"`

    - `name: "web_fetch"`

      Name of the tool.

      This is how the tool will be called by the model and in `tool_use` blocks.

    - `allowed_callers: optional array of "direct" or "code_execution_20250825" or "code_execution_20260120" or "code_execution_20260521"`

      - `"direct"`

      - `"code_execution_20250825"`

      - `"code_execution_20260120"`

      - `"code_execution_20260521"`

    - `allowed_domains: optional array of string or null`

      List of domains to allow fetching from

    - `blocked_domains: optional array of string or null`

      List of domains to block fetching from

    - `cache_control: optional CacheControlEphemeral or null`

      Create a cache control breakpoint at this content block.

    - `citations: optional CitationsConfigParam or null`

      Citations configuration for fetched documents. Citations are disabled by default.

    - `defer_loading: optional boolean`

      If true, tool will not be included in initial system prompt. Only loaded when returned via tool_reference from tool search.

    - `max_content_tokens: optional number or null`

      Maximum number of tokens used by including web page text content in the context. The limit is approximate and does not apply to binary content such as PDFs.

      minimum: 1

    - `max_uses: optional number or null`

      Maximum number of times the tool can be used in the API request.

      minimum: 1

    - `strict: optional boolean`

      When true, guarantees schema validation on tool names and inputs

    - `url_sources: optional WebFetchURLSources or null`

      Which sources contribute to the set of URLs the tool may fetch. Omitted means every source.

    - `use_cache: optional boolean`

      Whether to use cached content. Set to false to bypass the cache and fetch fresh content. Only set to false when the user explicitly requests fresh content or when fetching rapidly-changing sources.

  - `WebSearchTool20260318 object`

    - `type: "web_search_20260318"`

    - `name: "web_search"`

      Name of the tool.

      This is how the tool will be called by the model and in `tool_use` blocks.

    - `allowed_callers: optional array of "direct" or "code_execution_20250825" or "code_execution_20260120" or "code_execution_20260521"`

      - `"direct"`

      - `"code_execution_20250825"`

      - `"code_execution_20260120"`

      - `"code_execution_20260521"`

    - `allowed_domains: optional array of string or null`

      If provided, only these domains will be included in results. Cannot be used alongside `blocked_domains`.

    - `blocked_domains: optional array of string or null`

      If provided, these domains will never appear in results. Cannot be used alongside `allowed_domains`.

    - `cache_control: optional CacheControlEphemeral or null`

      Create a cache control breakpoint at this content block.

    - `defer_loading: optional boolean`

      If true, tool will not be included in initial system prompt. Only loaded when returned via tool_reference from tool search.

    - `max_uses: optional number or null`

      Maximum number of times the tool can be used in the API request.

      minimum: 1

    - `response_inclusion: optional "full" or "excluded"`

      How this tool's result blocks appear in the API response when the result was consumed by a completed code_execution call in the same turn. 'full' returns the complete content (default). 'excluded' drops the nested server_tool_use and result block pair entirely. Results from direct calls, or from code_execution calls that paused before completing, are always returned in full so they can be sent back on the next turn.

      - `"full"`

      - `"excluded"`

    - `strict: optional boolean`

      When true, guarantees schema validation on tool names and inputs

    - `user_location: optional UserLocation or null`

      Parameters for the user's location. Used to provide more relevant search results.

  - `WebFetchTool20260318 object`

    - `type: "web_fetch_20260318"`

    - `name: "web_fetch"`

      Name of the tool.

      This is how the tool will be called by the model and in `tool_use` blocks.

    - `allowed_callers: optional array of "direct" or "code_execution_20250825" or "code_execution_20260120" or "code_execution_20260521"`

      - `"direct"`

      - `"code_execution_20250825"`

      - `"code_execution_20260120"`

      - `"code_execution_20260521"`

    - `allowed_domains: optional array of string or null`

      List of domains to allow fetching from

    - `blocked_domains: optional array of string or null`

      List of domains to block fetching from

    - `cache_control: optional CacheControlEphemeral or null`

      Create a cache control breakpoint at this content block.

    - `citations: optional CitationsConfigParam or null`

      Citations configuration for fetched documents. Citations are disabled by default.

    - `defer_loading: optional boolean`

      If true, tool will not be included in initial system prompt. Only loaded when returned via tool_reference from tool search.

    - `max_content_tokens: optional number or null`

      Maximum number of tokens used by including web page text content in the context. The limit is approximate and does not apply to binary content such as PDFs.

      minimum: 1

    - `max_uses: optional number or null`

      Maximum number of times the tool can be used in the API request.

      minimum: 1

    - `response_inclusion: optional "full" or "excluded"`

      How this tool's result blocks appear in the API response when the result was consumed by a completed code_execution call in the same turn. 'full' returns the complete content (default). 'excluded' drops the nested server_tool_use and result block pair entirely. Results from direct calls, or from code_execution calls that paused before completing, are always returned in full so they can be sent back on the next turn.

      - `"full"`

      - `"excluded"`

    - `strict: optional boolean`

      When true, guarantees schema validation on tool names and inputs

    - `url_sources: optional WebFetchURLSources or null`

      Which sources contribute to the set of URLs the tool may fetch. Omitted means every source.

    - `use_cache: optional boolean`

      Whether to use cached content. Set to false to bypass the cache and fetch fresh content. Only set to false when the user explicitly requests fresh content or when fetching rapidly-changing sources.

  - `ToolSearchToolBM25_20251119 object`

    - `type: "tool_search_tool_bm25_20251119" or "tool_search_tool_bm25"`

      - `"tool_search_tool_bm25_20251119"`

      - `"tool_search_tool_bm25"`

    - `name: "tool_search_tool_bm25"`

      Name of the tool.

      This is how the tool will be called by the model and in `tool_use` blocks.

    - `allowed_callers: optional array of "direct" or "code_execution_20250825" or "code_execution_20260120" or "code_execution_20260521"`

      - `"direct"`

      - `"code_execution_20250825"`

      - `"code_execution_20260120"`

      - `"code_execution_20260521"`

    - `cache_control: optional CacheControlEphemeral or null`

      Create a cache control breakpoint at this content block.

    - `defer_loading: optional boolean`

      If true, tool will not be included in initial system prompt. Only loaded when returned via tool_reference from tool search.

    - `strict: optional boolean`

      When true, guarantees schema validation on tool names and inputs

  - `ToolSearchToolRegex20251119 object`

    - `type: "tool_search_tool_regex_20251119" or "tool_search_tool_regex"`

      - `"tool_search_tool_regex_20251119"`

      - `"tool_search_tool_regex"`

    - `name: "tool_search_tool_regex"`

      Name of the tool.

      This is how the tool will be called by the model and in `tool_use` blocks.

    - `allowed_callers: optional array of "direct" or "code_execution_20250825" or "code_execution_20260120" or "code_execution_20260521"`

      - `"direct"`

      - `"code_execution_20250825"`

      - `"code_execution_20260120"`

      - `"code_execution_20260521"`

    - `cache_control: optional CacheControlEphemeral or null`

      Create a cache control breakpoint at this content block.

    - `defer_loading: optional boolean`

      If true, tool will not be included in initial system prompt. Only loaded when returned via tool_reference from tool search.

    - `strict: optional boolean`

      When true, guarantees schema validation on tool names and inputs

  - `WaitTool20261101 object`

    The tool that the model calls when it has nothing to do until a running
    tool call has a result.

    Declare it from the first request of a conversation, so that `tools` does not
    change midway. A request must declare it once `messages` holds a `tool_result`
    whose `status` is `running`, or a later result for the same call.

    The API does not wait. After a `wait` call, send your next request when a
    result is ready, or when any `timeout_seconds` in the `wait` call's input or
    your `max_wait_seconds` has passed. In that request, answer the `wait` call
    with a `tool_result` of its own, and send each ready result as a `tool_result`
    with the `tool_use_id` of the call that it belongs to.

    - `type: "wait_20261101"`

    - `name: "wait"`

      Name of the tool.

      This is how the tool will be called by the model and in `tool_use` blocks.

    - `cache_control: optional CacheControlEphemeral or null`

      Create a cache control breakpoint at this content block.

    - `max_wait_seconds: optional number`

      The longest that one wait may last, in seconds. The model is told this limit. The API does not enforce it, so your code must end the wait.

      minimum: 1, maximum: 86400

### Message Create Params Container

- `MessageCreateParamsContainer = ContainerParams or string`

  Container identifier for reuse across requests.

  - `ContainerParams object`

    Container parameters with skills to be loaded.

    - `id: optional string or null`

      Container id

    - `skills: optional array of SkillParams or null`

      List of skills to load in the container

      maxItems: 20

      - `type: "anthropic" or "custom"`

        Type of skill - either 'anthropic' (built-in) or 'custom' (user-defined)

        - `"anthropic"`

        - `"custom"`

      - `skill_id: string`

        Skill ID

        minLength: 1, maxLength: 64

      - `version: optional string`

        Skill version or 'latest' for most recent version

        minLength: 1, maxLength: 64

  - `string`

### Message Delta Usage

- `MessageDeltaUsage object`

  - `cache_creation_input_tokens: number or null`

    The cumulative number of input tokens used to create the cache entry.

    minimum: 0

  - `cache_read_input_tokens: number or null`

    The cumulative number of input tokens read from the cache.

    minimum: 0

  - `input_tokens: number or null`

    The cumulative number of input tokens which were used.

    minimum: 0

  - `output_tokens: number`

    The cumulative number of output tokens which were used.

  - `output_tokens_details: OutputTokensDetails or null`

    Breakdown of output tokens by category.

    `output_tokens` remains the inclusive, authoritative total used for billing.
    This object provides a read-only decomposition for observability — for example,
    how many of the billed output tokens were spent on internal reasoning that may
    have been summarized before being returned to you.

    - `thinking_tokens: number`

      Number of output tokens the model generated as internal reasoning, including
      the thinking-block delimiter tokens.

      Reflects the raw reasoning the model produced, not the (possibly shorter)
      summarized thinking text returned in the response body. It may differ from the model's exact
      generation count by a small number of tokens. Always ≤ `output_tokens`;
      `output_tokens - thinking_tokens` approximates the non-reasoning output.

      default: 0, minimum: 0

  - `server_tool_use: ServerToolUsage or null`

    The number of server tool requests.

    - `web_fetch_requests: number`

      The number of web fetch tool requests.

      default: 0, minimum: 0

    - `web_search_requests: number`

      The number of web search tool requests.

      default: 0, minimum: 0

### Message Param

- `MessageParam = UserMessageParam or AssistantMessageParam or SystemMessageParam`

  - `UserMessageParam object`

    - `content: MessageContentParam`

      - `string`

      - `array of ContentBlockParam`

        - `TextBlockParam object`

          - `type: "text"`

          - `text: string`

            minLength: 1

          - `cache_control: optional CacheControlEphemeral or null`

            Create a cache control breakpoint at this content block.

            - `type: "ephemeral"`

            - `ttl: optional "5m" or "1h"`

              The time-to-live for the cache control breakpoint.

              This may be one the following values:

              - `5m`: 5 minutes
              - `1h`: 1 hour

              Defaults to `5m`. See [prompt caching pricing](https://platform.claude.com/docs/en/build-with-claude/prompt-caching?sdk=http) for details.

              - `"5m"`

              - `"1h"`

          - `citations: optional array of TextCitationParam or null`

            - `CitationCharLocationParam object`

              - `type: "char_location"`

              - `cited_text: string`

              - `document_index: number`

                minimum: 0

              - `document_title: string or null`

                minLength: 1, maxLength: 500

              - `end_char_index: number`

              - `start_char_index: number`

                minimum: 0

            - `CitationPageLocationParam object`

              - `type: "page_location"`

              - `cited_text: string`

              - `document_index: number`

                minimum: 0

              - `document_title: string or null`

                minLength: 1, maxLength: 500

              - `end_page_number: number`

              - `start_page_number: number`

                minimum: 1

            - `CitationContentBlockLocationParam object`

              - `type: "content_block_location"`

              - `cited_text: string`

                The full text of the cited block range, concatenated.

                Always equals the contents of `content[start_block_index:end_block_index]` joined together. The text block is the minimal citable unit; this field is never a substring of a single block. Not counted toward output tokens, and not counted toward input tokens when sent back in subsequent turns.

              - `document_index: number`

                minimum: 0

              - `document_title: string or null`

                minLength: 1, maxLength: 500

              - `end_block_index: number`

                Exclusive 0-based end index of the cited block range in the source's `content` array.

                Always greater than `start_block_index`; a single-block citation has `end_block_index = start_block_index + 1`.

              - `start_block_index: number`

                0-based index of the first cited block in the source's `content` array.

                minimum: 0

            - `CitationWebSearchResultLocationParam object`

              - `type: "web_search_result_location"`

              - `cited_text: string`

              - `encrypted_index: string`

              - `title: string or null`

                minLength: 1, maxLength: 512

              - `url: string`

                minLength: 1

            - `CitationSearchResultLocationParam object`

              - `type: "search_result_location"`

              - `cited_text: string`

                The full text of the cited block range, concatenated.

                Always equals the contents of `content[start_block_index:end_block_index]` joined together. The text block is the minimal citable unit; this field is never a substring of a single block. Not counted toward output tokens, and not counted toward input tokens when sent back in subsequent turns.

              - `end_block_index: number`

                Exclusive 0-based end index of the cited block range in the source's `content` array.

                Always greater than `start_block_index`; a single-block citation has `end_block_index = start_block_index + 1`.

              - `search_result_index: number`

                0-based index of the cited search result among all `search_result` content blocks in the request, in the order they appear across messages and tool results.

                Counted separately from `document_index`; server-side web search results are not included in this count.

                minimum: 0

              - `source: string`

              - `start_block_index: number`

                0-based index of the first cited block in the source's `content` array.

                minimum: 0

              - `title: string or null`

        - `ImageBlockParam object`

          - `type: "image"`

          - `source: Base64ImageSource or URLImageSource or FileImageSource`

            - `Base64ImageSource object`

              - `type: "base64"`

              - `data: string`

                format: byte

              - `media_type: "image/jpeg" or "image/png" or "image/gif" or "image/webp"`

                - `"image/jpeg"`

                - `"image/png"`

                - `"image/gif"`

                - `"image/webp"`

            - `URLImageSource object`

              - `type: "url"`

              - `url: string`

            - `FileImageSource object`

              - `type: "file"`

              - `file_id: string`

          - `cache_control: optional CacheControlEphemeral or null`

            Create a cache control breakpoint at this content block.

          - `transformations: optional ImageTransformationsParam or null`

            Configures the transformations the server applies to this image before the model observes it. Each key names a condition the server transforms images for; its value selects the transformation applied. Omitted keys keep their default behavior, and an empty object is equivalent to omitting the field.

            - `oversized_image: optional "downsize" or "error"`

              What the server does when this image exceeds the model's maximum image size. `"downsize"` (the default) scales the image down to fit, which changes the dimensions the model observes without telling you. `"error"` instead rejects the request with a 400 error naming the image's dimensions and the largest dimensions that fit, so you can scale the image deliberately — your image is never silently scaled down.

              - `"downsize"`

              - `"error"`

        - `DocumentBlockParam object`

          - `type: "document"`

          - `source: Base64PDFSource or PlainTextSource or ContentBlockSource or 2 more`

            - `Base64PDFSource object`

              - `type: "base64"`

              - `data: string`

                format: byte

              - `media_type: "application/pdf"`

            - `PlainTextSource object`

              - `type: "text"`

              - `data: string`

              - `media_type: "text/plain"`

            - `ContentBlockSource object`

              - `type: "content"`

              - `content: string or array of ContentBlockSourceContent`

                - `string`

                - `ContentBlockSourceContent = array of ContentBlockSourceContent`

                  - `TextBlockParam object`

                  - `ImageBlockParam object`

            - `URLPDFSource object`

              - `type: "url"`

              - `url: string`

            - `FileDocumentSource object`

              - `type: "file"`

              - `file_id: string`

          - `cache_control: optional CacheControlEphemeral or null`

            Create a cache control breakpoint at this content block.

          - `citations: optional CitationsConfigParam or null`

            - `enabled: optional boolean`

          - `context: optional string or null`

            minLength: 1

          - `title: optional string or null`

            minLength: 1, maxLength: 500

        - `SearchResultBlockParam object`

          - `type: "search_result"`

          - `content: array of TextBlockParam`

            - `type: "text"`

            - `text: string`

              minLength: 1

            - `cache_control: optional CacheControlEphemeral or null`

              Create a cache control breakpoint at this content block.

            - `citations: optional array of TextCitationParam or null`

          - `source: string`

          - `title: string`

          - `cache_control: optional CacheControlEphemeral or null`

            Create a cache control breakpoint at this content block.

          - `citations: optional CitationsConfigParam`

        - `ThinkingBlockParam object`

          - `type: "thinking"`

          - `signature: string`

            The `signature` value of this thinking block, exactly as returned by the API in a previous response. Used to verify that the block was generated by Claude.

            Thinking blocks must be passed back unmodified and in their original order; a modified block results in a 400 `invalid_request_error`.

          - `thinking: string`

            The `thinking` text of this block as returned by the API.

        - `RedactedThinkingBlockParam object`

          - `type: "redacted_thinking"`

          - `data: string`

            The `data` value of this redacted thinking block, exactly as returned by the API in a previous response. Opaque and encrypted; pass it back unchanged.

        - `ToolUseBlockParam object`

          - `type: "tool_use"`

          - `id: string`

            pattern: ^[a-zA-Z0-9_-]+$

          - `input: map[unknown]`

          - `name: string`

            minLength: 1, maxLength: 200

          - `cache_control: optional CacheControlEphemeral or null`

            Create a cache control breakpoint at this content block.

          - `caller: optional DirectCaller or ServerToolCaller or ServerToolCaller20260120`

            - `DirectCaller object`

              Tool invocation directly from the model.

              - `type: "direct"`

            - `ServerToolCaller object`

              Tool invocation generated by a server-side tool.

              - `type: "code_execution_20250825"`

              - `tool_id: string`

                pattern: ^srvtoolu_[a-zA-Z0-9_]+$

            - `ServerToolCaller20260120 object`

              - `type: "code_execution_20260120"`

              - `tool_id: string`

                pattern: ^srvtoolu_[a-zA-Z0-9_]+$

          - `toolset_name: optional string or null`

            For a toolset member tool_use, the toolset family this member belongs to.

            minLength: 1, maxLength: 64, pattern: ^[a-zA-Z0-9_-]+$

        - `ToolResultBlockParam object`

          - `type: "tool_result"`

          - `tool_use_id: string`

            pattern: ^[a-zA-Z0-9_-]+$

          - `cache_control: optional CacheControlEphemeral or null`

            Create a cache control breakpoint at this content block.

          - `content: optional string or array of TextBlockParam or ImageBlockParam or SearchResultBlockParam or 3 more`

            - `string`

            - `array of TextBlockParam or ImageBlockParam or SearchResultBlockParam or 3 more`

              - `TextBlockParam object`

              - `ImageBlockParam object`

              - `SearchResultBlockParam object`

              - `DocumentBlockParam object`

              - `ToolReferenceBlockParam object`

                Tool reference block that can be included in tool_result content.

                - `type: "tool_reference"`

                - `tool_name: string`

                  minLength: 1, maxLength: 256, pattern: ^[a-zA-Z0-9_-]{1,256}$

                - `cache_control: optional CacheControlEphemeral or null`

                  Create a cache control breakpoint at this content block.

              - `BrowserStateBlockParam object`

                The caller's browser state after a browser toolset member call —
                the full inventory of open tabs, which tab is active, and any side
                effects (tabs opened, download state changes) the call produced.

                At most one per `tool_result`, only on a non-error result answering a
                browser toolset member `tool_use`. The server renders the
                model-visible text from it; the model never sees the raw fields.

                - `type: "browser_state"`

                - `tabs: array of BrowserStateTabEntry`

                  All tabs open in the browser after this call — the full inventory, not a delta. May be empty. Whenever non-empty, exactly one entry carries `active: true`.

                  maxItems: 100

                  - `tab_id: string`

                    The caller-assigned identifier for this tab, unique within the inventory.

                    minLength: 1, maxLength: 4096, pattern: ^[^\x00-\x1f\x7f-\x9f\u2028\u2029]*$

                  - `title: string`

                    The title of the page the tab is showing. May be empty.

                    maxLength: 4096, pattern: ^[^\x00-\x1f\x7f-\x9f\u2028\u2029]*$

                  - `url: string`

                    The URL of the page the tab is showing. May be empty.

                    maxLength: 4096, pattern: ^[^\x00-\x1f\x7f-\x9f\u2028\u2029]*$

                  - `active: optional boolean`

                    Whether this tab is the active tab after this call. Whenever `tabs` is non-empty, exactly one entry is marked `active: true`.

                - `cache_control: optional CacheControlEphemeral or null`

                  Create a cache control breakpoint at this content block.

                - `state_changes: optional array of BrowserStateChange or null`

                  Tabs opened and download state changes during this call. "Nothing to report" is expressed by omitting the field, never by an empty list.

                  minItems: 1, maxItems: 200

                  - `BrowserStateChangeTabOpened object`

                    A tab this call's execution opened that remains open at its end —
                    the creation delta of the `tabs` inventory, not an event log.

                    Carries only the `tab_id`; the tab's `title` and `url` live on its
                    `tabs` entry, which must include the same `tab_id`. A tab opened
                    during a failed call gets no deferred `tab_opened`; it simply appears
                    in the next result's `tabs` inventory.

                    - `type: "tab_opened"`

                    - `tab_id: string`

                      The `tab_id` of the opened tab, present in `tabs`.

                      minLength: 1, maxLength: 4096, pattern: ^[^\x00-\x1f\x7f-\x9f\u2028\u2029]*$

                  - `BrowserStateChangeDownloadStarted object`

                    A file download that started during this call.

                    - `type: "download_started"`

                    - `download_id: string`

                      The caller-assigned identifier for this download, stable across the state changes reporting it.

                      minLength: 1, maxLength: 4096, pattern: ^[^\x00-\x1f\x7f-\x9f\u2028\u2029]*$

                    - `url: string`

                      The final post-redirect URL the download was served from.

                      maxLength: 4096, pattern: ^[^\x00-\x1f\x7f-\x9f\u2028\u2029]*$

                  - `BrowserStateChangeDownloadCompleted object`

                    A file download that finished during this call, reported with the
                    same `download_id` as its `download_started` — or without a prior
                    `download_started`, when the download finished during the call that
                    started it (at most one state change per `download_id` per result).

                    - `type: "download_completed"`

                    - `download_id: string`

                      The caller-assigned identifier for this download, stable across the state changes reporting it.

                      minLength: 1, maxLength: 4096, pattern: ^[^\x00-\x1f\x7f-\x9f\u2028\u2029]*$

                    - `url: string`

                      The final post-redirect URL the download was served from.

                      maxLength: 4096, pattern: ^[^\x00-\x1f\x7f-\x9f\u2028\u2029]*$

                    - `path: optional string or null`

                      Where the executor saved the file, on the executor's filesystem. Only included when another tool in the same environment can read the file at that path.

                      maxLength: 4096, pattern: ^[^\x00-\x1f\x7f-\x9f\u2028\u2029]*$

                    - `size_bytes: optional number or null`

                      The completed download's size.

                      minimum: 0

                  - `BrowserStateChangeDownloadFailed object`

                    A file download that failed — or was cancelled — during this call.

                    - `type: "download_failed"`

                    - `download_id: string`

                      The caller-assigned identifier for this download, stable across the state changes reporting it.

                      minLength: 1, maxLength: 4096, pattern: ^[^\x00-\x1f\x7f-\x9f\u2028\u2029]*$

                    - `url: string`

                      The final post-redirect URL the download was served from.

                      maxLength: 4096, pattern: ^[^\x00-\x1f\x7f-\x9f\u2028\u2029]*$

                    - `error: optional string or null`

                      The failure or cancellation detail, when known.

                      maxLength: 4096, pattern: ^[^\x00-\x1f\x7f-\x9f\u2028\u2029]*$

          - `is_error: optional boolean`

          - `status: optional "running" or "completed" or "failed"`

            The state of the tool call after this result. `running` keeps the call open, so that later `user` messages can send more results for it. `running` works only for a call to a custom tool that the request defines, and only when the model made that call directly, not from code execution. The request must then declare the `wait_20261101` tool. `completed` and `failed` end the call, and `failed` means the same as `is_error: true`. `status` and `is_error` cannot be sent together. Without `status`, the call ends as `failed` if `is_error` is true, and as `completed` otherwise.

            - `"running"`

            - `"completed"`

            - `"failed"`

          - `toolset_name: optional string or null`

            For a toolset member tool_result, the toolset family of the paired tool_use.

            minLength: 1, maxLength: 64, pattern: ^[a-zA-Z0-9_-]+$

        - `ServerToolUseBlockParam object`

          - `type: "server_tool_use"`

          - `id: string`

            pattern: ^srvtoolu_[a-zA-Z0-9_]+$

          - `input: map[unknown]`

          - `name: "web_search" or "web_fetch" or "code_execution" or 4 more`

            - `"web_search"`

            - `"web_fetch"`

            - `"code_execution"`

            - `"bash_code_execution"`

            - `"text_editor_code_execution"`

            - `"tool_search_tool_regex"`

            - `"tool_search_tool_bm25"`

          - `cache_control: optional CacheControlEphemeral or null`

            Create a cache control breakpoint at this content block.

          - `caller: optional DirectCaller or ServerToolCaller or ServerToolCaller20260120`

            - `DirectCaller object`

              Tool invocation directly from the model.

            - `ServerToolCaller object`

              Tool invocation generated by a server-side tool.

            - `ServerToolCaller20260120 object`

        - `WebSearchToolResultBlockParam object`

          - `type: "web_search_tool_result"`

          - `content: WebSearchToolResultBlockParamContent`

            - `WebSearchToolResultBlockItem = array of WebSearchResultBlockParam`

              - `type: "web_search_result"`

              - `encrypted_content: string`

              - `title: string`

              - `url: string`

              - `page_age: optional string or null`

            - `WebSearchToolRequestErrorObject object`

              - `type: "web_search_tool_result_error"`

              - `error_code: WebSearchToolResultErrorCode`

                - `"invalid_tool_input"`

                - `"unavailable"`

                - `"max_uses_exceeded"`

                - `"too_many_requests"`

                - `"query_too_long"`

                - `"request_too_large"`

          - `tool_use_id: string`

            pattern: ^srvtoolu_[a-zA-Z0-9_]+$

          - `cache_control: optional CacheControlEphemeral or null`

            Create a cache control breakpoint at this content block.

          - `caller: optional DirectCaller or ServerToolCaller or ServerToolCaller20260120`

            - `DirectCaller object`

              Tool invocation directly from the model.

            - `ServerToolCaller object`

              Tool invocation generated by a server-side tool.

            - `ServerToolCaller20260120 object`

        - `WebFetchToolResultBlockParam object`

          - `type: "web_fetch_tool_result"`

          - `content: WebFetchToolResultErrorBlockParam or WebFetchBlockParam`

            - `WebFetchToolResultErrorBlockParam object`

              - `type: "web_fetch_tool_result_error"`

              - `error_code: WebFetchToolResultErrorCode`

                - `"invalid_tool_input"`

                - `"url_too_long"`

                - `"url_not_allowed"`

                - `"url_not_in_prior_context"`

                - `"url_not_accessible"`

                - `"unsupported_content_type"`

                - `"too_many_requests"`

                - `"max_uses_exceeded"`

                - `"unavailable"`

                - `"content_too_large"`

            - `WebFetchBlockParam object`

              - `type: "web_fetch_result"`

              - `content: DocumentBlockParam`

              - `url: string`

                Fetched content URL

              - `retrieved_at: optional string or null`

                ISO 8601 timestamp when the content was retrieved

          - `tool_use_id: string`

            pattern: ^srvtoolu_[a-zA-Z0-9_]+$

          - `cache_control: optional CacheControlEphemeral or null`

            Create a cache control breakpoint at this content block.

          - `caller: optional DirectCaller or ServerToolCaller or ServerToolCaller20260120`

            - `DirectCaller object`

              Tool invocation directly from the model.

            - `ServerToolCaller object`

              Tool invocation generated by a server-side tool.

            - `ServerToolCaller20260120 object`

        - `CodeExecutionToolResultBlockParam object`

          - `type: "code_execution_tool_result"`

          - `content: CodeExecutionToolResultBlockParamContent`

            - `CodeExecutionToolResultErrorParam object`

              - `type: "code_execution_tool_result_error"`

              - `error_code: CodeExecutionToolResultErrorCode`

                - `"invalid_tool_input"`

                - `"unavailable"`

                - `"too_many_requests"`

                - `"execution_time_exceeded"`

            - `CodeExecutionResultBlockParam object`

              - `type: "code_execution_result"`

              - `content: array of CodeExecutionOutputBlockParam`

                - `type: "code_execution_output"`

                - `file_id: string`

              - `return_code: number`

              - `stderr: string`

              - `stdout: string`

            - `EncryptedCodeExecutionResultBlockParam object`

              The output and exit code of Python code that Claude ran with the code execution tool, with standard output in encrypted form, sent back in a later request.

              - `type: "encrypted_code_execution_result"`

              - `content: array of CodeExecutionOutputBlockParam`

                - `type: "code_execution_output"`

                - `file_id: string`

              - `encrypted_stdout: string`

              - `return_code: number`

              - `stderr: string`

          - `tool_use_id: string`

            pattern: ^srvtoolu_[a-zA-Z0-9_]+$

          - `cache_control: optional CacheControlEphemeral or null`

            Create a cache control breakpoint at this content block.

        - `BashCodeExecutionToolResultBlockParam object`

          - `type: "bash_code_execution_tool_result"`

          - `content: BashCodeExecutionToolResultErrorParam or BashCodeExecutionResultBlockParam`

            - `BashCodeExecutionToolResultErrorParam object`

              - `type: "bash_code_execution_tool_result_error"`

              - `error_code: BashCodeExecutionToolResultErrorCode`

                - `"invalid_tool_input"`

                - `"unavailable"`

                - `"too_many_requests"`

                - `"execution_time_exceeded"`

                - `"output_file_too_large"`

            - `BashCodeExecutionResultBlockParam object`

              - `type: "bash_code_execution_result"`

              - `content: array of BashCodeExecutionOutputBlockParam`

                - `type: "bash_code_execution_output"`

                - `file_id: string`

              - `return_code: number`

              - `stderr: string`

              - `stdout: string`

          - `tool_use_id: string`

            pattern: ^srvtoolu_[a-zA-Z0-9_]+$

          - `cache_control: optional CacheControlEphemeral or null`

            Create a cache control breakpoint at this content block.

        - `TextEditorCodeExecutionToolResultBlockParam object`

          - `type: "text_editor_code_execution_tool_result"`

          - `content: TextEditorCodeExecutionToolResultErrorParam or TextEditorCodeExecutionViewResultBlockParam or TextEditorCodeExecutionCreateResultBlockParam or TextEditorCodeExecutionStrReplaceResultBlockParam`

            - `TextEditorCodeExecutionToolResultErrorParam object`

              - `type: "text_editor_code_execution_tool_result_error"`

              - `error_code: TextEditorCodeExecutionToolResultErrorCode`

                - `"invalid_tool_input"`

                - `"unavailable"`

                - `"too_many_requests"`

                - `"execution_time_exceeded"`

                - `"file_not_found"`

              - `error_message: optional string or null`

            - `TextEditorCodeExecutionViewResultBlockParam object`

              - `type: "text_editor_code_execution_view_result"`

              - `content: string`

              - `file_type: "text" or "image" or "pdf"`

                - `"text"`

                - `"image"`

                - `"pdf"`

              - `num_lines: optional number or null`

              - `start_line: optional number or null`

              - `total_lines: optional number or null`

            - `TextEditorCodeExecutionCreateResultBlockParam object`

              - `type: "text_editor_code_execution_create_result"`

              - `is_file_update: boolean`

            - `TextEditorCodeExecutionStrReplaceResultBlockParam object`

              - `type: "text_editor_code_execution_str_replace_result"`

              - `lines: optional array of string or null`

              - `new_lines: optional number or null`

              - `new_start: optional number or null`

              - `old_lines: optional number or null`

              - `old_start: optional number or null`

          - `tool_use_id: string`

            pattern: ^srvtoolu_[a-zA-Z0-9_]+$

          - `cache_control: optional CacheControlEphemeral or null`

            Create a cache control breakpoint at this content block.

        - `ToolSearchToolResultBlockParam object`

          - `type: "tool_search_tool_result"`

          - `content: ToolSearchToolResultErrorParam or ToolSearchToolSearchResultBlockParam`

            - `ToolSearchToolResultErrorParam object`

              - `type: "tool_search_tool_result_error"`

              - `error_code: ToolSearchToolResultErrorCode`

                - `"invalid_tool_input"`

                - `"unavailable"`

                - `"too_many_requests"`

                - `"execution_time_exceeded"`

              - `error_message: optional string or null`

            - `ToolSearchToolSearchResultBlockParam object`

              - `type: "tool_search_tool_search_result"`

              - `tool_references: array of ToolReferenceBlockParam`

                - `type: "tool_reference"`

                - `tool_name: string`

                  minLength: 1, maxLength: 256, pattern: ^[a-zA-Z0-9_-]{1,256}$

                - `cache_control: optional CacheControlEphemeral or null`

                  Create a cache control breakpoint at this content block.

          - `tool_use_id: string`

            pattern: ^srvtoolu_[a-zA-Z0-9_]+$

          - `cache_control: optional CacheControlEphemeral or null`

            Create a cache control breakpoint at this content block.

        - `ContainerUploadBlockParam object`

          A content block that represents a file to be uploaded to the container
          Files uploaded via this block will be available in the container's input directory.

          - `type: "container_upload"`

          - `file_id: string`

          - `cache_control: optional CacheControlEphemeral or null`

            Create a cache control breakpoint at this content block.

    - `role: "user"`

  - `AssistantMessageParam object`

    - `content: MessageContentParam`

    - `role: "assistant"`

  - `SystemMessageParam object`

    - `content: string or array of TextBlockParam`

      - `string`

      - `Blocks = array of TextBlockParam`

        - `type: "text"`

        - `text: string`

          minLength: 1

        - `cache_control: optional CacheControlEphemeral or null`

          Create a cache control breakpoint at this content block.

        - `citations: optional array of TextCitationParam or null`

    - `role: "system"`

### Message Tokens Count

- `MessageTokensCount object`

  - `input_tokens: number`

    The total number of tokens across the provided list of messages, system prompt, and tools.

### Metadata

- `Metadata object`

  - `user_id: optional string or null`

    An external identifier for the user who is associated with the request.

    This should be a uuid, hash value, or other opaque identifier. Anthropic may use this id to help detect abuse. Do not include any identifying information such as name, email address, or phone number.

    maxLength: 512

### Model

- `Model = "claude-opus-5-6" or "claude-sonnet-5-6" or "claude-fable-5-2" or 18 more or string`

  The model that will complete your prompt.

  See [models](https://docs.anthropic.com/en/docs/models-overview) for additional details and options.

  - `"claude-opus-5-6"`

    Powerful intelligence for coding, knowledge work, and long-running agents

  - `"claude-sonnet-5-6"`

    Efficient model for coding and agents

  - `"claude-fable-5-2"`

    Built for the most ambitious work in coding, enterprise workflows, and the sciences

  - `"claude-mythos-5-2"`

    Built for the most demanding cybersecurity and life sciences research, available through verification programs

  - `"claude-haiku-5-5"`

    Fastest model for high-volume, real-time tasks

  - `"claude-sonnet-5-5"`

    Efficient model for coding and agents

  - `"claude-fable-5-1"`

    Frontier intelligence for ambitious tasks across coding, scientific discovery, and enterprise workflows

  - `"claude-opus-5-5"`

    Powerful intelligence for coding, knowledge work, and long-running agents

  - `"claude-mythos-5-1"`

    Our most capable model for cybersecurity and biology research, available through trusted access programs

  - `"claude-sonnet-5"`

    Efficient model for coding and agents

  - `"claude-fable-5"`

    Next generation of intelligence for the hardest knowledge work and coding problems

  - `"claude-mythos-5"`

    Most capable model for cybersecurity and biology research

  - `"claude-opus-5"`

    Powerful intelligence for long-running agents and coding

  - `"claude-opus-4-8"`

    Powerful intelligence for long-running agents and coding

  - `"claude-opus-4-7"`

    Powerful intelligence for long-running agents and coding

  - `"claude-opus-4-6"`

    Powerful intelligence for long-running agents and coding

  - `"claude-sonnet-4-6"`

    Best combination of speed and intelligence

  - `"claude-haiku-4-5"`

  - `"claude-haiku-4-5-20251001"`

  - `"claude-opus-4-5"`

    **Deprecated**: Will reach end-of-life on January 22, 2027. Please migrate to claude-opus-5-5. Visit https://docs.anthropic.com/en/docs/resources/model-deprecations for more information.

    Powerful intelligence for long-running agents and coding

  - `"claude-opus-4-5-20251101"`

    **Deprecated**: Will reach end-of-life on January 22, 2027. Please migrate to claude-opus-5-5. Visit https://docs.anthropic.com/en/docs/resources/model-deprecations for more information.

    Powerful intelligence for long-running agents and coding

  - `string`

### Output Config

- `OutputConfig object`

  - `effort: optional "low" or "medium" or "high" or 2 more or null`

    How much effort the model should put into its response. Higher effort levels may result in more thorough analysis but take longer.

    Valid values are `low`, `medium`, `high`, `xhigh`, or `max`.

    - `"low"`

    - `"medium"`

    - `"high"`

    - `"xhigh"`

    - `"max"`

  - `format: optional JSONOutputFormat or null`

    A schema to specify Claude's output format in responses. See [structured outputs](https://platform.claude.com/docs/en/build-with-claude/structured-outputs?sdk=http)

    - `type: "json_schema"`

    - `schema: map[unknown]`

      The JSON schema of the format

### Output Tokens Details

- `OutputTokensDetails object`

  - `thinking_tokens: number`

    Number of output tokens the model generated as internal reasoning, including
    the thinking-block delimiter tokens.

    Reflects the raw reasoning the model produced, not the (possibly shorter)
    summarized thinking text returned in the response body. It may differ from the model's exact
    generation count by a small number of tokens. Always ≤ `output_tokens`;
    `output_tokens - thinking_tokens` approximates the non-reasoning output.

    default: 0, minimum: 0

### Plain Text Source

- `PlainTextSource object`

  - `type: "text"`

  - `data: string`

  - `media_type: "text/plain"`

### Raw Content Block Delta

- `RawContentBlockDelta = TextDelta or InputJSONDelta or CitationsDelta or 2 more`

  - `TextDelta object`

    - `type: "text_delta"`

      default: text_delta

    - `text: string`

  - `InputJSONDelta object`

    - `type: "input_json_delta"`

      default: input_json_delta

    - `partial_json: string`

  - `CitationsDelta object`

    - `type: "citations_delta"`

      default: citations_delta

    - `citation: CitationCharLocation or CitationPageLocation or CitationContentBlockLocation or 2 more`

      - `CitationCharLocation object`

        - `type: "char_location"`

          default: char_location

        - `cited_text: string`

        - `document_index: number`

          minimum: 0

        - `document_title: string or null`

        - `end_char_index: number`

        - `file_id: string or null`

        - `start_char_index: number`

          minimum: 0

      - `CitationPageLocation object`

        - `type: "page_location"`

          default: page_location

        - `cited_text: string`

        - `document_index: number`

          minimum: 0

        - `document_title: string or null`

        - `end_page_number: number`

        - `file_id: string or null`

        - `start_page_number: number`

          minimum: 1

      - `CitationContentBlockLocation object`

        - `type: "content_block_location"`

          default: content_block_location

        - `cited_text: string`

          The full text of the cited block range, concatenated.

          Always equals the contents of `content[start_block_index:end_block_index]` joined together. The text block is the minimal citable unit; this field is never a substring of a single block. Not counted toward output tokens, and not counted toward input tokens when sent back in subsequent turns.

        - `document_index: number`

          minimum: 0

        - `document_title: string or null`

        - `end_block_index: number`

          Exclusive 0-based end index of the cited block range in the source's `content` array.

          Always greater than `start_block_index`; a single-block citation has `end_block_index = start_block_index + 1`.

        - `file_id: string or null`

        - `start_block_index: number`

          0-based index of the first cited block in the source's `content` array.

          minimum: 0

      - `CitationsWebSearchResultLocation object`

        - `type: "web_search_result_location"`

          default: web_search_result_location

        - `cited_text: string`

        - `encrypted_index: string`

        - `title: string or null`

          maxLength: 512

        - `url: string`

      - `CitationsSearchResultLocation object`

        - `type: "search_result_location"`

          default: search_result_location

        - `cited_text: string`

          The full text of the cited block range, concatenated.

          Always equals the contents of `content[start_block_index:end_block_index]` joined together. The text block is the minimal citable unit; this field is never a substring of a single block. Not counted toward output tokens, and not counted toward input tokens when sent back in subsequent turns.

        - `end_block_index: number`

          Exclusive 0-based end index of the cited block range in the source's `content` array.

          Always greater than `start_block_index`; a single-block citation has `end_block_index = start_block_index + 1`.

        - `search_result_index: number`

          0-based index of the cited search result among all `search_result` content blocks in the request, in the order they appear across messages and tool results.

          Counted separately from `document_index`; server-side web search results are not included in this count.

          minimum: 0

        - `source: string`

        - `start_block_index: number`

          0-based index of the first cited block in the source's `content` array.

          minimum: 0

        - `title: string or null`

  - `ThinkingDelta object`

    - `type: "thinking_delta"`

      default: thinking_delta

    - `thinking: string`

      The incremental `thinking` text for this content block. Concatenate the `thinking` values of successive `thinking_delta` events to assemble the block's full `thinking` value.

  - `SignatureDelta object`

    - `type: "signature_delta"`

      default: signature_delta

    - `signature: string`

      The `signature` for this thinking block: an opaque value used to verify that the block was generated by Claude when it is passed back to the API. Delivered in a `signature_delta` event just before the block's `content_block_stop` event.

### Raw Content Block Delta Event

- `RawContentBlockDeltaEvent object`

  - `type: "content_block_delta"`

    default: content_block_delta

  - `delta: RawContentBlockDelta`

    - `TextDelta object`

      - `type: "text_delta"`

        default: text_delta

      - `text: string`

    - `InputJSONDelta object`

      - `type: "input_json_delta"`

        default: input_json_delta

      - `partial_json: string`

    - `CitationsDelta object`

      - `type: "citations_delta"`

        default: citations_delta

      - `citation: CitationCharLocation or CitationPageLocation or CitationContentBlockLocation or 2 more`

        - `CitationCharLocation object`

          - `type: "char_location"`

            default: char_location

          - `cited_text: string`

          - `document_index: number`

            minimum: 0

          - `document_title: string or null`

          - `end_char_index: number`

          - `file_id: string or null`

          - `start_char_index: number`

            minimum: 0

        - `CitationPageLocation object`

          - `type: "page_location"`

            default: page_location

          - `cited_text: string`

          - `document_index: number`

            minimum: 0

          - `document_title: string or null`

          - `end_page_number: number`

          - `file_id: string or null`

          - `start_page_number: number`

            minimum: 1

        - `CitationContentBlockLocation object`

          - `type: "content_block_location"`

            default: content_block_location

          - `cited_text: string`

            The full text of the cited block range, concatenated.

            Always equals the contents of `content[start_block_index:end_block_index]` joined together. The text block is the minimal citable unit; this field is never a substring of a single block. Not counted toward output tokens, and not counted toward input tokens when sent back in subsequent turns.

          - `document_index: number`

            minimum: 0

          - `document_title: string or null`

          - `end_block_index: number`

            Exclusive 0-based end index of the cited block range in the source's `content` array.

            Always greater than `start_block_index`; a single-block citation has `end_block_index = start_block_index + 1`.

          - `file_id: string or null`

          - `start_block_index: number`

            0-based index of the first cited block in the source's `content` array.

            minimum: 0

        - `CitationsWebSearchResultLocation object`

          - `type: "web_search_result_location"`

            default: web_search_result_location

          - `cited_text: string`

          - `encrypted_index: string`

          - `title: string or null`

            maxLength: 512

          - `url: string`

        - `CitationsSearchResultLocation object`

          - `type: "search_result_location"`

            default: search_result_location

          - `cited_text: string`

            The full text of the cited block range, concatenated.

            Always equals the contents of `content[start_block_index:end_block_index]` joined together. The text block is the minimal citable unit; this field is never a substring of a single block. Not counted toward output tokens, and not counted toward input tokens when sent back in subsequent turns.

          - `end_block_index: number`

            Exclusive 0-based end index of the cited block range in the source's `content` array.

            Always greater than `start_block_index`; a single-block citation has `end_block_index = start_block_index + 1`.

          - `search_result_index: number`

            0-based index of the cited search result among all `search_result` content blocks in the request, in the order they appear across messages and tool results.

            Counted separately from `document_index`; server-side web search results are not included in this count.

            minimum: 0

          - `source: string`

          - `start_block_index: number`

            0-based index of the first cited block in the source's `content` array.

            minimum: 0

          - `title: string or null`

    - `ThinkingDelta object`

      - `type: "thinking_delta"`

        default: thinking_delta

      - `thinking: string`

        The incremental `thinking` text for this content block. Concatenate the `thinking` values of successive `thinking_delta` events to assemble the block's full `thinking` value.

    - `SignatureDelta object`

      - `type: "signature_delta"`

        default: signature_delta

      - `signature: string`

        The `signature` for this thinking block: an opaque value used to verify that the block was generated by Claude when it is passed back to the API. Delivered in a `signature_delta` event just before the block's `content_block_stop` event.

  - `index: number`

### Raw Content Block Start Event

- `RawContentBlockStartEvent object`

  - `type: "content_block_start"`

    default: content_block_start

  - `content_block: TextBlock or ThinkingBlock or RedactedThinkingBlock or 9 more`

    - `TextBlock object`

      - `type: "text"`

        default: text

      - `citations: array of TextCitation or null`

        Citations supporting the text block.

        The type of citation returned will depend on the type of document being cited. Citing a PDF results in `page_location`, plain text results in `char_location`, and content document results in `content_block_location`.

        - `CitationCharLocation object`

          - `type: "char_location"`

            default: char_location

          - `cited_text: string`

          - `document_index: number`

            minimum: 0

          - `document_title: string or null`

          - `end_char_index: number`

          - `file_id: string or null`

          - `start_char_index: number`

            minimum: 0

        - `CitationPageLocation object`

          - `type: "page_location"`

            default: page_location

          - `cited_text: string`

          - `document_index: number`

            minimum: 0

          - `document_title: string or null`

          - `end_page_number: number`

          - `file_id: string or null`

          - `start_page_number: number`

            minimum: 1

        - `CitationContentBlockLocation object`

          - `type: "content_block_location"`

            default: content_block_location

          - `cited_text: string`

            The full text of the cited block range, concatenated.

            Always equals the contents of `content[start_block_index:end_block_index]` joined together. The text block is the minimal citable unit; this field is never a substring of a single block. Not counted toward output tokens, and not counted toward input tokens when sent back in subsequent turns.

          - `document_index: number`

            minimum: 0

          - `document_title: string or null`

          - `end_block_index: number`

            Exclusive 0-based end index of the cited block range in the source's `content` array.

            Always greater than `start_block_index`; a single-block citation has `end_block_index = start_block_index + 1`.

          - `file_id: string or null`

          - `start_block_index: number`

            0-based index of the first cited block in the source's `content` array.

            minimum: 0

        - `CitationsWebSearchResultLocation object`

          - `type: "web_search_result_location"`

            default: web_search_result_location

          - `cited_text: string`

          - `encrypted_index: string`

          - `title: string or null`

            maxLength: 512

          - `url: string`

        - `CitationsSearchResultLocation object`

          - `type: "search_result_location"`

            default: search_result_location

          - `cited_text: string`

            The full text of the cited block range, concatenated.

            Always equals the contents of `content[start_block_index:end_block_index]` joined together. The text block is the minimal citable unit; this field is never a substring of a single block. Not counted toward output tokens, and not counted toward input tokens when sent back in subsequent turns.

          - `end_block_index: number`

            Exclusive 0-based end index of the cited block range in the source's `content` array.

            Always greater than `start_block_index`; a single-block citation has `end_block_index = start_block_index + 1`.

          - `search_result_index: number`

            0-based index of the cited search result among all `search_result` content blocks in the request, in the order they appear across messages and tool results.

            Counted separately from `document_index`; server-side web search results are not included in this count.

            minimum: 0

          - `source: string`

          - `start_block_index: number`

            0-based index of the first cited block in the source's `content` array.

            minimum: 0

          - `title: string or null`

      - `text: string`

    - `ThinkingBlock object`

      - `type: "thinking"`

        default: thinking

      - `signature: string`

        A value used to verify that this thinking block was generated by Claude when it is passed back to the API.

        This is an opaque field and should not be interpreted or parsed. When passing thinking blocks back to the API (required when using tools with extended thinking), pass them back exactly as received, with this field intact.

        See [extended thinking](https://platform.claude.com/docs/en/build-with-claude/extended-thinking?sdk=http) for details.

      - `thinking: string`

        The text of Claude's thinking process for this block.

    - `RedactedThinkingBlock object`

      - `type: "redacted_thinking"`

        default: redacted_thinking

      - `data: string`

        The contents of this redacted thinking block, returned when portions of the model's thinking were safety-redacted. This field is opaque and encrypted, with no readable content.

        Pass `redacted_thinking` blocks back to the API unchanged when continuing a multi-turn conversation.

        See [extended thinking](https://platform.claude.com/docs/en/build-with-claude/extended-thinking?sdk=http#redacted-thinking-blocks) for details.

    - `ToolUseBlock object`

      - `type: "tool_use"`

        default: tool_use

      - `id: string`

        pattern: ^[a-zA-Z0-9_-]+$

      - `caller: DirectCaller or ServerToolCaller or ServerToolCaller20260120`

        default: {"type":"direct"}

        - `DirectCaller object`

          Tool invocation directly from the model.

          - `type: "direct"`

        - `ServerToolCaller object`

          Tool invocation generated by a server-side tool.

          - `type: "code_execution_20250825"`

          - `tool_id: string`

            pattern: ^srvtoolu_[a-zA-Z0-9_]+$

        - `ServerToolCaller20260120 object`

          - `type: "code_execution_20260120"`

          - `tool_id: string`

            pattern: ^srvtoolu_[a-zA-Z0-9_]+$

      - `input: map[unknown]`

      - `name: string`

        minLength: 1

      - `toolset_name: optional string or null`

        For a toolset member tool_use, the toolset family.

        minLength: 1, maxLength: 64, pattern: ^[a-zA-Z0-9_-]+$

    - `ServerToolUseBlock object`

      - `type: "server_tool_use"`

        default: server_tool_use

      - `id: string`

        pattern: ^srvtoolu_[a-zA-Z0-9_]+$

      - `caller: DirectCaller or ServerToolCaller or ServerToolCaller20260120`

        default: {"type":"direct"}

        - `DirectCaller object`

          Tool invocation directly from the model.

        - `ServerToolCaller object`

          Tool invocation generated by a server-side tool.

        - `ServerToolCaller20260120 object`

      - `input: map[unknown]`

      - `name: "web_search" or "web_fetch" or "code_execution" or 4 more`

        - `"web_search"`

        - `"web_fetch"`

        - `"code_execution"`

        - `"bash_code_execution"`

        - `"text_editor_code_execution"`

        - `"tool_search_tool_regex"`

        - `"tool_search_tool_bm25"`

    - `WebSearchToolResultBlock object`

      - `type: "web_search_tool_result"`

        default: web_search_tool_result

      - `caller: DirectCaller or ServerToolCaller or ServerToolCaller20260120`

        default: {"type":"direct"}

        - `DirectCaller object`

          Tool invocation directly from the model.

        - `ServerToolCaller object`

          Tool invocation generated by a server-side tool.

        - `ServerToolCaller20260120 object`

      - `content: WebSearchToolResultBlockContent`

        - `WebSearchToolResultErrorObject object`

          - `type: "web_search_tool_result_error"`

            default: web_search_tool_result_error

          - `error_code: WebSearchToolResultErrorCode`

            - `"invalid_tool_input"`

            - `"unavailable"`

            - `"max_uses_exceeded"`

            - `"too_many_requests"`

            - `"query_too_long"`

            - `"request_too_large"`

        - `array of WebSearchResultBlock`

          - `type: "web_search_result"`

            default: web_search_result

          - `encrypted_content: string`

          - `page_age: string or null`

          - `title: string`

          - `url: string`

      - `tool_use_id: string`

        pattern: ^srvtoolu_[a-zA-Z0-9_]+$

    - `WebFetchToolResultBlock object`

      - `type: "web_fetch_tool_result"`

        default: web_fetch_tool_result

      - `caller: DirectCaller or ServerToolCaller or ServerToolCaller20260120`

        default: {"type":"direct"}

        - `DirectCaller object`

          Tool invocation directly from the model.

        - `ServerToolCaller object`

          Tool invocation generated by a server-side tool.

        - `ServerToolCaller20260120 object`

      - `content: WebFetchToolResultErrorBlock or WebFetchBlock`

        - `WebFetchToolResultErrorBlock object`

          - `type: "web_fetch_tool_result_error"`

            default: web_fetch_tool_result_error

          - `error_code: WebFetchToolResultErrorCode`

            - `"invalid_tool_input"`

            - `"url_too_long"`

            - `"url_not_allowed"`

            - `"url_not_in_prior_context"`

            - `"url_not_accessible"`

            - `"unsupported_content_type"`

            - `"too_many_requests"`

            - `"max_uses_exceeded"`

            - `"unavailable"`

            - `"content_too_large"`

        - `WebFetchBlock object`

          - `type: "web_fetch_result"`

            default: web_fetch_result

          - `content: DocumentBlock`

            - `type: "document"`

              default: document

            - `citations: CitationsConfig or null`

              Citation configuration for the document

              - `enabled: boolean`

                default: false

            - `source: Base64PDFSource or PlainTextSource`

              - `Base64PDFSource object`

                - `type: "base64"`

                - `data: string`

                  format: byte

                - `media_type: "application/pdf"`

              - `PlainTextSource object`

                - `type: "text"`

                - `data: string`

                - `media_type: "text/plain"`

            - `title: string or null`

              The title of the document

          - `retrieved_at: string or null`

            ISO 8601 timestamp when the content was retrieved

          - `url: string`

            Fetched content URL

      - `tool_use_id: string`

        pattern: ^srvtoolu_[a-zA-Z0-9_]+$

    - `CodeExecutionToolResultBlock object`

      - `type: "code_execution_tool_result"`

        default: code_execution_tool_result

      - `content: CodeExecutionToolResultBlockContent`

        - `CodeExecutionToolResultErrorObject object`

          - `type: "code_execution_tool_result_error"`

            default: code_execution_tool_result_error

          - `error_code: CodeExecutionToolResultErrorCode`

            - `"invalid_tool_input"`

            - `"unavailable"`

            - `"too_many_requests"`

            - `"execution_time_exceeded"`

        - `CodeExecutionResultBlock object`

          - `type: "code_execution_result"`

            default: code_execution_result

          - `content: array of CodeExecutionOutputBlock`

            - `type: "code_execution_output"`

              default: code_execution_output

            - `file_id: string`

          - `return_code: number`

          - `stderr: string`

          - `stdout: string`

        - `EncryptedCodeExecutionResultBlock object`

          The output and exit code of Python code that Claude ran with the code execution tool, with standard output in encrypted form.

          The API returns this block in place of `code_execution_result` when the code called the web search tool.

          See the [programmatic tool calling guide](https://platform.claude.com/docs/en/agents-and-tools/tool-use/programmatic-tool-calling?sdk=http) to learn more about programmatic tool calling.

          - `type: "encrypted_code_execution_result"`

            default: encrypted_code_execution_result

          - `content: array of CodeExecutionOutputBlock`

            - `type: "code_execution_output"`

              default: code_execution_output

            - `file_id: string`

          - `encrypted_stdout: string`

          - `return_code: number`

          - `stderr: string`

      - `tool_use_id: string`

        pattern: ^srvtoolu_[a-zA-Z0-9_]+$

    - `BashCodeExecutionToolResultBlock object`

      - `type: "bash_code_execution_tool_result"`

        default: bash_code_execution_tool_result

      - `content: BashCodeExecutionToolResultErrorObject or BashCodeExecutionResultBlock`

        - `BashCodeExecutionToolResultErrorObject object`

          - `type: "bash_code_execution_tool_result_error"`

            default: bash_code_execution_tool_result_error

          - `error_code: BashCodeExecutionToolResultErrorCode`

            - `"invalid_tool_input"`

            - `"unavailable"`

            - `"too_many_requests"`

            - `"execution_time_exceeded"`

            - `"output_file_too_large"`

        - `BashCodeExecutionResultBlock object`

          - `type: "bash_code_execution_result"`

            default: bash_code_execution_result

          - `content: array of BashCodeExecutionOutputBlock`

            - `type: "bash_code_execution_output"`

              default: bash_code_execution_output

            - `file_id: string`

          - `return_code: number`

          - `stderr: string`

          - `stdout: string`

      - `tool_use_id: string`

        pattern: ^srvtoolu_[a-zA-Z0-9_]+$

    - `TextEditorCodeExecutionToolResultBlock object`

      - `type: "text_editor_code_execution_tool_result"`

        default: text_editor_code_execution_tool_result

      - `content: TextEditorCodeExecutionToolResultErrorObject or TextEditorCodeExecutionViewResultBlock or TextEditorCodeExecutionCreateResultBlock or TextEditorCodeExecutionStrReplaceResultBlock`

        - `TextEditorCodeExecutionToolResultErrorObject object`

          - `type: "text_editor_code_execution_tool_result_error"`

            default: text_editor_code_execution_tool_result_error

          - `error_code: TextEditorCodeExecutionToolResultErrorCode`

            - `"invalid_tool_input"`

            - `"unavailable"`

            - `"too_many_requests"`

            - `"execution_time_exceeded"`

            - `"file_not_found"`

          - `error_message: string or null`

        - `TextEditorCodeExecutionViewResultBlock object`

          - `type: "text_editor_code_execution_view_result"`

            default: text_editor_code_execution_view_result

          - `content: string`

          - `file_type: "text" or "image" or "pdf"`

            - `"text"`

            - `"image"`

            - `"pdf"`

          - `num_lines: number or null`

          - `start_line: number or null`

          - `total_lines: number or null`

        - `TextEditorCodeExecutionCreateResultBlock object`

          - `type: "text_editor_code_execution_create_result"`

            default: text_editor_code_execution_create_result

          - `is_file_update: boolean`

        - `TextEditorCodeExecutionStrReplaceResultBlock object`

          - `type: "text_editor_code_execution_str_replace_result"`

            default: text_editor_code_execution_str_replace_result

          - `lines: array of string or null`

          - `new_lines: number or null`

          - `new_start: number or null`

          - `old_lines: number or null`

          - `old_start: number or null`

      - `tool_use_id: string`

        pattern: ^srvtoolu_[a-zA-Z0-9_]+$

    - `ToolSearchToolResultBlock object`

      - `type: "tool_search_tool_result"`

        default: tool_search_tool_result

      - `content: ToolSearchToolResultErrorObject or ToolSearchToolSearchResultBlock`

        - `ToolSearchToolResultErrorObject object`

          - `type: "tool_search_tool_result_error"`

            default: tool_search_tool_result_error

          - `error_code: ToolSearchToolResultErrorCode`

            - `"invalid_tool_input"`

            - `"unavailable"`

            - `"too_many_requests"`

            - `"execution_time_exceeded"`

          - `error_message: string or null`

        - `ToolSearchToolSearchResultBlock object`

          - `type: "tool_search_tool_search_result"`

            default: tool_search_tool_search_result

          - `tool_references: array of ToolReferenceBlock`

            - `type: "tool_reference"`

              default: tool_reference

            - `tool_name: string`

              minLength: 1, maxLength: 256, pattern: ^[a-zA-Z0-9_-]{1,256}$

      - `tool_use_id: string`

        pattern: ^srvtoolu_[a-zA-Z0-9_]+$

    - `ContainerUploadBlock object`

      Response model for a file uploaded to the container.

      - `type: "container_upload"`

        default: container_upload

      - `file_id: string`

  - `index: number`

### Raw Content Block Stop Event

- `RawContentBlockStopEvent object`

  - `type: "content_block_stop"`

    default: content_block_stop

  - `index: number`

### Raw Message Delta Event

- `RawMessageDeltaEvent object`

  - `type: "message_delta"`

    default: message_delta

  - `delta: object`

    - `container: Container or null`

      Information about the container used in this request.

      This will be non-null if a container tool (e.g. code execution) was used.

      - `id: string`

        Identifier for the container used in this request

      - `expires_at: string`

        The time at which the container will expire.

        format: date-time

      - `skills: array of ContainerSkill or null`

        Skills loaded in the container

        - `type: "anthropic" or "custom"`

          Type of skill - either 'anthropic' (built-in) or 'custom' (user-defined)

          - `"anthropic"`

          - `"custom"`

        - `skill_id: string`

          Skill ID

          minLength: 1, maxLength: 64

        - `version: string`

          The resolved version: a skill version ID for custom skills.

          minLength: 1, maxLength: 64

    - `stop_details: RefusalStopDetails or null`

      Structured information about why model output stopped.

      This is `null` when the `stop_reason` has no additional detail to report.

      - `type: "refusal"`

        default: refusal

      - `category: "cyber" or "bio" or "frontier_llm" or 3 more or null`

        The policy category that triggered the refusal.

        `null` when the refusal doesn't map to a named category.

        - `"cyber"`

          The request could enable cyber harm, such as malware or exploit development. Benign cybersecurity work can also trigger this category.

        - `"bio"`

          The request could enable biological harm, such as dangerous lab methods. Beneficial life sciences work can also trigger this category.

        - `"frontier_llm"`

          The request may involve work that could speed up frontier AI development. Adjacent AI research work can also trigger this category.

        - `"reasoning_extraction"`

          The request asks the model to reproduce its internal reasoning in the response text. To get reasoning in a structured form instead, use [adaptive thinking](https://platform.claude.com/docs/en/build-with-claude/adaptive-thinking?sdk=http).

        - `"general_harms"`

          The request could be related to an area that was determined as harmful. Benign work might sometimes trigger this category.

        - `"cryptanalysis"`

          The request could help with research aimed at breaking widely used cryptography deployed in real-world systems, including legacy or deprecated schemes, or at solving the math problems that this cryptography relies on. Benign math and cybersecurity work can also trigger this category.

      - `explanation: string or null`

        Human-readable explanation of the refusal.

        This text is not guaranteed to be stable. `null` when no explanation is available for the category.

    - `stop_reason: StopReason or null`

      - `"end_turn"`

      - `"max_tokens"`

      - `"stop_sequence"`

      - `"tool_use"`

      - `"pause_turn"`

      - `"refusal"`

      - `"model_context_window_exceeded"`

      - `"schema_enforcement_failed"`

    - `stop_sequence: string or null`

  - `usage: MessageDeltaUsage`

    Billing and rate-limit usage.

    Anthropic's API bills and rate-limits by token counts, as tokens represent the underlying cost to our systems.

    Under the hood, the API transforms requests into a format suitable for the model. The model's output then goes through a parsing stage before becoming an API response. As a result, the token counts in `usage` will not match one-to-one with the exact visible content of an API request or response.

    For example, `output_tokens` will be non-zero, even for an empty string response from Claude.

    Total input tokens in a request is the summation of `input_tokens`, `cache_creation_input_tokens`, and `cache_read_input_tokens`.

    - `cache_creation_input_tokens: number or null`

      The cumulative number of input tokens used to create the cache entry.

      minimum: 0

    - `cache_read_input_tokens: number or null`

      The cumulative number of input tokens read from the cache.

      minimum: 0

    - `input_tokens: number or null`

      The cumulative number of input tokens which were used.

      minimum: 0

    - `output_tokens: number`

      The cumulative number of output tokens which were used.

    - `output_tokens_details: OutputTokensDetails or null`

      Breakdown of output tokens by category.

      `output_tokens` remains the inclusive, authoritative total used for billing.
      This object provides a read-only decomposition for observability — for example,
      how many of the billed output tokens were spent on internal reasoning that may
      have been summarized before being returned to you.

      - `thinking_tokens: number`

        Number of output tokens the model generated as internal reasoning, including
        the thinking-block delimiter tokens.

        Reflects the raw reasoning the model produced, not the (possibly shorter)
        summarized thinking text returned in the response body. It may differ from the model's exact
        generation count by a small number of tokens. Always ≤ `output_tokens`;
        `output_tokens - thinking_tokens` approximates the non-reasoning output.

        default: 0, minimum: 0

    - `server_tool_use: ServerToolUsage or null`

      The number of server tool requests.

      - `web_fetch_requests: number`

        The number of web fetch tool requests.

        default: 0, minimum: 0

      - `web_search_requests: number`

        The number of web search tool requests.

        default: 0, minimum: 0

### Raw Message Start Event

- `RawMessageStartEvent object`

  - `type: "message_start"`

    default: message_start

  - `message: Message`

    - `type: "message"`

      Object type.

      For Messages, this is always `"message"`.

      default: message

    - `id: string`

      Unique object identifier.

      The format and length of IDs may change over time.

    - `container: Container or null`

      Information about the container used in this request.

      This will be non-null if a container tool (e.g. code execution) was used.

      - `id: string`

        Identifier for the container used in this request

      - `expires_at: string`

        The time at which the container will expire.

        format: date-time

      - `skills: array of ContainerSkill or null`

        Skills loaded in the container

        - `type: "anthropic" or "custom"`

          Type of skill - either 'anthropic' (built-in) or 'custom' (user-defined)

          - `"anthropic"`

          - `"custom"`

        - `skill_id: string`

          Skill ID

          minLength: 1, maxLength: 64

        - `version: string`

          The resolved version: a skill version ID for custom skills.

          minLength: 1, maxLength: 64

    - `content: array of ContentBlock`

      Content generated by the model.

      This is an array of content blocks, each of which has a `type` that determines its shape.

      Example:

      ```json
      [{"type": "text", "text": "Hi, I'm Claude."}]
      ```

      If the request input `messages` ended with an `assistant` turn, then the response `content` will continue directly from that last turn. You can use this to constrain the model's output.

      For example, if the input `messages` were:

      ```json
      [
        {"role": "user", "content": "What's the Greek name for Sun? (A) Sol (B) Helios (C) Sun"},
        {"role": "assistant", "content": "The best answer is ("}
      ]
      ```

      Then the response `content` might be:

      ```json
      [{"type": "text", "text": "B)"}]
      ```

      - `TextBlock object`

        - `type: "text"`

          default: text

        - `citations: array of TextCitation or null`

          Citations supporting the text block.

          The type of citation returned will depend on the type of document being cited. Citing a PDF results in `page_location`, plain text results in `char_location`, and content document results in `content_block_location`.

          - `CitationCharLocation object`

            - `type: "char_location"`

              default: char_location

            - `cited_text: string`

            - `document_index: number`

              minimum: 0

            - `document_title: string or null`

            - `end_char_index: number`

            - `file_id: string or null`

            - `start_char_index: number`

              minimum: 0

          - `CitationPageLocation object`

            - `type: "page_location"`

              default: page_location

            - `cited_text: string`

            - `document_index: number`

              minimum: 0

            - `document_title: string or null`

            - `end_page_number: number`

            - `file_id: string or null`

            - `start_page_number: number`

              minimum: 1

          - `CitationContentBlockLocation object`

            - `type: "content_block_location"`

              default: content_block_location

            - `cited_text: string`

              The full text of the cited block range, concatenated.

              Always equals the contents of `content[start_block_index:end_block_index]` joined together. The text block is the minimal citable unit; this field is never a substring of a single block. Not counted toward output tokens, and not counted toward input tokens when sent back in subsequent turns.

            - `document_index: number`

              minimum: 0

            - `document_title: string or null`

            - `end_block_index: number`

              Exclusive 0-based end index of the cited block range in the source's `content` array.

              Always greater than `start_block_index`; a single-block citation has `end_block_index = start_block_index + 1`.

            - `file_id: string or null`

            - `start_block_index: number`

              0-based index of the first cited block in the source's `content` array.

              minimum: 0

          - `CitationsWebSearchResultLocation object`

            - `type: "web_search_result_location"`

              default: web_search_result_location

            - `cited_text: string`

            - `encrypted_index: string`

            - `title: string or null`

              maxLength: 512

            - `url: string`

          - `CitationsSearchResultLocation object`

            - `type: "search_result_location"`

              default: search_result_location

            - `cited_text: string`

              The full text of the cited block range, concatenated.

              Always equals the contents of `content[start_block_index:end_block_index]` joined together. The text block is the minimal citable unit; this field is never a substring of a single block. Not counted toward output tokens, and not counted toward input tokens when sent back in subsequent turns.

            - `end_block_index: number`

              Exclusive 0-based end index of the cited block range in the source's `content` array.

              Always greater than `start_block_index`; a single-block citation has `end_block_index = start_block_index + 1`.

            - `search_result_index: number`

              0-based index of the cited search result among all `search_result` content blocks in the request, in the order they appear across messages and tool results.

              Counted separately from `document_index`; server-side web search results are not included in this count.

              minimum: 0

            - `source: string`

            - `start_block_index: number`

              0-based index of the first cited block in the source's `content` array.

              minimum: 0

            - `title: string or null`

        - `text: string`

      - `ThinkingBlock object`

        - `type: "thinking"`

          default: thinking

        - `signature: string`

          A value used to verify that this thinking block was generated by Claude when it is passed back to the API.

          This is an opaque field and should not be interpreted or parsed. When passing thinking blocks back to the API (required when using tools with extended thinking), pass them back exactly as received, with this field intact.

          See [extended thinking](https://platform.claude.com/docs/en/build-with-claude/extended-thinking?sdk=http) for details.

        - `thinking: string`

          The text of Claude's thinking process for this block.

      - `RedactedThinkingBlock object`

        - `type: "redacted_thinking"`

          default: redacted_thinking

        - `data: string`

          The contents of this redacted thinking block, returned when portions of the model's thinking were safety-redacted. This field is opaque and encrypted, with no readable content.

          Pass `redacted_thinking` blocks back to the API unchanged when continuing a multi-turn conversation.

          See [extended thinking](https://platform.claude.com/docs/en/build-with-claude/extended-thinking?sdk=http#redacted-thinking-blocks) for details.

      - `ToolUseBlock object`

        - `type: "tool_use"`

          default: tool_use

        - `id: string`

          pattern: ^[a-zA-Z0-9_-]+$

        - `caller: DirectCaller or ServerToolCaller or ServerToolCaller20260120`

          default: {"type":"direct"}

          - `DirectCaller object`

            Tool invocation directly from the model.

            - `type: "direct"`

          - `ServerToolCaller object`

            Tool invocation generated by a server-side tool.

            - `type: "code_execution_20250825"`

            - `tool_id: string`

              pattern: ^srvtoolu_[a-zA-Z0-9_]+$

          - `ServerToolCaller20260120 object`

            - `type: "code_execution_20260120"`

            - `tool_id: string`

              pattern: ^srvtoolu_[a-zA-Z0-9_]+$

        - `input: map[unknown]`

        - `name: string`

          minLength: 1

        - `toolset_name: optional string or null`

          For a toolset member tool_use, the toolset family.

          minLength: 1, maxLength: 64, pattern: ^[a-zA-Z0-9_-]+$

      - `ServerToolUseBlock object`

        - `type: "server_tool_use"`

          default: server_tool_use

        - `id: string`

          pattern: ^srvtoolu_[a-zA-Z0-9_]+$

        - `caller: DirectCaller or ServerToolCaller or ServerToolCaller20260120`

          default: {"type":"direct"}

          - `DirectCaller object`

            Tool invocation directly from the model.

          - `ServerToolCaller object`

            Tool invocation generated by a server-side tool.

          - `ServerToolCaller20260120 object`

        - `input: map[unknown]`

        - `name: "web_search" or "web_fetch" or "code_execution" or 4 more`

          - `"web_search"`

          - `"web_fetch"`

          - `"code_execution"`

          - `"bash_code_execution"`

          - `"text_editor_code_execution"`

          - `"tool_search_tool_regex"`

          - `"tool_search_tool_bm25"`

      - `WebSearchToolResultBlock object`

        - `type: "web_search_tool_result"`

          default: web_search_tool_result

        - `caller: DirectCaller or ServerToolCaller or ServerToolCaller20260120`

          default: {"type":"direct"}

          - `DirectCaller object`

            Tool invocation directly from the model.

          - `ServerToolCaller object`

            Tool invocation generated by a server-side tool.

          - `ServerToolCaller20260120 object`

        - `content: WebSearchToolResultBlockContent`

          - `WebSearchToolResultErrorObject object`

            - `type: "web_search_tool_result_error"`

              default: web_search_tool_result_error

            - `error_code: WebSearchToolResultErrorCode`

              - `"invalid_tool_input"`

              - `"unavailable"`

              - `"max_uses_exceeded"`

              - `"too_many_requests"`

              - `"query_too_long"`

              - `"request_too_large"`

          - `array of WebSearchResultBlock`

            - `type: "web_search_result"`

              default: web_search_result

            - `encrypted_content: string`

            - `page_age: string or null`

            - `title: string`

            - `url: string`

        - `tool_use_id: string`

          pattern: ^srvtoolu_[a-zA-Z0-9_]+$

      - `WebFetchToolResultBlock object`

        - `type: "web_fetch_tool_result"`

          default: web_fetch_tool_result

        - `caller: DirectCaller or ServerToolCaller or ServerToolCaller20260120`

          default: {"type":"direct"}

          - `DirectCaller object`

            Tool invocation directly from the model.

          - `ServerToolCaller object`

            Tool invocation generated by a server-side tool.

          - `ServerToolCaller20260120 object`

        - `content: WebFetchToolResultErrorBlock or WebFetchBlock`

          - `WebFetchToolResultErrorBlock object`

            - `type: "web_fetch_tool_result_error"`

              default: web_fetch_tool_result_error

            - `error_code: WebFetchToolResultErrorCode`

              - `"invalid_tool_input"`

              - `"url_too_long"`

              - `"url_not_allowed"`

              - `"url_not_in_prior_context"`

              - `"url_not_accessible"`

              - `"unsupported_content_type"`

              - `"too_many_requests"`

              - `"max_uses_exceeded"`

              - `"unavailable"`

              - `"content_too_large"`

          - `WebFetchBlock object`

            - `type: "web_fetch_result"`

              default: web_fetch_result

            - `content: DocumentBlock`

              - `type: "document"`

                default: document

              - `citations: CitationsConfig or null`

                Citation configuration for the document

                - `enabled: boolean`

                  default: false

              - `source: Base64PDFSource or PlainTextSource`

                - `Base64PDFSource object`

                  - `type: "base64"`

                  - `data: string`

                    format: byte

                  - `media_type: "application/pdf"`

                - `PlainTextSource object`

                  - `type: "text"`

                  - `data: string`

                  - `media_type: "text/plain"`

              - `title: string or null`

                The title of the document

            - `retrieved_at: string or null`

              ISO 8601 timestamp when the content was retrieved

            - `url: string`

              Fetched content URL

        - `tool_use_id: string`

          pattern: ^srvtoolu_[a-zA-Z0-9_]+$

      - `CodeExecutionToolResultBlock object`

        - `type: "code_execution_tool_result"`

          default: code_execution_tool_result

        - `content: CodeExecutionToolResultBlockContent`

          - `CodeExecutionToolResultErrorObject object`

            - `type: "code_execution_tool_result_error"`

              default: code_execution_tool_result_error

            - `error_code: CodeExecutionToolResultErrorCode`

              - `"invalid_tool_input"`

              - `"unavailable"`

              - `"too_many_requests"`

              - `"execution_time_exceeded"`

          - `CodeExecutionResultBlock object`

            - `type: "code_execution_result"`

              default: code_execution_result

            - `content: array of CodeExecutionOutputBlock`

              - `type: "code_execution_output"`

                default: code_execution_output

              - `file_id: string`

            - `return_code: number`

            - `stderr: string`

            - `stdout: string`

          - `EncryptedCodeExecutionResultBlock object`

            The output and exit code of Python code that Claude ran with the code execution tool, with standard output in encrypted form.

            The API returns this block in place of `code_execution_result` when the code called the web search tool.

            See the [programmatic tool calling guide](https://platform.claude.com/docs/en/agents-and-tools/tool-use/programmatic-tool-calling?sdk=http) to learn more about programmatic tool calling.

            - `type: "encrypted_code_execution_result"`

              default: encrypted_code_execution_result

            - `content: array of CodeExecutionOutputBlock`

              - `type: "code_execution_output"`

                default: code_execution_output

              - `file_id: string`

            - `encrypted_stdout: string`

            - `return_code: number`

            - `stderr: string`

        - `tool_use_id: string`

          pattern: ^srvtoolu_[a-zA-Z0-9_]+$

      - `BashCodeExecutionToolResultBlock object`

        - `type: "bash_code_execution_tool_result"`

          default: bash_code_execution_tool_result

        - `content: BashCodeExecutionToolResultErrorObject or BashCodeExecutionResultBlock`

          - `BashCodeExecutionToolResultErrorObject object`

            - `type: "bash_code_execution_tool_result_error"`

              default: bash_code_execution_tool_result_error

            - `error_code: BashCodeExecutionToolResultErrorCode`

              - `"invalid_tool_input"`

              - `"unavailable"`

              - `"too_many_requests"`

              - `"execution_time_exceeded"`

              - `"output_file_too_large"`

          - `BashCodeExecutionResultBlock object`

            - `type: "bash_code_execution_result"`

              default: bash_code_execution_result

            - `content: array of BashCodeExecutionOutputBlock`

              - `type: "bash_code_execution_output"`

                default: bash_code_execution_output

              - `file_id: string`

            - `return_code: number`

            - `stderr: string`

            - `stdout: string`

        - `tool_use_id: string`

          pattern: ^srvtoolu_[a-zA-Z0-9_]+$

      - `TextEditorCodeExecutionToolResultBlock object`

        - `type: "text_editor_code_execution_tool_result"`

          default: text_editor_code_execution_tool_result

        - `content: TextEditorCodeExecutionToolResultErrorObject or TextEditorCodeExecutionViewResultBlock or TextEditorCodeExecutionCreateResultBlock or TextEditorCodeExecutionStrReplaceResultBlock`

          - `TextEditorCodeExecutionToolResultErrorObject object`

            - `type: "text_editor_code_execution_tool_result_error"`

              default: text_editor_code_execution_tool_result_error

            - `error_code: TextEditorCodeExecutionToolResultErrorCode`

              - `"invalid_tool_input"`

              - `"unavailable"`

              - `"too_many_requests"`

              - `"execution_time_exceeded"`

              - `"file_not_found"`

            - `error_message: string or null`

          - `TextEditorCodeExecutionViewResultBlock object`

            - `type: "text_editor_code_execution_view_result"`

              default: text_editor_code_execution_view_result

            - `content: string`

            - `file_type: "text" or "image" or "pdf"`

              - `"text"`

              - `"image"`

              - `"pdf"`

            - `num_lines: number or null`

            - `start_line: number or null`

            - `total_lines: number or null`

          - `TextEditorCodeExecutionCreateResultBlock object`

            - `type: "text_editor_code_execution_create_result"`

              default: text_editor_code_execution_create_result

            - `is_file_update: boolean`

          - `TextEditorCodeExecutionStrReplaceResultBlock object`

            - `type: "text_editor_code_execution_str_replace_result"`

              default: text_editor_code_execution_str_replace_result

            - `lines: array of string or null`

            - `new_lines: number or null`

            - `new_start: number or null`

            - `old_lines: number or null`

            - `old_start: number or null`

        - `tool_use_id: string`

          pattern: ^srvtoolu_[a-zA-Z0-9_]+$

      - `ToolSearchToolResultBlock object`

        - `type: "tool_search_tool_result"`

          default: tool_search_tool_result

        - `content: ToolSearchToolResultErrorObject or ToolSearchToolSearchResultBlock`

          - `ToolSearchToolResultErrorObject object`

            - `type: "tool_search_tool_result_error"`

              default: tool_search_tool_result_error

            - `error_code: ToolSearchToolResultErrorCode`

              - `"invalid_tool_input"`

              - `"unavailable"`

              - `"too_many_requests"`

              - `"execution_time_exceeded"`

            - `error_message: string or null`

          - `ToolSearchToolSearchResultBlock object`

            - `type: "tool_search_tool_search_result"`

              default: tool_search_tool_search_result

            - `tool_references: array of ToolReferenceBlock`

              - `type: "tool_reference"`

                default: tool_reference

              - `tool_name: string`

                minLength: 1, maxLength: 256, pattern: ^[a-zA-Z0-9_-]{1,256}$

        - `tool_use_id: string`

          pattern: ^srvtoolu_[a-zA-Z0-9_]+$

      - `ContainerUploadBlock object`

        Response model for a file uploaded to the container.

        - `type: "container_upload"`

          default: container_upload

        - `file_id: string`

    - `diagnostics: Diagnostics or null`

      Request-level diagnostics. `null` when the request did not supply `diagnostics`, or when it did and no prompt-cache divergence was detected.

      - `cache_miss_reason: CacheMissReason or null`

        Explains why the prompt cache could not fully reuse the prefix from the request identified by `diagnostics.previous_message_id`. `null` means diagnosis is still pending — the response was serialized before the background comparison completed.

        - `CacheMissModelChanged object`

          A `cache_miss_reason` for a request whose `model` or `speed` differs from the previous request's.

          See the [cache diagnostics guide](https://platform.claude.com/docs/en/build-with-claude/cache-diagnostics?sdk=http#cache-miss-reason-types) to learn what to change for each reason.

          - `type: "model_changed"`

            default: model_changed

          - `cache_missed_input_tokens: number`

            Approximate number of input tokens that would have been read from cache had the prefix matched the previous request.

        - `CacheMissSystemChanged object`

          A `cache_miss_reason` for a request whose `system` differs from the previous request's.

          See the [cache diagnostics guide](https://platform.claude.com/docs/en/build-with-claude/cache-diagnostics?sdk=http#cache-miss-reason-types) to learn what to change for each reason.

          - `type: "system_changed"`

            default: system_changed

          - `cache_missed_input_tokens: number`

            Approximate number of input tokens that would have been read from cache had the prefix matched the previous request.

        - `CacheMissToolsChanged object`

          A `cache_miss_reason` for a request whose `tools` differ from the previous request's, for example because tools were added, removed, or reordered.

          See the [cache diagnostics guide](https://platform.claude.com/docs/en/build-with-claude/cache-diagnostics?sdk=http#cache-miss-reason-types) to learn what to change for each reason.

          - `type: "tools_changed"`

            default: tools_changed

          - `cache_missed_input_tokens: number`

            Approximate number of input tokens that would have been read from cache had the prefix matched the previous request.

        - `CacheMissMessagesChanged object`

          A `cache_miss_reason` for a request whose `messages` differ from the previous request's in an earlier entry, instead of only having entries appended. The `model`, `system`, and `tools` match.

          See the [cache diagnostics guide](https://platform.claude.com/docs/en/build-with-claude/cache-diagnostics?sdk=http#cache-miss-reason-types) to learn what to change for each reason.

          - `type: "messages_changed"`

            default: messages_changed

          - `cache_missed_input_tokens: number`

            Approximate number of input tokens that would have been read from cache had the prefix matched the previous request.

        - `CacheMissPreviousMessageNotFound object`

          A `cache_miss_reason` for when the API doesn't have a stored record of the request that `diagnostics.previous_message_id` references.

          This doesn't mean that this request changed.

          See the [cache diagnostics guide](https://platform.claude.com/docs/en/build-with-claude/cache-diagnostics?sdk=http#cache-miss-reason-types) to learn what to change for each reason.

          - `type: "previous_message_not_found"`

            default: previous_message_not_found

        - `CacheMissUnavailable object`

          A `cache_miss_reason` for when the API can't give a diagnosis. The request itself was processed normally.

          This includes a request whose `model`, `system`, and `tools` match the previous request's but whose other prompt-affecting parameters, such as `thinking` or `tool_choice`, differ.

          See the [cache diagnostics guide](https://platform.claude.com/docs/en/build-with-claude/cache-diagnostics?sdk=http#cache-miss-reason-types) to learn what to change for each reason.

          - `type: "unavailable"`

            default: unavailable

    - `model: Model`

      The model that will complete your prompt.

      See [models](https://docs.anthropic.com/en/docs/models-overview) for additional details and options.

      - `"claude-opus-5-6"`

        Powerful intelligence for coding, knowledge work, and long-running agents

      - `"claude-sonnet-5-6"`

        Efficient model for coding and agents

      - `"claude-fable-5-2"`

        Built for the most ambitious work in coding, enterprise workflows, and the sciences

      - `"claude-mythos-5-2"`

        Built for the most demanding cybersecurity and life sciences research, available through verification programs

      - `"claude-haiku-5-5"`

        Fastest model for high-volume, real-time tasks

      - `"claude-sonnet-5-5"`

        Efficient model for coding and agents

      - `"claude-fable-5-1"`

        Frontier intelligence for ambitious tasks across coding, scientific discovery, and enterprise workflows

      - `"claude-opus-5-5"`

        Powerful intelligence for coding, knowledge work, and long-running agents

      - `"claude-mythos-5-1"`

        Our most capable model for cybersecurity and biology research, available through trusted access programs

      - `"claude-sonnet-5"`

        Efficient model for coding and agents

      - `"claude-fable-5"`

        Next generation of intelligence for the hardest knowledge work and coding problems

      - `"claude-mythos-5"`

        Most capable model for cybersecurity and biology research

      - `"claude-opus-5"`

        Powerful intelligence for long-running agents and coding

      - `"claude-opus-4-8"`

        Powerful intelligence for long-running agents and coding

      - `"claude-opus-4-7"`

        Powerful intelligence for long-running agents and coding

      - `"claude-opus-4-6"`

        Powerful intelligence for long-running agents and coding

      - `"claude-sonnet-4-6"`

        Best combination of speed and intelligence

      - `"claude-haiku-4-5"`

      - `"claude-haiku-4-5-20251001"`

      - `"claude-opus-4-5"`

        **Deprecated**: Will reach end-of-life on January 22, 2027. Please migrate to claude-opus-5-5. Visit https://docs.anthropic.com/en/docs/resources/model-deprecations for more information.

        Powerful intelligence for long-running agents and coding

      - `"claude-opus-4-5-20251101"`

        **Deprecated**: Will reach end-of-life on January 22, 2027. Please migrate to claude-opus-5-5. Visit https://docs.anthropic.com/en/docs/resources/model-deprecations for more information.

        Powerful intelligence for long-running agents and coding

      - `string`

    - `role: "assistant"`

      Conversational role of the generated message.

      This will always be `"assistant"`.

      default: assistant

    - `stop_details: RefusalStopDetails or null`

      Structured information about why model output stopped.

      This is `null` when the `stop_reason` has no additional detail to report.

      - `type: "refusal"`

        default: refusal

      - `category: "cyber" or "bio" or "frontier_llm" or 3 more or null`

        The policy category that triggered the refusal.

        `null` when the refusal doesn't map to a named category.

        - `"cyber"`

          The request could enable cyber harm, such as malware or exploit development. Benign cybersecurity work can also trigger this category.

        - `"bio"`

          The request could enable biological harm, such as dangerous lab methods. Beneficial life sciences work can also trigger this category.

        - `"frontier_llm"`

          The request may involve work that could speed up frontier AI development. Adjacent AI research work can also trigger this category.

        - `"reasoning_extraction"`

          The request asks the model to reproduce its internal reasoning in the response text. To get reasoning in a structured form instead, use [adaptive thinking](https://platform.claude.com/docs/en/build-with-claude/adaptive-thinking?sdk=http).

        - `"general_harms"`

          The request could be related to an area that was determined as harmful. Benign work might sometimes trigger this category.

        - `"cryptanalysis"`

          The request could help with research aimed at breaking widely used cryptography deployed in real-world systems, including legacy or deprecated schemes, or at solving the math problems that this cryptography relies on. Benign math and cybersecurity work can also trigger this category.

      - `explanation: string or null`

        Human-readable explanation of the refusal.

        This text is not guaranteed to be stable. `null` when no explanation is available for the category.

    - `stop_reason: StopReason or null`

      The reason the response stopped.

      Possible values:

      * `"end_turn"`: The model reached a natural stopping point.
      * `"max_tokens"`: The response reached your `max_tokens` limit or the model's maximum.
      * `"stop_sequence"`: The model generated one of your `stop_sequences`.
      * `"tool_use"`: The model called one or more tools.
      * `"pause_turn"`: The API paused a long-running turn. To continue, send the response back as-is in another request.
      * `"refusal"`: Streaming classifiers intervened to handle a possible policy violation.
      * `"model_context_window_exceeded"`: The model reached its context window limit.
      * `"schema_enforcement_failed"`: The model's output didn't match the schema of your output format or strict tool. Discard the response, and don't run its tool calls.

      This value is null only in the `message_start` event of a streaming response.

      - `"end_turn"`

      - `"max_tokens"`

      - `"stop_sequence"`

      - `"tool_use"`

      - `"pause_turn"`

      - `"refusal"`

      - `"model_context_window_exceeded"`

      - `"schema_enforcement_failed"`

    - `stop_sequence: string or null`

      Which custom stop sequence was generated, if any.

      This value will be a non-null string if one of your custom stop sequences was generated.

    - `usage: Usage`

      Billing and rate-limit usage.

      Anthropic's API bills and rate-limits by token counts, as tokens represent the underlying cost to our systems.

      Under the hood, the API transforms requests into a format suitable for the model. The model's output then goes through a parsing stage before becoming an API response. As a result, the token counts in `usage` will not match one-to-one with the exact visible content of an API request or response.

      For example, `output_tokens` will be non-zero, even for an empty string response from Claude.

      Total input tokens in a request is the summation of `input_tokens`, `cache_creation_input_tokens`, and `cache_read_input_tokens`.

      - `cache_creation: CacheCreation or null`

        Breakdown of cached tokens by TTL

        - `ephemeral_1h_input_tokens: number`

          The number of input tokens used to create the 1 hour cache entry.

          default: 0, minimum: 0

        - `ephemeral_5m_input_tokens: number`

          The number of input tokens used to create the 5 minute cache entry.

          default: 0, minimum: 0

      - `cache_creation_input_tokens: number or null`

        The number of input tokens used to create the cache entry.

        minimum: 0

      - `cache_read_input_tokens: number or null`

        The number of input tokens read from the cache.

        minimum: 0

      - `inference_geo: string or null`

        The geographic region where inference was performed for this request.

      - `input_tokens: number`

        The number of input tokens which were used.

        minimum: 0

      - `output_tokens: number`

        The number of output tokens which were used.

        minimum: 0

      - `output_tokens_details: OutputTokensDetails or null`

        Breakdown of output tokens by category.

        `output_tokens` remains the inclusive, authoritative total used for billing.
        This object provides a read-only decomposition for observability — for example,
        how many of the billed output tokens were spent on internal reasoning that may
        have been summarized before being returned to you.

        - `thinking_tokens: number`

          Number of output tokens the model generated as internal reasoning, including
          the thinking-block delimiter tokens.

          Reflects the raw reasoning the model produced, not the (possibly shorter)
          summarized thinking text returned in the response body. It may differ from the model's exact
          generation count by a small number of tokens. Always ≤ `output_tokens`;
          `output_tokens - thinking_tokens` approximates the non-reasoning output.

          default: 0, minimum: 0

      - `server_tool_use: ServerToolUsage or null`

        The number of server tool requests.

        - `web_fetch_requests: number`

          The number of web fetch tool requests.

          default: 0, minimum: 0

        - `web_search_requests: number`

          The number of web search tool requests.

          default: 0, minimum: 0

      - `service_tier: "standard" or "priority" or "batch" or null`

        If the request used the priority, standard, or batch tier.

        - `"standard"`

        - `"priority"`

        - `"batch"`

      - `speed: "standard" or "fast" or null`

        The inference speed mode used for this request.

        - `"standard"`

        - `"fast"`

### Raw Message Stop Event

- `RawMessageStopEvent object`

  - `type: "message_stop"`

    default: message_stop

### Raw Message Stream Event

- `RawMessageStreamEvent = RawMessageStartEvent or RawMessageDeltaEvent or RawMessageStopEvent or 3 more`

  - `RawMessageStartEvent object`

    - `type: "message_start"`

      default: message_start

    - `message: Message`

      - `type: "message"`

        Object type.

        For Messages, this is always `"message"`.

        default: message

      - `id: string`

        Unique object identifier.

        The format and length of IDs may change over time.

      - `container: Container or null`

        Information about the container used in this request.

        This will be non-null if a container tool (e.g. code execution) was used.

        - `id: string`

          Identifier for the container used in this request

        - `expires_at: string`

          The time at which the container will expire.

          format: date-time

        - `skills: array of ContainerSkill or null`

          Skills loaded in the container

          - `type: "anthropic" or "custom"`

            Type of skill - either 'anthropic' (built-in) or 'custom' (user-defined)

            - `"anthropic"`

            - `"custom"`

          - `skill_id: string`

            Skill ID

            minLength: 1, maxLength: 64

          - `version: string`

            The resolved version: a skill version ID for custom skills.

            minLength: 1, maxLength: 64

      - `content: array of ContentBlock`

        Content generated by the model.

        This is an array of content blocks, each of which has a `type` that determines its shape.

        Example:

        ```json
        [{"type": "text", "text": "Hi, I'm Claude."}]
        ```

        If the request input `messages` ended with an `assistant` turn, then the response `content` will continue directly from that last turn. You can use this to constrain the model's output.

        For example, if the input `messages` were:

        ```json
        [
          {"role": "user", "content": "What's the Greek name for Sun? (A) Sol (B) Helios (C) Sun"},
          {"role": "assistant", "content": "The best answer is ("}
        ]
        ```

        Then the response `content` might be:

        ```json
        [{"type": "text", "text": "B)"}]
        ```

        - `TextBlock object`

          - `type: "text"`

            default: text

          - `citations: array of TextCitation or null`

            Citations supporting the text block.

            The type of citation returned will depend on the type of document being cited. Citing a PDF results in `page_location`, plain text results in `char_location`, and content document results in `content_block_location`.

            - `CitationCharLocation object`

              - `type: "char_location"`

                default: char_location

              - `cited_text: string`

              - `document_index: number`

                minimum: 0

              - `document_title: string or null`

              - `end_char_index: number`

              - `file_id: string or null`

              - `start_char_index: number`

                minimum: 0

            - `CitationPageLocation object`

              - `type: "page_location"`

                default: page_location

              - `cited_text: string`

              - `document_index: number`

                minimum: 0

              - `document_title: string or null`

              - `end_page_number: number`

              - `file_id: string or null`

              - `start_page_number: number`

                minimum: 1

            - `CitationContentBlockLocation object`

              - `type: "content_block_location"`

                default: content_block_location

              - `cited_text: string`

                The full text of the cited block range, concatenated.

                Always equals the contents of `content[start_block_index:end_block_index]` joined together. The text block is the minimal citable unit; this field is never a substring of a single block. Not counted toward output tokens, and not counted toward input tokens when sent back in subsequent turns.

              - `document_index: number`

                minimum: 0

              - `document_title: string or null`

              - `end_block_index: number`

                Exclusive 0-based end index of the cited block range in the source's `content` array.

                Always greater than `start_block_index`; a single-block citation has `end_block_index = start_block_index + 1`.

              - `file_id: string or null`

              - `start_block_index: number`

                0-based index of the first cited block in the source's `content` array.

                minimum: 0

            - `CitationsWebSearchResultLocation object`

              - `type: "web_search_result_location"`

                default: web_search_result_location

              - `cited_text: string`

              - `encrypted_index: string`

              - `title: string or null`

                maxLength: 512

              - `url: string`

            - `CitationsSearchResultLocation object`

              - `type: "search_result_location"`

                default: search_result_location

              - `cited_text: string`

                The full text of the cited block range, concatenated.

                Always equals the contents of `content[start_block_index:end_block_index]` joined together. The text block is the minimal citable unit; this field is never a substring of a single block. Not counted toward output tokens, and not counted toward input tokens when sent back in subsequent turns.

              - `end_block_index: number`

                Exclusive 0-based end index of the cited block range in the source's `content` array.

                Always greater than `start_block_index`; a single-block citation has `end_block_index = start_block_index + 1`.

              - `search_result_index: number`

                0-based index of the cited search result among all `search_result` content blocks in the request, in the order they appear across messages and tool results.

                Counted separately from `document_index`; server-side web search results are not included in this count.

                minimum: 0

              - `source: string`

              - `start_block_index: number`

                0-based index of the first cited block in the source's `content` array.

                minimum: 0

              - `title: string or null`

          - `text: string`

        - `ThinkingBlock object`

          - `type: "thinking"`

            default: thinking

          - `signature: string`

            A value used to verify that this thinking block was generated by Claude when it is passed back to the API.

            This is an opaque field and should not be interpreted or parsed. When passing thinking blocks back to the API (required when using tools with extended thinking), pass them back exactly as received, with this field intact.

            See [extended thinking](https://platform.claude.com/docs/en/build-with-claude/extended-thinking?sdk=http) for details.

          - `thinking: string`

            The text of Claude's thinking process for this block.

        - `RedactedThinkingBlock object`

          - `type: "redacted_thinking"`

            default: redacted_thinking

          - `data: string`

            The contents of this redacted thinking block, returned when portions of the model's thinking were safety-redacted. This field is opaque and encrypted, with no readable content.

            Pass `redacted_thinking` blocks back to the API unchanged when continuing a multi-turn conversation.

            See [extended thinking](https://platform.claude.com/docs/en/build-with-claude/extended-thinking?sdk=http#redacted-thinking-blocks) for details.

        - `ToolUseBlock object`

          - `type: "tool_use"`

            default: tool_use

          - `id: string`

            pattern: ^[a-zA-Z0-9_-]+$

          - `caller: DirectCaller or ServerToolCaller or ServerToolCaller20260120`

            default: {"type":"direct"}

            - `DirectCaller object`

              Tool invocation directly from the model.

              - `type: "direct"`

            - `ServerToolCaller object`

              Tool invocation generated by a server-side tool.

              - `type: "code_execution_20250825"`

              - `tool_id: string`

                pattern: ^srvtoolu_[a-zA-Z0-9_]+$

            - `ServerToolCaller20260120 object`

              - `type: "code_execution_20260120"`

              - `tool_id: string`

                pattern: ^srvtoolu_[a-zA-Z0-9_]+$

          - `input: map[unknown]`

          - `name: string`

            minLength: 1

          - `toolset_name: optional string or null`

            For a toolset member tool_use, the toolset family.

            minLength: 1, maxLength: 64, pattern: ^[a-zA-Z0-9_-]+$

        - `ServerToolUseBlock object`

          - `type: "server_tool_use"`

            default: server_tool_use

          - `id: string`

            pattern: ^srvtoolu_[a-zA-Z0-9_]+$

          - `caller: DirectCaller or ServerToolCaller or ServerToolCaller20260120`

            default: {"type":"direct"}

            - `DirectCaller object`

              Tool invocation directly from the model.

            - `ServerToolCaller object`

              Tool invocation generated by a server-side tool.

            - `ServerToolCaller20260120 object`

          - `input: map[unknown]`

          - `name: "web_search" or "web_fetch" or "code_execution" or 4 more`

            - `"web_search"`

            - `"web_fetch"`

            - `"code_execution"`

            - `"bash_code_execution"`

            - `"text_editor_code_execution"`

            - `"tool_search_tool_regex"`

            - `"tool_search_tool_bm25"`

        - `WebSearchToolResultBlock object`

          - `type: "web_search_tool_result"`

            default: web_search_tool_result

          - `caller: DirectCaller or ServerToolCaller or ServerToolCaller20260120`

            default: {"type":"direct"}

            - `DirectCaller object`

              Tool invocation directly from the model.

            - `ServerToolCaller object`

              Tool invocation generated by a server-side tool.

            - `ServerToolCaller20260120 object`

          - `content: WebSearchToolResultBlockContent`

            - `WebSearchToolResultErrorObject object`

              - `type: "web_search_tool_result_error"`

                default: web_search_tool_result_error

              - `error_code: WebSearchToolResultErrorCode`

                - `"invalid_tool_input"`

                - `"unavailable"`

                - `"max_uses_exceeded"`

                - `"too_many_requests"`

                - `"query_too_long"`

                - `"request_too_large"`

            - `array of WebSearchResultBlock`

              - `type: "web_search_result"`

                default: web_search_result

              - `encrypted_content: string`

              - `page_age: string or null`

              - `title: string`

              - `url: string`

          - `tool_use_id: string`

            pattern: ^srvtoolu_[a-zA-Z0-9_]+$

        - `WebFetchToolResultBlock object`

          - `type: "web_fetch_tool_result"`

            default: web_fetch_tool_result

          - `caller: DirectCaller or ServerToolCaller or ServerToolCaller20260120`

            default: {"type":"direct"}

            - `DirectCaller object`

              Tool invocation directly from the model.

            - `ServerToolCaller object`

              Tool invocation generated by a server-side tool.

            - `ServerToolCaller20260120 object`

          - `content: WebFetchToolResultErrorBlock or WebFetchBlock`

            - `WebFetchToolResultErrorBlock object`

              - `type: "web_fetch_tool_result_error"`

                default: web_fetch_tool_result_error

              - `error_code: WebFetchToolResultErrorCode`

                - `"invalid_tool_input"`

                - `"url_too_long"`

                - `"url_not_allowed"`

                - `"url_not_in_prior_context"`

                - `"url_not_accessible"`

                - `"unsupported_content_type"`

                - `"too_many_requests"`

                - `"max_uses_exceeded"`

                - `"unavailable"`

                - `"content_too_large"`

            - `WebFetchBlock object`

              - `type: "web_fetch_result"`

                default: web_fetch_result

              - `content: DocumentBlock`

                - `type: "document"`

                  default: document

                - `citations: CitationsConfig or null`

                  Citation configuration for the document

                  - `enabled: boolean`

                    default: false

                - `source: Base64PDFSource or PlainTextSource`

                  - `Base64PDFSource object`

                    - `type: "base64"`

                    - `data: string`

                      format: byte

                    - `media_type: "application/pdf"`

                  - `PlainTextSource object`

                    - `type: "text"`

                    - `data: string`

                    - `media_type: "text/plain"`

                - `title: string or null`

                  The title of the document

              - `retrieved_at: string or null`

                ISO 8601 timestamp when the content was retrieved

              - `url: string`

                Fetched content URL

          - `tool_use_id: string`

            pattern: ^srvtoolu_[a-zA-Z0-9_]+$

        - `CodeExecutionToolResultBlock object`

          - `type: "code_execution_tool_result"`

            default: code_execution_tool_result

          - `content: CodeExecutionToolResultBlockContent`

            - `CodeExecutionToolResultErrorObject object`

              - `type: "code_execution_tool_result_error"`

                default: code_execution_tool_result_error

              - `error_code: CodeExecutionToolResultErrorCode`

                - `"invalid_tool_input"`

                - `"unavailable"`

                - `"too_many_requests"`

                - `"execution_time_exceeded"`

            - `CodeExecutionResultBlock object`

              - `type: "code_execution_result"`

                default: code_execution_result

              - `content: array of CodeExecutionOutputBlock`

                - `type: "code_execution_output"`

                  default: code_execution_output

                - `file_id: string`

              - `return_code: number`

              - `stderr: string`

              - `stdout: string`

            - `EncryptedCodeExecutionResultBlock object`

              The output and exit code of Python code that Claude ran with the code execution tool, with standard output in encrypted form.

              The API returns this block in place of `code_execution_result` when the code called the web search tool.

              See the [programmatic tool calling guide](https://platform.claude.com/docs/en/agents-and-tools/tool-use/programmatic-tool-calling?sdk=http) to learn more about programmatic tool calling.

              - `type: "encrypted_code_execution_result"`

                default: encrypted_code_execution_result

              - `content: array of CodeExecutionOutputBlock`

                - `type: "code_execution_output"`

                  default: code_execution_output

                - `file_id: string`

              - `encrypted_stdout: string`

              - `return_code: number`

              - `stderr: string`

          - `tool_use_id: string`

            pattern: ^srvtoolu_[a-zA-Z0-9_]+$

        - `BashCodeExecutionToolResultBlock object`

          - `type: "bash_code_execution_tool_result"`

            default: bash_code_execution_tool_result

          - `content: BashCodeExecutionToolResultErrorObject or BashCodeExecutionResultBlock`

            - `BashCodeExecutionToolResultErrorObject object`

              - `type: "bash_code_execution_tool_result_error"`

                default: bash_code_execution_tool_result_error

              - `error_code: BashCodeExecutionToolResultErrorCode`

                - `"invalid_tool_input"`

                - `"unavailable"`

                - `"too_many_requests"`

                - `"execution_time_exceeded"`

                - `"output_file_too_large"`

            - `BashCodeExecutionResultBlock object`

              - `type: "bash_code_execution_result"`

                default: bash_code_execution_result

              - `content: array of BashCodeExecutionOutputBlock`

                - `type: "bash_code_execution_output"`

                  default: bash_code_execution_output

                - `file_id: string`

              - `return_code: number`

              - `stderr: string`

              - `stdout: string`

          - `tool_use_id: string`

            pattern: ^srvtoolu_[a-zA-Z0-9_]+$

        - `TextEditorCodeExecutionToolResultBlock object`

          - `type: "text_editor_code_execution_tool_result"`

            default: text_editor_code_execution_tool_result

          - `content: TextEditorCodeExecutionToolResultErrorObject or TextEditorCodeExecutionViewResultBlock or TextEditorCodeExecutionCreateResultBlock or TextEditorCodeExecutionStrReplaceResultBlock`

            - `TextEditorCodeExecutionToolResultErrorObject object`

              - `type: "text_editor_code_execution_tool_result_error"`

                default: text_editor_code_execution_tool_result_error

              - `error_code: TextEditorCodeExecutionToolResultErrorCode`

                - `"invalid_tool_input"`

                - `"unavailable"`

                - `"too_many_requests"`

                - `"execution_time_exceeded"`

                - `"file_not_found"`

              - `error_message: string or null`

            - `TextEditorCodeExecutionViewResultBlock object`

              - `type: "text_editor_code_execution_view_result"`

                default: text_editor_code_execution_view_result

              - `content: string`

              - `file_type: "text" or "image" or "pdf"`

                - `"text"`

                - `"image"`

                - `"pdf"`

              - `num_lines: number or null`

              - `start_line: number or null`

              - `total_lines: number or null`

            - `TextEditorCodeExecutionCreateResultBlock object`

              - `type: "text_editor_code_execution_create_result"`

                default: text_editor_code_execution_create_result

              - `is_file_update: boolean`

            - `TextEditorCodeExecutionStrReplaceResultBlock object`

              - `type: "text_editor_code_execution_str_replace_result"`

                default: text_editor_code_execution_str_replace_result

              - `lines: array of string or null`

              - `new_lines: number or null`

              - `new_start: number or null`

              - `old_lines: number or null`

              - `old_start: number or null`

          - `tool_use_id: string`

            pattern: ^srvtoolu_[a-zA-Z0-9_]+$

        - `ToolSearchToolResultBlock object`

          - `type: "tool_search_tool_result"`

            default: tool_search_tool_result

          - `content: ToolSearchToolResultErrorObject or ToolSearchToolSearchResultBlock`

            - `ToolSearchToolResultErrorObject object`

              - `type: "tool_search_tool_result_error"`

                default: tool_search_tool_result_error

              - `error_code: ToolSearchToolResultErrorCode`

                - `"invalid_tool_input"`

                - `"unavailable"`

                - `"too_many_requests"`

                - `"execution_time_exceeded"`

              - `error_message: string or null`

            - `ToolSearchToolSearchResultBlock object`

              - `type: "tool_search_tool_search_result"`

                default: tool_search_tool_search_result

              - `tool_references: array of ToolReferenceBlock`

                - `type: "tool_reference"`

                  default: tool_reference

                - `tool_name: string`

                  minLength: 1, maxLength: 256, pattern: ^[a-zA-Z0-9_-]{1,256}$

          - `tool_use_id: string`

            pattern: ^srvtoolu_[a-zA-Z0-9_]+$

        - `ContainerUploadBlock object`

          Response model for a file uploaded to the container.

          - `type: "container_upload"`

            default: container_upload

          - `file_id: string`

      - `diagnostics: Diagnostics or null`

        Request-level diagnostics. `null` when the request did not supply `diagnostics`, or when it did and no prompt-cache divergence was detected.

        - `cache_miss_reason: CacheMissReason or null`

          Explains why the prompt cache could not fully reuse the prefix from the request identified by `diagnostics.previous_message_id`. `null` means diagnosis is still pending — the response was serialized before the background comparison completed.

          - `CacheMissModelChanged object`

            A `cache_miss_reason` for a request whose `model` or `speed` differs from the previous request's.

            See the [cache diagnostics guide](https://platform.claude.com/docs/en/build-with-claude/cache-diagnostics?sdk=http#cache-miss-reason-types) to learn what to change for each reason.

            - `type: "model_changed"`

              default: model_changed

            - `cache_missed_input_tokens: number`

              Approximate number of input tokens that would have been read from cache had the prefix matched the previous request.

          - `CacheMissSystemChanged object`

            A `cache_miss_reason` for a request whose `system` differs from the previous request's.

            See the [cache diagnostics guide](https://platform.claude.com/docs/en/build-with-claude/cache-diagnostics?sdk=http#cache-miss-reason-types) to learn what to change for each reason.

            - `type: "system_changed"`

              default: system_changed

            - `cache_missed_input_tokens: number`

              Approximate number of input tokens that would have been read from cache had the prefix matched the previous request.

          - `CacheMissToolsChanged object`

            A `cache_miss_reason` for a request whose `tools` differ from the previous request's, for example because tools were added, removed, or reordered.

            See the [cache diagnostics guide](https://platform.claude.com/docs/en/build-with-claude/cache-diagnostics?sdk=http#cache-miss-reason-types) to learn what to change for each reason.

            - `type: "tools_changed"`

              default: tools_changed

            - `cache_missed_input_tokens: number`

              Approximate number of input tokens that would have been read from cache had the prefix matched the previous request.

          - `CacheMissMessagesChanged object`

            A `cache_miss_reason` for a request whose `messages` differ from the previous request's in an earlier entry, instead of only having entries appended. The `model`, `system`, and `tools` match.

            See the [cache diagnostics guide](https://platform.claude.com/docs/en/build-with-claude/cache-diagnostics?sdk=http#cache-miss-reason-types) to learn what to change for each reason.

            - `type: "messages_changed"`

              default: messages_changed

            - `cache_missed_input_tokens: number`

              Approximate number of input tokens that would have been read from cache had the prefix matched the previous request.

          - `CacheMissPreviousMessageNotFound object`

            A `cache_miss_reason` for when the API doesn't have a stored record of the request that `diagnostics.previous_message_id` references.

            This doesn't mean that this request changed.

            See the [cache diagnostics guide](https://platform.claude.com/docs/en/build-with-claude/cache-diagnostics?sdk=http#cache-miss-reason-types) to learn what to change for each reason.

            - `type: "previous_message_not_found"`

              default: previous_message_not_found

          - `CacheMissUnavailable object`

            A `cache_miss_reason` for when the API can't give a diagnosis. The request itself was processed normally.

            This includes a request whose `model`, `system`, and `tools` match the previous request's but whose other prompt-affecting parameters, such as `thinking` or `tool_choice`, differ.

            See the [cache diagnostics guide](https://platform.claude.com/docs/en/build-with-claude/cache-diagnostics?sdk=http#cache-miss-reason-types) to learn what to change for each reason.

            - `type: "unavailable"`

              default: unavailable

      - `model: Model`

        The model that will complete your prompt.

        See [models](https://docs.anthropic.com/en/docs/models-overview) for additional details and options.

        - `"claude-opus-5-6"`

          Powerful intelligence for coding, knowledge work, and long-running agents

        - `"claude-sonnet-5-6"`

          Efficient model for coding and agents

        - `"claude-fable-5-2"`

          Built for the most ambitious work in coding, enterprise workflows, and the sciences

        - `"claude-mythos-5-2"`

          Built for the most demanding cybersecurity and life sciences research, available through verification programs

        - `"claude-haiku-5-5"`

          Fastest model for high-volume, real-time tasks

        - `"claude-sonnet-5-5"`

          Efficient model for coding and agents

        - `"claude-fable-5-1"`

          Frontier intelligence for ambitious tasks across coding, scientific discovery, and enterprise workflows

        - `"claude-opus-5-5"`

          Powerful intelligence for coding, knowledge work, and long-running agents

        - `"claude-mythos-5-1"`

          Our most capable model for cybersecurity and biology research, available through trusted access programs

        - `"claude-sonnet-5"`

          Efficient model for coding and agents

        - `"claude-fable-5"`

          Next generation of intelligence for the hardest knowledge work and coding problems

        - `"claude-mythos-5"`

          Most capable model for cybersecurity and biology research

        - `"claude-opus-5"`

          Powerful intelligence for long-running agents and coding

        - `"claude-opus-4-8"`

          Powerful intelligence for long-running agents and coding

        - `"claude-opus-4-7"`

          Powerful intelligence for long-running agents and coding

        - `"claude-opus-4-6"`

          Powerful intelligence for long-running agents and coding

        - `"claude-sonnet-4-6"`

          Best combination of speed and intelligence

        - `"claude-haiku-4-5"`

        - `"claude-haiku-4-5-20251001"`

        - `"claude-opus-4-5"`

          **Deprecated**: Will reach end-of-life on January 22, 2027. Please migrate to claude-opus-5-5. Visit https://docs.anthropic.com/en/docs/resources/model-deprecations for more information.

          Powerful intelligence for long-running agents and coding

        - `"claude-opus-4-5-20251101"`

          **Deprecated**: Will reach end-of-life on January 22, 2027. Please migrate to claude-opus-5-5. Visit https://docs.anthropic.com/en/docs/resources/model-deprecations for more information.

          Powerful intelligence for long-running agents and coding

        - `string`

      - `role: "assistant"`

        Conversational role of the generated message.

        This will always be `"assistant"`.

        default: assistant

      - `stop_details: RefusalStopDetails or null`

        Structured information about why model output stopped.

        This is `null` when the `stop_reason` has no additional detail to report.

        - `type: "refusal"`

          default: refusal

        - `category: "cyber" or "bio" or "frontier_llm" or 3 more or null`

          The policy category that triggered the refusal.

          `null` when the refusal doesn't map to a named category.

          - `"cyber"`

            The request could enable cyber harm, such as malware or exploit development. Benign cybersecurity work can also trigger this category.

          - `"bio"`

            The request could enable biological harm, such as dangerous lab methods. Beneficial life sciences work can also trigger this category.

          - `"frontier_llm"`

            The request may involve work that could speed up frontier AI development. Adjacent AI research work can also trigger this category.

          - `"reasoning_extraction"`

            The request asks the model to reproduce its internal reasoning in the response text. To get reasoning in a structured form instead, use [adaptive thinking](https://platform.claude.com/docs/en/build-with-claude/adaptive-thinking?sdk=http).

          - `"general_harms"`

            The request could be related to an area that was determined as harmful. Benign work might sometimes trigger this category.

          - `"cryptanalysis"`

            The request could help with research aimed at breaking widely used cryptography deployed in real-world systems, including legacy or deprecated schemes, or at solving the math problems that this cryptography relies on. Benign math and cybersecurity work can also trigger this category.

        - `explanation: string or null`

          Human-readable explanation of the refusal.

          This text is not guaranteed to be stable. `null` when no explanation is available for the category.

      - `stop_reason: StopReason or null`

        The reason the response stopped.

        Possible values:

        * `"end_turn"`: The model reached a natural stopping point.
        * `"max_tokens"`: The response reached your `max_tokens` limit or the model's maximum.
        * `"stop_sequence"`: The model generated one of your `stop_sequences`.
        * `"tool_use"`: The model called one or more tools.
        * `"pause_turn"`: The API paused a long-running turn. To continue, send the response back as-is in another request.
        * `"refusal"`: Streaming classifiers intervened to handle a possible policy violation.
        * `"model_context_window_exceeded"`: The model reached its context window limit.
        * `"schema_enforcement_failed"`: The model's output didn't match the schema of your output format or strict tool. Discard the response, and don't run its tool calls.

        This value is null only in the `message_start` event of a streaming response.

        - `"end_turn"`

        - `"max_tokens"`

        - `"stop_sequence"`

        - `"tool_use"`

        - `"pause_turn"`

        - `"refusal"`

        - `"model_context_window_exceeded"`

        - `"schema_enforcement_failed"`

      - `stop_sequence: string or null`

        Which custom stop sequence was generated, if any.

        This value will be a non-null string if one of your custom stop sequences was generated.

      - `usage: Usage`

        Billing and rate-limit usage.

        Anthropic's API bills and rate-limits by token counts, as tokens represent the underlying cost to our systems.

        Under the hood, the API transforms requests into a format suitable for the model. The model's output then goes through a parsing stage before becoming an API response. As a result, the token counts in `usage` will not match one-to-one with the exact visible content of an API request or response.

        For example, `output_tokens` will be non-zero, even for an empty string response from Claude.

        Total input tokens in a request is the summation of `input_tokens`, `cache_creation_input_tokens`, and `cache_read_input_tokens`.

        - `cache_creation: CacheCreation or null`

          Breakdown of cached tokens by TTL

          - `ephemeral_1h_input_tokens: number`

            The number of input tokens used to create the 1 hour cache entry.

            default: 0, minimum: 0

          - `ephemeral_5m_input_tokens: number`

            The number of input tokens used to create the 5 minute cache entry.

            default: 0, minimum: 0

        - `cache_creation_input_tokens: number or null`

          The number of input tokens used to create the cache entry.

          minimum: 0

        - `cache_read_input_tokens: number or null`

          The number of input tokens read from the cache.

          minimum: 0

        - `inference_geo: string or null`

          The geographic region where inference was performed for this request.

        - `input_tokens: number`

          The number of input tokens which were used.

          minimum: 0

        - `output_tokens: number`

          The number of output tokens which were used.

          minimum: 0

        - `output_tokens_details: OutputTokensDetails or null`

          Breakdown of output tokens by category.

          `output_tokens` remains the inclusive, authoritative total used for billing.
          This object provides a read-only decomposition for observability — for example,
          how many of the billed output tokens were spent on internal reasoning that may
          have been summarized before being returned to you.

          - `thinking_tokens: number`

            Number of output tokens the model generated as internal reasoning, including
            the thinking-block delimiter tokens.

            Reflects the raw reasoning the model produced, not the (possibly shorter)
            summarized thinking text returned in the response body. It may differ from the model's exact
            generation count by a small number of tokens. Always ≤ `output_tokens`;
            `output_tokens - thinking_tokens` approximates the non-reasoning output.

            default: 0, minimum: 0

        - `server_tool_use: ServerToolUsage or null`

          The number of server tool requests.

          - `web_fetch_requests: number`

            The number of web fetch tool requests.

            default: 0, minimum: 0

          - `web_search_requests: number`

            The number of web search tool requests.

            default: 0, minimum: 0

        - `service_tier: "standard" or "priority" or "batch" or null`

          If the request used the priority, standard, or batch tier.

          - `"standard"`

          - `"priority"`

          - `"batch"`

        - `speed: "standard" or "fast" or null`

          The inference speed mode used for this request.

          - `"standard"`

          - `"fast"`

  - `RawMessageDeltaEvent object`

    - `type: "message_delta"`

      default: message_delta

    - `delta: object`

      - `container: Container or null`

        Information about the container used in this request.

        This will be non-null if a container tool (e.g. code execution) was used.

      - `stop_details: RefusalStopDetails or null`

        Structured information about why model output stopped.

        This is `null` when the `stop_reason` has no additional detail to report.

      - `stop_reason: StopReason or null`

      - `stop_sequence: string or null`

    - `usage: MessageDeltaUsage`

      Billing and rate-limit usage.

      Anthropic's API bills and rate-limits by token counts, as tokens represent the underlying cost to our systems.

      Under the hood, the API transforms requests into a format suitable for the model. The model's output then goes through a parsing stage before becoming an API response. As a result, the token counts in `usage` will not match one-to-one with the exact visible content of an API request or response.

      For example, `output_tokens` will be non-zero, even for an empty string response from Claude.

      Total input tokens in a request is the summation of `input_tokens`, `cache_creation_input_tokens`, and `cache_read_input_tokens`.

      - `cache_creation_input_tokens: number or null`

        The cumulative number of input tokens used to create the cache entry.

        minimum: 0

      - `cache_read_input_tokens: number or null`

        The cumulative number of input tokens read from the cache.

        minimum: 0

      - `input_tokens: number or null`

        The cumulative number of input tokens which were used.

        minimum: 0

      - `output_tokens: number`

        The cumulative number of output tokens which were used.

      - `output_tokens_details: OutputTokensDetails or null`

        Breakdown of output tokens by category.

        `output_tokens` remains the inclusive, authoritative total used for billing.
        This object provides a read-only decomposition for observability — for example,
        how many of the billed output tokens were spent on internal reasoning that may
        have been summarized before being returned to you.

      - `server_tool_use: ServerToolUsage or null`

        The number of server tool requests.

  - `RawMessageStopEvent object`

    - `type: "message_stop"`

      default: message_stop

  - `RawContentBlockStartEvent object`

    - `type: "content_block_start"`

      default: content_block_start

    - `content_block: TextBlock or ThinkingBlock or RedactedThinkingBlock or 9 more`

      - `TextBlock object`

      - `ThinkingBlock object`

      - `RedactedThinkingBlock object`

      - `ToolUseBlock object`

      - `ServerToolUseBlock object`

      - `WebSearchToolResultBlock object`

      - `WebFetchToolResultBlock object`

      - `CodeExecutionToolResultBlock object`

      - `BashCodeExecutionToolResultBlock object`

      - `TextEditorCodeExecutionToolResultBlock object`

      - `ToolSearchToolResultBlock object`

      - `ContainerUploadBlock object`

        Response model for a file uploaded to the container.

    - `index: number`

  - `RawContentBlockDeltaEvent object`

    - `type: "content_block_delta"`

      default: content_block_delta

    - `delta: RawContentBlockDelta`

      - `TextDelta object`

        - `type: "text_delta"`

          default: text_delta

        - `text: string`

      - `InputJSONDelta object`

        - `type: "input_json_delta"`

          default: input_json_delta

        - `partial_json: string`

      - `CitationsDelta object`

        - `type: "citations_delta"`

          default: citations_delta

        - `citation: CitationCharLocation or CitationPageLocation or CitationContentBlockLocation or 2 more`

          - `CitationCharLocation object`

          - `CitationPageLocation object`

          - `CitationContentBlockLocation object`

          - `CitationsWebSearchResultLocation object`

          - `CitationsSearchResultLocation object`

      - `ThinkingDelta object`

        - `type: "thinking_delta"`

          default: thinking_delta

        - `thinking: string`

          The incremental `thinking` text for this content block. Concatenate the `thinking` values of successive `thinking_delta` events to assemble the block's full `thinking` value.

      - `SignatureDelta object`

        - `type: "signature_delta"`

          default: signature_delta

        - `signature: string`

          The `signature` for this thinking block: an opaque value used to verify that the block was generated by Claude when it is passed back to the API. Delivered in a `signature_delta` event just before the block's `content_block_stop` event.

    - `index: number`

  - `RawContentBlockStopEvent object`

    - `type: "content_block_stop"`

      default: content_block_stop

    - `index: number`

### Redacted Thinking Block

- `RedactedThinkingBlock object`

  - `type: "redacted_thinking"`

    default: redacted_thinking

  - `data: string`

    The contents of this redacted thinking block, returned when portions of the model's thinking were safety-redacted. This field is opaque and encrypted, with no readable content.

    Pass `redacted_thinking` blocks back to the API unchanged when continuing a multi-turn conversation.

    See [extended thinking](https://platform.claude.com/docs/en/build-with-claude/extended-thinking?sdk=http#redacted-thinking-blocks) for details.

### Redacted Thinking Block Param

- `RedactedThinkingBlockParam object`

  - `type: "redacted_thinking"`

  - `data: string`

    The `data` value of this redacted thinking block, exactly as returned by the API in a previous response. Opaque and encrypted; pass it back unchanged.

### Refusal Stop Details

- `RefusalStopDetails object`

  Structured information about a refusal.

  - `type: "refusal"`

    default: refusal

  - `category: "cyber" or "bio" or "frontier_llm" or 3 more or null`

    The policy category that triggered the refusal.

    `null` when the refusal doesn't map to a named category.

    - `"cyber"`

      The request could enable cyber harm, such as malware or exploit development. Benign cybersecurity work can also trigger this category.

    - `"bio"`

      The request could enable biological harm, such as dangerous lab methods. Beneficial life sciences work can also trigger this category.

    - `"frontier_llm"`

      The request may involve work that could speed up frontier AI development. Adjacent AI research work can also trigger this category.

    - `"reasoning_extraction"`

      The request asks the model to reproduce its internal reasoning in the response text. To get reasoning in a structured form instead, use [adaptive thinking](https://platform.claude.com/docs/en/build-with-claude/adaptive-thinking?sdk=http).

    - `"general_harms"`

      The request could be related to an area that was determined as harmful. Benign work might sometimes trigger this category.

    - `"cryptanalysis"`

      The request could help with research aimed at breaking widely used cryptography deployed in real-world systems, including legacy or deprecated schemes, or at solving the math problems that this cryptography relies on. Benign math and cybersecurity work can also trigger this category.

  - `explanation: string or null`

    Human-readable explanation of the refusal.

    This text is not guaranteed to be stable. `null` when no explanation is available for the category.

### Schema Compilation Rate Limit Exceeded Error Details

- `SchemaCompilationRateLimitExceededErrorDetails object`

  - `error_code: "schema_compilation_rate_limit_exceeded"`

### Search Result Block Param

- `SearchResultBlockParam object`

  - `type: "search_result"`

  - `content: array of TextBlockParam`

    - `type: "text"`

    - `text: string`

      minLength: 1

    - `cache_control: optional CacheControlEphemeral or null`

      Create a cache control breakpoint at this content block.

      - `type: "ephemeral"`

      - `ttl: optional "5m" or "1h"`

        The time-to-live for the cache control breakpoint.

        This may be one the following values:

        - `5m`: 5 minutes
        - `1h`: 1 hour

        Defaults to `5m`. See [prompt caching pricing](https://platform.claude.com/docs/en/build-with-claude/prompt-caching?sdk=http) for details.

        - `"5m"`

        - `"1h"`

    - `citations: optional array of TextCitationParam or null`

      - `CitationCharLocationParam object`

        - `type: "char_location"`

        - `cited_text: string`

        - `document_index: number`

          minimum: 0

        - `document_title: string or null`

          minLength: 1, maxLength: 500

        - `end_char_index: number`

        - `start_char_index: number`

          minimum: 0

      - `CitationPageLocationParam object`

        - `type: "page_location"`

        - `cited_text: string`

        - `document_index: number`

          minimum: 0

        - `document_title: string or null`

          minLength: 1, maxLength: 500

        - `end_page_number: number`

        - `start_page_number: number`

          minimum: 1

      - `CitationContentBlockLocationParam object`

        - `type: "content_block_location"`

        - `cited_text: string`

          The full text of the cited block range, concatenated.

          Always equals the contents of `content[start_block_index:end_block_index]` joined together. The text block is the minimal citable unit; this field is never a substring of a single block. Not counted toward output tokens, and not counted toward input tokens when sent back in subsequent turns.

        - `document_index: number`

          minimum: 0

        - `document_title: string or null`

          minLength: 1, maxLength: 500

        - `end_block_index: number`

          Exclusive 0-based end index of the cited block range in the source's `content` array.

          Always greater than `start_block_index`; a single-block citation has `end_block_index = start_block_index + 1`.

        - `start_block_index: number`

          0-based index of the first cited block in the source's `content` array.

          minimum: 0

      - `CitationWebSearchResultLocationParam object`

        - `type: "web_search_result_location"`

        - `cited_text: string`

        - `encrypted_index: string`

        - `title: string or null`

          minLength: 1, maxLength: 512

        - `url: string`

          minLength: 1

      - `CitationSearchResultLocationParam object`

        - `type: "search_result_location"`

        - `cited_text: string`

          The full text of the cited block range, concatenated.

          Always equals the contents of `content[start_block_index:end_block_index]` joined together. The text block is the minimal citable unit; this field is never a substring of a single block. Not counted toward output tokens, and not counted toward input tokens when sent back in subsequent turns.

        - `end_block_index: number`

          Exclusive 0-based end index of the cited block range in the source's `content` array.

          Always greater than `start_block_index`; a single-block citation has `end_block_index = start_block_index + 1`.

        - `search_result_index: number`

          0-based index of the cited search result among all `search_result` content blocks in the request, in the order they appear across messages and tool results.

          Counted separately from `document_index`; server-side web search results are not included in this count.

          minimum: 0

        - `source: string`

        - `start_block_index: number`

          0-based index of the first cited block in the source's `content` array.

          minimum: 0

        - `title: string or null`

  - `source: string`

  - `title: string`

  - `cache_control: optional CacheControlEphemeral or null`

    Create a cache control breakpoint at this content block.

  - `citations: optional CitationsConfigParam`

    - `enabled: optional boolean`

### Server Tool Caller

- `ServerToolCaller object`

  Tool invocation generated by a server-side tool.

  - `type: "code_execution_20250825"`

  - `tool_id: string`

    pattern: ^srvtoolu_[a-zA-Z0-9_]+$

### Server Tool Caller 20260120

- `ServerToolCaller20260120 object`

  - `type: "code_execution_20260120"`

  - `tool_id: string`

    pattern: ^srvtoolu_[a-zA-Z0-9_]+$

### Server Tool Usage

- `ServerToolUsage object`

  - `web_fetch_requests: number`

    The number of web fetch tool requests.

    default: 0, minimum: 0

  - `web_search_requests: number`

    The number of web search tool requests.

    default: 0, minimum: 0

### Server Tool Use Block

- `ServerToolUseBlock object`

  - `type: "server_tool_use"`

    default: server_tool_use

  - `id: string`

    pattern: ^srvtoolu_[a-zA-Z0-9_]+$

  - `caller: DirectCaller or ServerToolCaller or ServerToolCaller20260120`

    default: {"type":"direct"}

    - `DirectCaller object`

      Tool invocation directly from the model.

      - `type: "direct"`

    - `ServerToolCaller object`

      Tool invocation generated by a server-side tool.

      - `type: "code_execution_20250825"`

      - `tool_id: string`

        pattern: ^srvtoolu_[a-zA-Z0-9_]+$

    - `ServerToolCaller20260120 object`

      - `type: "code_execution_20260120"`

      - `tool_id: string`

        pattern: ^srvtoolu_[a-zA-Z0-9_]+$

  - `input: map[unknown]`

  - `name: "web_search" or "web_fetch" or "code_execution" or 4 more`

    - `"web_search"`

    - `"web_fetch"`

    - `"code_execution"`

    - `"bash_code_execution"`

    - `"text_editor_code_execution"`

    - `"tool_search_tool_regex"`

    - `"tool_search_tool_bm25"`

### Server Tool Use Block Param

- `ServerToolUseBlockParam object`

  - `type: "server_tool_use"`

  - `id: string`

    pattern: ^srvtoolu_[a-zA-Z0-9_]+$

  - `input: map[unknown]`

  - `name: "web_search" or "web_fetch" or "code_execution" or 4 more`

    - `"web_search"`

    - `"web_fetch"`

    - `"code_execution"`

    - `"bash_code_execution"`

    - `"text_editor_code_execution"`

    - `"tool_search_tool_regex"`

    - `"tool_search_tool_bm25"`

  - `cache_control: optional CacheControlEphemeral or null`

    Create a cache control breakpoint at this content block.

    - `type: "ephemeral"`

    - `ttl: optional "5m" or "1h"`

      The time-to-live for the cache control breakpoint.

      This may be one the following values:

      - `5m`: 5 minutes
      - `1h`: 1 hour

      Defaults to `5m`. See [prompt caching pricing](https://platform.claude.com/docs/en/build-with-claude/prompt-caching?sdk=http) for details.

      - `"5m"`

      - `"1h"`

  - `caller: optional DirectCaller or ServerToolCaller or ServerToolCaller20260120`

    - `DirectCaller object`

      Tool invocation directly from the model.

      - `type: "direct"`

    - `ServerToolCaller object`

      Tool invocation generated by a server-side tool.

      - `type: "code_execution_20250825"`

      - `tool_id: string`

        pattern: ^srvtoolu_[a-zA-Z0-9_]+$

    - `ServerToolCaller20260120 object`

      - `type: "code_execution_20260120"`

      - `tool_id: string`

        pattern: ^srvtoolu_[a-zA-Z0-9_]+$

### Signature Delta

- `SignatureDelta object`

  - `type: "signature_delta"`

    default: signature_delta

  - `signature: string`

    The `signature` for this thinking block: an opaque value used to verify that the block was generated by Claude when it is passed back to the API. Delivered in a `signature_delta` event just before the block's `content_block_stop` event.

### Skill Params

- `SkillParams object`

  Specification for a skill to be loaded in a container.

  - `type: "anthropic" or "custom"`

    Type of skill - either 'anthropic' (built-in) or 'custom' (user-defined)

    - `"anthropic"`

    - `"custom"`

  - `skill_id: string`

    Skill ID

    minLength: 1, maxLength: 64

  - `version: optional string`

    Skill version or 'latest' for most recent version

    minLength: 1, maxLength: 64

### Stop Reason

- `StopReason = "end_turn" or "max_tokens" or "stop_sequence" or 5 more`

  - `"end_turn"`

  - `"max_tokens"`

  - `"stop_sequence"`

  - `"tool_use"`

  - `"pause_turn"`

  - `"refusal"`

  - `"model_context_window_exceeded"`

  - `"schema_enforcement_failed"`

### System Message Param

- `SystemMessageParam object`

  - `content: string or array of TextBlockParam`

    - `string`

    - `Blocks = array of TextBlockParam`

      - `type: "text"`

      - `text: string`

        minLength: 1

      - `cache_control: optional CacheControlEphemeral or null`

        Create a cache control breakpoint at this content block.

        - `type: "ephemeral"`

        - `ttl: optional "5m" or "1h"`

          The time-to-live for the cache control breakpoint.

          This may be one the following values:

          - `5m`: 5 minutes
          - `1h`: 1 hour

          Defaults to `5m`. See [prompt caching pricing](https://platform.claude.com/docs/en/build-with-claude/prompt-caching?sdk=http) for details.

          - `"5m"`

          - `"1h"`

      - `citations: optional array of TextCitationParam or null`

        - `CitationCharLocationParam object`

          - `type: "char_location"`

          - `cited_text: string`

          - `document_index: number`

            minimum: 0

          - `document_title: string or null`

            minLength: 1, maxLength: 500

          - `end_char_index: number`

          - `start_char_index: number`

            minimum: 0

        - `CitationPageLocationParam object`

          - `type: "page_location"`

          - `cited_text: string`

          - `document_index: number`

            minimum: 0

          - `document_title: string or null`

            minLength: 1, maxLength: 500

          - `end_page_number: number`

          - `start_page_number: number`

            minimum: 1

        - `CitationContentBlockLocationParam object`

          - `type: "content_block_location"`

          - `cited_text: string`

            The full text of the cited block range, concatenated.

            Always equals the contents of `content[start_block_index:end_block_index]` joined together. The text block is the minimal citable unit; this field is never a substring of a single block. Not counted toward output tokens, and not counted toward input tokens when sent back in subsequent turns.

          - `document_index: number`

            minimum: 0

          - `document_title: string or null`

            minLength: 1, maxLength: 500

          - `end_block_index: number`

            Exclusive 0-based end index of the cited block range in the source's `content` array.

            Always greater than `start_block_index`; a single-block citation has `end_block_index = start_block_index + 1`.

          - `start_block_index: number`

            0-based index of the first cited block in the source's `content` array.

            minimum: 0

        - `CitationWebSearchResultLocationParam object`

          - `type: "web_search_result_location"`

          - `cited_text: string`

          - `encrypted_index: string`

          - `title: string or null`

            minLength: 1, maxLength: 512

          - `url: string`

            minLength: 1

        - `CitationSearchResultLocationParam object`

          - `type: "search_result_location"`

          - `cited_text: string`

            The full text of the cited block range, concatenated.

            Always equals the contents of `content[start_block_index:end_block_index]` joined together. The text block is the minimal citable unit; this field is never a substring of a single block. Not counted toward output tokens, and not counted toward input tokens when sent back in subsequent turns.

          - `end_block_index: number`

            Exclusive 0-based end index of the cited block range in the source's `content` array.

            Always greater than `start_block_index`; a single-block citation has `end_block_index = start_block_index + 1`.

          - `search_result_index: number`

            0-based index of the cited search result among all `search_result` content blocks in the request, in the order they appear across messages and tool results.

            Counted separately from `document_index`; server-side web search results are not included in this count.

            minimum: 0

          - `source: string`

          - `start_block_index: number`

            0-based index of the first cited block in the source's `content` array.

            minimum: 0

          - `title: string or null`

  - `role: "system"`

### Text Block

- `TextBlock object`

  - `type: "text"`

    default: text

  - `citations: array of TextCitation or null`

    Citations supporting the text block.

    The type of citation returned will depend on the type of document being cited. Citing a PDF results in `page_location`, plain text results in `char_location`, and content document results in `content_block_location`.

    - `CitationCharLocation object`

      - `type: "char_location"`

        default: char_location

      - `cited_text: string`

      - `document_index: number`

        minimum: 0

      - `document_title: string or null`

      - `end_char_index: number`

      - `file_id: string or null`

      - `start_char_index: number`

        minimum: 0

    - `CitationPageLocation object`

      - `type: "page_location"`

        default: page_location

      - `cited_text: string`

      - `document_index: number`

        minimum: 0

      - `document_title: string or null`

      - `end_page_number: number`

      - `file_id: string or null`

      - `start_page_number: number`

        minimum: 1

    - `CitationContentBlockLocation object`

      - `type: "content_block_location"`

        default: content_block_location

      - `cited_text: string`

        The full text of the cited block range, concatenated.

        Always equals the contents of `content[start_block_index:end_block_index]` joined together. The text block is the minimal citable unit; this field is never a substring of a single block. Not counted toward output tokens, and not counted toward input tokens when sent back in subsequent turns.

      - `document_index: number`

        minimum: 0

      - `document_title: string or null`

      - `end_block_index: number`

        Exclusive 0-based end index of the cited block range in the source's `content` array.

        Always greater than `start_block_index`; a single-block citation has `end_block_index = start_block_index + 1`.

      - `file_id: string or null`

      - `start_block_index: number`

        0-based index of the first cited block in the source's `content` array.

        minimum: 0

    - `CitationsWebSearchResultLocation object`

      - `type: "web_search_result_location"`

        default: web_search_result_location

      - `cited_text: string`

      - `encrypted_index: string`

      - `title: string or null`

        maxLength: 512

      - `url: string`

    - `CitationsSearchResultLocation object`

      - `type: "search_result_location"`

        default: search_result_location

      - `cited_text: string`

        The full text of the cited block range, concatenated.

        Always equals the contents of `content[start_block_index:end_block_index]` joined together. The text block is the minimal citable unit; this field is never a substring of a single block. Not counted toward output tokens, and not counted toward input tokens when sent back in subsequent turns.

      - `end_block_index: number`

        Exclusive 0-based end index of the cited block range in the source's `content` array.

        Always greater than `start_block_index`; a single-block citation has `end_block_index = start_block_index + 1`.

      - `search_result_index: number`

        0-based index of the cited search result among all `search_result` content blocks in the request, in the order they appear across messages and tool results.

        Counted separately from `document_index`; server-side web search results are not included in this count.

        minimum: 0

      - `source: string`

      - `start_block_index: number`

        0-based index of the first cited block in the source's `content` array.

        minimum: 0

      - `title: string or null`

  - `text: string`

### Text Block Param

- `TextBlockParam object`

  - `type: "text"`

  - `text: string`

    minLength: 1

  - `cache_control: optional CacheControlEphemeral or null`

    Create a cache control breakpoint at this content block.

    - `type: "ephemeral"`

    - `ttl: optional "5m" or "1h"`

      The time-to-live for the cache control breakpoint.

      This may be one the following values:

      - `5m`: 5 minutes
      - `1h`: 1 hour

      Defaults to `5m`. See [prompt caching pricing](https://platform.claude.com/docs/en/build-with-claude/prompt-caching?sdk=http) for details.

      - `"5m"`

      - `"1h"`

  - `citations: optional array of TextCitationParam or null`

    - `CitationCharLocationParam object`

      - `type: "char_location"`

      - `cited_text: string`

      - `document_index: number`

        minimum: 0

      - `document_title: string or null`

        minLength: 1, maxLength: 500

      - `end_char_index: number`

      - `start_char_index: number`

        minimum: 0

    - `CitationPageLocationParam object`

      - `type: "page_location"`

      - `cited_text: string`

      - `document_index: number`

        minimum: 0

      - `document_title: string or null`

        minLength: 1, maxLength: 500

      - `end_page_number: number`

      - `start_page_number: number`

        minimum: 1

    - `CitationContentBlockLocationParam object`

      - `type: "content_block_location"`

      - `cited_text: string`

        The full text of the cited block range, concatenated.

        Always equals the contents of `content[start_block_index:end_block_index]` joined together. The text block is the minimal citable unit; this field is never a substring of a single block. Not counted toward output tokens, and not counted toward input tokens when sent back in subsequent turns.

      - `document_index: number`

        minimum: 0

      - `document_title: string or null`

        minLength: 1, maxLength: 500

      - `end_block_index: number`

        Exclusive 0-based end index of the cited block range in the source's `content` array.

        Always greater than `start_block_index`; a single-block citation has `end_block_index = start_block_index + 1`.

      - `start_block_index: number`

        0-based index of the first cited block in the source's `content` array.

        minimum: 0

    - `CitationWebSearchResultLocationParam object`

      - `type: "web_search_result_location"`

      - `cited_text: string`

      - `encrypted_index: string`

      - `title: string or null`

        minLength: 1, maxLength: 512

      - `url: string`

        minLength: 1

    - `CitationSearchResultLocationParam object`

      - `type: "search_result_location"`

      - `cited_text: string`

        The full text of the cited block range, concatenated.

        Always equals the contents of `content[start_block_index:end_block_index]` joined together. The text block is the minimal citable unit; this field is never a substring of a single block. Not counted toward output tokens, and not counted toward input tokens when sent back in subsequent turns.

      - `end_block_index: number`

        Exclusive 0-based end index of the cited block range in the source's `content` array.

        Always greater than `start_block_index`; a single-block citation has `end_block_index = start_block_index + 1`.

      - `search_result_index: number`

        0-based index of the cited search result among all `search_result` content blocks in the request, in the order they appear across messages and tool results.

        Counted separately from `document_index`; server-side web search results are not included in this count.

        minimum: 0

      - `source: string`

      - `start_block_index: number`

        0-based index of the first cited block in the source's `content` array.

        minimum: 0

      - `title: string or null`

### Text Citation

- `TextCitation = CitationCharLocation or CitationPageLocation or CitationContentBlockLocation or 2 more`

  - `CitationCharLocation object`

    - `type: "char_location"`

      default: char_location

    - `cited_text: string`

    - `document_index: number`

      minimum: 0

    - `document_title: string or null`

    - `end_char_index: number`

    - `file_id: string or null`

    - `start_char_index: number`

      minimum: 0

  - `CitationPageLocation object`

    - `type: "page_location"`

      default: page_location

    - `cited_text: string`

    - `document_index: number`

      minimum: 0

    - `document_title: string or null`

    - `end_page_number: number`

    - `file_id: string or null`

    - `start_page_number: number`

      minimum: 1

  - `CitationContentBlockLocation object`

    - `type: "content_block_location"`

      default: content_block_location

    - `cited_text: string`

      The full text of the cited block range, concatenated.

      Always equals the contents of `content[start_block_index:end_block_index]` joined together. The text block is the minimal citable unit; this field is never a substring of a single block. Not counted toward output tokens, and not counted toward input tokens when sent back in subsequent turns.

    - `document_index: number`

      minimum: 0

    - `document_title: string or null`

    - `end_block_index: number`

      Exclusive 0-based end index of the cited block range in the source's `content` array.

      Always greater than `start_block_index`; a single-block citation has `end_block_index = start_block_index + 1`.

    - `file_id: string or null`

    - `start_block_index: number`

      0-based index of the first cited block in the source's `content` array.

      minimum: 0

  - `CitationsWebSearchResultLocation object`

    - `type: "web_search_result_location"`

      default: web_search_result_location

    - `cited_text: string`

    - `encrypted_index: string`

    - `title: string or null`

      maxLength: 512

    - `url: string`

  - `CitationsSearchResultLocation object`

    - `type: "search_result_location"`

      default: search_result_location

    - `cited_text: string`

      The full text of the cited block range, concatenated.

      Always equals the contents of `content[start_block_index:end_block_index]` joined together. The text block is the minimal citable unit; this field is never a substring of a single block. Not counted toward output tokens, and not counted toward input tokens when sent back in subsequent turns.

    - `end_block_index: number`

      Exclusive 0-based end index of the cited block range in the source's `content` array.

      Always greater than `start_block_index`; a single-block citation has `end_block_index = start_block_index + 1`.

    - `search_result_index: number`

      0-based index of the cited search result among all `search_result` content blocks in the request, in the order they appear across messages and tool results.

      Counted separately from `document_index`; server-side web search results are not included in this count.

      minimum: 0

    - `source: string`

    - `start_block_index: number`

      0-based index of the first cited block in the source's `content` array.

      minimum: 0

    - `title: string or null`

### Text Citation Param

- `TextCitationParam = CitationCharLocationParam or CitationPageLocationParam or CitationContentBlockLocationParam or 2 more`

  - `CitationCharLocationParam object`

    - `type: "char_location"`

    - `cited_text: string`

    - `document_index: number`

      minimum: 0

    - `document_title: string or null`

      minLength: 1, maxLength: 500

    - `end_char_index: number`

    - `start_char_index: number`

      minimum: 0

  - `CitationPageLocationParam object`

    - `type: "page_location"`

    - `cited_text: string`

    - `document_index: number`

      minimum: 0

    - `document_title: string or null`

      minLength: 1, maxLength: 500

    - `end_page_number: number`

    - `start_page_number: number`

      minimum: 1

  - `CitationContentBlockLocationParam object`

    - `type: "content_block_location"`

    - `cited_text: string`

      The full text of the cited block range, concatenated.

      Always equals the contents of `content[start_block_index:end_block_index]` joined together. The text block is the minimal citable unit; this field is never a substring of a single block. Not counted toward output tokens, and not counted toward input tokens when sent back in subsequent turns.

    - `document_index: number`

      minimum: 0

    - `document_title: string or null`

      minLength: 1, maxLength: 500

    - `end_block_index: number`

      Exclusive 0-based end index of the cited block range in the source's `content` array.

      Always greater than `start_block_index`; a single-block citation has `end_block_index = start_block_index + 1`.

    - `start_block_index: number`

      0-based index of the first cited block in the source's `content` array.

      minimum: 0

  - `CitationWebSearchResultLocationParam object`

    - `type: "web_search_result_location"`

    - `cited_text: string`

    - `encrypted_index: string`

    - `title: string or null`

      minLength: 1, maxLength: 512

    - `url: string`

      minLength: 1

  - `CitationSearchResultLocationParam object`

    - `type: "search_result_location"`

    - `cited_text: string`

      The full text of the cited block range, concatenated.

      Always equals the contents of `content[start_block_index:end_block_index]` joined together. The text block is the minimal citable unit; this field is never a substring of a single block. Not counted toward output tokens, and not counted toward input tokens when sent back in subsequent turns.

    - `end_block_index: number`

      Exclusive 0-based end index of the cited block range in the source's `content` array.

      Always greater than `start_block_index`; a single-block citation has `end_block_index = start_block_index + 1`.

    - `search_result_index: number`

      0-based index of the cited search result among all `search_result` content blocks in the request, in the order they appear across messages and tool results.

      Counted separately from `document_index`; server-side web search results are not included in this count.

      minimum: 0

    - `source: string`

    - `start_block_index: number`

      0-based index of the first cited block in the source's `content` array.

      minimum: 0

    - `title: string or null`

### Text Delta

- `TextDelta object`

  - `type: "text_delta"`

    default: text_delta

  - `text: string`

### Text Editor Code Execution Create Result Block

- `TextEditorCodeExecutionCreateResultBlock object`

  - `type: "text_editor_code_execution_create_result"`

    default: text_editor_code_execution_create_result

  - `is_file_update: boolean`

### Text Editor Code Execution Create Result Block Param

- `TextEditorCodeExecutionCreateResultBlockParam object`

  - `type: "text_editor_code_execution_create_result"`

  - `is_file_update: boolean`

### Text Editor Code Execution Str Replace Result Block

- `TextEditorCodeExecutionStrReplaceResultBlock object`

  - `type: "text_editor_code_execution_str_replace_result"`

    default: text_editor_code_execution_str_replace_result

  - `lines: array of string or null`

  - `new_lines: number or null`

  - `new_start: number or null`

  - `old_lines: number or null`

  - `old_start: number or null`

### Text Editor Code Execution Str Replace Result Block Param

- `TextEditorCodeExecutionStrReplaceResultBlockParam object`

  - `type: "text_editor_code_execution_str_replace_result"`

  - `lines: optional array of string or null`

  - `new_lines: optional number or null`

  - `new_start: optional number or null`

  - `old_lines: optional number or null`

  - `old_start: optional number or null`

### Text Editor Code Execution Tool Result Block

- `TextEditorCodeExecutionToolResultBlock object`

  - `type: "text_editor_code_execution_tool_result"`

    default: text_editor_code_execution_tool_result

  - `content: TextEditorCodeExecutionToolResultErrorObject or TextEditorCodeExecutionViewResultBlock or TextEditorCodeExecutionCreateResultBlock or TextEditorCodeExecutionStrReplaceResultBlock`

    - `TextEditorCodeExecutionToolResultErrorObject object`

      - `type: "text_editor_code_execution_tool_result_error"`

        default: text_editor_code_execution_tool_result_error

      - `error_code: TextEditorCodeExecutionToolResultErrorCode`

        - `"invalid_tool_input"`

        - `"unavailable"`

        - `"too_many_requests"`

        - `"execution_time_exceeded"`

        - `"file_not_found"`

      - `error_message: string or null`

    - `TextEditorCodeExecutionViewResultBlock object`

      - `type: "text_editor_code_execution_view_result"`

        default: text_editor_code_execution_view_result

      - `content: string`

      - `file_type: "text" or "image" or "pdf"`

        - `"text"`

        - `"image"`

        - `"pdf"`

      - `num_lines: number or null`

      - `start_line: number or null`

      - `total_lines: number or null`

    - `TextEditorCodeExecutionCreateResultBlock object`

      - `type: "text_editor_code_execution_create_result"`

        default: text_editor_code_execution_create_result

      - `is_file_update: boolean`

    - `TextEditorCodeExecutionStrReplaceResultBlock object`

      - `type: "text_editor_code_execution_str_replace_result"`

        default: text_editor_code_execution_str_replace_result

      - `lines: array of string or null`

      - `new_lines: number or null`

      - `new_start: number or null`

      - `old_lines: number or null`

      - `old_start: number or null`

  - `tool_use_id: string`

    pattern: ^srvtoolu_[a-zA-Z0-9_]+$

### Text Editor Code Execution Tool Result Block Param

- `TextEditorCodeExecutionToolResultBlockParam object`

  - `type: "text_editor_code_execution_tool_result"`

  - `content: TextEditorCodeExecutionToolResultErrorParam or TextEditorCodeExecutionViewResultBlockParam or TextEditorCodeExecutionCreateResultBlockParam or TextEditorCodeExecutionStrReplaceResultBlockParam`

    - `TextEditorCodeExecutionToolResultErrorParam object`

      - `type: "text_editor_code_execution_tool_result_error"`

      - `error_code: TextEditorCodeExecutionToolResultErrorCode`

        - `"invalid_tool_input"`

        - `"unavailable"`

        - `"too_many_requests"`

        - `"execution_time_exceeded"`

        - `"file_not_found"`

      - `error_message: optional string or null`

    - `TextEditorCodeExecutionViewResultBlockParam object`

      - `type: "text_editor_code_execution_view_result"`

      - `content: string`

      - `file_type: "text" or "image" or "pdf"`

        - `"text"`

        - `"image"`

        - `"pdf"`

      - `num_lines: optional number or null`

      - `start_line: optional number or null`

      - `total_lines: optional number or null`

    - `TextEditorCodeExecutionCreateResultBlockParam object`

      - `type: "text_editor_code_execution_create_result"`

      - `is_file_update: boolean`

    - `TextEditorCodeExecutionStrReplaceResultBlockParam object`

      - `type: "text_editor_code_execution_str_replace_result"`

      - `lines: optional array of string or null`

      - `new_lines: optional number or null`

      - `new_start: optional number or null`

      - `old_lines: optional number or null`

      - `old_start: optional number or null`

  - `tool_use_id: string`

    pattern: ^srvtoolu_[a-zA-Z0-9_]+$

  - `cache_control: optional CacheControlEphemeral or null`

    Create a cache control breakpoint at this content block.

    - `type: "ephemeral"`

    - `ttl: optional "5m" or "1h"`

      The time-to-live for the cache control breakpoint.

      This may be one the following values:

      - `5m`: 5 minutes
      - `1h`: 1 hour

      Defaults to `5m`. See [prompt caching pricing](https://platform.claude.com/docs/en/build-with-claude/prompt-caching?sdk=http) for details.

      - `"5m"`

      - `"1h"`

### Text Editor Code Execution Tool Result Error Code

- `TextEditorCodeExecutionToolResultErrorCode = "invalid_tool_input" or "unavailable" or "too_many_requests" or 2 more`

  - `"invalid_tool_input"`

  - `"unavailable"`

  - `"too_many_requests"`

  - `"execution_time_exceeded"`

  - `"file_not_found"`

### Text Editor Code Execution Tool Result Error Object

- `TextEditorCodeExecutionToolResultErrorObject object`

  - `type: "text_editor_code_execution_tool_result_error"`

    default: text_editor_code_execution_tool_result_error

  - `error_code: TextEditorCodeExecutionToolResultErrorCode`

    - `"invalid_tool_input"`

    - `"unavailable"`

    - `"too_many_requests"`

    - `"execution_time_exceeded"`

    - `"file_not_found"`

  - `error_message: string or null`

### Text Editor Code Execution Tool Result Error Param

- `TextEditorCodeExecutionToolResultErrorParam object`

  - `type: "text_editor_code_execution_tool_result_error"`

  - `error_code: TextEditorCodeExecutionToolResultErrorCode`

    - `"invalid_tool_input"`

    - `"unavailable"`

    - `"too_many_requests"`

    - `"execution_time_exceeded"`

    - `"file_not_found"`

  - `error_message: optional string or null`

### Text Editor Code Execution View Result Block

- `TextEditorCodeExecutionViewResultBlock object`

  - `type: "text_editor_code_execution_view_result"`

    default: text_editor_code_execution_view_result

  - `content: string`

  - `file_type: "text" or "image" or "pdf"`

    - `"text"`

    - `"image"`

    - `"pdf"`

  - `num_lines: number or null`

  - `start_line: number or null`

  - `total_lines: number or null`

### Text Editor Code Execution View Result Block Param

- `TextEditorCodeExecutionViewResultBlockParam object`

  - `type: "text_editor_code_execution_view_result"`

  - `content: string`

  - `file_type: "text" or "image" or "pdf"`

    - `"text"`

    - `"image"`

    - `"pdf"`

  - `num_lines: optional number or null`

  - `start_line: optional number or null`

  - `total_lines: optional number or null`

### Thinking Block

- `ThinkingBlock object`

  - `type: "thinking"`

    default: thinking

  - `signature: string`

    A value used to verify that this thinking block was generated by Claude when it is passed back to the API.

    This is an opaque field and should not be interpreted or parsed. When passing thinking blocks back to the API (required when using tools with extended thinking), pass them back exactly as received, with this field intact.

    See [extended thinking](https://platform.claude.com/docs/en/build-with-claude/extended-thinking?sdk=http) for details.

  - `thinking: string`

    The text of Claude's thinking process for this block.

### Thinking Block Param

- `ThinkingBlockParam object`

  - `type: "thinking"`

  - `signature: string`

    The `signature` value of this thinking block, exactly as returned by the API in a previous response. Used to verify that the block was generated by Claude.

    Thinking blocks must be passed back unmodified and in their original order; a modified block results in a 400 `invalid_request_error`.

  - `thinking: string`

    The `thinking` text of this block as returned by the API.

### Thinking Config Adaptive

- `ThinkingConfigAdaptive object`

  - `type: "adaptive"`

  - `display: optional "summarized" or "omitted" or null`

    Controls how thinking content appears in the response. When set to `summarized`, thinking is returned normally. When set to `omitted`, thinking content is redacted but a signature is returned for multi-turn continuity. The default depends on the model; see [Controlling thinking display](https://platform.claude.com/docs/en/build-with-claude/thinking?sdk=http#controlling-thinking-display).

    - `"summarized"`

    - `"omitted"`

### Thinking Config Between Tools

- `ThinkingConfigBetweenTools object`

  - `type: "between_tools"`

### Thinking Config Disabled

- `ThinkingConfigDisabled object`

  - `type: "disabled"`

### Thinking Config Enabled

- `ThinkingConfigEnabled object`

  - `type: "enabled"`

  - `budget_tokens: number`

    Determines how many tokens Claude can use for its internal reasoning process. Larger budgets can enable more thorough analysis for complex problems, improving response quality.

    Must be ≥1024 and less than `max_tokens`.

    See [extended thinking](https://platform.claude.com/docs/en/build-with-claude/extended-thinking?sdk=http) for details.

    minimum: 1024

  - `display: optional "summarized" or "omitted" or null`

    Controls how thinking content appears in the response. When set to `summarized`, thinking is returned normally. When set to `omitted`, thinking content is redacted but a signature is returned for multi-turn continuity. The default depends on the model; see [Controlling thinking display](https://platform.claude.com/docs/en/build-with-claude/thinking?sdk=http#controlling-thinking-display).

    - `"summarized"`

    - `"omitted"`

### Thinking Config Param

- `ThinkingConfigParam = ThinkingConfigEnabled or ThinkingConfigDisabled or ThinkingConfigBetweenTools or ThinkingConfigAdaptive`

  Configuration for Claude's thinking.

  With `{"type": "adaptive"}`, Claude decides when and how much to think. With `{"type": "enabled"}` (manual extended thinking), you set a `budget_tokens` of at least 1,024. Thinking tokens count toward your `max_tokens` limit.

  Which `type` values are accepted, and what happens when you omit `thinking`, depend on the model. See [thinking](https://platform.claude.com/docs/en/build-with-claude/thinking?sdk=http#configuring-thinking) for each model's behavior.

  - `ThinkingConfigEnabled object`

    - `type: "enabled"`

    - `budget_tokens: number`

      Determines how many tokens Claude can use for its internal reasoning process. Larger budgets can enable more thorough analysis for complex problems, improving response quality.

      Must be ≥1024 and less than `max_tokens`.

      See [extended thinking](https://platform.claude.com/docs/en/build-with-claude/extended-thinking?sdk=http) for details.

      minimum: 1024

    - `display: optional "summarized" or "omitted" or null`

      Controls how thinking content appears in the response. When set to `summarized`, thinking is returned normally. When set to `omitted`, thinking content is redacted but a signature is returned for multi-turn continuity. The default depends on the model; see [Controlling thinking display](https://platform.claude.com/docs/en/build-with-claude/thinking?sdk=http#controlling-thinking-display).

      - `"summarized"`

      - `"omitted"`

  - `ThinkingConfigDisabled object`

    - `type: "disabled"`

  - `ThinkingConfigBetweenTools object`

    - `type: "between_tools"`

  - `ThinkingConfigAdaptive object`

    - `type: "adaptive"`

    - `display: optional "summarized" or "omitted" or null`

      Controls how thinking content appears in the response. When set to `summarized`, thinking is returned normally. When set to `omitted`, thinking content is redacted but a signature is returned for multi-turn continuity. The default depends on the model; see [Controlling thinking display](https://platform.claude.com/docs/en/build-with-claude/thinking?sdk=http#controlling-thinking-display).

      - `"summarized"`

      - `"omitted"`

### Thinking Delta

- `ThinkingDelta object`

  - `type: "thinking_delta"`

    default: thinking_delta

  - `thinking: string`

    The incremental `thinking` text for this content block. Concatenate the `thinking` values of successive `thinking_delta` events to assemble the block's full `thinking` value.

### Thread Already Continued Error Details

- `ThreadAlreadyContinuedErrorDetails object`

  - `error_code: "thread_already_continued"`

### Thread Continue In Flight Error Details

- `ThreadContinueInFlightErrorDetails object`

  - `error_code: "thread_continue_in_flight"`

### Thread Fingerprint Mismatch Error Details

- `ThreadFingerprintMismatchErrorDetails object`

  - `error_code: "thread_fingerprint_mismatch"`

### Thread Not Found Error Details

- `ThreadNotFoundErrorDetails object`

  - `error_code: "thread_not_found"`

### Thread Unsupported Feature Name

- `ThreadUnsupportedFeatureName = "cache_control" or "context_management" or "fallbacks" or 3 more`

  - `"cache_control"`

  - `"context_management"`

  - `"fallbacks"`

  - `"hipaa"`

  - `"inference_hooks"`

  - `"thinking"`

### Thread Unsupported Request Error Details

- `ThreadUnsupportedRequestErrorDetails object`

  - `error_code: "thread_unsupported_request"`

  - `unsupported: optional array of ThreadUnsupportedFeatureName or null`

    Each entry names a request field or an organization setting that Threads do not support. On a value you do not recognize, send the full conversation without `thread`.

    - `"cache_control"`

    - `"context_management"`

    - `"fallbacks"`

    - `"hipaa"`

    - `"inference_hooks"`

    - `"thinking"`

### Tool

- `Tool object`

  - `type: optional "custom" or null`

  - `input_schema: object`

    [JSON schema](https://json-schema.org/draft/2020-12) for this tool's input.

    This defines the shape of the `input` that your tool accepts and that the model will produce.

    - `type: "object"`

    - `properties: optional map[unknown] or null`

    - `required: optional array of string or null`

  - `name: string`

    Name of the tool.

    This is how the tool will be called by the model and in `tool_use` blocks.

    minLength: 1, maxLength: 128, pattern: ^[a-zA-Z0-9_-]{1,128}$

  - `allowed_callers: optional array of "direct" or "code_execution_20250825" or "code_execution_20260120" or "code_execution_20260521"`

    - `"direct"`

    - `"code_execution_20250825"`

    - `"code_execution_20260120"`

    - `"code_execution_20260521"`

  - `cache_control: optional CacheControlEphemeral or null`

    Create a cache control breakpoint at this content block.

    - `type: "ephemeral"`

    - `ttl: optional "5m" or "1h"`

      The time-to-live for the cache control breakpoint.

      This may be one the following values:

      - `5m`: 5 minutes
      - `1h`: 1 hour

      Defaults to `5m`. See [prompt caching pricing](https://platform.claude.com/docs/en/build-with-claude/prompt-caching?sdk=http) for details.

      - `"5m"`

      - `"1h"`

  - `defer_loading: optional boolean`

    If true, tool will not be included in initial system prompt. Only loaded when returned via tool_reference from tool search.

  - `description: optional string`

    Description of what this tool does.

    Tool descriptions should be as detailed as possible. The more information that the model has about what the tool is and how to use it, the better it will perform. You can use natural language descriptions to reinforce important aspects of the tool input JSON schema.

  - `eager_input_streaming: optional boolean or null`

    Enable eager input streaming for this tool. When true, tool input parameters will be streamed incrementally as they are generated, and types will be inferred on-the-fly rather than buffering the full JSON output. When false, streaming is disabled for this tool even if the fine-grained-tool-streaming beta is active. When null (default), uses the default behavior based on beta headers.

  - `input_examples: optional array of map[unknown]`

  - `strict: optional boolean`

    When true, guarantees schema validation on tool names and inputs

### Tool Bash 20250124

- `ToolBash20250124 object`

  - `type: "bash_20250124"`

  - `name: "bash"`

    Name of the tool.

    This is how the tool will be called by the model and in `tool_use` blocks.

  - `allowed_callers: optional array of "direct" or "code_execution_20250825" or "code_execution_20260120" or "code_execution_20260521"`

    - `"direct"`

    - `"code_execution_20250825"`

    - `"code_execution_20260120"`

    - `"code_execution_20260521"`

  - `cache_control: optional CacheControlEphemeral or null`

    Create a cache control breakpoint at this content block.

    - `type: "ephemeral"`

    - `ttl: optional "5m" or "1h"`

      The time-to-live for the cache control breakpoint.

      This may be one the following values:

      - `5m`: 5 minutes
      - `1h`: 1 hour

      Defaults to `5m`. See [prompt caching pricing](https://platform.claude.com/docs/en/build-with-claude/prompt-caching?sdk=http) for details.

      - `"5m"`

      - `"1h"`

  - `defer_loading: optional boolean`

    If true, tool will not be included in initial system prompt. Only loaded when returned via tool_reference from tool search.

  - `input_examples: optional array of map[unknown]`

  - `strict: optional boolean`

    When true, guarantees schema validation on tool names and inputs

### Tool Choice

- `ToolChoice = ToolChoiceAuto or ToolChoiceAny or ToolChoiceTool or ToolChoiceNone`

  How the model should use the provided tools. The model can use a specific tool, any available tool, decide by itself, or not use tools at all.

  - `ToolChoiceAuto object`

    The model will automatically decide whether to use tools.

    - `type: "auto"`

    - `disable_parallel_tool_use: optional boolean`

      Whether to disable parallel tool use.

      Defaults to `false`. If set to `true`, the model will output at most one tool use.

  - `ToolChoiceAny object`

    The model will use any available tools.

    - `type: "any"`

    - `disable_parallel_tool_use: optional boolean`

      Whether to disable parallel tool use.

      Defaults to `false`. If set to `true`, the model will output exactly one tool use.

  - `ToolChoiceTool object`

    The model will use the specified tool with `tool_choice.name`.

    - `type: "tool"`

    - `name: string`

      The name of the tool to use.

    - `disable_parallel_tool_use: optional boolean`

      Whether to disable parallel tool use.

      Defaults to `false`. If set to `true`, the model will output exactly one tool use.

  - `ToolChoiceNone object`

    The model will not be allowed to use tools.

    - `type: "none"`

### Tool Choice Any

- `ToolChoiceAny object`

  The model will use any available tools.

  - `type: "any"`

  - `disable_parallel_tool_use: optional boolean`

    Whether to disable parallel tool use.

    Defaults to `false`. If set to `true`, the model will output exactly one tool use.

### Tool Choice Auto

- `ToolChoiceAuto object`

  The model will automatically decide whether to use tools.

  - `type: "auto"`

  - `disable_parallel_tool_use: optional boolean`

    Whether to disable parallel tool use.

    Defaults to `false`. If set to `true`, the model will output at most one tool use.

### Tool Choice None

- `ToolChoiceNone object`

  The model will not be allowed to use tools.

  - `type: "none"`

### Tool Choice Tool

- `ToolChoiceTool object`

  The model will use the specified tool with `tool_choice.name`.

  - `type: "tool"`

  - `name: string`

    The name of the tool to use.

  - `disable_parallel_tool_use: optional boolean`

    Whether to disable parallel tool use.

    Defaults to `false`. If set to `true`, the model will output exactly one tool use.

### Tool Name Conflict Error Details

- `ToolNameConflictErrorDetails object`

  - `error_code: "tool_name_conflict"`

### Tool Reference Block

- `ToolReferenceBlock object`

  - `type: "tool_reference"`

    default: tool_reference

  - `tool_name: string`

    minLength: 1, maxLength: 256, pattern: ^[a-zA-Z0-9_-]{1,256}$

### Tool Reference Block Param

- `ToolReferenceBlockParam object`

  Tool reference block that can be included in tool_result content.

  - `type: "tool_reference"`

  - `tool_name: string`

    minLength: 1, maxLength: 256, pattern: ^[a-zA-Z0-9_-]{1,256}$

  - `cache_control: optional CacheControlEphemeral or null`

    Create a cache control breakpoint at this content block.

    - `type: "ephemeral"`

    - `ttl: optional "5m" or "1h"`

      The time-to-live for the cache control breakpoint.

      This may be one the following values:

      - `5m`: 5 minutes
      - `1h`: 1 hour

      Defaults to `5m`. See [prompt caching pricing](https://platform.claude.com/docs/en/build-with-claude/prompt-caching?sdk=http) for details.

      - `"5m"`

      - `"1h"`

### Tool Reference Unresolved Error Details

- `ToolReferenceUnresolvedErrorDetails object`

  - `error_code: "tool_reference_unresolved"`

### Tool Result Block Param

- `ToolResultBlockParam object`

  - `type: "tool_result"`

  - `tool_use_id: string`

    pattern: ^[a-zA-Z0-9_-]+$

  - `cache_control: optional CacheControlEphemeral or null`

    Create a cache control breakpoint at this content block.

    - `type: "ephemeral"`

    - `ttl: optional "5m" or "1h"`

      The time-to-live for the cache control breakpoint.

      This may be one the following values:

      - `5m`: 5 minutes
      - `1h`: 1 hour

      Defaults to `5m`. See [prompt caching pricing](https://platform.claude.com/docs/en/build-with-claude/prompt-caching?sdk=http) for details.

      - `"5m"`

      - `"1h"`

  - `content: optional string or array of TextBlockParam or ImageBlockParam or SearchResultBlockParam or 3 more`

    - `string`

    - `array of TextBlockParam or ImageBlockParam or SearchResultBlockParam or 3 more`

      - `TextBlockParam object`

        - `type: "text"`

        - `text: string`

          minLength: 1

        - `cache_control: optional CacheControlEphemeral or null`

          Create a cache control breakpoint at this content block.

        - `citations: optional array of TextCitationParam or null`

          - `CitationCharLocationParam object`

            - `type: "char_location"`

            - `cited_text: string`

            - `document_index: number`

              minimum: 0

            - `document_title: string or null`

              minLength: 1, maxLength: 500

            - `end_char_index: number`

            - `start_char_index: number`

              minimum: 0

          - `CitationPageLocationParam object`

            - `type: "page_location"`

            - `cited_text: string`

            - `document_index: number`

              minimum: 0

            - `document_title: string or null`

              minLength: 1, maxLength: 500

            - `end_page_number: number`

            - `start_page_number: number`

              minimum: 1

          - `CitationContentBlockLocationParam object`

            - `type: "content_block_location"`

            - `cited_text: string`

              The full text of the cited block range, concatenated.

              Always equals the contents of `content[start_block_index:end_block_index]` joined together. The text block is the minimal citable unit; this field is never a substring of a single block. Not counted toward output tokens, and not counted toward input tokens when sent back in subsequent turns.

            - `document_index: number`

              minimum: 0

            - `document_title: string or null`

              minLength: 1, maxLength: 500

            - `end_block_index: number`

              Exclusive 0-based end index of the cited block range in the source's `content` array.

              Always greater than `start_block_index`; a single-block citation has `end_block_index = start_block_index + 1`.

            - `start_block_index: number`

              0-based index of the first cited block in the source's `content` array.

              minimum: 0

          - `CitationWebSearchResultLocationParam object`

            - `type: "web_search_result_location"`

            - `cited_text: string`

            - `encrypted_index: string`

            - `title: string or null`

              minLength: 1, maxLength: 512

            - `url: string`

              minLength: 1

          - `CitationSearchResultLocationParam object`

            - `type: "search_result_location"`

            - `cited_text: string`

              The full text of the cited block range, concatenated.

              Always equals the contents of `content[start_block_index:end_block_index]` joined together. The text block is the minimal citable unit; this field is never a substring of a single block. Not counted toward output tokens, and not counted toward input tokens when sent back in subsequent turns.

            - `end_block_index: number`

              Exclusive 0-based end index of the cited block range in the source's `content` array.

              Always greater than `start_block_index`; a single-block citation has `end_block_index = start_block_index + 1`.

            - `search_result_index: number`

              0-based index of the cited search result among all `search_result` content blocks in the request, in the order they appear across messages and tool results.

              Counted separately from `document_index`; server-side web search results are not included in this count.

              minimum: 0

            - `source: string`

            - `start_block_index: number`

              0-based index of the first cited block in the source's `content` array.

              minimum: 0

            - `title: string or null`

      - `ImageBlockParam object`

        - `type: "image"`

        - `source: Base64ImageSource or URLImageSource or FileImageSource`

          - `Base64ImageSource object`

            - `type: "base64"`

            - `data: string`

              format: byte

            - `media_type: "image/jpeg" or "image/png" or "image/gif" or "image/webp"`

              - `"image/jpeg"`

              - `"image/png"`

              - `"image/gif"`

              - `"image/webp"`

          - `URLImageSource object`

            - `type: "url"`

            - `url: string`

          - `FileImageSource object`

            - `type: "file"`

            - `file_id: string`

        - `cache_control: optional CacheControlEphemeral or null`

          Create a cache control breakpoint at this content block.

        - `transformations: optional ImageTransformationsParam or null`

          Configures the transformations the server applies to this image before the model observes it. Each key names a condition the server transforms images for; its value selects the transformation applied. Omitted keys keep their default behavior, and an empty object is equivalent to omitting the field.

          - `oversized_image: optional "downsize" or "error"`

            What the server does when this image exceeds the model's maximum image size. `"downsize"` (the default) scales the image down to fit, which changes the dimensions the model observes without telling you. `"error"` instead rejects the request with a 400 error naming the image's dimensions and the largest dimensions that fit, so you can scale the image deliberately — your image is never silently scaled down.

            - `"downsize"`

            - `"error"`

      - `SearchResultBlockParam object`

        - `type: "search_result"`

        - `content: array of TextBlockParam`

          - `type: "text"`

          - `text: string`

            minLength: 1

          - `cache_control: optional CacheControlEphemeral or null`

            Create a cache control breakpoint at this content block.

          - `citations: optional array of TextCitationParam or null`

        - `source: string`

        - `title: string`

        - `cache_control: optional CacheControlEphemeral or null`

          Create a cache control breakpoint at this content block.

        - `citations: optional CitationsConfigParam`

          - `enabled: optional boolean`

      - `DocumentBlockParam object`

        - `type: "document"`

        - `source: Base64PDFSource or PlainTextSource or ContentBlockSource or 2 more`

          - `Base64PDFSource object`

            - `type: "base64"`

            - `data: string`

              format: byte

            - `media_type: "application/pdf"`

          - `PlainTextSource object`

            - `type: "text"`

            - `data: string`

            - `media_type: "text/plain"`

          - `ContentBlockSource object`

            - `type: "content"`

            - `content: string or array of ContentBlockSourceContent`

              - `string`

              - `ContentBlockSourceContent = array of ContentBlockSourceContent`

                - `TextBlockParam object`

                - `ImageBlockParam object`

          - `URLPDFSource object`

            - `type: "url"`

            - `url: string`

          - `FileDocumentSource object`

            - `type: "file"`

            - `file_id: string`

        - `cache_control: optional CacheControlEphemeral or null`

          Create a cache control breakpoint at this content block.

        - `citations: optional CitationsConfigParam or null`

        - `context: optional string or null`

          minLength: 1

        - `title: optional string or null`

          minLength: 1, maxLength: 500

      - `ToolReferenceBlockParam object`

        Tool reference block that can be included in tool_result content.

        - `type: "tool_reference"`

        - `tool_name: string`

          minLength: 1, maxLength: 256, pattern: ^[a-zA-Z0-9_-]{1,256}$

        - `cache_control: optional CacheControlEphemeral or null`

          Create a cache control breakpoint at this content block.

      - `BrowserStateBlockParam object`

        The caller's browser state after a browser toolset member call —
        the full inventory of open tabs, which tab is active, and any side
        effects (tabs opened, download state changes) the call produced.

        At most one per `tool_result`, only on a non-error result answering a
        browser toolset member `tool_use`. The server renders the
        model-visible text from it; the model never sees the raw fields.

        - `type: "browser_state"`

        - `tabs: array of BrowserStateTabEntry`

          All tabs open in the browser after this call — the full inventory, not a delta. May be empty. Whenever non-empty, exactly one entry carries `active: true`.

          maxItems: 100

          - `tab_id: string`

            The caller-assigned identifier for this tab, unique within the inventory.

            minLength: 1, maxLength: 4096, pattern: ^[^\x00-\x1f\x7f-\x9f\u2028\u2029]*$

          - `title: string`

            The title of the page the tab is showing. May be empty.

            maxLength: 4096, pattern: ^[^\x00-\x1f\x7f-\x9f\u2028\u2029]*$

          - `url: string`

            The URL of the page the tab is showing. May be empty.

            maxLength: 4096, pattern: ^[^\x00-\x1f\x7f-\x9f\u2028\u2029]*$

          - `active: optional boolean`

            Whether this tab is the active tab after this call. Whenever `tabs` is non-empty, exactly one entry is marked `active: true`.

        - `cache_control: optional CacheControlEphemeral or null`

          Create a cache control breakpoint at this content block.

        - `state_changes: optional array of BrowserStateChange or null`

          Tabs opened and download state changes during this call. "Nothing to report" is expressed by omitting the field, never by an empty list.

          minItems: 1, maxItems: 200

          - `BrowserStateChangeTabOpened object`

            A tab this call's execution opened that remains open at its end —
            the creation delta of the `tabs` inventory, not an event log.

            Carries only the `tab_id`; the tab's `title` and `url` live on its
            `tabs` entry, which must include the same `tab_id`. A tab opened
            during a failed call gets no deferred `tab_opened`; it simply appears
            in the next result's `tabs` inventory.

            - `type: "tab_opened"`

            - `tab_id: string`

              The `tab_id` of the opened tab, present in `tabs`.

              minLength: 1, maxLength: 4096, pattern: ^[^\x00-\x1f\x7f-\x9f\u2028\u2029]*$

          - `BrowserStateChangeDownloadStarted object`

            A file download that started during this call.

            - `type: "download_started"`

            - `download_id: string`

              The caller-assigned identifier for this download, stable across the state changes reporting it.

              minLength: 1, maxLength: 4096, pattern: ^[^\x00-\x1f\x7f-\x9f\u2028\u2029]*$

            - `url: string`

              The final post-redirect URL the download was served from.

              maxLength: 4096, pattern: ^[^\x00-\x1f\x7f-\x9f\u2028\u2029]*$

          - `BrowserStateChangeDownloadCompleted object`

            A file download that finished during this call, reported with the
            same `download_id` as its `download_started` — or without a prior
            `download_started`, when the download finished during the call that
            started it (at most one state change per `download_id` per result).

            - `type: "download_completed"`

            - `download_id: string`

              The caller-assigned identifier for this download, stable across the state changes reporting it.

              minLength: 1, maxLength: 4096, pattern: ^[^\x00-\x1f\x7f-\x9f\u2028\u2029]*$

            - `url: string`

              The final post-redirect URL the download was served from.

              maxLength: 4096, pattern: ^[^\x00-\x1f\x7f-\x9f\u2028\u2029]*$

            - `path: optional string or null`

              Where the executor saved the file, on the executor's filesystem. Only included when another tool in the same environment can read the file at that path.

              maxLength: 4096, pattern: ^[^\x00-\x1f\x7f-\x9f\u2028\u2029]*$

            - `size_bytes: optional number or null`

              The completed download's size.

              minimum: 0

          - `BrowserStateChangeDownloadFailed object`

            A file download that failed — or was cancelled — during this call.

            - `type: "download_failed"`

            - `download_id: string`

              The caller-assigned identifier for this download, stable across the state changes reporting it.

              minLength: 1, maxLength: 4096, pattern: ^[^\x00-\x1f\x7f-\x9f\u2028\u2029]*$

            - `url: string`

              The final post-redirect URL the download was served from.

              maxLength: 4096, pattern: ^[^\x00-\x1f\x7f-\x9f\u2028\u2029]*$

            - `error: optional string or null`

              The failure or cancellation detail, when known.

              maxLength: 4096, pattern: ^[^\x00-\x1f\x7f-\x9f\u2028\u2029]*$

  - `is_error: optional boolean`

  - `status: optional "running" or "completed" or "failed"`

    The state of the tool call after this result. `running` keeps the call open, so that later `user` messages can send more results for it. `running` works only for a call to a custom tool that the request defines, and only when the model made that call directly, not from code execution. The request must then declare the `wait_20261101` tool. `completed` and `failed` end the call, and `failed` means the same as `is_error: true`. `status` and `is_error` cannot be sent together. Without `status`, the call ends as `failed` if `is_error` is true, and as `completed` otherwise.

    - `"running"`

    - `"completed"`

    - `"failed"`

  - `toolset_name: optional string or null`

    For a toolset member tool_result, the toolset family of the paired tool_use.

    minLength: 1, maxLength: 64, pattern: ^[a-zA-Z0-9_-]+$

### Tool Search Tool BM25 20251119

- `ToolSearchToolBM25_20251119 object`

  - `type: "tool_search_tool_bm25_20251119" or "tool_search_tool_bm25"`

    - `"tool_search_tool_bm25_20251119"`

    - `"tool_search_tool_bm25"`

  - `name: "tool_search_tool_bm25"`

    Name of the tool.

    This is how the tool will be called by the model and in `tool_use` blocks.

  - `allowed_callers: optional array of "direct" or "code_execution_20250825" or "code_execution_20260120" or "code_execution_20260521"`

    - `"direct"`

    - `"code_execution_20250825"`

    - `"code_execution_20260120"`

    - `"code_execution_20260521"`

  - `cache_control: optional CacheControlEphemeral or null`

    Create a cache control breakpoint at this content block.

    - `type: "ephemeral"`

    - `ttl: optional "5m" or "1h"`

      The time-to-live for the cache control breakpoint.

      This may be one the following values:

      - `5m`: 5 minutes
      - `1h`: 1 hour

      Defaults to `5m`. See [prompt caching pricing](https://platform.claude.com/docs/en/build-with-claude/prompt-caching?sdk=http) for details.

      - `"5m"`

      - `"1h"`

  - `defer_loading: optional boolean`

    If true, tool will not be included in initial system prompt. Only loaded when returned via tool_reference from tool search.

  - `strict: optional boolean`

    When true, guarantees schema validation on tool names and inputs

### Tool Search Tool Regex 20251119

- `ToolSearchToolRegex20251119 object`

  - `type: "tool_search_tool_regex_20251119" or "tool_search_tool_regex"`

    - `"tool_search_tool_regex_20251119"`

    - `"tool_search_tool_regex"`

  - `name: "tool_search_tool_regex"`

    Name of the tool.

    This is how the tool will be called by the model and in `tool_use` blocks.

  - `allowed_callers: optional array of "direct" or "code_execution_20250825" or "code_execution_20260120" or "code_execution_20260521"`

    - `"direct"`

    - `"code_execution_20250825"`

    - `"code_execution_20260120"`

    - `"code_execution_20260521"`

  - `cache_control: optional CacheControlEphemeral or null`

    Create a cache control breakpoint at this content block.

    - `type: "ephemeral"`

    - `ttl: optional "5m" or "1h"`

      The time-to-live for the cache control breakpoint.

      This may be one the following values:

      - `5m`: 5 minutes
      - `1h`: 1 hour

      Defaults to `5m`. See [prompt caching pricing](https://platform.claude.com/docs/en/build-with-claude/prompt-caching?sdk=http) for details.

      - `"5m"`

      - `"1h"`

  - `defer_loading: optional boolean`

    If true, tool will not be included in initial system prompt. Only loaded when returned via tool_reference from tool search.

  - `strict: optional boolean`

    When true, guarantees schema validation on tool names and inputs

### Tool Search Tool Result Block

- `ToolSearchToolResultBlock object`

  - `type: "tool_search_tool_result"`

    default: tool_search_tool_result

  - `content: ToolSearchToolResultErrorObject or ToolSearchToolSearchResultBlock`

    - `ToolSearchToolResultErrorObject object`

      - `type: "tool_search_tool_result_error"`

        default: tool_search_tool_result_error

      - `error_code: ToolSearchToolResultErrorCode`

        - `"invalid_tool_input"`

        - `"unavailable"`

        - `"too_many_requests"`

        - `"execution_time_exceeded"`

      - `error_message: string or null`

    - `ToolSearchToolSearchResultBlock object`

      - `type: "tool_search_tool_search_result"`

        default: tool_search_tool_search_result

      - `tool_references: array of ToolReferenceBlock`

        - `type: "tool_reference"`

          default: tool_reference

        - `tool_name: string`

          minLength: 1, maxLength: 256, pattern: ^[a-zA-Z0-9_-]{1,256}$

  - `tool_use_id: string`

    pattern: ^srvtoolu_[a-zA-Z0-9_]+$

### Tool Search Tool Result Block Param

- `ToolSearchToolResultBlockParam object`

  - `type: "tool_search_tool_result"`

  - `content: ToolSearchToolResultErrorParam or ToolSearchToolSearchResultBlockParam`

    - `ToolSearchToolResultErrorParam object`

      - `type: "tool_search_tool_result_error"`

      - `error_code: ToolSearchToolResultErrorCode`

        - `"invalid_tool_input"`

        - `"unavailable"`

        - `"too_many_requests"`

        - `"execution_time_exceeded"`

      - `error_message: optional string or null`

    - `ToolSearchToolSearchResultBlockParam object`

      - `type: "tool_search_tool_search_result"`

      - `tool_references: array of ToolReferenceBlockParam`

        - `type: "tool_reference"`

        - `tool_name: string`

          minLength: 1, maxLength: 256, pattern: ^[a-zA-Z0-9_-]{1,256}$

        - `cache_control: optional CacheControlEphemeral or null`

          Create a cache control breakpoint at this content block.

          - `type: "ephemeral"`

          - `ttl: optional "5m" or "1h"`

            The time-to-live for the cache control breakpoint.

            This may be one the following values:

            - `5m`: 5 minutes
            - `1h`: 1 hour

            Defaults to `5m`. See [prompt caching pricing](https://platform.claude.com/docs/en/build-with-claude/prompt-caching?sdk=http) for details.

            - `"5m"`

            - `"1h"`

  - `tool_use_id: string`

    pattern: ^srvtoolu_[a-zA-Z0-9_]+$

  - `cache_control: optional CacheControlEphemeral or null`

    Create a cache control breakpoint at this content block.

### Tool Search Tool Result Error Code

- `ToolSearchToolResultErrorCode = "invalid_tool_input" or "unavailable" or "too_many_requests" or "execution_time_exceeded"`

  - `"invalid_tool_input"`

  - `"unavailable"`

  - `"too_many_requests"`

  - `"execution_time_exceeded"`

### Tool Search Tool Result Error Object

- `ToolSearchToolResultErrorObject object`

  - `type: "tool_search_tool_result_error"`

    default: tool_search_tool_result_error

  - `error_code: ToolSearchToolResultErrorCode`

    - `"invalid_tool_input"`

    - `"unavailable"`

    - `"too_many_requests"`

    - `"execution_time_exceeded"`

  - `error_message: string or null`

### Tool Search Tool Result Error Param

- `ToolSearchToolResultErrorParam object`

  - `type: "tool_search_tool_result_error"`

  - `error_code: ToolSearchToolResultErrorCode`

    - `"invalid_tool_input"`

    - `"unavailable"`

    - `"too_many_requests"`

    - `"execution_time_exceeded"`

  - `error_message: optional string or null`

### Tool Search Tool Search Result Block

- `ToolSearchToolSearchResultBlock object`

  - `type: "tool_search_tool_search_result"`

    default: tool_search_tool_search_result

  - `tool_references: array of ToolReferenceBlock`

    - `type: "tool_reference"`

      default: tool_reference

    - `tool_name: string`

      minLength: 1, maxLength: 256, pattern: ^[a-zA-Z0-9_-]{1,256}$

### Tool Search Tool Search Result Block Param

- `ToolSearchToolSearchResultBlockParam object`

  - `type: "tool_search_tool_search_result"`

  - `tool_references: array of ToolReferenceBlockParam`

    - `type: "tool_reference"`

    - `tool_name: string`

      minLength: 1, maxLength: 256, pattern: ^[a-zA-Z0-9_-]{1,256}$

    - `cache_control: optional CacheControlEphemeral or null`

      Create a cache control breakpoint at this content block.

      - `type: "ephemeral"`

      - `ttl: optional "5m" or "1h"`

        The time-to-live for the cache control breakpoint.

        This may be one the following values:

        - `5m`: 5 minutes
        - `1h`: 1 hour

        Defaults to `5m`. See [prompt caching pricing](https://platform.claude.com/docs/en/build-with-claude/prompt-caching?sdk=http) for details.

        - `"5m"`

        - `"1h"`

### Tool Text Editor 20250124

- `ToolTextEditor20250124 object`

  - `type: "text_editor_20250124"`

  - `name: "str_replace_editor"`

    Name of the tool.

    This is how the tool will be called by the model and in `tool_use` blocks.

  - `allowed_callers: optional array of "direct" or "code_execution_20250825" or "code_execution_20260120" or "code_execution_20260521"`

    - `"direct"`

    - `"code_execution_20250825"`

    - `"code_execution_20260120"`

    - `"code_execution_20260521"`

  - `cache_control: optional CacheControlEphemeral or null`

    Create a cache control breakpoint at this content block.

    - `type: "ephemeral"`

    - `ttl: optional "5m" or "1h"`

      The time-to-live for the cache control breakpoint.

      This may be one the following values:

      - `5m`: 5 minutes
      - `1h`: 1 hour

      Defaults to `5m`. See [prompt caching pricing](https://platform.claude.com/docs/en/build-with-claude/prompt-caching?sdk=http) for details.

      - `"5m"`

      - `"1h"`

  - `defer_loading: optional boolean`

    If true, tool will not be included in initial system prompt. Only loaded when returned via tool_reference from tool search.

  - `input_examples: optional array of map[unknown]`

  - `strict: optional boolean`

    When true, guarantees schema validation on tool names and inputs

### Tool Text Editor 20250429

- `ToolTextEditor20250429 object`

  - `type: "text_editor_20250429"`

  - `name: "str_replace_based_edit_tool"`

    Name of the tool.

    This is how the tool will be called by the model and in `tool_use` blocks.

  - `allowed_callers: optional array of "direct" or "code_execution_20250825" or "code_execution_20260120" or "code_execution_20260521"`

    - `"direct"`

    - `"code_execution_20250825"`

    - `"code_execution_20260120"`

    - `"code_execution_20260521"`

  - `cache_control: optional CacheControlEphemeral or null`

    Create a cache control breakpoint at this content block.

    - `type: "ephemeral"`

    - `ttl: optional "5m" or "1h"`

      The time-to-live for the cache control breakpoint.

      This may be one the following values:

      - `5m`: 5 minutes
      - `1h`: 1 hour

      Defaults to `5m`. See [prompt caching pricing](https://platform.claude.com/docs/en/build-with-claude/prompt-caching?sdk=http) for details.

      - `"5m"`

      - `"1h"`

  - `defer_loading: optional boolean`

    If true, tool will not be included in initial system prompt. Only loaded when returned via tool_reference from tool search.

  - `input_examples: optional array of map[unknown]`

  - `strict: optional boolean`

    When true, guarantees schema validation on tool names and inputs

### Tool Text Editor 20250728

- `ToolTextEditor20250728 object`

  - `type: "text_editor_20250728"`

  - `name: "str_replace_based_edit_tool"`

    Name of the tool.

    This is how the tool will be called by the model and in `tool_use` blocks.

  - `allowed_callers: optional array of "direct" or "code_execution_20250825" or "code_execution_20260120" or "code_execution_20260521"`

    - `"direct"`

    - `"code_execution_20250825"`

    - `"code_execution_20260120"`

    - `"code_execution_20260521"`

  - `cache_control: optional CacheControlEphemeral or null`

    Create a cache control breakpoint at this content block.

    - `type: "ephemeral"`

    - `ttl: optional "5m" or "1h"`

      The time-to-live for the cache control breakpoint.

      This may be one the following values:

      - `5m`: 5 minutes
      - `1h`: 1 hour

      Defaults to `5m`. See [prompt caching pricing](https://platform.claude.com/docs/en/build-with-claude/prompt-caching?sdk=http) for details.

      - `"5m"`

      - `"1h"`

  - `defer_loading: optional boolean`

    If true, tool will not be included in initial system prompt. Only loaded when returned via tool_reference from tool search.

  - `input_examples: optional array of map[unknown]`

  - `max_characters: optional number or null`

    Maximum number of characters to display when viewing a file. If not specified, defaults to displaying the full file.

    minimum: 1

  - `strict: optional boolean`

    When true, guarantees schema validation on tool names and inputs

### Tool Union

- `ToolUnion = Tool or ToolBash20250124 or CodeExecutionTool20250522 or 19 more`

  - `Tool object`

    - `type: optional "custom" or null`

    - `input_schema: object`

      [JSON schema](https://json-schema.org/draft/2020-12) for this tool's input.

      This defines the shape of the `input` that your tool accepts and that the model will produce.

      - `type: "object"`

      - `properties: optional map[unknown] or null`

      - `required: optional array of string or null`

    - `name: string`

      Name of the tool.

      This is how the tool will be called by the model and in `tool_use` blocks.

      minLength: 1, maxLength: 128, pattern: ^[a-zA-Z0-9_-]{1,128}$

    - `allowed_callers: optional array of "direct" or "code_execution_20250825" or "code_execution_20260120" or "code_execution_20260521"`

      - `"direct"`

      - `"code_execution_20250825"`

      - `"code_execution_20260120"`

      - `"code_execution_20260521"`

    - `cache_control: optional CacheControlEphemeral or null`

      Create a cache control breakpoint at this content block.

      - `type: "ephemeral"`

      - `ttl: optional "5m" or "1h"`

        The time-to-live for the cache control breakpoint.

        This may be one the following values:

        - `5m`: 5 minutes
        - `1h`: 1 hour

        Defaults to `5m`. See [prompt caching pricing](https://platform.claude.com/docs/en/build-with-claude/prompt-caching?sdk=http) for details.

        - `"5m"`

        - `"1h"`

    - `defer_loading: optional boolean`

      If true, tool will not be included in initial system prompt. Only loaded when returned via tool_reference from tool search.

    - `description: optional string`

      Description of what this tool does.

      Tool descriptions should be as detailed as possible. The more information that the model has about what the tool is and how to use it, the better it will perform. You can use natural language descriptions to reinforce important aspects of the tool input JSON schema.

    - `eager_input_streaming: optional boolean or null`

      Enable eager input streaming for this tool. When true, tool input parameters will be streamed incrementally as they are generated, and types will be inferred on-the-fly rather than buffering the full JSON output. When false, streaming is disabled for this tool even if the fine-grained-tool-streaming beta is active. When null (default), uses the default behavior based on beta headers.

    - `input_examples: optional array of map[unknown]`

    - `strict: optional boolean`

      When true, guarantees schema validation on tool names and inputs

  - `ToolBash20250124 object`

    - `type: "bash_20250124"`

    - `name: "bash"`

      Name of the tool.

      This is how the tool will be called by the model and in `tool_use` blocks.

    - `allowed_callers: optional array of "direct" or "code_execution_20250825" or "code_execution_20260120" or "code_execution_20260521"`

      - `"direct"`

      - `"code_execution_20250825"`

      - `"code_execution_20260120"`

      - `"code_execution_20260521"`

    - `cache_control: optional CacheControlEphemeral or null`

      Create a cache control breakpoint at this content block.

    - `defer_loading: optional boolean`

      If true, tool will not be included in initial system prompt. Only loaded when returned via tool_reference from tool search.

    - `input_examples: optional array of map[unknown]`

    - `strict: optional boolean`

      When true, guarantees schema validation on tool names and inputs

  - `CodeExecutionTool20250522 object`

    - `type: "code_execution_20250522"`

    - `name: "code_execution"`

      Name of the tool.

      This is how the tool will be called by the model and in `tool_use` blocks.

    - `allowed_callers: optional array of "direct" or "code_execution_20250825" or "code_execution_20260120" or "code_execution_20260521"`

      - `"direct"`

      - `"code_execution_20250825"`

      - `"code_execution_20260120"`

      - `"code_execution_20260521"`

    - `cache_control: optional CacheControlEphemeral or null`

      Create a cache control breakpoint at this content block.

    - `defer_loading: optional boolean`

      If true, tool will not be included in initial system prompt. Only loaded when returned via tool_reference from tool search.

    - `strict: optional boolean`

      When true, guarantees schema validation on tool names and inputs

  - `CodeExecutionTool20250825 object`

    - `type: "code_execution_20250825"`

    - `name: "code_execution"`

      Name of the tool.

      This is how the tool will be called by the model and in `tool_use` blocks.

    - `allowed_callers: optional array of "direct" or "code_execution_20250825" or "code_execution_20260120" or "code_execution_20260521"`

      - `"direct"`

      - `"code_execution_20250825"`

      - `"code_execution_20260120"`

      - `"code_execution_20260521"`

    - `cache_control: optional CacheControlEphemeral or null`

      Create a cache control breakpoint at this content block.

    - `defer_loading: optional boolean`

      If true, tool will not be included in initial system prompt. Only loaded when returned via tool_reference from tool search.

    - `strict: optional boolean`

      When true, guarantees schema validation on tool names and inputs

  - `CodeExecutionTool20260120 object`

    A `tools` entry for the code execution tool, version `code_execution_20260120`. It adds REPL state persistence to version `code_execution_20250825`.

    REPL state persistence applies with programmatic tool calling. With it, the Python interpreter state, such as variable bindings, persists across requests that reuse the container.

    See the [code execution tool guide](https://platform.claude.com/docs/en/agents-and-tools/tool-use/code-execution-tool?sdk=http#tool-versions) to learn what each tool version adds.

    - `type: "code_execution_20260120"`

    - `name: "code_execution"`

      Name of the tool.

      This is how the tool will be called by the model and in `tool_use` blocks.

    - `allowed_callers: optional array of "direct" or "code_execution_20250825" or "code_execution_20260120" or "code_execution_20260521"`

      - `"direct"`

      - `"code_execution_20250825"`

      - `"code_execution_20260120"`

      - `"code_execution_20260521"`

    - `cache_control: optional CacheControlEphemeral or null`

      Create a cache control breakpoint at this content block.

    - `defer_loading: optional boolean`

      If true, tool will not be included in initial system prompt. Only loaded when returned via tool_reference from tool search.

    - `strict: optional boolean`

      When true, guarantees schema validation on tool names and inputs

  - `CodeExecutionTool20260521 object`

    Code execution tool with REPL state persistence.

    - `type: "code_execution_20260521"`

    - `name: "code_execution"`

      Name of the tool.

      This is how the tool will be called by the model and in `tool_use` blocks.

    - `allowed_callers: optional array of "direct" or "code_execution_20250825" or "code_execution_20260120" or "code_execution_20260521"`

      - `"direct"`

      - `"code_execution_20250825"`

      - `"code_execution_20260120"`

      - `"code_execution_20260521"`

    - `cache_control: optional CacheControlEphemeral or null`

      Create a cache control breakpoint at this content block.

    - `defer_loading: optional boolean`

      If true, tool will not be included in initial system prompt. Only loaded when returned via tool_reference from tool search.

    - `strict: optional boolean`

      When true, guarantees schema validation on tool names and inputs

  - `BrowserToolset20260801 object`

    The browser toolset: a single `tools[]` entry (carrying no
    `name`) that declares the browser tool family. The model is served
    the family's tool with any members disabled via `configs` removed
    from its schema.

    - `type: "browser_toolset_20260801"`

    - `cache_control: optional CacheControlEphemeral or null`

      Create a cache control breakpoint at this content block.

    - `configs: optional BrowserToolsetConfigs or null`

      Sparse per-member overrides, keyed by member name. Absent, null, and {} are equivalent; a member's defaults apply wherever its key is absent.

      - `type: optional BrowserTypeConfig or null`

        `type`'s config overrides.

        - `defer_loading: optional boolean or null`

          Defer loading for this member. Must resolve to the same value on every enabled member of the toolset.

        - `enabled: optional boolean or null`

          Whether this member is offered to the model. Default is per member, per the toolset's documentation. A member whose enabled resolves false is withheld from the served schema.

      - `close_tab: optional BrowserCloseTabConfig or null`

        `close_tab`'s config overrides.

        - `defer_loading: optional boolean or null`

          Defer loading for this member. Must resolve to the same value on every enabled member of the toolset.

        - `enabled: optional boolean or null`

          Whether this member is offered to the model. Default is per member, per the toolset's documentation. A member whose enabled resolves false is withheld from the served schema.

      - `double_click: optional BrowserDoubleClickConfig or null`

        `double_click`'s config overrides.

        - `defer_loading: optional boolean or null`

          Defer loading for this member. Must resolve to the same value on every enabled member of the toolset.

        - `enabled: optional boolean or null`

          Whether this member is offered to the model. Default is per member, per the toolset's documentation. A member whose enabled resolves false is withheld from the served schema.

      - `file_upload: optional BrowserFileUploadConfig or null`

        `file_upload`'s config overrides.

        - `defer_loading: optional boolean or null`

          Defer loading for this member. Must resolve to the same value on every enabled member of the toolset.

        - `enabled: optional boolean or null`

          Whether this member is offered to the model. Default is per member, per the toolset's documentation. A member whose enabled resolves false is withheld from the served schema.

      - `find: optional BrowserFindConfig or null`

        `find`'s config overrides.

        - `defer_loading: optional boolean or null`

          Defer loading for this member. Must resolve to the same value on every enabled member of the toolset.

        - `enabled: optional boolean or null`

          Whether this member is offered to the model. Default is per member, per the toolset's documentation. A member whose enabled resolves false is withheld from the served schema.

      - `form_input: optional BrowserFormInputConfig or null`

        `form_input`'s config overrides.

        - `defer_loading: optional boolean or null`

          Defer loading for this member. Must resolve to the same value on every enabled member of the toolset.

        - `enabled: optional boolean or null`

          Whether this member is offered to the model. Default is per member, per the toolset's documentation. A member whose enabled resolves false is withheld from the served schema.

      - `get_page_text: optional BrowserGetPageTextConfig or null`

        `get_page_text`'s config overrides.

        - `defer_loading: optional boolean or null`

          Defer loading for this member. Must resolve to the same value on every enabled member of the toolset.

        - `enabled: optional boolean or null`

          Whether this member is offered to the model. Default is per member, per the toolset's documentation. A member whose enabled resolves false is withheld from the served schema.

      - `hold_key: optional BrowserHoldKeyConfig or null`

        `hold_key`'s config overrides.

        - `defer_loading: optional boolean or null`

          Defer loading for this member. Must resolve to the same value on every enabled member of the toolset.

        - `enabled: optional boolean or null`

          Whether this member is offered to the model. Default is per member, per the toolset's documentation. A member whose enabled resolves false is withheld from the served schema.

      - `hover: optional BrowserHoverConfig or null`

        `hover`'s config overrides.

        - `defer_loading: optional boolean or null`

          Defer loading for this member. Must resolve to the same value on every enabled member of the toolset.

        - `enabled: optional boolean or null`

          Whether this member is offered to the model. Default is per member, per the toolset's documentation. A member whose enabled resolves false is withheld from the served schema.

      - `javascript_exec: optional BrowserJavaScriptExecConfig or null`

        `javascript_exec`'s config overrides.

        - `defer_loading: optional boolean or null`

          Defer loading for this member. Must resolve to the same value on every enabled member of the toolset.

        - `enabled: optional boolean or null`

          Whether this member is offered to the model. Default is per member, per the toolset's documentation. A member whose enabled resolves false is withheld from the served schema.

      - `key: optional BrowserKeyConfig or null`

        `key`'s config overrides.

        - `defer_loading: optional boolean or null`

          Defer loading for this member. Must resolve to the same value on every enabled member of the toolset.

        - `enabled: optional boolean or null`

          Whether this member is offered to the model. Default is per member, per the toolset's documentation. A member whose enabled resolves false is withheld from the served schema.

      - `left_click: optional BrowserLeftClickConfig or null`

        `left_click`'s config overrides.

        - `defer_loading: optional boolean or null`

          Defer loading for this member. Must resolve to the same value on every enabled member of the toolset.

        - `enabled: optional boolean or null`

          Whether this member is offered to the model. Default is per member, per the toolset's documentation. A member whose enabled resolves false is withheld from the served schema.

      - `left_click_drag: optional BrowserLeftClickDragConfig or null`

        `left_click_drag`'s config overrides.

        - `defer_loading: optional boolean or null`

          Defer loading for this member. Must resolve to the same value on every enabled member of the toolset.

        - `enabled: optional boolean or null`

          Whether this member is offered to the model. Default is per member, per the toolset's documentation. A member whose enabled resolves false is withheld from the served schema.

      - `left_mouse_down: optional BrowserLeftMouseDownConfig or null`

        `left_mouse_down`'s config overrides.

        - `defer_loading: optional boolean or null`

          Defer loading for this member. Must resolve to the same value on every enabled member of the toolset.

        - `enabled: optional boolean or null`

          Whether this member is offered to the model. Default is per member, per the toolset's documentation. A member whose enabled resolves false is withheld from the served schema.

      - `left_mouse_up: optional BrowserLeftMouseUpConfig or null`

        `left_mouse_up`'s config overrides.

        - `defer_loading: optional boolean or null`

          Defer loading for this member. Must resolve to the same value on every enabled member of the toolset.

        - `enabled: optional boolean or null`

          Whether this member is offered to the model. Default is per member, per the toolset's documentation. A member whose enabled resolves false is withheld from the served schema.

      - `list_tabs: optional BrowserListTabsConfig or null`

        `list_tabs`'s config overrides.

        - `defer_loading: optional boolean or null`

          Defer loading for this member. Must resolve to the same value on every enabled member of the toolset.

        - `enabled: optional boolean or null`

          Whether this member is offered to the model. Default is per member, per the toolset's documentation. A member whose enabled resolves false is withheld from the served schema.

      - `middle_click: optional BrowserMiddleClickConfig or null`

        `middle_click`'s config overrides.

        - `defer_loading: optional boolean or null`

          Defer loading for this member. Must resolve to the same value on every enabled member of the toolset.

        - `enabled: optional boolean or null`

          Whether this member is offered to the model. Default is per member, per the toolset's documentation. A member whose enabled resolves false is withheld from the served schema.

      - `mouse_move: optional BrowserMouseMoveConfig or null`

        `mouse_move`'s config overrides.

        - `defer_loading: optional boolean or null`

          Defer loading for this member. Must resolve to the same value on every enabled member of the toolset.

        - `enabled: optional boolean or null`

          Whether this member is offered to the model. Default is per member, per the toolset's documentation. A member whose enabled resolves false is withheld from the served schema.

      - `navigate: optional BrowserNavigateConfig or null`

        `navigate`'s config overrides.

        - `defer_loading: optional boolean or null`

          Defer loading for this member. Must resolve to the same value on every enabled member of the toolset.

        - `enabled: optional boolean or null`

          Whether this member is offered to the model. Default is per member, per the toolset's documentation. A member whose enabled resolves false is withheld from the served schema.

      - `new_tab: optional BrowserNewTabConfig or null`

        `new_tab`'s config overrides.

        - `defer_loading: optional boolean or null`

          Defer loading for this member. Must resolve to the same value on every enabled member of the toolset.

        - `enabled: optional boolean or null`

          Whether this member is offered to the model. Default is per member, per the toolset's documentation. A member whose enabled resolves false is withheld from the served schema.

      - `read_console: optional BrowserReadConsoleConfig or null`

        `read_console`'s config overrides.

        - `defer_loading: optional boolean or null`

          Defer loading for this member. Must resolve to the same value on every enabled member of the toolset.

        - `enabled: optional boolean or null`

          Whether this member is offered to the model. Default is per member, per the toolset's documentation. A member whose enabled resolves false is withheld from the served schema.

      - `read_network: optional BrowserReadNetworkConfig or null`

        `read_network`'s config overrides.

        - `defer_loading: optional boolean or null`

          Defer loading for this member. Must resolve to the same value on every enabled member of the toolset.

        - `enabled: optional boolean or null`

          Whether this member is offered to the model. Default is per member, per the toolset's documentation. A member whose enabled resolves false is withheld from the served schema.

      - `read_page: optional BrowserReadPageConfig or null`

        `read_page`'s config overrides.

        - `defer_loading: optional boolean or null`

          Defer loading for this member. Must resolve to the same value on every enabled member of the toolset.

        - `enabled: optional boolean or null`

          Whether this member is offered to the model. Default is per member, per the toolset's documentation. A member whose enabled resolves false is withheld from the served schema.

      - `right_click: optional BrowserRightClickConfig or null`

        `right_click`'s config overrides.

        - `defer_loading: optional boolean or null`

          Defer loading for this member. Must resolve to the same value on every enabled member of the toolset.

        - `enabled: optional boolean or null`

          Whether this member is offered to the model. Default is per member, per the toolset's documentation. A member whose enabled resolves false is withheld from the served schema.

      - `screenshot: optional BrowserScreenshotConfig or null`

        `screenshot`'s config overrides.

        - `defer_loading: optional boolean or null`

          Defer loading for this member. Must resolve to the same value on every enabled member of the toolset.

        - `enabled: optional boolean or null`

          Whether this member is offered to the model. Default is per member, per the toolset's documentation. A member whose enabled resolves false is withheld from the served schema.

      - `scroll: optional BrowserScrollConfig or null`

        `scroll`'s config overrides.

        - `defer_loading: optional boolean or null`

          Defer loading for this member. Must resolve to the same value on every enabled member of the toolset.

        - `enabled: optional boolean or null`

          Whether this member is offered to the model. Default is per member, per the toolset's documentation. A member whose enabled resolves false is withheld from the served schema.

      - `scroll_to: optional BrowserScrollToConfig or null`

        `scroll_to`'s config overrides.

        - `defer_loading: optional boolean or null`

          Defer loading for this member. Must resolve to the same value on every enabled member of the toolset.

        - `enabled: optional boolean or null`

          Whether this member is offered to the model. Default is per member, per the toolset's documentation. A member whose enabled resolves false is withheld from the served schema.

      - `switch_tab: optional BrowserSwitchTabConfig or null`

        `switch_tab`'s config overrides.

        - `defer_loading: optional boolean or null`

          Defer loading for this member. Must resolve to the same value on every enabled member of the toolset.

        - `enabled: optional boolean or null`

          Whether this member is offered to the model. Default is per member, per the toolset's documentation. A member whose enabled resolves false is withheld from the served schema.

      - `triple_click: optional BrowserTripleClickConfig or null`

        `triple_click`'s config overrides.

        - `defer_loading: optional boolean or null`

          Defer loading for this member. Must resolve to the same value on every enabled member of the toolset.

        - `enabled: optional boolean or null`

          Whether this member is offered to the model. Default is per member, per the toolset's documentation. A member whose enabled resolves false is withheld from the served schema.

      - `wait: optional BrowserWaitConfig or null`

        `wait`'s config overrides.

        - `defer_loading: optional boolean or null`

          Defer loading for this member. Must resolve to the same value on every enabled member of the toolset.

        - `enabled: optional boolean or null`

          Whether this member is offered to the model. Default is per member, per the toolset's documentation. A member whose enabled resolves false is withheld from the served schema.

      - `zoom: optional BrowserZoomConfig or null`

        `zoom`'s config overrides.

        - `defer_loading: optional boolean or null`

          Defer loading for this member. Must resolve to the same value on every enabled member of the toolset.

        - `enabled: optional boolean or null`

          Whether this member is offered to the model. Default is per member, per the toolset's documentation. A member whose enabled resolves false is withheld from the served schema.

  - `MemoryTool20250818 object`

    - `type: "memory_20250818"`

    - `name: "memory"`

      Name of the tool.

      This is how the tool will be called by the model and in `tool_use` blocks.

    - `allowed_callers: optional array of "direct" or "code_execution_20250825" or "code_execution_20260120" or "code_execution_20260521"`

      - `"direct"`

      - `"code_execution_20250825"`

      - `"code_execution_20260120"`

      - `"code_execution_20260521"`

    - `cache_control: optional CacheControlEphemeral or null`

      Create a cache control breakpoint at this content block.

    - `defer_loading: optional boolean`

      If true, tool will not be included in initial system prompt. Only loaded when returned via tool_reference from tool search.

    - `input_examples: optional array of map[unknown]`

    - `strict: optional boolean`

      When true, guarantees schema validation on tool names and inputs

  - `ComputerToolset20260801 object`

    The computer toolset: a single `tools[]` entry (carrying no
    `name`) that declares the computer tool family. The model is
    served the family's tool with any members disabled via `configs`
    removed from its schema. Every member is enabled by default, zoom
    included. The single-tool options `display_number` and
    `enable_zoom` are not fields of a toolset entry — it carries only
    `type`, `configs`, and `cache_control`; zoom is controlled
    via `configs.zoom.enabled`.

    - `type: "computer_toolset_20260801"`

    - `cache_control: optional CacheControlEphemeral or null`

      Create a cache control breakpoint at this content block.

    - `configs: optional ComputerToolsetConfigs or null`

      Sparse per-member overrides, keyed by member name. Absent, null, and {} are equivalent; a member's defaults apply wherever its key is absent.

      - `type: optional ComputerTypeConfig or null`

        `type`'s config overrides.

        - `defer_loading: optional boolean or null`

          Defer loading for this member. Must resolve to the same value on every enabled member of the toolset.

        - `enabled: optional boolean or null`

          Whether this member is offered to the model. Default is per member, per the toolset's documentation. A member whose enabled resolves false is withheld from the served schema.

      - `cursor_position: optional ComputerCursorPositionConfig or null`

        `cursor_position`'s config overrides.

        - `defer_loading: optional boolean or null`

          Defer loading for this member. Must resolve to the same value on every enabled member of the toolset.

        - `enabled: optional boolean or null`

          Whether this member is offered to the model. Default is per member, per the toolset's documentation. A member whose enabled resolves false is withheld from the served schema.

      - `double_click: optional ComputerDoubleClickConfig or null`

        `double_click`'s config overrides.

        - `defer_loading: optional boolean or null`

          Defer loading for this member. Must resolve to the same value on every enabled member of the toolset.

        - `enabled: optional boolean or null`

          Whether this member is offered to the model. Default is per member, per the toolset's documentation. A member whose enabled resolves false is withheld from the served schema.

      - `hold_key: optional ComputerHoldKeyConfig or null`

        `hold_key`'s config overrides.

        - `defer_loading: optional boolean or null`

          Defer loading for this member. Must resolve to the same value on every enabled member of the toolset.

        - `enabled: optional boolean or null`

          Whether this member is offered to the model. Default is per member, per the toolset's documentation. A member whose enabled resolves false is withheld from the served schema.

      - `key: optional ComputerKeyConfig or null`

        `key`'s config overrides.

        - `defer_loading: optional boolean or null`

          Defer loading for this member. Must resolve to the same value on every enabled member of the toolset.

        - `enabled: optional boolean or null`

          Whether this member is offered to the model. Default is per member, per the toolset's documentation. A member whose enabled resolves false is withheld from the served schema.

      - `left_click: optional ComputerLeftClickConfig or null`

        `left_click`'s config overrides.

        - `defer_loading: optional boolean or null`

          Defer loading for this member. Must resolve to the same value on every enabled member of the toolset.

        - `enabled: optional boolean or null`

          Whether this member is offered to the model. Default is per member, per the toolset's documentation. A member whose enabled resolves false is withheld from the served schema.

      - `left_click_drag: optional ComputerLeftClickDragConfig or null`

        `left_click_drag`'s config overrides.

        - `defer_loading: optional boolean or null`

          Defer loading for this member. Must resolve to the same value on every enabled member of the toolset.

        - `enabled: optional boolean or null`

          Whether this member is offered to the model. Default is per member, per the toolset's documentation. A member whose enabled resolves false is withheld from the served schema.

      - `left_mouse_down: optional ComputerLeftMouseDownConfig or null`

        `left_mouse_down`'s config overrides.

        - `defer_loading: optional boolean or null`

          Defer loading for this member. Must resolve to the same value on every enabled member of the toolset.

        - `enabled: optional boolean or null`

          Whether this member is offered to the model. Default is per member, per the toolset's documentation. A member whose enabled resolves false is withheld from the served schema.

      - `left_mouse_up: optional ComputerLeftMouseUpConfig or null`

        `left_mouse_up`'s config overrides.

        - `defer_loading: optional boolean or null`

          Defer loading for this member. Must resolve to the same value on every enabled member of the toolset.

        - `enabled: optional boolean or null`

          Whether this member is offered to the model. Default is per member, per the toolset's documentation. A member whose enabled resolves false is withheld from the served schema.

      - `middle_click: optional ComputerMiddleClickConfig or null`

        `middle_click`'s config overrides.

        - `defer_loading: optional boolean or null`

          Defer loading for this member. Must resolve to the same value on every enabled member of the toolset.

        - `enabled: optional boolean or null`

          Whether this member is offered to the model. Default is per member, per the toolset's documentation. A member whose enabled resolves false is withheld from the served schema.

      - `mouse_move: optional ComputerMouseMoveConfig or null`

        `mouse_move`'s config overrides.

        - `defer_loading: optional boolean or null`

          Defer loading for this member. Must resolve to the same value on every enabled member of the toolset.

        - `enabled: optional boolean or null`

          Whether this member is offered to the model. Default is per member, per the toolset's documentation. A member whose enabled resolves false is withheld from the served schema.

      - `right_click: optional ComputerRightClickConfig or null`

        `right_click`'s config overrides.

        - `defer_loading: optional boolean or null`

          Defer loading for this member. Must resolve to the same value on every enabled member of the toolset.

        - `enabled: optional boolean or null`

          Whether this member is offered to the model. Default is per member, per the toolset's documentation. A member whose enabled resolves false is withheld from the served schema.

      - `screenshot: optional ComputerScreenshotConfig or null`

        `screenshot`'s config overrides.

        - `defer_loading: optional boolean or null`

          Defer loading for this member. Must resolve to the same value on every enabled member of the toolset.

        - `enabled: optional boolean or null`

          Whether this member is offered to the model. Default is per member, per the toolset's documentation. A member whose enabled resolves false is withheld from the served schema.

      - `scroll: optional ComputerScrollConfig or null`

        `scroll`'s config overrides.

        - `defer_loading: optional boolean or null`

          Defer loading for this member. Must resolve to the same value on every enabled member of the toolset.

        - `enabled: optional boolean or null`

          Whether this member is offered to the model. Default is per member, per the toolset's documentation. A member whose enabled resolves false is withheld from the served schema.

      - `triple_click: optional ComputerTripleClickConfig or null`

        `triple_click`'s config overrides.

        - `defer_loading: optional boolean or null`

          Defer loading for this member. Must resolve to the same value on every enabled member of the toolset.

        - `enabled: optional boolean or null`

          Whether this member is offered to the model. Default is per member, per the toolset's documentation. A member whose enabled resolves false is withheld from the served schema.

      - `wait: optional ComputerWaitConfig or null`

        `wait`'s config overrides.

        - `defer_loading: optional boolean or null`

          Defer loading for this member. Must resolve to the same value on every enabled member of the toolset.

        - `enabled: optional boolean or null`

          Whether this member is offered to the model. Default is per member, per the toolset's documentation. A member whose enabled resolves false is withheld from the served schema.

      - `zoom: optional ComputerZoomConfig or null`

        `zoom`'s config overrides.

        - `defer_loading: optional boolean or null`

          Defer loading for this member. Must resolve to the same value on every enabled member of the toolset.

        - `enabled: optional boolean or null`

          Whether this member is offered to the model. Default is per member, per the toolset's documentation. A member whose enabled resolves false is withheld from the served schema.

  - `ToolTextEditor20250124 object`

    - `type: "text_editor_20250124"`

    - `name: "str_replace_editor"`

      Name of the tool.

      This is how the tool will be called by the model and in `tool_use` blocks.

    - `allowed_callers: optional array of "direct" or "code_execution_20250825" or "code_execution_20260120" or "code_execution_20260521"`

      - `"direct"`

      - `"code_execution_20250825"`

      - `"code_execution_20260120"`

      - `"code_execution_20260521"`

    - `cache_control: optional CacheControlEphemeral or null`

      Create a cache control breakpoint at this content block.

    - `defer_loading: optional boolean`

      If true, tool will not be included in initial system prompt. Only loaded when returned via tool_reference from tool search.

    - `input_examples: optional array of map[unknown]`

    - `strict: optional boolean`

      When true, guarantees schema validation on tool names and inputs

  - `ToolTextEditor20250429 object`

    - `type: "text_editor_20250429"`

    - `name: "str_replace_based_edit_tool"`

      Name of the tool.

      This is how the tool will be called by the model and in `tool_use` blocks.

    - `allowed_callers: optional array of "direct" or "code_execution_20250825" or "code_execution_20260120" or "code_execution_20260521"`

      - `"direct"`

      - `"code_execution_20250825"`

      - `"code_execution_20260120"`

      - `"code_execution_20260521"`

    - `cache_control: optional CacheControlEphemeral or null`

      Create a cache control breakpoint at this content block.

    - `defer_loading: optional boolean`

      If true, tool will not be included in initial system prompt. Only loaded when returned via tool_reference from tool search.

    - `input_examples: optional array of map[unknown]`

    - `strict: optional boolean`

      When true, guarantees schema validation on tool names and inputs

  - `ToolTextEditor20250728 object`

    - `type: "text_editor_20250728"`

    - `name: "str_replace_based_edit_tool"`

      Name of the tool.

      This is how the tool will be called by the model and in `tool_use` blocks.

    - `allowed_callers: optional array of "direct" or "code_execution_20250825" or "code_execution_20260120" or "code_execution_20260521"`

      - `"direct"`

      - `"code_execution_20250825"`

      - `"code_execution_20260120"`

      - `"code_execution_20260521"`

    - `cache_control: optional CacheControlEphemeral or null`

      Create a cache control breakpoint at this content block.

    - `defer_loading: optional boolean`

      If true, tool will not be included in initial system prompt. Only loaded when returned via tool_reference from tool search.

    - `input_examples: optional array of map[unknown]`

    - `max_characters: optional number or null`

      Maximum number of characters to display when viewing a file. If not specified, defaults to displaying the full file.

      minimum: 1

    - `strict: optional boolean`

      When true, guarantees schema validation on tool names and inputs

  - `WebSearchTool20250305 object`

    - `type: "web_search_20250305"`

    - `name: "web_search"`

      Name of the tool.

      This is how the tool will be called by the model and in `tool_use` blocks.

    - `allowed_callers: optional array of "direct" or "code_execution_20250825" or "code_execution_20260120" or "code_execution_20260521"`

      - `"direct"`

      - `"code_execution_20250825"`

      - `"code_execution_20260120"`

      - `"code_execution_20260521"`

    - `allowed_domains: optional array of string or null`

      If provided, only these domains will be included in results. Cannot be used alongside `blocked_domains`.

    - `blocked_domains: optional array of string or null`

      If provided, these domains will never appear in results. Cannot be used alongside `allowed_domains`.

    - `cache_control: optional CacheControlEphemeral or null`

      Create a cache control breakpoint at this content block.

    - `defer_loading: optional boolean`

      If true, tool will not be included in initial system prompt. Only loaded when returned via tool_reference from tool search.

    - `max_uses: optional number or null`

      Maximum number of times the tool can be used in the API request.

      minimum: 1

    - `strict: optional boolean`

      When true, guarantees schema validation on tool names and inputs

    - `user_location: optional UserLocation or null`

      Parameters for the user's location. Used to provide more relevant search results.

      - `type: "approximate"`

      - `city: optional string or null`

        The city of the user.

        minLength: 1, maxLength: 255

      - `country: optional string or null`

        The two letter [ISO country code](https://en.wikipedia.org/wiki/ISO_3166-1_alpha-2) of the user.

        minLength: 2, maxLength: 2

      - `region: optional string or null`

        The region of the user.

        minLength: 1, maxLength: 255

      - `timezone: optional string or null`

        The [IANA timezone](https://nodatime.org/TimeZones) of the user.

        minLength: 1, maxLength: 255

  - `WebFetchTool20250910 object`

    - `type: "web_fetch_20250910"`

    - `name: "web_fetch"`

      Name of the tool.

      This is how the tool will be called by the model and in `tool_use` blocks.

    - `allowed_callers: optional array of "direct" or "code_execution_20250825" or "code_execution_20260120" or "code_execution_20260521"`

      - `"direct"`

      - `"code_execution_20250825"`

      - `"code_execution_20260120"`

      - `"code_execution_20260521"`

    - `allowed_domains: optional array of string or null`

      List of domains to allow fetching from

    - `blocked_domains: optional array of string or null`

      List of domains to block fetching from

    - `cache_control: optional CacheControlEphemeral or null`

      Create a cache control breakpoint at this content block.

    - `citations: optional CitationsConfigParam or null`

      Citations configuration for fetched documents. Citations are disabled by default.

      - `enabled: optional boolean`

    - `defer_loading: optional boolean`

      If true, tool will not be included in initial system prompt. Only loaded when returned via tool_reference from tool search.

    - `max_content_tokens: optional number or null`

      Maximum number of tokens used by including web page text content in the context. The limit is approximate and does not apply to binary content such as PDFs.

      minimum: 1

    - `max_uses: optional number or null`

      Maximum number of times the tool can be used in the API request.

      minimum: 1

    - `strict: optional boolean`

      When true, guarantees schema validation on tool names and inputs

    - `url_sources: optional WebFetchURLSources or null`

      Which sources contribute to the set of URLs the tool may fetch. Omitted means every source.

      - `client_tool_results: optional WebFetchURLSourceAll or WebFetchURLSourceNone or WebFetchURLSourceOnly or WebFetchURLSourceExcept`

        Which client tools' results contribute fetchable URLs: "all", "none", or an only or except list of client tool names from tools[].

        - `WebFetchURLSourceAll object`

          The `url_sources` variant under which a source contributes in
          full: every result of the tool filter's source, or all user input.

          - `type: "all"`

        - `WebFetchURLSourceNone object`

          The `url_sources` variant under which a source contributes nothing:
          no result of the tool filter's source, or no user input.

          - `type: "none"`

        - `WebFetchURLSourceOnly object`

          The tool filter variant under which only the named tools' results
          contribute.

          - `type: "only"`

          - `tools: array of WebFetchURLSourceToolReference`

            - `type: "tool_reference"`

            - `name: string`

        - `WebFetchURLSourceExcept object`

          The tool filter variant under which every result but the named
          tools' contributes.

          - `type: "except"`

          - `tools: array of WebFetchURLSourceToolReference`

            - `type: "tool_reference"`

            - `name: string`

      - `server_tool_results: optional WebFetchURLSourceAll or WebFetchURLSourceNone or WebFetchURLSourceOnly or WebFetchURLSourceExcept`

        Which server tools' results contribute fetchable URLs: "all", "none", or an only or except list of server tool names from tools[]; only web_search and web_fetch results ever contribute.

        - `WebFetchURLSourceAll object`

          The `url_sources` variant under which a source contributes in
          full: every result of the tool filter's source, or all user input.

        - `WebFetchURLSourceNone object`

          The `url_sources` variant under which a source contributes nothing:
          no result of the tool filter's source, or no user input.

        - `WebFetchURLSourceOnly object`

          The tool filter variant under which only the named tools' results
          contribute.

        - `WebFetchURLSourceExcept object`

          The tool filter variant under which every result but the named
          tools' contributes.

      - `user_input: optional WebFetchURLSourceAll or WebFetchURLSourceNone`

        Whether URLs in user messages are fetchable: "all" or "none".

        - `WebFetchURLSourceAll object`

          The `url_sources` variant under which a source contributes in
          full: every result of the tool filter's source, or all user input.

        - `WebFetchURLSourceNone object`

          The `url_sources` variant under which a source contributes nothing:
          no result of the tool filter's source, or no user input.

  - `WebSearchTool20260209 object`

    - `type: "web_search_20260209"`

    - `name: "web_search"`

      Name of the tool.

      This is how the tool will be called by the model and in `tool_use` blocks.

    - `allowed_callers: optional array of "direct" or "code_execution_20250825" or "code_execution_20260120" or "code_execution_20260521"`

      - `"direct"`

      - `"code_execution_20250825"`

      - `"code_execution_20260120"`

      - `"code_execution_20260521"`

    - `allowed_domains: optional array of string or null`

      If provided, only these domains will be included in results. Cannot be used alongside `blocked_domains`.

    - `blocked_domains: optional array of string or null`

      If provided, these domains will never appear in results. Cannot be used alongside `allowed_domains`.

    - `cache_control: optional CacheControlEphemeral or null`

      Create a cache control breakpoint at this content block.

    - `defer_loading: optional boolean`

      If true, tool will not be included in initial system prompt. Only loaded when returned via tool_reference from tool search.

    - `max_uses: optional number or null`

      Maximum number of times the tool can be used in the API request.

      minimum: 1

    - `strict: optional boolean`

      When true, guarantees schema validation on tool names and inputs

    - `user_location: optional UserLocation or null`

      Parameters for the user's location. Used to provide more relevant search results.

  - `WebFetchTool20260209 object`

    - `type: "web_fetch_20260209"`

    - `name: "web_fetch"`

      Name of the tool.

      This is how the tool will be called by the model and in `tool_use` blocks.

    - `allowed_callers: optional array of "direct" or "code_execution_20250825" or "code_execution_20260120" or "code_execution_20260521"`

      - `"direct"`

      - `"code_execution_20250825"`

      - `"code_execution_20260120"`

      - `"code_execution_20260521"`

    - `allowed_domains: optional array of string or null`

      List of domains to allow fetching from

    - `blocked_domains: optional array of string or null`

      List of domains to block fetching from

    - `cache_control: optional CacheControlEphemeral or null`

      Create a cache control breakpoint at this content block.

    - `citations: optional CitationsConfigParam or null`

      Citations configuration for fetched documents. Citations are disabled by default.

    - `defer_loading: optional boolean`

      If true, tool will not be included in initial system prompt. Only loaded when returned via tool_reference from tool search.

    - `max_content_tokens: optional number or null`

      Maximum number of tokens used by including web page text content in the context. The limit is approximate and does not apply to binary content such as PDFs.

      minimum: 1

    - `max_uses: optional number or null`

      Maximum number of times the tool can be used in the API request.

      minimum: 1

    - `strict: optional boolean`

      When true, guarantees schema validation on tool names and inputs

    - `url_sources: optional WebFetchURLSources or null`

      Which sources contribute to the set of URLs the tool may fetch. Omitted means every source.

  - `WebFetchTool20260309 object`

    Web fetch tool with use_cache parameter for bypassing cached content.

    - `type: "web_fetch_20260309"`

    - `name: "web_fetch"`

      Name of the tool.

      This is how the tool will be called by the model and in `tool_use` blocks.

    - `allowed_callers: optional array of "direct" or "code_execution_20250825" or "code_execution_20260120" or "code_execution_20260521"`

      - `"direct"`

      - `"code_execution_20250825"`

      - `"code_execution_20260120"`

      - `"code_execution_20260521"`

    - `allowed_domains: optional array of string or null`

      List of domains to allow fetching from

    - `blocked_domains: optional array of string or null`

      List of domains to block fetching from

    - `cache_control: optional CacheControlEphemeral or null`

      Create a cache control breakpoint at this content block.

    - `citations: optional CitationsConfigParam or null`

      Citations configuration for fetched documents. Citations are disabled by default.

    - `defer_loading: optional boolean`

      If true, tool will not be included in initial system prompt. Only loaded when returned via tool_reference from tool search.

    - `max_content_tokens: optional number or null`

      Maximum number of tokens used by including web page text content in the context. The limit is approximate and does not apply to binary content such as PDFs.

      minimum: 1

    - `max_uses: optional number or null`

      Maximum number of times the tool can be used in the API request.

      minimum: 1

    - `strict: optional boolean`

      When true, guarantees schema validation on tool names and inputs

    - `url_sources: optional WebFetchURLSources or null`

      Which sources contribute to the set of URLs the tool may fetch. Omitted means every source.

    - `use_cache: optional boolean`

      Whether to use cached content. Set to false to bypass the cache and fetch fresh content. Only set to false when the user explicitly requests fresh content or when fetching rapidly-changing sources.

  - `WebSearchTool20260318 object`

    - `type: "web_search_20260318"`

    - `name: "web_search"`

      Name of the tool.

      This is how the tool will be called by the model and in `tool_use` blocks.

    - `allowed_callers: optional array of "direct" or "code_execution_20250825" or "code_execution_20260120" or "code_execution_20260521"`

      - `"direct"`

      - `"code_execution_20250825"`

      - `"code_execution_20260120"`

      - `"code_execution_20260521"`

    - `allowed_domains: optional array of string or null`

      If provided, only these domains will be included in results. Cannot be used alongside `blocked_domains`.

    - `blocked_domains: optional array of string or null`

      If provided, these domains will never appear in results. Cannot be used alongside `allowed_domains`.

    - `cache_control: optional CacheControlEphemeral or null`

      Create a cache control breakpoint at this content block.

    - `defer_loading: optional boolean`

      If true, tool will not be included in initial system prompt. Only loaded when returned via tool_reference from tool search.

    - `max_uses: optional number or null`

      Maximum number of times the tool can be used in the API request.

      minimum: 1

    - `response_inclusion: optional "full" or "excluded"`

      How this tool's result blocks appear in the API response when the result was consumed by a completed code_execution call in the same turn. 'full' returns the complete content (default). 'excluded' drops the nested server_tool_use and result block pair entirely. Results from direct calls, or from code_execution calls that paused before completing, are always returned in full so they can be sent back on the next turn.

      - `"full"`

      - `"excluded"`

    - `strict: optional boolean`

      When true, guarantees schema validation on tool names and inputs

    - `user_location: optional UserLocation or null`

      Parameters for the user's location. Used to provide more relevant search results.

  - `WebFetchTool20260318 object`

    - `type: "web_fetch_20260318"`

    - `name: "web_fetch"`

      Name of the tool.

      This is how the tool will be called by the model and in `tool_use` blocks.

    - `allowed_callers: optional array of "direct" or "code_execution_20250825" or "code_execution_20260120" or "code_execution_20260521"`

      - `"direct"`

      - `"code_execution_20250825"`

      - `"code_execution_20260120"`

      - `"code_execution_20260521"`

    - `allowed_domains: optional array of string or null`

      List of domains to allow fetching from

    - `blocked_domains: optional array of string or null`

      List of domains to block fetching from

    - `cache_control: optional CacheControlEphemeral or null`

      Create a cache control breakpoint at this content block.

    - `citations: optional CitationsConfigParam or null`

      Citations configuration for fetched documents. Citations are disabled by default.

    - `defer_loading: optional boolean`

      If true, tool will not be included in initial system prompt. Only loaded when returned via tool_reference from tool search.

    - `max_content_tokens: optional number or null`

      Maximum number of tokens used by including web page text content in the context. The limit is approximate and does not apply to binary content such as PDFs.

      minimum: 1

    - `max_uses: optional number or null`

      Maximum number of times the tool can be used in the API request.

      minimum: 1

    - `response_inclusion: optional "full" or "excluded"`

      How this tool's result blocks appear in the API response when the result was consumed by a completed code_execution call in the same turn. 'full' returns the complete content (default). 'excluded' drops the nested server_tool_use and result block pair entirely. Results from direct calls, or from code_execution calls that paused before completing, are always returned in full so they can be sent back on the next turn.

      - `"full"`

      - `"excluded"`

    - `strict: optional boolean`

      When true, guarantees schema validation on tool names and inputs

    - `url_sources: optional WebFetchURLSources or null`

      Which sources contribute to the set of URLs the tool may fetch. Omitted means every source.

    - `use_cache: optional boolean`

      Whether to use cached content. Set to false to bypass the cache and fetch fresh content. Only set to false when the user explicitly requests fresh content or when fetching rapidly-changing sources.

  - `ToolSearchToolBM25_20251119 object`

    - `type: "tool_search_tool_bm25_20251119" or "tool_search_tool_bm25"`

      - `"tool_search_tool_bm25_20251119"`

      - `"tool_search_tool_bm25"`

    - `name: "tool_search_tool_bm25"`

      Name of the tool.

      This is how the tool will be called by the model and in `tool_use` blocks.

    - `allowed_callers: optional array of "direct" or "code_execution_20250825" or "code_execution_20260120" or "code_execution_20260521"`

      - `"direct"`

      - `"code_execution_20250825"`

      - `"code_execution_20260120"`

      - `"code_execution_20260521"`

    - `cache_control: optional CacheControlEphemeral or null`

      Create a cache control breakpoint at this content block.

    - `defer_loading: optional boolean`

      If true, tool will not be included in initial system prompt. Only loaded when returned via tool_reference from tool search.

    - `strict: optional boolean`

      When true, guarantees schema validation on tool names and inputs

  - `ToolSearchToolRegex20251119 object`

    - `type: "tool_search_tool_regex_20251119" or "tool_search_tool_regex"`

      - `"tool_search_tool_regex_20251119"`

      - `"tool_search_tool_regex"`

    - `name: "tool_search_tool_regex"`

      Name of the tool.

      This is how the tool will be called by the model and in `tool_use` blocks.

    - `allowed_callers: optional array of "direct" or "code_execution_20250825" or "code_execution_20260120" or "code_execution_20260521"`

      - `"direct"`

      - `"code_execution_20250825"`

      - `"code_execution_20260120"`

      - `"code_execution_20260521"`

    - `cache_control: optional CacheControlEphemeral or null`

      Create a cache control breakpoint at this content block.

    - `defer_loading: optional boolean`

      If true, tool will not be included in initial system prompt. Only loaded when returned via tool_reference from tool search.

    - `strict: optional boolean`

      When true, guarantees schema validation on tool names and inputs

  - `WaitTool20261101 object`

    The tool that the model calls when it has nothing to do until a running
    tool call has a result.

    Declare it from the first request of a conversation, so that `tools` does not
    change midway. A request must declare it once `messages` holds a `tool_result`
    whose `status` is `running`, or a later result for the same call.

    The API does not wait. After a `wait` call, send your next request when a
    result is ready, or when any `timeout_seconds` in the `wait` call's input or
    your `max_wait_seconds` has passed. In that request, answer the `wait` call
    with a `tool_result` of its own, and send each ready result as a `tool_result`
    with the `tool_use_id` of the call that it belongs to.

    - `type: "wait_20261101"`

    - `name: "wait"`

      Name of the tool.

      This is how the tool will be called by the model and in `tool_use` blocks.

    - `cache_control: optional CacheControlEphemeral or null`

      Create a cache control breakpoint at this content block.

    - `max_wait_seconds: optional number`

      The longest that one wait may last, in seconds. The model is told this limit. The API does not enforce it, so your code must end the wait.

      minimum: 1, maximum: 86400

### Tool Use Block

- `ToolUseBlock object`

  - `type: "tool_use"`

    default: tool_use

  - `id: string`

    pattern: ^[a-zA-Z0-9_-]+$

  - `caller: DirectCaller or ServerToolCaller or ServerToolCaller20260120`

    default: {"type":"direct"}

    - `DirectCaller object`

      Tool invocation directly from the model.

      - `type: "direct"`

    - `ServerToolCaller object`

      Tool invocation generated by a server-side tool.

      - `type: "code_execution_20250825"`

      - `tool_id: string`

        pattern: ^srvtoolu_[a-zA-Z0-9_]+$

    - `ServerToolCaller20260120 object`

      - `type: "code_execution_20260120"`

      - `tool_id: string`

        pattern: ^srvtoolu_[a-zA-Z0-9_]+$

  - `input: map[unknown]`

  - `name: string`

    minLength: 1

  - `toolset_name: optional string or null`

    For a toolset member tool_use, the toolset family.

    minLength: 1, maxLength: 64, pattern: ^[a-zA-Z0-9_-]+$

### Tool Use Block Param

- `ToolUseBlockParam object`

  - `type: "tool_use"`

  - `id: string`

    pattern: ^[a-zA-Z0-9_-]+$

  - `input: map[unknown]`

  - `name: string`

    minLength: 1, maxLength: 200

  - `cache_control: optional CacheControlEphemeral or null`

    Create a cache control breakpoint at this content block.

    - `type: "ephemeral"`

    - `ttl: optional "5m" or "1h"`

      The time-to-live for the cache control breakpoint.

      This may be one the following values:

      - `5m`: 5 minutes
      - `1h`: 1 hour

      Defaults to `5m`. See [prompt caching pricing](https://platform.claude.com/docs/en/build-with-claude/prompt-caching?sdk=http) for details.

      - `"5m"`

      - `"1h"`

  - `caller: optional DirectCaller or ServerToolCaller or ServerToolCaller20260120`

    - `DirectCaller object`

      Tool invocation directly from the model.

      - `type: "direct"`

    - `ServerToolCaller object`

      Tool invocation generated by a server-side tool.

      - `type: "code_execution_20250825"`

      - `tool_id: string`

        pattern: ^srvtoolu_[a-zA-Z0-9_]+$

    - `ServerToolCaller20260120 object`

      - `type: "code_execution_20260120"`

      - `tool_id: string`

        pattern: ^srvtoolu_[a-zA-Z0-9_]+$

  - `toolset_name: optional string or null`

    For a toolset member tool_use, the toolset family this member belongs to.

    minLength: 1, maxLength: 64, pattern: ^[a-zA-Z0-9_-]+$

### Tool Use Caller

- `ToolUseCaller = DirectCaller or ServerToolCaller or ServerToolCaller20260120`

  Which party invoked the tool call: the model directly, or a server tool on its behalf.

  - `DirectCaller object`

    Tool invocation directly from the model.

    - `type: "direct"`

  - `ServerToolCaller object`

    Tool invocation generated by a server-side tool.

    - `type: "code_execution_20250825"`

    - `tool_id: string`

      pattern: ^srvtoolu_[a-zA-Z0-9_]+$

  - `ServerToolCaller20260120 object`

    - `type: "code_execution_20260120"`

    - `tool_id: string`

      pattern: ^srvtoolu_[a-zA-Z0-9_]+$

### Toolset Tool Use Block

- `ToolsetToolUseBlock = BrowserToolUseBlock or ComputerToolUseBlock or ToolUseBlock`

  - `BrowserToolUseBlock = BrowserNavigateToolUseBlock or BrowserListTabsToolUseBlock or BrowserNewTabToolUseBlock or 28 more`

    - `BrowserNavigateToolUseBlock object`

      - `type: "tool_use"`

        default: tool_use

      - `id: string`

        pattern: ^[a-zA-Z0-9_-]+$

      - `caller: ToolUseCaller`

        Which party invoked the tool call: the model directly, or a server tool on its behalf.

        - `DirectCaller object`

          Tool invocation directly from the model.

          - `type: "direct"`

        - `ServerToolCaller object`

          Tool invocation generated by a server-side tool.

          - `type: "code_execution_20250825"`

          - `tool_id: string`

            pattern: ^srvtoolu_[a-zA-Z0-9_]+$

        - `ServerToolCaller20260120 object`

          - `type: "code_execution_20260120"`

          - `tool_id: string`

            pattern: ^srvtoolu_[a-zA-Z0-9_]+$

      - `input: BrowserNavigateInput`

        Navigate to a URL, or go back/forward/reload in history. The protocol may be
        omitted (defaults to https://).

        - `url: string`

          The URL to navigate to, or "back" / "forward" / "reload" for history navigation.

        - `tab_id: optional string or null`

          Tab to act on. Defaults to the active tab when omitted.

      - `name: "navigate"`

      - `toolset_name: "browser"`

    - `BrowserListTabsToolUseBlock object`

      - `type: "tool_use"`

        default: tool_use

      - `id: string`

        pattern: ^[a-zA-Z0-9_-]+$

      - `caller: ToolUseCaller`

        Which party invoked the tool call: the model directly, or a server tool on its behalf.

      - `input: BrowserListTabsInput`

        List all open tabs with each tab's tab_id, title, and URL.

      - `name: "list_tabs"`

      - `toolset_name: "browser"`

    - `BrowserNewTabToolUseBlock object`

      - `type: "tool_use"`

        default: tool_use

      - `id: string`

        pattern: ^[a-zA-Z0-9_-]+$

      - `caller: ToolUseCaller`

        Which party invoked the tool call: the model directly, or a server tool on its behalf.

      - `input: BrowserNewTabInput`

        Open a new empty tab and return its tab_id.

      - `name: "new_tab"`

      - `toolset_name: "browser"`

    - `BrowserSwitchTabToolUseBlock object`

      - `type: "tool_use"`

        default: tool_use

      - `id: string`

        pattern: ^[a-zA-Z0-9_-]+$

      - `caller: ToolUseCaller`

        Which party invoked the tool call: the model directly, or a server tool on its behalf.

      - `input: BrowserSwitchTabInput`

        Make the tab with the given tab_id the active tab — the tab that actions without
        a tab_id apply to.

        - `tab_id: string`

          The tab to switch to.

      - `name: "switch_tab"`

      - `toolset_name: "browser"`

    - `BrowserCloseTabToolUseBlock object`

      - `type: "tool_use"`

        default: tool_use

      - `id: string`

        pattern: ^[a-zA-Z0-9_-]+$

      - `caller: ToolUseCaller`

        Which party invoked the tool call: the model directly, or a server tool on its behalf.

      - `input: BrowserCloseTabInput`

        Close the tab with the given tab_id.

        - `tab_id: string`

          The tab to close.

      - `name: "close_tab"`

      - `toolset_name: "browser"`

    - `BrowserReadPageToolUseBlock object`

      - `type: "tool_use"`

        default: tool_use

      - `id: string`

        pattern: ^[a-zA-Z0-9_-]+$

      - `caller: ToolUseCaller`

        Which party invoked the tool call: the model directly, or a server tool on its behalf.

      - `input: BrowserReadPageInput`

        Return a structured accessibility tree of the page (or the subtree rooted at
        `ref`), with element references like [ref_7] that can be used as targets on later
        actions. Output is capped at 50,000 characters — narrow with `ref` or a smaller
        `depth` when exceeded.

        - `depth: optional number or null`

          Maximum tree depth. Default 15.

          minimum: 1

        - `filter: optional BrowserReadPageFilter or null`

          Which elements to include. Omitted: every visible element. "interactive": interactive elements only. "all": additionally includes off-viewport elements.

          - `"all"`

          - `"interactive"`

        - `ref: optional string or null`

          Element reference to read a subtree from. Omit to read from the page root.

        - `tab_id: optional string or null`

          Tab to act on. Defaults to the active tab when omitted.

      - `name: "read_page"`

      - `toolset_name: "browser"`

    - `BrowserGetPageTextToolUseBlock object`

      - `type: "tool_use"`

        default: tool_use

      - `id: string`

        pattern: ^[a-zA-Z0-9_-]+$

      - `caller: ToolUseCaller`

        Which party invoked the tool call: the model directly, or a server tool on its behalf.

      - `input: BrowserGetPageTextInput`

        Return the page's visible text content as plain text, prioritizing article
        content. Suited to articles, documentation, and other text-heavy pages.

        - `tab_id: optional string or null`

          Tab to act on. Defaults to the active tab when omitted.

      - `name: "get_page_text"`

      - `toolset_name: "browser"`

    - `BrowserReadConsoleToolUseBlock object`

      - `type: "tool_use"`

        default: tool_use

      - `id: string`

        pattern: ^[a-zA-Z0-9_-]+$

      - `caller: ToolUseCaller`

        Which party invoked the tool call: the model directly, or a server tool on its behalf.

      - `input: BrowserReadConsoleInput`

        Return console output (log entries, errors, warnings) accumulated since the
        driver attached to the tab and since the last read, one line per entry. An empty
        result does not mean no traffic for a tab that predates attach.

        - `tab_id: optional string or null`

          Tab to act on. Defaults to the active tab when omitted.

      - `name: "read_console"`

      - `toolset_name: "browser"`

    - `BrowserReadNetworkToolUseBlock object`

      - `type: "tool_use"`

        default: tool_use

      - `id: string`

        pattern: ^[a-zA-Z0-9_-]+$

      - `caller: ToolUseCaller`

        Which party invoked the tool call: the model directly, or a server tool on its behalf.

      - `input: BrowserReadNetworkInput`

        Return the network requests (method, URL, status, MIME type, timing) recorded
        since the driver attached to the tab and since the last read, one line per entry.
        An empty result does not mean no traffic for a tab that predates attach.

        - `tab_id: optional string or null`

          Tab to act on. Defaults to the active tab when omitted.

      - `name: "read_network"`

      - `toolset_name: "browser"`

    - `BrowserFindToolUseBlock object`

      - `type: "tool_use"`

        default: tool_use

      - `id: string`

        pattern: ^[a-zA-Z0-9_-]+$

      - `caller: ToolUseCaller`

        Which party invoked the tool call: the model directly, or a server tool on its behalf.

      - `input: BrowserFindInput`

        Find elements matching a natural-language description (e.g. "search bar", "add to
        cart button") and return up to 20 matches with element references.

        - `query: string`

          Natural-language description of the element(s) to find.

        - `tab_id: optional string or null`

          Tab to act on. Defaults to the active tab when omitted.

      - `name: "find"`

      - `toolset_name: "browser"`

    - `BrowserFormInputToolUseBlock object`

      - `type: "tool_use"`

        default: tool_use

      - `id: string`

        pattern: ^[a-zA-Z0-9_-]+$

      - `caller: ToolUseCaller`

        Which party invoked the tool call: the model directly, or a server tool on its behalf.

      - `input: BrowserFormInputInput`

        Set the value of a form element (input, textarea, select, checkbox). Use a
        boolean for checkboxes, an option value or text for selects.

        - `target: BrowserRefTarget`

          An element on the page, identified by a reference from a prior `read_page` or
          `find` result. References are scoped to the tab that produced them and become
          stale after navigation or a major re-render.

          - `type: "ref"`

          - `ref: string`

            An element reference (e.g. "ref_7") returned by a prior `read_page` or `find` result.

        - `value: BrowserFormInputValue`

          The value to set.

          - `string`

          - `number`

          - `boolean`

        - `tab_id: optional string or null`

          Tab to act on. Defaults to the active tab when omitted.

      - `name: "form_input"`

      - `toolset_name: "browser"`

    - `BrowserFileUploadToolUseBlock object`

      - `type: "tool_use"`

        default: tool_use

      - `id: string`

        pattern: ^[a-zA-Z0-9_-]+$

      - `caller: ToolUseCaller`

        Which party invoked the tool call: the model directly, or a server tool on its behalf.

      - `input: BrowserFileUploadInput`

        Set the value of a file-input element to one or more files. The target must be an
        element reference; at least one of paths or document_ids is required.

        - `target: BrowserRefTarget`

          An element on the page, identified by a reference from a prior `read_page` or
          `find` result. References are scoped to the tab that produced them and become
          stale after navigation or a major re-render.

        - `document_ids: optional array of string or null`

          References to files the harness has staged, for deployments where the browser executor cannot read the caller's filesystem.

          minItems: 1

        - `paths: optional array of string or null`

          File paths on the browser executor's filesystem.

          minItems: 1

        - `tab_id: optional string or null`

          Tab to act on. Defaults to the active tab when omitted.

      - `name: "file_upload"`

      - `toolset_name: "browser"`

    - `BrowserScrollToToolUseBlock object`

      - `type: "tool_use"`

        default: tool_use

      - `id: string`

        pattern: ^[a-zA-Z0-9_-]+$

      - `caller: ToolUseCaller`

        Which party invoked the tool call: the model directly, or a server tool on its behalf.

      - `input: BrowserScrollToInput`

        Scroll an element into view.

        - `target: BrowserRefTarget`

          An element on the page, identified by a reference from a prior `read_page` or
          `find` result. References are scoped to the tab that produced them and become
          stale after navigation or a major re-render.

        - `tab_id: optional string or null`

          Tab to act on. Defaults to the active tab when omitted.

      - `name: "scroll_to"`

      - `toolset_name: "browser"`

    - `BrowserScreenshotToolUseBlock object`

      - `type: "tool_use"`

        default: tool_use

      - `id: string`

        pattern: ^[a-zA-Z0-9_-]+$

      - `caller: ToolUseCaller`

        Which party invoked the tool call: the model directly, or a server tool on its behalf.

      - `input: BrowserScreenshotInput`

        Capture the current browser viewport.

        - `tab_id: optional string or null`

          Tab to act on. Defaults to the active tab when omitted.

      - `name: "screenshot"`

      - `toolset_name: "browser"`

    - `BrowserZoomToolUseBlock object`

      - `type: "tool_use"`

        default: tool_use

      - `id: string`

        pattern: ^[a-zA-Z0-9_-]+$

      - `caller: ToolUseCaller`

        Which party invoked the tool call: the model directly, or a server tool on its behalf.

      - `input: BrowserZoomInput`

        Return a cropped screenshot of the given viewport region, scaled up for closer
        inspection — useful for small icons, buttons, or text. Coordinates are in the
        same viewport-pixel space as a full screenshot.

        - `region: array of number`

          [x0, y0, x1, y1] in viewport pixels.

          minItems: 4, maxItems: 4

        - `tab_id: optional string or null`

          Tab to act on. Defaults to the active tab when omitted.

      - `name: "zoom"`

      - `toolset_name: "browser"`

    - `BrowserLeftClickToolUseBlock object`

      - `type: "tool_use"`

        default: tool_use

      - `id: string`

        pattern: ^[a-zA-Z0-9_-]+$

      - `caller: ToolUseCaller`

        Which party invoked the tool call: the model directly, or a server tool on its behalf.

      - `input: BrowserLeftClickInput`

        Left-click at a viewport coordinate or on an element by reference.

        - `target: BrowserClickTarget`

          Where to act: either a viewport coordinate or an element reference.

          - `BrowserCoordinateTarget object`

            A point in the browser viewport, in viewport pixels (the same frame as a
            full-viewport screenshot).

            - `type: "coordinate"`

            - `x: number`

              Pixels from the left edge of the viewport.

              minimum: 0

            - `y: number`

              Pixels from the top edge of the viewport.

              minimum: 0

          - `BrowserRefTarget object`

            An element on the page, identified by a reference from a prior `read_page` or
            `find` result. References are scoped to the tab that produced them and become
            stale after navigation or a major re-render.

        - `modifiers: optional string or null`

          Optional modifier key chord to hold for the duration of this action (e.g. "shift", "ctrl+shift", "cmd+alt").

        - `tab_id: optional string or null`

          Tab to act on. Defaults to the active tab when omitted.

      - `name: "left_click"`

      - `toolset_name: "browser"`

    - `BrowserRightClickToolUseBlock object`

      - `type: "tool_use"`

        default: tool_use

      - `id: string`

        pattern: ^[a-zA-Z0-9_-]+$

      - `caller: ToolUseCaller`

        Which party invoked the tool call: the model directly, or a server tool on its behalf.

      - `input: BrowserRightClickInput`

        Right-click at a viewport coordinate or on an element by reference.

        - `target: BrowserClickTarget`

          Where to act: either a viewport coordinate or an element reference.

        - `modifiers: optional string or null`

          Optional modifier key chord to hold for the duration of this action (e.g. "shift", "ctrl+shift", "cmd+alt").

        - `tab_id: optional string or null`

          Tab to act on. Defaults to the active tab when omitted.

      - `name: "right_click"`

      - `toolset_name: "browser"`

    - `BrowserMiddleClickToolUseBlock object`

      - `type: "tool_use"`

        default: tool_use

      - `id: string`

        pattern: ^[a-zA-Z0-9_-]+$

      - `caller: ToolUseCaller`

        Which party invoked the tool call: the model directly, or a server tool on its behalf.

      - `input: BrowserMiddleClickInput`

        Middle-click at a viewport coordinate or on an element by reference.

        - `target: BrowserClickTarget`

          Where to act: either a viewport coordinate or an element reference.

        - `modifiers: optional string or null`

          Optional modifier key chord to hold for the duration of this action (e.g. "shift", "ctrl+shift", "cmd+alt").

        - `tab_id: optional string or null`

          Tab to act on. Defaults to the active tab when omitted.

      - `name: "middle_click"`

      - `toolset_name: "browser"`

    - `BrowserDoubleClickToolUseBlock object`

      - `type: "tool_use"`

        default: tool_use

      - `id: string`

        pattern: ^[a-zA-Z0-9_-]+$

      - `caller: ToolUseCaller`

        Which party invoked the tool call: the model directly, or a server tool on its behalf.

      - `input: BrowserDoubleClickInput`

        Double left-click at a viewport coordinate or on an element by reference.

        - `target: BrowserClickTarget`

          Where to act: either a viewport coordinate or an element reference.

        - `modifiers: optional string or null`

          Optional modifier key chord to hold for the duration of this action (e.g. "shift", "ctrl+shift", "cmd+alt").

        - `tab_id: optional string or null`

          Tab to act on. Defaults to the active tab when omitted.

      - `name: "double_click"`

      - `toolset_name: "browser"`

    - `BrowserTripleClickToolUseBlock object`

      - `type: "tool_use"`

        default: tool_use

      - `id: string`

        pattern: ^[a-zA-Z0-9_-]+$

      - `caller: ToolUseCaller`

        Which party invoked the tool call: the model directly, or a server tool on its behalf.

      - `input: BrowserTripleClickInput`

        Triple left-click at a viewport coordinate or on an element by reference
        (typically selects a line or paragraph).

        - `target: BrowserClickTarget`

          Where to act: either a viewport coordinate or an element reference.

        - `modifiers: optional string or null`

          Optional modifier key chord to hold for the duration of this action (e.g. "shift", "ctrl+shift", "cmd+alt").

        - `tab_id: optional string or null`

          Tab to act on. Defaults to the active tab when omitted.

      - `name: "triple_click"`

      - `toolset_name: "browser"`

    - `BrowserHoverToolUseBlock object`

      - `type: "tool_use"`

        default: tool_use

      - `id: string`

        pattern: ^[a-zA-Z0-9_-]+$

      - `caller: ToolUseCaller`

        Which party invoked the tool call: the model directly, or a server tool on its behalf.

      - `input: BrowserHoverInput`

        Move the cursor to a coordinate or element without clicking.

        - `target: BrowserClickTarget`

          Where to act: either a viewport coordinate or an element reference.

        - `tab_id: optional string or null`

          Tab to act on. Defaults to the active tab when omitted.

      - `name: "hover"`

      - `toolset_name: "browser"`

    - `BrowserLeftClickDragToolUseBlock object`

      - `type: "tool_use"`

        default: tool_use

      - `id: string`

        pattern: ^[a-zA-Z0-9_-]+$

      - `caller: ToolUseCaller`

        Which party invoked the tool call: the model directly, or a server tool on its behalf.

      - `input: BrowserLeftClickDragInput`

        Press at `from`, drag to `target`, release. Both must be coordinate targets.

        - `from: BrowserCoordinateTarget`

          A point in the browser viewport, in viewport pixels (the same frame as a
          full-viewport screenshot).

        - `target: BrowserCoordinateTarget`

          A point in the browser viewport, in viewport pixels (the same frame as a
          full-viewport screenshot).

        - `tab_id: optional string or null`

          Tab to act on. Defaults to the active tab when omitted.

      - `name: "left_click_drag"`

      - `toolset_name: "browser"`

    - `BrowserLeftMouseDownToolUseBlock object`

      - `type: "tool_use"`

        default: tool_use

      - `id: string`

        pattern: ^[a-zA-Z0-9_-]+$

      - `caller: ToolUseCaller`

        Which party invoked the tool call: the model directly, or a server tool on its behalf.

      - `input: BrowserLeftMouseDownInput`

        Press and hold the left mouse button at a viewport coordinate. Pair with
        left_mouse_up to perform a custom drag.

        - `target: BrowserCoordinateTarget`

          A point in the browser viewport, in viewport pixels (the same frame as a
          full-viewport screenshot).

        - `tab_id: optional string or null`

          Tab to act on. Defaults to the active tab when omitted.

      - `name: "left_mouse_down"`

      - `toolset_name: "browser"`

    - `BrowserLeftMouseUpToolUseBlock object`

      - `type: "tool_use"`

        default: tool_use

      - `id: string`

        pattern: ^[a-zA-Z0-9_-]+$

      - `caller: ToolUseCaller`

        Which party invoked the tool call: the model directly, or a server tool on its behalf.

      - `input: BrowserLeftMouseUpInput`

        Release the left mouse button at a viewport coordinate.

        - `target: BrowserCoordinateTarget`

          A point in the browser viewport, in viewport pixels (the same frame as a
          full-viewport screenshot).

        - `tab_id: optional string or null`

          Tab to act on. Defaults to the active tab when omitted.

      - `name: "left_mouse_up"`

      - `toolset_name: "browser"`

    - `BrowserMouseMoveToolUseBlock object`

      - `type: "tool_use"`

        default: tool_use

      - `id: string`

        pattern: ^[a-zA-Z0-9_-]+$

      - `caller: ToolUseCaller`

        Which party invoked the tool call: the model directly, or a server tool on its behalf.

      - `input: BrowserMouseMoveInput`

        Move the pointer to a viewport coordinate without clicking.

        - `target: BrowserCoordinateTarget`

          A point in the browser viewport, in viewport pixels (the same frame as a
          full-viewport screenshot).

        - `tab_id: optional string or null`

          Tab to act on. Defaults to the active tab when omitted.

      - `name: "mouse_move"`

      - `toolset_name: "browser"`

    - `BrowserScrollToolUseBlock object`

      - `type: "tool_use"`

        default: tool_use

      - `id: string`

        pattern: ^[a-zA-Z0-9_-]+$

      - `caller: ToolUseCaller`

        Which party invoked the tool call: the model directly, or a server tool on its behalf.

      - `input: BrowserScrollInput`

        Scroll at a viewport position. `target` must be a coordinate target.

        - `scroll_direction: BrowserScrollDirection`

          - `"up"`

          - `"down"`

          - `"left"`

          - `"right"`

        - `target: BrowserCoordinateTarget`

          A point in the browser viewport, in viewport pixels (the same frame as a
          full-viewport screenshot).

        - `scroll_amount: optional number or null`

          Scroll-wheel notches (1–10). Default 3.

          minimum: 1, maximum: 10

        - `tab_id: optional string or null`

          Tab to act on. Defaults to the active tab when omitted.

      - `name: "scroll"`

      - `toolset_name: "browser"`

    - `BrowserTypeToolUseBlock object`

      - `type: "tool_use"`

        default: tool_use

      - `id: string`

        pattern: ^[a-zA-Z0-9_-]+$

      - `caller: ToolUseCaller`

        Which party invoked the tool call: the model directly, or a server tool on its behalf.

      - `input: BrowserTypeInput`

        Type a literal string at the current focus.

        - `text: string`

          The text to type.

        - `tab_id: optional string or null`

          Tab to act on. Defaults to the active tab when omitted.

      - `name: "type"`

      - `toolset_name: "browser"`

    - `BrowserKeyToolUseBlock object`

      - `type: "tool_use"`

        default: tool_use

      - `id: string`

        pattern: ^[a-zA-Z0-9_-]+$

      - `caller: ToolUseCaller`

        Which party invoked the tool call: the model directly, or a server tool on its behalf.

      - `input: BrowserKeyInput`

        Press a key or key chord. Use "+" to combine modifiers with a key (e.g. "ctrl+a",
        "cmd+shift+p") and space to sequence presses (e.g. "Backspace Backspace Delete").
        Common names like "Return", "Tab", "Escape", "BackSpace" are supported.

        - `text: string`

          The key, chord, or space-separated sequence to press.

        - `repeat: optional number or null`

          Number of times to repeat. Default 1.

          minimum: 1, maximum: 100

        - `tab_id: optional string or null`

          Tab to act on. Defaults to the active tab when omitted.

      - `name: "key"`

      - `toolset_name: "browser"`

    - `BrowserHoldKeyToolUseBlock object`

      - `type: "tool_use"`

        default: tool_use

      - `id: string`

        pattern: ^[a-zA-Z0-9_-]+$

      - `caller: ToolUseCaller`

        Which party invoked the tool call: the model directly, or a server tool on its behalf.

      - `input: BrowserHoldKeyInput`

        Hold a key or key chord down for a duration, then release it. Uses the same key
        names and "+" chord syntax as the key action.

        - `duration: number`

          Seconds to hold the key down (maximum 30).

          minimum: 0, maximum: 30

        - `text: string`

          The key or chord to hold.

        - `tab_id: optional string or null`

          Tab to act on. Defaults to the active tab when omitted.

      - `name: "hold_key"`

      - `toolset_name: "browser"`

    - `BrowserWaitToolUseBlock object`

      - `type: "tool_use"`

        default: tool_use

      - `id: string`

        pattern: ^[a-zA-Z0-9_-]+$

      - `caller: ToolUseCaller`

        Which party invoked the tool call: the model directly, or a server tool on its behalf.

      - `input: BrowserWaitInput`

        Pause for the given duration.

        - `duration: number`

          Seconds to wait (maximum 30).

          minimum: 0, maximum: 30

        - `tab_id: optional string or null`

          Tab to act on. Defaults to the active tab when omitted.

      - `name: "wait"`

      - `toolset_name: "browser"`

    - `BrowserJavaScriptExecToolUseBlock object`

      - `type: "tool_use"`

        default: tool_use

      - `id: string`

        pattern: ^[a-zA-Z0-9_-]+$

      - `caller: ToolUseCaller`

        Which party invoked the tool call: the model directly, or a server tool on its behalf.

      - `input: BrowserJavaScriptExecInput`

        Execute JavaScript in the page context and return the value of the last
        expression. The code runs with access to the DOM, `window`, and page variables.
        Write the expression you want evaluated — do NOT use `return`.

        - `text: string`

          JavaScript to execute in the page context.

        - `tab_id: optional string or null`

          Tab to act on. Defaults to the active tab when omitted.

      - `name: "javascript_exec"`

      - `toolset_name: "browser"`

  - `ComputerToolUseBlock = ComputerKeyToolUseBlock or ComputerHoldKeyToolUseBlock or ComputerTypeToolUseBlock or 14 more`

    - `ComputerKeyToolUseBlock object`

      - `type: "tool_use"`

        default: tool_use

      - `id: string`

        pattern: ^[a-zA-Z0-9_-]+$

      - `caller: ToolUseCaller`

        Which party invoked the tool call: the model directly, or a server tool on its behalf.

      - `input: ComputerKeyInput`

        Press a key or key-combination on the keyboard. Use "+" to combine modifiers with
        a key (e.g. "ctrl+s", "alt+Tab", "ctrl+shift+Escape"). Key names are
        case-insensitive; common names like "Return", "Tab", "Escape", "Up", "Down",
        "Left", "Right", "Home", "End", "Page_Up", "Page_Down", "Delete", "BackSpace" are
        supported.

        - `text: string`

          The key or key-combination to press.

        - `repeat: optional number or null`

          Number of times to repeat the key press. Default is 1.

          minimum: 1, maximum: 100

      - `name: "key"`

      - `toolset_name: "computer"`

    - `ComputerHoldKeyToolUseBlock object`

      - `type: "tool_use"`

        default: tool_use

      - `id: string`

        pattern: ^[a-zA-Z0-9_-]+$

      - `caller: ToolUseCaller`

        Which party invoked the tool call: the model directly, or a server tool on its behalf.

      - `input: ComputerHoldKeyInput`

        Hold down a key or key-combination for a specified duration. Uses the same key
        syntax as `key`.

        - `duration: number`

          Duration to hold the key, in seconds.

          maximum: 300

        - `text: string`

          The key or key-combination to hold.

      - `name: "hold_key"`

      - `toolset_name: "computer"`

    - `ComputerTypeToolUseBlock object`

      - `type: "tool_use"`

        default: tool_use

      - `id: string`

        pattern: ^[a-zA-Z0-9_-]+$

      - `caller: ToolUseCaller`

        Which party invoked the tool call: the model directly, or a server tool on its behalf.

      - `input: ComputerTypeInput`

        Type a string of text on the keyboard.

        - `text: string`

          The text to type.

      - `name: "type"`

      - `toolset_name: "computer"`

    - `ComputerCursorPositionToolUseBlock object`

      - `type: "tool_use"`

        default: tool_use

      - `id: string`

        pattern: ^[a-zA-Z0-9_-]+$

      - `caller: ToolUseCaller`

        Which party invoked the tool call: the model directly, or a server tool on its behalf.

      - `input: ComputerCursorPositionInput`

        Get the current (x, y) pixel coordinate of the cursor.

      - `name: "cursor_position"`

      - `toolset_name: "computer"`

    - `ComputerMouseMoveToolUseBlock object`

      - `type: "tool_use"`

        default: tool_use

      - `id: string`

        pattern: ^[a-zA-Z0-9_-]+$

      - `caller: ToolUseCaller`

        Which party invoked the tool call: the model directly, or a server tool on its behalf.

      - `input: ComputerMouseMoveInput`

        Move the cursor to a specified (x, y) pixel coordinate. Use this ONLY to hover
        without clicking; otherwise use a click action directly.

        - `coordinate: array of number`

          (x, y): x pixels from the left edge, y pixels from the top edge.

          minItems: 2, maxItems: 2

      - `name: "mouse_move"`

      - `toolset_name: "computer"`

    - `ComputerLeftMouseDownToolUseBlock object`

      - `type: "tool_use"`

        default: tool_use

      - `id: string`

        pattern: ^[a-zA-Z0-9_-]+$

      - `caller: ToolUseCaller`

        Which party invoked the tool call: the model directly, or a server tool on its behalf.

      - `input: ComputerLeftMouseDownInput`

        Press and hold the left mouse button at the current cursor position.

      - `name: "left_mouse_down"`

      - `toolset_name: "computer"`

    - `ComputerLeftMouseUpToolUseBlock object`

      - `type: "tool_use"`

        default: tool_use

      - `id: string`

        pattern: ^[a-zA-Z0-9_-]+$

      - `caller: ToolUseCaller`

        Which party invoked the tool call: the model directly, or a server tool on its behalf.

      - `input: ComputerLeftMouseUpInput`

        Release the left mouse button.

      - `name: "left_mouse_up"`

      - `toolset_name: "computer"`

    - `ComputerLeftClickToolUseBlock object`

      - `type: "tool_use"`

        default: tool_use

      - `id: string`

        pattern: ^[a-zA-Z0-9_-]+$

      - `caller: ToolUseCaller`

        Which party invoked the tool call: the model directly, or a server tool on its behalf.

      - `input: ComputerLeftClickInput`

        Click the left mouse button at the specified (x, y) pixel coordinate, or the
        current cursor position if `coordinate` is omitted.

        - `coordinate: optional array of number or null`

          (x, y): x pixels from the left edge, y pixels from the top edge.

          minItems: 2, maxItems: 2

        - `text: optional string or null`

          Optional key combination to hold down during this action (e.g. "ctrl", "shift", "ctrl+shift").

      - `name: "left_click"`

      - `toolset_name: "computer"`

    - `ComputerLeftClickDragToolUseBlock object`

      - `type: "tool_use"`

        default: tool_use

      - `id: string`

        pattern: ^[a-zA-Z0-9_-]+$

      - `caller: ToolUseCaller`

        Which party invoked the tool call: the model directly, or a server tool on its behalf.

      - `input: ComputerLeftClickDragInput`

        Click and drag the cursor from `start_coordinate` to `coordinate`.

        - `coordinate: array of number`

          (x, y): x pixels from the left edge, y pixels from the top edge.

          minItems: 2, maxItems: 2

        - `start_coordinate: array of number`

          (x, y): x pixels from the left edge, y pixels from the top edge.

          minItems: 2, maxItems: 2

        - `text: optional string or null`

          Optional key combination to hold down during this action (e.g. "ctrl", "shift", "ctrl+shift").

      - `name: "left_click_drag"`

      - `toolset_name: "computer"`

    - `ComputerRightClickToolUseBlock object`

      - `type: "tool_use"`

        default: tool_use

      - `id: string`

        pattern: ^[a-zA-Z0-9_-]+$

      - `caller: ToolUseCaller`

        Which party invoked the tool call: the model directly, or a server tool on its behalf.

      - `input: ComputerRightClickInput`

        Click the right mouse button at the specified (x, y) pixel coordinate, or the
        current cursor position if `coordinate` is omitted.

        - `coordinate: optional array of number or null`

          (x, y): x pixels from the left edge, y pixels from the top edge.

          minItems: 2, maxItems: 2

        - `text: optional string or null`

          Optional key combination to hold down during this action (e.g. "ctrl", "shift", "ctrl+shift").

      - `name: "right_click"`

      - `toolset_name: "computer"`

    - `ComputerMiddleClickToolUseBlock object`

      - `type: "tool_use"`

        default: tool_use

      - `id: string`

        pattern: ^[a-zA-Z0-9_-]+$

      - `caller: ToolUseCaller`

        Which party invoked the tool call: the model directly, or a server tool on its behalf.

      - `input: ComputerMiddleClickInput`

        Click the middle mouse button at the specified (x, y) pixel coordinate, or the
        current cursor position if `coordinate` is omitted.

        - `coordinate: optional array of number or null`

          (x, y): x pixels from the left edge, y pixels from the top edge.

          minItems: 2, maxItems: 2

        - `text: optional string or null`

          Optional key combination to hold down during this action (e.g. "ctrl", "shift", "ctrl+shift").

      - `name: "middle_click"`

      - `toolset_name: "computer"`

    - `ComputerDoubleClickToolUseBlock object`

      - `type: "tool_use"`

        default: tool_use

      - `id: string`

        pattern: ^[a-zA-Z0-9_-]+$

      - `caller: ToolUseCaller`

        Which party invoked the tool call: the model directly, or a server tool on its behalf.

      - `input: ComputerDoubleClickInput`

        Double-click the left mouse button at the specified (x, y) pixel coordinate, or
        the current cursor position if `coordinate` is omitted.

        - `coordinate: optional array of number or null`

          (x, y): x pixels from the left edge, y pixels from the top edge.

          minItems: 2, maxItems: 2

        - `text: optional string or null`

          Optional key combination to hold down during this action (e.g. "ctrl", "shift", "ctrl+shift").

      - `name: "double_click"`

      - `toolset_name: "computer"`

    - `ComputerTripleClickToolUseBlock object`

      - `type: "tool_use"`

        default: tool_use

      - `id: string`

        pattern: ^[a-zA-Z0-9_-]+$

      - `caller: ToolUseCaller`

        Which party invoked the tool call: the model directly, or a server tool on its behalf.

      - `input: ComputerTripleClickInput`

        Triple-click the left mouse button at the specified (x, y) pixel coordinate, or
        the current cursor position if `coordinate` is omitted.

        - `coordinate: optional array of number or null`

          (x, y): x pixels from the left edge, y pixels from the top edge.

          minItems: 2, maxItems: 2

        - `text: optional string or null`

          Optional key combination to hold down during this action (e.g. "ctrl", "shift", "ctrl+shift").

      - `name: "triple_click"`

      - `toolset_name: "computer"`

    - `ComputerScrollToolUseBlock object`

      - `type: "tool_use"`

        default: tool_use

      - `id: string`

        pattern: ^[a-zA-Z0-9_-]+$

      - `caller: ToolUseCaller`

        Which party invoked the tool call: the model directly, or a server tool on its behalf.

      - `input: ComputerScrollInput`

        Scroll the screen at the specified (x, y) pixel coordinate, or the current cursor
        position if `coordinate` is omitted. Do NOT use PageUp/PageDown to scroll.

        - `scroll_amount: number`

          Number of 'clicks' of the scroll wheel.

        - `scroll_direction: ComputerScrollDirection`

          - `"up"`

          - `"down"`

          - `"left"`

          - `"right"`

        - `coordinate: optional array of number or null`

          (x, y): x pixels from the left edge, y pixels from the top edge.

          minItems: 2, maxItems: 2

        - `text: optional string or null`

          Optional key combination to hold down during this action (e.g. "ctrl", "shift", "ctrl+shift").

      - `name: "scroll"`

      - `toolset_name: "computer"`

    - `ComputerWaitToolUseBlock object`

      - `type: "tool_use"`

        default: tool_use

      - `id: string`

        pattern: ^[a-zA-Z0-9_-]+$

      - `caller: ToolUseCaller`

        Which party invoked the tool call: the model directly, or a server tool on its behalf.

      - `input: ComputerWaitInput`

        Wait for a specified duration.

        - `duration: number`

          Duration to wait, in seconds.

          maximum: 300

      - `name: "wait"`

      - `toolset_name: "computer"`

    - `ComputerScreenshotToolUseBlock object`

      - `type: "tool_use"`

        default: tool_use

      - `id: string`

        pattern: ^[a-zA-Z0-9_-]+$

      - `caller: ToolUseCaller`

        Which party invoked the tool call: the model directly, or a server tool on its behalf.

      - `input: ComputerScreenshotInput`

        Take a screenshot of the screen.

      - `name: "screenshot"`

      - `toolset_name: "computer"`

    - `ComputerZoomToolUseBlock object`

      - `type: "tool_use"`

        default: tool_use

      - `id: string`

        pattern: ^[a-zA-Z0-9_-]+$

      - `caller: ToolUseCaller`

        Which party invoked the tool call: the model directly, or a server tool on its behalf.

      - `input: ComputerZoomInput`

        Take a screenshot of a rectangular region. Region coordinates are in the
        full-screenshot space (not physical display pixels). The crop is scaled up to
        fill the image budget so fine details become legible.

        - `region: array of number`

          (x0, y0, x1, y1): The region to capture.

          minItems: 4, maxItems: 4

      - `name: "zoom"`

      - `toolset_name: "computer"`

  - `ToolUseBlock object`

    - `type: "tool_use"`

      default: tool_use

    - `id: string`

      pattern: ^[a-zA-Z0-9_-]+$

    - `caller: DirectCaller or ServerToolCaller or ServerToolCaller20260120`

      default: {"type":"direct"}

      - `DirectCaller object`

        Tool invocation directly from the model.

      - `ServerToolCaller object`

        Tool invocation generated by a server-side tool.

      - `ServerToolCaller20260120 object`

    - `input: map[unknown]`

    - `name: string`

      minLength: 1

    - `toolset_name: optional string or null`

      For a toolset member tool_use, the toolset family.

      minLength: 1, maxLength: 64, pattern: ^[a-zA-Z0-9_-]+$

### URL Image Source

- `URLImageSource object`

  - `type: "url"`

  - `url: string`

### URL PDF Source

- `URLPDFSource object`

  - `type: "url"`

  - `url: string`

### Usage

- `Usage object`

  - `cache_creation: CacheCreation or null`

    Breakdown of cached tokens by TTL

    - `ephemeral_1h_input_tokens: number`

      The number of input tokens used to create the 1 hour cache entry.

      default: 0, minimum: 0

    - `ephemeral_5m_input_tokens: number`

      The number of input tokens used to create the 5 minute cache entry.

      default: 0, minimum: 0

  - `cache_creation_input_tokens: number or null`

    The number of input tokens used to create the cache entry.

    minimum: 0

  - `cache_read_input_tokens: number or null`

    The number of input tokens read from the cache.

    minimum: 0

  - `inference_geo: string or null`

    The geographic region where inference was performed for this request.

  - `input_tokens: number`

    The number of input tokens which were used.

    minimum: 0

  - `output_tokens: number`

    The number of output tokens which were used.

    minimum: 0

  - `output_tokens_details: OutputTokensDetails or null`

    Breakdown of output tokens by category.

    `output_tokens` remains the inclusive, authoritative total used for billing.
    This object provides a read-only decomposition for observability — for example,
    how many of the billed output tokens were spent on internal reasoning that may
    have been summarized before being returned to you.

    - `thinking_tokens: number`

      Number of output tokens the model generated as internal reasoning, including
      the thinking-block delimiter tokens.

      Reflects the raw reasoning the model produced, not the (possibly shorter)
      summarized thinking text returned in the response body. It may differ from the model's exact
      generation count by a small number of tokens. Always ≤ `output_tokens`;
      `output_tokens - thinking_tokens` approximates the non-reasoning output.

      default: 0, minimum: 0

  - `server_tool_use: ServerToolUsage or null`

    The number of server tool requests.

    - `web_fetch_requests: number`

      The number of web fetch tool requests.

      default: 0, minimum: 0

    - `web_search_requests: number`

      The number of web search tool requests.

      default: 0, minimum: 0

  - `service_tier: "standard" or "priority" or "batch" or null`

    If the request used the priority, standard, or batch tier.

    - `"standard"`

    - `"priority"`

    - `"batch"`

  - `speed: "standard" or "fast" or null`

    The inference speed mode used for this request.

    - `"standard"`

    - `"fast"`

### User Location

- `UserLocation object`

  - `type: "approximate"`

  - `city: optional string or null`

    The city of the user.

    minLength: 1, maxLength: 255

  - `country: optional string or null`

    The two letter [ISO country code](https://en.wikipedia.org/wiki/ISO_3166-1_alpha-2) of the user.

    minLength: 2, maxLength: 2

  - `region: optional string or null`

    The region of the user.

    minLength: 1, maxLength: 255

  - `timezone: optional string or null`

    The [IANA timezone](https://nodatime.org/TimeZones) of the user.

    minLength: 1, maxLength: 255

### User Message Param

- `UserMessageParam object`

  - `content: MessageContentParam`

    - `string`

    - `array of ContentBlockParam`

      - `TextBlockParam object`

        - `type: "text"`

        - `text: string`

          minLength: 1

        - `cache_control: optional CacheControlEphemeral or null`

          Create a cache control breakpoint at this content block.

          - `type: "ephemeral"`

          - `ttl: optional "5m" or "1h"`

            The time-to-live for the cache control breakpoint.

            This may be one the following values:

            - `5m`: 5 minutes
            - `1h`: 1 hour

            Defaults to `5m`. See [prompt caching pricing](https://platform.claude.com/docs/en/build-with-claude/prompt-caching?sdk=http) for details.

            - `"5m"`

            - `"1h"`

        - `citations: optional array of TextCitationParam or null`

          - `CitationCharLocationParam object`

            - `type: "char_location"`

            - `cited_text: string`

            - `document_index: number`

              minimum: 0

            - `document_title: string or null`

              minLength: 1, maxLength: 500

            - `end_char_index: number`

            - `start_char_index: number`

              minimum: 0

          - `CitationPageLocationParam object`

            - `type: "page_location"`

            - `cited_text: string`

            - `document_index: number`

              minimum: 0

            - `document_title: string or null`

              minLength: 1, maxLength: 500

            - `end_page_number: number`

            - `start_page_number: number`

              minimum: 1

          - `CitationContentBlockLocationParam object`

            - `type: "content_block_location"`

            - `cited_text: string`

              The full text of the cited block range, concatenated.

              Always equals the contents of `content[start_block_index:end_block_index]` joined together. The text block is the minimal citable unit; this field is never a substring of a single block. Not counted toward output tokens, and not counted toward input tokens when sent back in subsequent turns.

            - `document_index: number`

              minimum: 0

            - `document_title: string or null`

              minLength: 1, maxLength: 500

            - `end_block_index: number`

              Exclusive 0-based end index of the cited block range in the source's `content` array.

              Always greater than `start_block_index`; a single-block citation has `end_block_index = start_block_index + 1`.

            - `start_block_index: number`

              0-based index of the first cited block in the source's `content` array.

              minimum: 0

          - `CitationWebSearchResultLocationParam object`

            - `type: "web_search_result_location"`

            - `cited_text: string`

            - `encrypted_index: string`

            - `title: string or null`

              minLength: 1, maxLength: 512

            - `url: string`

              minLength: 1

          - `CitationSearchResultLocationParam object`

            - `type: "search_result_location"`

            - `cited_text: string`

              The full text of the cited block range, concatenated.

              Always equals the contents of `content[start_block_index:end_block_index]` joined together. The text block is the minimal citable unit; this field is never a substring of a single block. Not counted toward output tokens, and not counted toward input tokens when sent back in subsequent turns.

            - `end_block_index: number`

              Exclusive 0-based end index of the cited block range in the source's `content` array.

              Always greater than `start_block_index`; a single-block citation has `end_block_index = start_block_index + 1`.

            - `search_result_index: number`

              0-based index of the cited search result among all `search_result` content blocks in the request, in the order they appear across messages and tool results.

              Counted separately from `document_index`; server-side web search results are not included in this count.

              minimum: 0

            - `source: string`

            - `start_block_index: number`

              0-based index of the first cited block in the source's `content` array.

              minimum: 0

            - `title: string or null`

      - `ImageBlockParam object`

        - `type: "image"`

        - `source: Base64ImageSource or URLImageSource or FileImageSource`

          - `Base64ImageSource object`

            - `type: "base64"`

            - `data: string`

              format: byte

            - `media_type: "image/jpeg" or "image/png" or "image/gif" or "image/webp"`

              - `"image/jpeg"`

              - `"image/png"`

              - `"image/gif"`

              - `"image/webp"`

          - `URLImageSource object`

            - `type: "url"`

            - `url: string`

          - `FileImageSource object`

            - `type: "file"`

            - `file_id: string`

        - `cache_control: optional CacheControlEphemeral or null`

          Create a cache control breakpoint at this content block.

        - `transformations: optional ImageTransformationsParam or null`

          Configures the transformations the server applies to this image before the model observes it. Each key names a condition the server transforms images for; its value selects the transformation applied. Omitted keys keep their default behavior, and an empty object is equivalent to omitting the field.

          - `oversized_image: optional "downsize" or "error"`

            What the server does when this image exceeds the model's maximum image size. `"downsize"` (the default) scales the image down to fit, which changes the dimensions the model observes without telling you. `"error"` instead rejects the request with a 400 error naming the image's dimensions and the largest dimensions that fit, so you can scale the image deliberately — your image is never silently scaled down.

            - `"downsize"`

            - `"error"`

      - `DocumentBlockParam object`

        - `type: "document"`

        - `source: Base64PDFSource or PlainTextSource or ContentBlockSource or 2 more`

          - `Base64PDFSource object`

            - `type: "base64"`

            - `data: string`

              format: byte

            - `media_type: "application/pdf"`

          - `PlainTextSource object`

            - `type: "text"`

            - `data: string`

            - `media_type: "text/plain"`

          - `ContentBlockSource object`

            - `type: "content"`

            - `content: string or array of ContentBlockSourceContent`

              - `string`

              - `ContentBlockSourceContent = array of ContentBlockSourceContent`

                - `TextBlockParam object`

                - `ImageBlockParam object`

          - `URLPDFSource object`

            - `type: "url"`

            - `url: string`

          - `FileDocumentSource object`

            - `type: "file"`

            - `file_id: string`

        - `cache_control: optional CacheControlEphemeral or null`

          Create a cache control breakpoint at this content block.

        - `citations: optional CitationsConfigParam or null`

          - `enabled: optional boolean`

        - `context: optional string or null`

          minLength: 1

        - `title: optional string or null`

          minLength: 1, maxLength: 500

      - `SearchResultBlockParam object`

        - `type: "search_result"`

        - `content: array of TextBlockParam`

          - `type: "text"`

          - `text: string`

            minLength: 1

          - `cache_control: optional CacheControlEphemeral or null`

            Create a cache control breakpoint at this content block.

          - `citations: optional array of TextCitationParam or null`

        - `source: string`

        - `title: string`

        - `cache_control: optional CacheControlEphemeral or null`

          Create a cache control breakpoint at this content block.

        - `citations: optional CitationsConfigParam`

      - `ThinkingBlockParam object`

        - `type: "thinking"`

        - `signature: string`

          The `signature` value of this thinking block, exactly as returned by the API in a previous response. Used to verify that the block was generated by Claude.

          Thinking blocks must be passed back unmodified and in their original order; a modified block results in a 400 `invalid_request_error`.

        - `thinking: string`

          The `thinking` text of this block as returned by the API.

      - `RedactedThinkingBlockParam object`

        - `type: "redacted_thinking"`

        - `data: string`

          The `data` value of this redacted thinking block, exactly as returned by the API in a previous response. Opaque and encrypted; pass it back unchanged.

      - `ToolUseBlockParam object`

        - `type: "tool_use"`

        - `id: string`

          pattern: ^[a-zA-Z0-9_-]+$

        - `input: map[unknown]`

        - `name: string`

          minLength: 1, maxLength: 200

        - `cache_control: optional CacheControlEphemeral or null`

          Create a cache control breakpoint at this content block.

        - `caller: optional DirectCaller or ServerToolCaller or ServerToolCaller20260120`

          - `DirectCaller object`

            Tool invocation directly from the model.

            - `type: "direct"`

          - `ServerToolCaller object`

            Tool invocation generated by a server-side tool.

            - `type: "code_execution_20250825"`

            - `tool_id: string`

              pattern: ^srvtoolu_[a-zA-Z0-9_]+$

          - `ServerToolCaller20260120 object`

            - `type: "code_execution_20260120"`

            - `tool_id: string`

              pattern: ^srvtoolu_[a-zA-Z0-9_]+$

        - `toolset_name: optional string or null`

          For a toolset member tool_use, the toolset family this member belongs to.

          minLength: 1, maxLength: 64, pattern: ^[a-zA-Z0-9_-]+$

      - `ToolResultBlockParam object`

        - `type: "tool_result"`

        - `tool_use_id: string`

          pattern: ^[a-zA-Z0-9_-]+$

        - `cache_control: optional CacheControlEphemeral or null`

          Create a cache control breakpoint at this content block.

        - `content: optional string or array of TextBlockParam or ImageBlockParam or SearchResultBlockParam or 3 more`

          - `string`

          - `array of TextBlockParam or ImageBlockParam or SearchResultBlockParam or 3 more`

            - `TextBlockParam object`

            - `ImageBlockParam object`

            - `SearchResultBlockParam object`

            - `DocumentBlockParam object`

            - `ToolReferenceBlockParam object`

              Tool reference block that can be included in tool_result content.

              - `type: "tool_reference"`

              - `tool_name: string`

                minLength: 1, maxLength: 256, pattern: ^[a-zA-Z0-9_-]{1,256}$

              - `cache_control: optional CacheControlEphemeral or null`

                Create a cache control breakpoint at this content block.

            - `BrowserStateBlockParam object`

              The caller's browser state after a browser toolset member call —
              the full inventory of open tabs, which tab is active, and any side
              effects (tabs opened, download state changes) the call produced.

              At most one per `tool_result`, only on a non-error result answering a
              browser toolset member `tool_use`. The server renders the
              model-visible text from it; the model never sees the raw fields.

              - `type: "browser_state"`

              - `tabs: array of BrowserStateTabEntry`

                All tabs open in the browser after this call — the full inventory, not a delta. May be empty. Whenever non-empty, exactly one entry carries `active: true`.

                maxItems: 100

                - `tab_id: string`

                  The caller-assigned identifier for this tab, unique within the inventory.

                  minLength: 1, maxLength: 4096, pattern: ^[^\x00-\x1f\x7f-\x9f\u2028\u2029]*$

                - `title: string`

                  The title of the page the tab is showing. May be empty.

                  maxLength: 4096, pattern: ^[^\x00-\x1f\x7f-\x9f\u2028\u2029]*$

                - `url: string`

                  The URL of the page the tab is showing. May be empty.

                  maxLength: 4096, pattern: ^[^\x00-\x1f\x7f-\x9f\u2028\u2029]*$

                - `active: optional boolean`

                  Whether this tab is the active tab after this call. Whenever `tabs` is non-empty, exactly one entry is marked `active: true`.

              - `cache_control: optional CacheControlEphemeral or null`

                Create a cache control breakpoint at this content block.

              - `state_changes: optional array of BrowserStateChange or null`

                Tabs opened and download state changes during this call. "Nothing to report" is expressed by omitting the field, never by an empty list.

                minItems: 1, maxItems: 200

                - `BrowserStateChangeTabOpened object`

                  A tab this call's execution opened that remains open at its end —
                  the creation delta of the `tabs` inventory, not an event log.

                  Carries only the `tab_id`; the tab's `title` and `url` live on its
                  `tabs` entry, which must include the same `tab_id`. A tab opened
                  during a failed call gets no deferred `tab_opened`; it simply appears
                  in the next result's `tabs` inventory.

                  - `type: "tab_opened"`

                  - `tab_id: string`

                    The `tab_id` of the opened tab, present in `tabs`.

                    minLength: 1, maxLength: 4096, pattern: ^[^\x00-\x1f\x7f-\x9f\u2028\u2029]*$

                - `BrowserStateChangeDownloadStarted object`

                  A file download that started during this call.

                  - `type: "download_started"`

                  - `download_id: string`

                    The caller-assigned identifier for this download, stable across the state changes reporting it.

                    minLength: 1, maxLength: 4096, pattern: ^[^\x00-\x1f\x7f-\x9f\u2028\u2029]*$

                  - `url: string`

                    The final post-redirect URL the download was served from.

                    maxLength: 4096, pattern: ^[^\x00-\x1f\x7f-\x9f\u2028\u2029]*$

                - `BrowserStateChangeDownloadCompleted object`

                  A file download that finished during this call, reported with the
                  same `download_id` as its `download_started` — or without a prior
                  `download_started`, when the download finished during the call that
                  started it (at most one state change per `download_id` per result).

                  - `type: "download_completed"`

                  - `download_id: string`

                    The caller-assigned identifier for this download, stable across the state changes reporting it.

                    minLength: 1, maxLength: 4096, pattern: ^[^\x00-\x1f\x7f-\x9f\u2028\u2029]*$

                  - `url: string`

                    The final post-redirect URL the download was served from.

                    maxLength: 4096, pattern: ^[^\x00-\x1f\x7f-\x9f\u2028\u2029]*$

                  - `path: optional string or null`

                    Where the executor saved the file, on the executor's filesystem. Only included when another tool in the same environment can read the file at that path.

                    maxLength: 4096, pattern: ^[^\x00-\x1f\x7f-\x9f\u2028\u2029]*$

                  - `size_bytes: optional number or null`

                    The completed download's size.

                    minimum: 0

                - `BrowserStateChangeDownloadFailed object`

                  A file download that failed — or was cancelled — during this call.

                  - `type: "download_failed"`

                  - `download_id: string`

                    The caller-assigned identifier for this download, stable across the state changes reporting it.

                    minLength: 1, maxLength: 4096, pattern: ^[^\x00-\x1f\x7f-\x9f\u2028\u2029]*$

                  - `url: string`

                    The final post-redirect URL the download was served from.

                    maxLength: 4096, pattern: ^[^\x00-\x1f\x7f-\x9f\u2028\u2029]*$

                  - `error: optional string or null`

                    The failure or cancellation detail, when known.

                    maxLength: 4096, pattern: ^[^\x00-\x1f\x7f-\x9f\u2028\u2029]*$

        - `is_error: optional boolean`

        - `status: optional "running" or "completed" or "failed"`

          The state of the tool call after this result. `running` keeps the call open, so that later `user` messages can send more results for it. `running` works only for a call to a custom tool that the request defines, and only when the model made that call directly, not from code execution. The request must then declare the `wait_20261101` tool. `completed` and `failed` end the call, and `failed` means the same as `is_error: true`. `status` and `is_error` cannot be sent together. Without `status`, the call ends as `failed` if `is_error` is true, and as `completed` otherwise.

          - `"running"`

          - `"completed"`

          - `"failed"`

        - `toolset_name: optional string or null`

          For a toolset member tool_result, the toolset family of the paired tool_use.

          minLength: 1, maxLength: 64, pattern: ^[a-zA-Z0-9_-]+$

      - `ServerToolUseBlockParam object`

        - `type: "server_tool_use"`

        - `id: string`

          pattern: ^srvtoolu_[a-zA-Z0-9_]+$

        - `input: map[unknown]`

        - `name: "web_search" or "web_fetch" or "code_execution" or 4 more`

          - `"web_search"`

          - `"web_fetch"`

          - `"code_execution"`

          - `"bash_code_execution"`

          - `"text_editor_code_execution"`

          - `"tool_search_tool_regex"`

          - `"tool_search_tool_bm25"`

        - `cache_control: optional CacheControlEphemeral or null`

          Create a cache control breakpoint at this content block.

        - `caller: optional DirectCaller or ServerToolCaller or ServerToolCaller20260120`

          - `DirectCaller object`

            Tool invocation directly from the model.

          - `ServerToolCaller object`

            Tool invocation generated by a server-side tool.

          - `ServerToolCaller20260120 object`

      - `WebSearchToolResultBlockParam object`

        - `type: "web_search_tool_result"`

        - `content: WebSearchToolResultBlockParamContent`

          - `WebSearchToolResultBlockItem = array of WebSearchResultBlockParam`

            - `type: "web_search_result"`

            - `encrypted_content: string`

            - `title: string`

            - `url: string`

            - `page_age: optional string or null`

          - `WebSearchToolRequestErrorObject object`

            - `type: "web_search_tool_result_error"`

            - `error_code: WebSearchToolResultErrorCode`

              - `"invalid_tool_input"`

              - `"unavailable"`

              - `"max_uses_exceeded"`

              - `"too_many_requests"`

              - `"query_too_long"`

              - `"request_too_large"`

        - `tool_use_id: string`

          pattern: ^srvtoolu_[a-zA-Z0-9_]+$

        - `cache_control: optional CacheControlEphemeral or null`

          Create a cache control breakpoint at this content block.

        - `caller: optional DirectCaller or ServerToolCaller or ServerToolCaller20260120`

          - `DirectCaller object`

            Tool invocation directly from the model.

          - `ServerToolCaller object`

            Tool invocation generated by a server-side tool.

          - `ServerToolCaller20260120 object`

      - `WebFetchToolResultBlockParam object`

        - `type: "web_fetch_tool_result"`

        - `content: WebFetchToolResultErrorBlockParam or WebFetchBlockParam`

          - `WebFetchToolResultErrorBlockParam object`

            - `type: "web_fetch_tool_result_error"`

            - `error_code: WebFetchToolResultErrorCode`

              - `"invalid_tool_input"`

              - `"url_too_long"`

              - `"url_not_allowed"`

              - `"url_not_in_prior_context"`

              - `"url_not_accessible"`

              - `"unsupported_content_type"`

              - `"too_many_requests"`

              - `"max_uses_exceeded"`

              - `"unavailable"`

              - `"content_too_large"`

          - `WebFetchBlockParam object`

            - `type: "web_fetch_result"`

            - `content: DocumentBlockParam`

            - `url: string`

              Fetched content URL

            - `retrieved_at: optional string or null`

              ISO 8601 timestamp when the content was retrieved

        - `tool_use_id: string`

          pattern: ^srvtoolu_[a-zA-Z0-9_]+$

        - `cache_control: optional CacheControlEphemeral or null`

          Create a cache control breakpoint at this content block.

        - `caller: optional DirectCaller or ServerToolCaller or ServerToolCaller20260120`

          - `DirectCaller object`

            Tool invocation directly from the model.

          - `ServerToolCaller object`

            Tool invocation generated by a server-side tool.

          - `ServerToolCaller20260120 object`

      - `CodeExecutionToolResultBlockParam object`

        - `type: "code_execution_tool_result"`

        - `content: CodeExecutionToolResultBlockParamContent`

          - `CodeExecutionToolResultErrorParam object`

            - `type: "code_execution_tool_result_error"`

            - `error_code: CodeExecutionToolResultErrorCode`

              - `"invalid_tool_input"`

              - `"unavailable"`

              - `"too_many_requests"`

              - `"execution_time_exceeded"`

          - `CodeExecutionResultBlockParam object`

            - `type: "code_execution_result"`

            - `content: array of CodeExecutionOutputBlockParam`

              - `type: "code_execution_output"`

              - `file_id: string`

            - `return_code: number`

            - `stderr: string`

            - `stdout: string`

          - `EncryptedCodeExecutionResultBlockParam object`

            The output and exit code of Python code that Claude ran with the code execution tool, with standard output in encrypted form, sent back in a later request.

            - `type: "encrypted_code_execution_result"`

            - `content: array of CodeExecutionOutputBlockParam`

              - `type: "code_execution_output"`

              - `file_id: string`

            - `encrypted_stdout: string`

            - `return_code: number`

            - `stderr: string`

        - `tool_use_id: string`

          pattern: ^srvtoolu_[a-zA-Z0-9_]+$

        - `cache_control: optional CacheControlEphemeral or null`

          Create a cache control breakpoint at this content block.

      - `BashCodeExecutionToolResultBlockParam object`

        - `type: "bash_code_execution_tool_result"`

        - `content: BashCodeExecutionToolResultErrorParam or BashCodeExecutionResultBlockParam`

          - `BashCodeExecutionToolResultErrorParam object`

            - `type: "bash_code_execution_tool_result_error"`

            - `error_code: BashCodeExecutionToolResultErrorCode`

              - `"invalid_tool_input"`

              - `"unavailable"`

              - `"too_many_requests"`

              - `"execution_time_exceeded"`

              - `"output_file_too_large"`

          - `BashCodeExecutionResultBlockParam object`

            - `type: "bash_code_execution_result"`

            - `content: array of BashCodeExecutionOutputBlockParam`

              - `type: "bash_code_execution_output"`

              - `file_id: string`

            - `return_code: number`

            - `stderr: string`

            - `stdout: string`

        - `tool_use_id: string`

          pattern: ^srvtoolu_[a-zA-Z0-9_]+$

        - `cache_control: optional CacheControlEphemeral or null`

          Create a cache control breakpoint at this content block.

      - `TextEditorCodeExecutionToolResultBlockParam object`

        - `type: "text_editor_code_execution_tool_result"`

        - `content: TextEditorCodeExecutionToolResultErrorParam or TextEditorCodeExecutionViewResultBlockParam or TextEditorCodeExecutionCreateResultBlockParam or TextEditorCodeExecutionStrReplaceResultBlockParam`

          - `TextEditorCodeExecutionToolResultErrorParam object`

            - `type: "text_editor_code_execution_tool_result_error"`

            - `error_code: TextEditorCodeExecutionToolResultErrorCode`

              - `"invalid_tool_input"`

              - `"unavailable"`

              - `"too_many_requests"`

              - `"execution_time_exceeded"`

              - `"file_not_found"`

            - `error_message: optional string or null`

          - `TextEditorCodeExecutionViewResultBlockParam object`

            - `type: "text_editor_code_execution_view_result"`

            - `content: string`

            - `file_type: "text" or "image" or "pdf"`

              - `"text"`

              - `"image"`

              - `"pdf"`

            - `num_lines: optional number or null`

            - `start_line: optional number or null`

            - `total_lines: optional number or null`

          - `TextEditorCodeExecutionCreateResultBlockParam object`

            - `type: "text_editor_code_execution_create_result"`

            - `is_file_update: boolean`

          - `TextEditorCodeExecutionStrReplaceResultBlockParam object`

            - `type: "text_editor_code_execution_str_replace_result"`

            - `lines: optional array of string or null`

            - `new_lines: optional number or null`

            - `new_start: optional number or null`

            - `old_lines: optional number or null`

            - `old_start: optional number or null`

        - `tool_use_id: string`

          pattern: ^srvtoolu_[a-zA-Z0-9_]+$

        - `cache_control: optional CacheControlEphemeral or null`

          Create a cache control breakpoint at this content block.

      - `ToolSearchToolResultBlockParam object`

        - `type: "tool_search_tool_result"`

        - `content: ToolSearchToolResultErrorParam or ToolSearchToolSearchResultBlockParam`

          - `ToolSearchToolResultErrorParam object`

            - `type: "tool_search_tool_result_error"`

            - `error_code: ToolSearchToolResultErrorCode`

              - `"invalid_tool_input"`

              - `"unavailable"`

              - `"too_many_requests"`

              - `"execution_time_exceeded"`

            - `error_message: optional string or null`

          - `ToolSearchToolSearchResultBlockParam object`

            - `type: "tool_search_tool_search_result"`

            - `tool_references: array of ToolReferenceBlockParam`

              - `type: "tool_reference"`

              - `tool_name: string`

                minLength: 1, maxLength: 256, pattern: ^[a-zA-Z0-9_-]{1,256}$

              - `cache_control: optional CacheControlEphemeral or null`

                Create a cache control breakpoint at this content block.

        - `tool_use_id: string`

          pattern: ^srvtoolu_[a-zA-Z0-9_]+$

        - `cache_control: optional CacheControlEphemeral or null`

          Create a cache control breakpoint at this content block.

      - `ContainerUploadBlockParam object`

        A content block that represents a file to be uploaded to the container
        Files uploaded via this block will be available in the container's input directory.

        - `type: "container_upload"`

        - `file_id: string`

        - `cache_control: optional CacheControlEphemeral or null`

          Create a cache control breakpoint at this content block.

  - `role: "user"`

### Wait Tool 20261101

- `WaitTool20261101 object`

  The tool that the model calls when it has nothing to do until a running
  tool call has a result.

  Declare it from the first request of a conversation, so that `tools` does not
  change midway. A request must declare it once `messages` holds a `tool_result`
  whose `status` is `running`, or a later result for the same call.

  The API does not wait. After a `wait` call, send your next request when a
  result is ready, or when any `timeout_seconds` in the `wait` call's input or
  your `max_wait_seconds` has passed. In that request, answer the `wait` call
  with a `tool_result` of its own, and send each ready result as a `tool_result`
  with the `tool_use_id` of the call that it belongs to.

  - `type: "wait_20261101"`

  - `name: "wait"`

    Name of the tool.

    This is how the tool will be called by the model and in `tool_use` blocks.

  - `cache_control: optional CacheControlEphemeral or null`

    Create a cache control breakpoint at this content block.

    - `type: "ephemeral"`

    - `ttl: optional "5m" or "1h"`

      The time-to-live for the cache control breakpoint.

      This may be one the following values:

      - `5m`: 5 minutes
      - `1h`: 1 hour

      Defaults to `5m`. See [prompt caching pricing](https://platform.claude.com/docs/en/build-with-claude/prompt-caching?sdk=http) for details.

      - `"5m"`

      - `"1h"`

  - `max_wait_seconds: optional number`

    The longest that one wait may last, in seconds. The model is told this limit. The API does not enforce it, so your code must end the wait.

    minimum: 1, maximum: 86400

### Web Fetch Block

- `WebFetchBlock object`

  - `type: "web_fetch_result"`

    default: web_fetch_result

  - `content: DocumentBlock`

    - `type: "document"`

      default: document

    - `citations: CitationsConfig or null`

      Citation configuration for the document

      - `enabled: boolean`

        default: false

    - `source: Base64PDFSource or PlainTextSource`

      - `Base64PDFSource object`

        - `type: "base64"`

        - `data: string`

          format: byte

        - `media_type: "application/pdf"`

      - `PlainTextSource object`

        - `type: "text"`

        - `data: string`

        - `media_type: "text/plain"`

    - `title: string or null`

      The title of the document

  - `retrieved_at: string or null`

    ISO 8601 timestamp when the content was retrieved

  - `url: string`

    Fetched content URL

### Web Fetch Block Param

- `WebFetchBlockParam object`

  - `type: "web_fetch_result"`

  - `content: DocumentBlockParam`

    - `type: "document"`

    - `source: Base64PDFSource or PlainTextSource or ContentBlockSource or 2 more`

      - `Base64PDFSource object`

        - `type: "base64"`

        - `data: string`

          format: byte

        - `media_type: "application/pdf"`

      - `PlainTextSource object`

        - `type: "text"`

        - `data: string`

        - `media_type: "text/plain"`

      - `ContentBlockSource object`

        - `type: "content"`

        - `content: string or array of ContentBlockSourceContent`

          - `string`

          - `ContentBlockSourceContent = array of ContentBlockSourceContent`

            - `TextBlockParam object`

              - `type: "text"`

              - `text: string`

                minLength: 1

              - `cache_control: optional CacheControlEphemeral or null`

                Create a cache control breakpoint at this content block.

                - `type: "ephemeral"`

                - `ttl: optional "5m" or "1h"`

                  The time-to-live for the cache control breakpoint.

                  This may be one the following values:

                  - `5m`: 5 minutes
                  - `1h`: 1 hour

                  Defaults to `5m`. See [prompt caching pricing](https://platform.claude.com/docs/en/build-with-claude/prompt-caching?sdk=http) for details.

                  - `"5m"`

                  - `"1h"`

              - `citations: optional array of TextCitationParam or null`

                - `CitationCharLocationParam object`

                  - `type: "char_location"`

                  - `cited_text: string`

                  - `document_index: number`

                    minimum: 0

                  - `document_title: string or null`

                    minLength: 1, maxLength: 500

                  - `end_char_index: number`

                  - `start_char_index: number`

                    minimum: 0

                - `CitationPageLocationParam object`

                  - `type: "page_location"`

                  - `cited_text: string`

                  - `document_index: number`

                    minimum: 0

                  - `document_title: string or null`

                    minLength: 1, maxLength: 500

                  - `end_page_number: number`

                  - `start_page_number: number`

                    minimum: 1

                - `CitationContentBlockLocationParam object`

                  - `type: "content_block_location"`

                  - `cited_text: string`

                    The full text of the cited block range, concatenated.

                    Always equals the contents of `content[start_block_index:end_block_index]` joined together. The text block is the minimal citable unit; this field is never a substring of a single block. Not counted toward output tokens, and not counted toward input tokens when sent back in subsequent turns.

                  - `document_index: number`

                    minimum: 0

                  - `document_title: string or null`

                    minLength: 1, maxLength: 500

                  - `end_block_index: number`

                    Exclusive 0-based end index of the cited block range in the source's `content` array.

                    Always greater than `start_block_index`; a single-block citation has `end_block_index = start_block_index + 1`.

                  - `start_block_index: number`

                    0-based index of the first cited block in the source's `content` array.

                    minimum: 0

                - `CitationWebSearchResultLocationParam object`

                  - `type: "web_search_result_location"`

                  - `cited_text: string`

                  - `encrypted_index: string`

                  - `title: string or null`

                    minLength: 1, maxLength: 512

                  - `url: string`

                    minLength: 1

                - `CitationSearchResultLocationParam object`

                  - `type: "search_result_location"`

                  - `cited_text: string`

                    The full text of the cited block range, concatenated.

                    Always equals the contents of `content[start_block_index:end_block_index]` joined together. The text block is the minimal citable unit; this field is never a substring of a single block. Not counted toward output tokens, and not counted toward input tokens when sent back in subsequent turns.

                  - `end_block_index: number`

                    Exclusive 0-based end index of the cited block range in the source's `content` array.

                    Always greater than `start_block_index`; a single-block citation has `end_block_index = start_block_index + 1`.

                  - `search_result_index: number`

                    0-based index of the cited search result among all `search_result` content blocks in the request, in the order they appear across messages and tool results.

                    Counted separately from `document_index`; server-side web search results are not included in this count.

                    minimum: 0

                  - `source: string`

                  - `start_block_index: number`

                    0-based index of the first cited block in the source's `content` array.

                    minimum: 0

                  - `title: string or null`

            - `ImageBlockParam object`

              - `type: "image"`

              - `source: Base64ImageSource or URLImageSource or FileImageSource`

                - `Base64ImageSource object`

                  - `type: "base64"`

                  - `data: string`

                    format: byte

                  - `media_type: "image/jpeg" or "image/png" or "image/gif" or "image/webp"`

                    - `"image/jpeg"`

                    - `"image/png"`

                    - `"image/gif"`

                    - `"image/webp"`

                - `URLImageSource object`

                  - `type: "url"`

                  - `url: string`

                - `FileImageSource object`

                  - `type: "file"`

                  - `file_id: string`

              - `cache_control: optional CacheControlEphemeral or null`

                Create a cache control breakpoint at this content block.

              - `transformations: optional ImageTransformationsParam or null`

                Configures the transformations the server applies to this image before the model observes it. Each key names a condition the server transforms images for; its value selects the transformation applied. Omitted keys keep their default behavior, and an empty object is equivalent to omitting the field.

                - `oversized_image: optional "downsize" or "error"`

                  What the server does when this image exceeds the model's maximum image size. `"downsize"` (the default) scales the image down to fit, which changes the dimensions the model observes without telling you. `"error"` instead rejects the request with a 400 error naming the image's dimensions and the largest dimensions that fit, so you can scale the image deliberately — your image is never silently scaled down.

                  - `"downsize"`

                  - `"error"`

      - `URLPDFSource object`

        - `type: "url"`

        - `url: string`

      - `FileDocumentSource object`

        - `type: "file"`

        - `file_id: string`

    - `cache_control: optional CacheControlEphemeral or null`

      Create a cache control breakpoint at this content block.

    - `citations: optional CitationsConfigParam or null`

      - `enabled: optional boolean`

    - `context: optional string or null`

      minLength: 1

    - `title: optional string or null`

      minLength: 1, maxLength: 500

  - `url: string`

    Fetched content URL

  - `retrieved_at: optional string or null`

    ISO 8601 timestamp when the content was retrieved

### Web Fetch Tool 20250910

- `WebFetchTool20250910 object`

  - `type: "web_fetch_20250910"`

  - `name: "web_fetch"`

    Name of the tool.

    This is how the tool will be called by the model and in `tool_use` blocks.

  - `allowed_callers: optional array of "direct" or "code_execution_20250825" or "code_execution_20260120" or "code_execution_20260521"`

    - `"direct"`

    - `"code_execution_20250825"`

    - `"code_execution_20260120"`

    - `"code_execution_20260521"`

  - `allowed_domains: optional array of string or null`

    List of domains to allow fetching from

  - `blocked_domains: optional array of string or null`

    List of domains to block fetching from

  - `cache_control: optional CacheControlEphemeral or null`

    Create a cache control breakpoint at this content block.

    - `type: "ephemeral"`

    - `ttl: optional "5m" or "1h"`

      The time-to-live for the cache control breakpoint.

      This may be one the following values:

      - `5m`: 5 minutes
      - `1h`: 1 hour

      Defaults to `5m`. See [prompt caching pricing](https://platform.claude.com/docs/en/build-with-claude/prompt-caching?sdk=http) for details.

      - `"5m"`

      - `"1h"`

  - `citations: optional CitationsConfigParam or null`

    Citations configuration for fetched documents. Citations are disabled by default.

    - `enabled: optional boolean`

  - `defer_loading: optional boolean`

    If true, tool will not be included in initial system prompt. Only loaded when returned via tool_reference from tool search.

  - `max_content_tokens: optional number or null`

    Maximum number of tokens used by including web page text content in the context. The limit is approximate and does not apply to binary content such as PDFs.

    minimum: 1

  - `max_uses: optional number or null`

    Maximum number of times the tool can be used in the API request.

    minimum: 1

  - `strict: optional boolean`

    When true, guarantees schema validation on tool names and inputs

  - `url_sources: optional WebFetchURLSources or null`

    Which sources contribute to the set of URLs the tool may fetch. Omitted means every source.

    - `client_tool_results: optional WebFetchURLSourceAll or WebFetchURLSourceNone or WebFetchURLSourceOnly or WebFetchURLSourceExcept`

      Which client tools' results contribute fetchable URLs: "all", "none", or an only or except list of client tool names from tools[].

      - `WebFetchURLSourceAll object`

        The `url_sources` variant under which a source contributes in
        full: every result of the tool filter's source, or all user input.

        - `type: "all"`

      - `WebFetchURLSourceNone object`

        The `url_sources` variant under which a source contributes nothing:
        no result of the tool filter's source, or no user input.

        - `type: "none"`

      - `WebFetchURLSourceOnly object`

        The tool filter variant under which only the named tools' results
        contribute.

        - `type: "only"`

        - `tools: array of WebFetchURLSourceToolReference`

          - `type: "tool_reference"`

          - `name: string`

      - `WebFetchURLSourceExcept object`

        The tool filter variant under which every result but the named
        tools' contributes.

        - `type: "except"`

        - `tools: array of WebFetchURLSourceToolReference`

          - `type: "tool_reference"`

          - `name: string`

    - `server_tool_results: optional WebFetchURLSourceAll or WebFetchURLSourceNone or WebFetchURLSourceOnly or WebFetchURLSourceExcept`

      Which server tools' results contribute fetchable URLs: "all", "none", or an only or except list of server tool names from tools[]; only web_search and web_fetch results ever contribute.

      - `WebFetchURLSourceAll object`

        The `url_sources` variant under which a source contributes in
        full: every result of the tool filter's source, or all user input.

      - `WebFetchURLSourceNone object`

        The `url_sources` variant under which a source contributes nothing:
        no result of the tool filter's source, or no user input.

      - `WebFetchURLSourceOnly object`

        The tool filter variant under which only the named tools' results
        contribute.

      - `WebFetchURLSourceExcept object`

        The tool filter variant under which every result but the named
        tools' contributes.

    - `user_input: optional WebFetchURLSourceAll or WebFetchURLSourceNone`

      Whether URLs in user messages are fetchable: "all" or "none".

      - `WebFetchURLSourceAll object`

        The `url_sources` variant under which a source contributes in
        full: every result of the tool filter's source, or all user input.

      - `WebFetchURLSourceNone object`

        The `url_sources` variant under which a source contributes nothing:
        no result of the tool filter's source, or no user input.

### Web Fetch Tool 20260209

- `WebFetchTool20260209 object`

  - `type: "web_fetch_20260209"`

  - `name: "web_fetch"`

    Name of the tool.

    This is how the tool will be called by the model and in `tool_use` blocks.

  - `allowed_callers: optional array of "direct" or "code_execution_20250825" or "code_execution_20260120" or "code_execution_20260521"`

    - `"direct"`

    - `"code_execution_20250825"`

    - `"code_execution_20260120"`

    - `"code_execution_20260521"`

  - `allowed_domains: optional array of string or null`

    List of domains to allow fetching from

  - `blocked_domains: optional array of string or null`

    List of domains to block fetching from

  - `cache_control: optional CacheControlEphemeral or null`

    Create a cache control breakpoint at this content block.

    - `type: "ephemeral"`

    - `ttl: optional "5m" or "1h"`

      The time-to-live for the cache control breakpoint.

      This may be one the following values:

      - `5m`: 5 minutes
      - `1h`: 1 hour

      Defaults to `5m`. See [prompt caching pricing](https://platform.claude.com/docs/en/build-with-claude/prompt-caching?sdk=http) for details.

      - `"5m"`

      - `"1h"`

  - `citations: optional CitationsConfigParam or null`

    Citations configuration for fetched documents. Citations are disabled by default.

    - `enabled: optional boolean`

  - `defer_loading: optional boolean`

    If true, tool will not be included in initial system prompt. Only loaded when returned via tool_reference from tool search.

  - `max_content_tokens: optional number or null`

    Maximum number of tokens used by including web page text content in the context. The limit is approximate and does not apply to binary content such as PDFs.

    minimum: 1

  - `max_uses: optional number or null`

    Maximum number of times the tool can be used in the API request.

    minimum: 1

  - `strict: optional boolean`

    When true, guarantees schema validation on tool names and inputs

  - `url_sources: optional WebFetchURLSources or null`

    Which sources contribute to the set of URLs the tool may fetch. Omitted means every source.

    - `client_tool_results: optional WebFetchURLSourceAll or WebFetchURLSourceNone or WebFetchURLSourceOnly or WebFetchURLSourceExcept`

      Which client tools' results contribute fetchable URLs: "all", "none", or an only or except list of client tool names from tools[].

      - `WebFetchURLSourceAll object`

        The `url_sources` variant under which a source contributes in
        full: every result of the tool filter's source, or all user input.

        - `type: "all"`

      - `WebFetchURLSourceNone object`

        The `url_sources` variant under which a source contributes nothing:
        no result of the tool filter's source, or no user input.

        - `type: "none"`

      - `WebFetchURLSourceOnly object`

        The tool filter variant under which only the named tools' results
        contribute.

        - `type: "only"`

        - `tools: array of WebFetchURLSourceToolReference`

          - `type: "tool_reference"`

          - `name: string`

      - `WebFetchURLSourceExcept object`

        The tool filter variant under which every result but the named
        tools' contributes.

        - `type: "except"`

        - `tools: array of WebFetchURLSourceToolReference`

          - `type: "tool_reference"`

          - `name: string`

    - `server_tool_results: optional WebFetchURLSourceAll or WebFetchURLSourceNone or WebFetchURLSourceOnly or WebFetchURLSourceExcept`

      Which server tools' results contribute fetchable URLs: "all", "none", or an only or except list of server tool names from tools[]; only web_search and web_fetch results ever contribute.

      - `WebFetchURLSourceAll object`

        The `url_sources` variant under which a source contributes in
        full: every result of the tool filter's source, or all user input.

      - `WebFetchURLSourceNone object`

        The `url_sources` variant under which a source contributes nothing:
        no result of the tool filter's source, or no user input.

      - `WebFetchURLSourceOnly object`

        The tool filter variant under which only the named tools' results
        contribute.

      - `WebFetchURLSourceExcept object`

        The tool filter variant under which every result but the named
        tools' contributes.

    - `user_input: optional WebFetchURLSourceAll or WebFetchURLSourceNone`

      Whether URLs in user messages are fetchable: "all" or "none".

      - `WebFetchURLSourceAll object`

        The `url_sources` variant under which a source contributes in
        full: every result of the tool filter's source, or all user input.

      - `WebFetchURLSourceNone object`

        The `url_sources` variant under which a source contributes nothing:
        no result of the tool filter's source, or no user input.

### Web Fetch Tool 20260309

- `WebFetchTool20260309 object`

  Web fetch tool with use_cache parameter for bypassing cached content.

  - `type: "web_fetch_20260309"`

  - `name: "web_fetch"`

    Name of the tool.

    This is how the tool will be called by the model and in `tool_use` blocks.

  - `allowed_callers: optional array of "direct" or "code_execution_20250825" or "code_execution_20260120" or "code_execution_20260521"`

    - `"direct"`

    - `"code_execution_20250825"`

    - `"code_execution_20260120"`

    - `"code_execution_20260521"`

  - `allowed_domains: optional array of string or null`

    List of domains to allow fetching from

  - `blocked_domains: optional array of string or null`

    List of domains to block fetching from

  - `cache_control: optional CacheControlEphemeral or null`

    Create a cache control breakpoint at this content block.

    - `type: "ephemeral"`

    - `ttl: optional "5m" or "1h"`

      The time-to-live for the cache control breakpoint.

      This may be one the following values:

      - `5m`: 5 minutes
      - `1h`: 1 hour

      Defaults to `5m`. See [prompt caching pricing](https://platform.claude.com/docs/en/build-with-claude/prompt-caching?sdk=http) for details.

      - `"5m"`

      - `"1h"`

  - `citations: optional CitationsConfigParam or null`

    Citations configuration for fetched documents. Citations are disabled by default.

    - `enabled: optional boolean`

  - `defer_loading: optional boolean`

    If true, tool will not be included in initial system prompt. Only loaded when returned via tool_reference from tool search.

  - `max_content_tokens: optional number or null`

    Maximum number of tokens used by including web page text content in the context. The limit is approximate and does not apply to binary content such as PDFs.

    minimum: 1

  - `max_uses: optional number or null`

    Maximum number of times the tool can be used in the API request.

    minimum: 1

  - `strict: optional boolean`

    When true, guarantees schema validation on tool names and inputs

  - `url_sources: optional WebFetchURLSources or null`

    Which sources contribute to the set of URLs the tool may fetch. Omitted means every source.

    - `client_tool_results: optional WebFetchURLSourceAll or WebFetchURLSourceNone or WebFetchURLSourceOnly or WebFetchURLSourceExcept`

      Which client tools' results contribute fetchable URLs: "all", "none", or an only or except list of client tool names from tools[].

      - `WebFetchURLSourceAll object`

        The `url_sources` variant under which a source contributes in
        full: every result of the tool filter's source, or all user input.

        - `type: "all"`

      - `WebFetchURLSourceNone object`

        The `url_sources` variant under which a source contributes nothing:
        no result of the tool filter's source, or no user input.

        - `type: "none"`

      - `WebFetchURLSourceOnly object`

        The tool filter variant under which only the named tools' results
        contribute.

        - `type: "only"`

        - `tools: array of WebFetchURLSourceToolReference`

          - `type: "tool_reference"`

          - `name: string`

      - `WebFetchURLSourceExcept object`

        The tool filter variant under which every result but the named
        tools' contributes.

        - `type: "except"`

        - `tools: array of WebFetchURLSourceToolReference`

          - `type: "tool_reference"`

          - `name: string`

    - `server_tool_results: optional WebFetchURLSourceAll or WebFetchURLSourceNone or WebFetchURLSourceOnly or WebFetchURLSourceExcept`

      Which server tools' results contribute fetchable URLs: "all", "none", or an only or except list of server tool names from tools[]; only web_search and web_fetch results ever contribute.

      - `WebFetchURLSourceAll object`

        The `url_sources` variant under which a source contributes in
        full: every result of the tool filter's source, or all user input.

      - `WebFetchURLSourceNone object`

        The `url_sources` variant under which a source contributes nothing:
        no result of the tool filter's source, or no user input.

      - `WebFetchURLSourceOnly object`

        The tool filter variant under which only the named tools' results
        contribute.

      - `WebFetchURLSourceExcept object`

        The tool filter variant under which every result but the named
        tools' contributes.

    - `user_input: optional WebFetchURLSourceAll or WebFetchURLSourceNone`

      Whether URLs in user messages are fetchable: "all" or "none".

      - `WebFetchURLSourceAll object`

        The `url_sources` variant under which a source contributes in
        full: every result of the tool filter's source, or all user input.

      - `WebFetchURLSourceNone object`

        The `url_sources` variant under which a source contributes nothing:
        no result of the tool filter's source, or no user input.

  - `use_cache: optional boolean`

    Whether to use cached content. Set to false to bypass the cache and fetch fresh content. Only set to false when the user explicitly requests fresh content or when fetching rapidly-changing sources.

### Web Fetch Tool 20260318

- `WebFetchTool20260318 object`

  - `type: "web_fetch_20260318"`

  - `name: "web_fetch"`

    Name of the tool.

    This is how the tool will be called by the model and in `tool_use` blocks.

  - `allowed_callers: optional array of "direct" or "code_execution_20250825" or "code_execution_20260120" or "code_execution_20260521"`

    - `"direct"`

    - `"code_execution_20250825"`

    - `"code_execution_20260120"`

    - `"code_execution_20260521"`

  - `allowed_domains: optional array of string or null`

    List of domains to allow fetching from

  - `blocked_domains: optional array of string or null`

    List of domains to block fetching from

  - `cache_control: optional CacheControlEphemeral or null`

    Create a cache control breakpoint at this content block.

    - `type: "ephemeral"`

    - `ttl: optional "5m" or "1h"`

      The time-to-live for the cache control breakpoint.

      This may be one the following values:

      - `5m`: 5 minutes
      - `1h`: 1 hour

      Defaults to `5m`. See [prompt caching pricing](https://platform.claude.com/docs/en/build-with-claude/prompt-caching?sdk=http) for details.

      - `"5m"`

      - `"1h"`

  - `citations: optional CitationsConfigParam or null`

    Citations configuration for fetched documents. Citations are disabled by default.

    - `enabled: optional boolean`

  - `defer_loading: optional boolean`

    If true, tool will not be included in initial system prompt. Only loaded when returned via tool_reference from tool search.

  - `max_content_tokens: optional number or null`

    Maximum number of tokens used by including web page text content in the context. The limit is approximate and does not apply to binary content such as PDFs.

    minimum: 1

  - `max_uses: optional number or null`

    Maximum number of times the tool can be used in the API request.

    minimum: 1

  - `response_inclusion: optional "full" or "excluded"`

    How this tool's result blocks appear in the API response when the result was consumed by a completed code_execution call in the same turn. 'full' returns the complete content (default). 'excluded' drops the nested server_tool_use and result block pair entirely. Results from direct calls, or from code_execution calls that paused before completing, are always returned in full so they can be sent back on the next turn.

    - `"full"`

    - `"excluded"`

  - `strict: optional boolean`

    When true, guarantees schema validation on tool names and inputs

  - `url_sources: optional WebFetchURLSources or null`

    Which sources contribute to the set of URLs the tool may fetch. Omitted means every source.

    - `client_tool_results: optional WebFetchURLSourceAll or WebFetchURLSourceNone or WebFetchURLSourceOnly or WebFetchURLSourceExcept`

      Which client tools' results contribute fetchable URLs: "all", "none", or an only or except list of client tool names from tools[].

      - `WebFetchURLSourceAll object`

        The `url_sources` variant under which a source contributes in
        full: every result of the tool filter's source, or all user input.

        - `type: "all"`

      - `WebFetchURLSourceNone object`

        The `url_sources` variant under which a source contributes nothing:
        no result of the tool filter's source, or no user input.

        - `type: "none"`

      - `WebFetchURLSourceOnly object`

        The tool filter variant under which only the named tools' results
        contribute.

        - `type: "only"`

        - `tools: array of WebFetchURLSourceToolReference`

          - `type: "tool_reference"`

          - `name: string`

      - `WebFetchURLSourceExcept object`

        The tool filter variant under which every result but the named
        tools' contributes.

        - `type: "except"`

        - `tools: array of WebFetchURLSourceToolReference`

          - `type: "tool_reference"`

          - `name: string`

    - `server_tool_results: optional WebFetchURLSourceAll or WebFetchURLSourceNone or WebFetchURLSourceOnly or WebFetchURLSourceExcept`

      Which server tools' results contribute fetchable URLs: "all", "none", or an only or except list of server tool names from tools[]; only web_search and web_fetch results ever contribute.

      - `WebFetchURLSourceAll object`

        The `url_sources` variant under which a source contributes in
        full: every result of the tool filter's source, or all user input.

      - `WebFetchURLSourceNone object`

        The `url_sources` variant under which a source contributes nothing:
        no result of the tool filter's source, or no user input.

      - `WebFetchURLSourceOnly object`

        The tool filter variant under which only the named tools' results
        contribute.

      - `WebFetchURLSourceExcept object`

        The tool filter variant under which every result but the named
        tools' contributes.

    - `user_input: optional WebFetchURLSourceAll or WebFetchURLSourceNone`

      Whether URLs in user messages are fetchable: "all" or "none".

      - `WebFetchURLSourceAll object`

        The `url_sources` variant under which a source contributes in
        full: every result of the tool filter's source, or all user input.

      - `WebFetchURLSourceNone object`

        The `url_sources` variant under which a source contributes nothing:
        no result of the tool filter's source, or no user input.

  - `use_cache: optional boolean`

    Whether to use cached content. Set to false to bypass the cache and fetch fresh content. Only set to false when the user explicitly requests fresh content or when fetching rapidly-changing sources.

### Web Fetch Tool Result Block

- `WebFetchToolResultBlock object`

  - `type: "web_fetch_tool_result"`

    default: web_fetch_tool_result

  - `caller: DirectCaller or ServerToolCaller or ServerToolCaller20260120`

    default: {"type":"direct"}

    - `DirectCaller object`

      Tool invocation directly from the model.

      - `type: "direct"`

    - `ServerToolCaller object`

      Tool invocation generated by a server-side tool.

      - `type: "code_execution_20250825"`

      - `tool_id: string`

        pattern: ^srvtoolu_[a-zA-Z0-9_]+$

    - `ServerToolCaller20260120 object`

      - `type: "code_execution_20260120"`

      - `tool_id: string`

        pattern: ^srvtoolu_[a-zA-Z0-9_]+$

  - `content: WebFetchToolResultErrorBlock or WebFetchBlock`

    - `WebFetchToolResultErrorBlock object`

      - `type: "web_fetch_tool_result_error"`

        default: web_fetch_tool_result_error

      - `error_code: WebFetchToolResultErrorCode`

        - `"invalid_tool_input"`

        - `"url_too_long"`

        - `"url_not_allowed"`

        - `"url_not_in_prior_context"`

        - `"url_not_accessible"`

        - `"unsupported_content_type"`

        - `"too_many_requests"`

        - `"max_uses_exceeded"`

        - `"unavailable"`

        - `"content_too_large"`

    - `WebFetchBlock object`

      - `type: "web_fetch_result"`

        default: web_fetch_result

      - `content: DocumentBlock`

        - `type: "document"`

          default: document

        - `citations: CitationsConfig or null`

          Citation configuration for the document

          - `enabled: boolean`

            default: false

        - `source: Base64PDFSource or PlainTextSource`

          - `Base64PDFSource object`

            - `type: "base64"`

            - `data: string`

              format: byte

            - `media_type: "application/pdf"`

          - `PlainTextSource object`

            - `type: "text"`

            - `data: string`

            - `media_type: "text/plain"`

        - `title: string or null`

          The title of the document

      - `retrieved_at: string or null`

        ISO 8601 timestamp when the content was retrieved

      - `url: string`

        Fetched content URL

  - `tool_use_id: string`

    pattern: ^srvtoolu_[a-zA-Z0-9_]+$

### Web Fetch Tool Result Block Param

- `WebFetchToolResultBlockParam object`

  - `type: "web_fetch_tool_result"`

  - `content: WebFetchToolResultErrorBlockParam or WebFetchBlockParam`

    - `WebFetchToolResultErrorBlockParam object`

      - `type: "web_fetch_tool_result_error"`

      - `error_code: WebFetchToolResultErrorCode`

        - `"invalid_tool_input"`

        - `"url_too_long"`

        - `"url_not_allowed"`

        - `"url_not_in_prior_context"`

        - `"url_not_accessible"`

        - `"unsupported_content_type"`

        - `"too_many_requests"`

        - `"max_uses_exceeded"`

        - `"unavailable"`

        - `"content_too_large"`

    - `WebFetchBlockParam object`

      - `type: "web_fetch_result"`

      - `content: DocumentBlockParam`

        - `type: "document"`

        - `source: Base64PDFSource or PlainTextSource or ContentBlockSource or 2 more`

          - `Base64PDFSource object`

            - `type: "base64"`

            - `data: string`

              format: byte

            - `media_type: "application/pdf"`

          - `PlainTextSource object`

            - `type: "text"`

            - `data: string`

            - `media_type: "text/plain"`

          - `ContentBlockSource object`

            - `type: "content"`

            - `content: string or array of ContentBlockSourceContent`

              - `string`

              - `ContentBlockSourceContent = array of ContentBlockSourceContent`

                - `TextBlockParam object`

                  - `type: "text"`

                  - `text: string`

                    minLength: 1

                  - `cache_control: optional CacheControlEphemeral or null`

                    Create a cache control breakpoint at this content block.

                    - `type: "ephemeral"`

                    - `ttl: optional "5m" or "1h"`

                      The time-to-live for the cache control breakpoint.

                      This may be one the following values:

                      - `5m`: 5 minutes
                      - `1h`: 1 hour

                      Defaults to `5m`. See [prompt caching pricing](https://platform.claude.com/docs/en/build-with-claude/prompt-caching?sdk=http) for details.

                      - `"5m"`

                      - `"1h"`

                  - `citations: optional array of TextCitationParam or null`

                    - `CitationCharLocationParam object`

                      - `type: "char_location"`

                      - `cited_text: string`

                      - `document_index: number`

                        minimum: 0

                      - `document_title: string or null`

                        minLength: 1, maxLength: 500

                      - `end_char_index: number`

                      - `start_char_index: number`

                        minimum: 0

                    - `CitationPageLocationParam object`

                      - `type: "page_location"`

                      - `cited_text: string`

                      - `document_index: number`

                        minimum: 0

                      - `document_title: string or null`

                        minLength: 1, maxLength: 500

                      - `end_page_number: number`

                      - `start_page_number: number`

                        minimum: 1

                    - `CitationContentBlockLocationParam object`

                      - `type: "content_block_location"`

                      - `cited_text: string`

                        The full text of the cited block range, concatenated.

                        Always equals the contents of `content[start_block_index:end_block_index]` joined together. The text block is the minimal citable unit; this field is never a substring of a single block. Not counted toward output tokens, and not counted toward input tokens when sent back in subsequent turns.

                      - `document_index: number`

                        minimum: 0

                      - `document_title: string or null`

                        minLength: 1, maxLength: 500

                      - `end_block_index: number`

                        Exclusive 0-based end index of the cited block range in the source's `content` array.

                        Always greater than `start_block_index`; a single-block citation has `end_block_index = start_block_index + 1`.

                      - `start_block_index: number`

                        0-based index of the first cited block in the source's `content` array.

                        minimum: 0

                    - `CitationWebSearchResultLocationParam object`

                      - `type: "web_search_result_location"`

                      - `cited_text: string`

                      - `encrypted_index: string`

                      - `title: string or null`

                        minLength: 1, maxLength: 512

                      - `url: string`

                        minLength: 1

                    - `CitationSearchResultLocationParam object`

                      - `type: "search_result_location"`

                      - `cited_text: string`

                        The full text of the cited block range, concatenated.

                        Always equals the contents of `content[start_block_index:end_block_index]` joined together. The text block is the minimal citable unit; this field is never a substring of a single block. Not counted toward output tokens, and not counted toward input tokens when sent back in subsequent turns.

                      - `end_block_index: number`

                        Exclusive 0-based end index of the cited block range in the source's `content` array.

                        Always greater than `start_block_index`; a single-block citation has `end_block_index = start_block_index + 1`.

                      - `search_result_index: number`

                        0-based index of the cited search result among all `search_result` content blocks in the request, in the order they appear across messages and tool results.

                        Counted separately from `document_index`; server-side web search results are not included in this count.

                        minimum: 0

                      - `source: string`

                      - `start_block_index: number`

                        0-based index of the first cited block in the source's `content` array.

                        minimum: 0

                      - `title: string or null`

                - `ImageBlockParam object`

                  - `type: "image"`

                  - `source: Base64ImageSource or URLImageSource or FileImageSource`

                    - `Base64ImageSource object`

                      - `type: "base64"`

                      - `data: string`

                        format: byte

                      - `media_type: "image/jpeg" or "image/png" or "image/gif" or "image/webp"`

                        - `"image/jpeg"`

                        - `"image/png"`

                        - `"image/gif"`

                        - `"image/webp"`

                    - `URLImageSource object`

                      - `type: "url"`

                      - `url: string`

                    - `FileImageSource object`

                      - `type: "file"`

                      - `file_id: string`

                  - `cache_control: optional CacheControlEphemeral or null`

                    Create a cache control breakpoint at this content block.

                  - `transformations: optional ImageTransformationsParam or null`

                    Configures the transformations the server applies to this image before the model observes it. Each key names a condition the server transforms images for; its value selects the transformation applied. Omitted keys keep their default behavior, and an empty object is equivalent to omitting the field.

                    - `oversized_image: optional "downsize" or "error"`

                      What the server does when this image exceeds the model's maximum image size. `"downsize"` (the default) scales the image down to fit, which changes the dimensions the model observes without telling you. `"error"` instead rejects the request with a 400 error naming the image's dimensions and the largest dimensions that fit, so you can scale the image deliberately — your image is never silently scaled down.

                      - `"downsize"`

                      - `"error"`

          - `URLPDFSource object`

            - `type: "url"`

            - `url: string`

          - `FileDocumentSource object`

            - `type: "file"`

            - `file_id: string`

        - `cache_control: optional CacheControlEphemeral or null`

          Create a cache control breakpoint at this content block.

        - `citations: optional CitationsConfigParam or null`

          - `enabled: optional boolean`

        - `context: optional string or null`

          minLength: 1

        - `title: optional string or null`

          minLength: 1, maxLength: 500

      - `url: string`

        Fetched content URL

      - `retrieved_at: optional string or null`

        ISO 8601 timestamp when the content was retrieved

  - `tool_use_id: string`

    pattern: ^srvtoolu_[a-zA-Z0-9_]+$

  - `cache_control: optional CacheControlEphemeral or null`

    Create a cache control breakpoint at this content block.

  - `caller: optional DirectCaller or ServerToolCaller or ServerToolCaller20260120`

    - `DirectCaller object`

      Tool invocation directly from the model.

      - `type: "direct"`

    - `ServerToolCaller object`

      Tool invocation generated by a server-side tool.

      - `type: "code_execution_20250825"`

      - `tool_id: string`

        pattern: ^srvtoolu_[a-zA-Z0-9_]+$

    - `ServerToolCaller20260120 object`

      - `type: "code_execution_20260120"`

      - `tool_id: string`

        pattern: ^srvtoolu_[a-zA-Z0-9_]+$

### Web Fetch Tool Result Error Block

- `WebFetchToolResultErrorBlock object`

  - `type: "web_fetch_tool_result_error"`

    default: web_fetch_tool_result_error

  - `error_code: WebFetchToolResultErrorCode`

    - `"invalid_tool_input"`

    - `"url_too_long"`

    - `"url_not_allowed"`

    - `"url_not_in_prior_context"`

    - `"url_not_accessible"`

    - `"unsupported_content_type"`

    - `"too_many_requests"`

    - `"max_uses_exceeded"`

    - `"unavailable"`

    - `"content_too_large"`

### Web Fetch Tool Result Error Block Param

- `WebFetchToolResultErrorBlockParam object`

  - `type: "web_fetch_tool_result_error"`

  - `error_code: WebFetchToolResultErrorCode`

    - `"invalid_tool_input"`

    - `"url_too_long"`

    - `"url_not_allowed"`

    - `"url_not_in_prior_context"`

    - `"url_not_accessible"`

    - `"unsupported_content_type"`

    - `"too_many_requests"`

    - `"max_uses_exceeded"`

    - `"unavailable"`

    - `"content_too_large"`

### Web Fetch Tool Result Error Code

- `WebFetchToolResultErrorCode = "invalid_tool_input" or "url_too_long" or "url_not_allowed" or 7 more`

  - `"invalid_tool_input"`

  - `"url_too_long"`

  - `"url_not_allowed"`

  - `"url_not_in_prior_context"`

  - `"url_not_accessible"`

  - `"unsupported_content_type"`

  - `"too_many_requests"`

  - `"max_uses_exceeded"`

  - `"unavailable"`

  - `"content_too_large"`

### Web Fetch URL Source All

- `WebFetchURLSourceAll object`

  The `url_sources` variant under which a source contributes in
  full: every result of the tool filter's source, or all user input.

  - `type: "all"`

### Web Fetch URL Source Except

- `WebFetchURLSourceExcept object`

  The tool filter variant under which every result but the named
  tools' contributes.

  - `type: "except"`

  - `tools: array of WebFetchURLSourceToolReference`

    - `type: "tool_reference"`

    - `name: string`

### Web Fetch URL Source None

- `WebFetchURLSourceNone object`

  The `url_sources` variant under which a source contributes nothing:
  no result of the tool filter's source, or no user input.

  - `type: "none"`

### Web Fetch URL Source Only

- `WebFetchURLSourceOnly object`

  The tool filter variant under which only the named tools' results
  contribute.

  - `type: "only"`

  - `tools: array of WebFetchURLSourceToolReference`

    - `type: "tool_reference"`

    - `name: string`

### Web Fetch URL Source Tool Reference

- `WebFetchURLSourceToolReference object`

  One entry of a tool filter's `tools`: it must name a tool declared
  in this request's `tools[]`.

  - `type: "tool_reference"`

  - `name: string`

### Web Fetch URL Sources

- `WebFetchURLSources object`

  Which sources contribute to the set of URLs web fetch may fetch.

  Each key is a tagged variant: `user_input` is `all` or `none`; the
  two tool filters are `all`, `none`, `only` (only the named tools'
  results) or `except` (every result but the named tools'). A named tool
  must be declared in this request's `tools[]`.

  - `client_tool_results: optional WebFetchURLSourceAll or WebFetchURLSourceNone or WebFetchURLSourceOnly or WebFetchURLSourceExcept`

    Which client tools' results contribute fetchable URLs: "all", "none", or an only or except list of client tool names from tools[].

    - `WebFetchURLSourceAll object`

      The `url_sources` variant under which a source contributes in
      full: every result of the tool filter's source, or all user input.

      - `type: "all"`

    - `WebFetchURLSourceNone object`

      The `url_sources` variant under which a source contributes nothing:
      no result of the tool filter's source, or no user input.

      - `type: "none"`

    - `WebFetchURLSourceOnly object`

      The tool filter variant under which only the named tools' results
      contribute.

      - `type: "only"`

      - `tools: array of WebFetchURLSourceToolReference`

        - `type: "tool_reference"`

        - `name: string`

    - `WebFetchURLSourceExcept object`

      The tool filter variant under which every result but the named
      tools' contributes.

      - `type: "except"`

      - `tools: array of WebFetchURLSourceToolReference`

        - `type: "tool_reference"`

        - `name: string`

  - `server_tool_results: optional WebFetchURLSourceAll or WebFetchURLSourceNone or WebFetchURLSourceOnly or WebFetchURLSourceExcept`

    Which server tools' results contribute fetchable URLs: "all", "none", or an only or except list of server tool names from tools[]; only web_search and web_fetch results ever contribute.

    - `WebFetchURLSourceAll object`

      The `url_sources` variant under which a source contributes in
      full: every result of the tool filter's source, or all user input.

    - `WebFetchURLSourceNone object`

      The `url_sources` variant under which a source contributes nothing:
      no result of the tool filter's source, or no user input.

    - `WebFetchURLSourceOnly object`

      The tool filter variant under which only the named tools' results
      contribute.

    - `WebFetchURLSourceExcept object`

      The tool filter variant under which every result but the named
      tools' contributes.

  - `user_input: optional WebFetchURLSourceAll or WebFetchURLSourceNone`

    Whether URLs in user messages are fetchable: "all" or "none".

    - `WebFetchURLSourceAll object`

      The `url_sources` variant under which a source contributes in
      full: every result of the tool filter's source, or all user input.

    - `WebFetchURLSourceNone object`

      The `url_sources` variant under which a source contributes nothing:
      no result of the tool filter's source, or no user input.

### Web Search Result Block

- `WebSearchResultBlock object`

  - `type: "web_search_result"`

    default: web_search_result

  - `encrypted_content: string`

  - `page_age: string or null`

  - `title: string`

  - `url: string`

### Web Search Result Block Param

- `WebSearchResultBlockParam object`

  - `type: "web_search_result"`

  - `encrypted_content: string`

  - `title: string`

  - `url: string`

  - `page_age: optional string or null`

### Web Search Tool 20250305

- `WebSearchTool20250305 object`

  - `type: "web_search_20250305"`

  - `name: "web_search"`

    Name of the tool.

    This is how the tool will be called by the model and in `tool_use` blocks.

  - `allowed_callers: optional array of "direct" or "code_execution_20250825" or "code_execution_20260120" or "code_execution_20260521"`

    - `"direct"`

    - `"code_execution_20250825"`

    - `"code_execution_20260120"`

    - `"code_execution_20260521"`

  - `allowed_domains: optional array of string or null`

    If provided, only these domains will be included in results. Cannot be used alongside `blocked_domains`.

  - `blocked_domains: optional array of string or null`

    If provided, these domains will never appear in results. Cannot be used alongside `allowed_domains`.

  - `cache_control: optional CacheControlEphemeral or null`

    Create a cache control breakpoint at this content block.

    - `type: "ephemeral"`

    - `ttl: optional "5m" or "1h"`

      The time-to-live for the cache control breakpoint.

      This may be one the following values:

      - `5m`: 5 minutes
      - `1h`: 1 hour

      Defaults to `5m`. See [prompt caching pricing](https://platform.claude.com/docs/en/build-with-claude/prompt-caching?sdk=http) for details.

      - `"5m"`

      - `"1h"`

  - `defer_loading: optional boolean`

    If true, tool will not be included in initial system prompt. Only loaded when returned via tool_reference from tool search.

  - `max_uses: optional number or null`

    Maximum number of times the tool can be used in the API request.

    minimum: 1

  - `strict: optional boolean`

    When true, guarantees schema validation on tool names and inputs

  - `user_location: optional UserLocation or null`

    Parameters for the user's location. Used to provide more relevant search results.

    - `type: "approximate"`

    - `city: optional string or null`

      The city of the user.

      minLength: 1, maxLength: 255

    - `country: optional string or null`

      The two letter [ISO country code](https://en.wikipedia.org/wiki/ISO_3166-1_alpha-2) of the user.

      minLength: 2, maxLength: 2

    - `region: optional string or null`

      The region of the user.

      minLength: 1, maxLength: 255

    - `timezone: optional string or null`

      The [IANA timezone](https://nodatime.org/TimeZones) of the user.

      minLength: 1, maxLength: 255

### Web Search Tool 20260209

- `WebSearchTool20260209 object`

  - `type: "web_search_20260209"`

  - `name: "web_search"`

    Name of the tool.

    This is how the tool will be called by the model and in `tool_use` blocks.

  - `allowed_callers: optional array of "direct" or "code_execution_20250825" or "code_execution_20260120" or "code_execution_20260521"`

    - `"direct"`

    - `"code_execution_20250825"`

    - `"code_execution_20260120"`

    - `"code_execution_20260521"`

  - `allowed_domains: optional array of string or null`

    If provided, only these domains will be included in results. Cannot be used alongside `blocked_domains`.

  - `blocked_domains: optional array of string or null`

    If provided, these domains will never appear in results. Cannot be used alongside `allowed_domains`.

  - `cache_control: optional CacheControlEphemeral or null`

    Create a cache control breakpoint at this content block.

    - `type: "ephemeral"`

    - `ttl: optional "5m" or "1h"`

      The time-to-live for the cache control breakpoint.

      This may be one the following values:

      - `5m`: 5 minutes
      - `1h`: 1 hour

      Defaults to `5m`. See [prompt caching pricing](https://platform.claude.com/docs/en/build-with-claude/prompt-caching?sdk=http) for details.

      - `"5m"`

      - `"1h"`

  - `defer_loading: optional boolean`

    If true, tool will not be included in initial system prompt. Only loaded when returned via tool_reference from tool search.

  - `max_uses: optional number or null`

    Maximum number of times the tool can be used in the API request.

    minimum: 1

  - `strict: optional boolean`

    When true, guarantees schema validation on tool names and inputs

  - `user_location: optional UserLocation or null`

    Parameters for the user's location. Used to provide more relevant search results.

    - `type: "approximate"`

    - `city: optional string or null`

      The city of the user.

      minLength: 1, maxLength: 255

    - `country: optional string or null`

      The two letter [ISO country code](https://en.wikipedia.org/wiki/ISO_3166-1_alpha-2) of the user.

      minLength: 2, maxLength: 2

    - `region: optional string or null`

      The region of the user.

      minLength: 1, maxLength: 255

    - `timezone: optional string or null`

      The [IANA timezone](https://nodatime.org/TimeZones) of the user.

      minLength: 1, maxLength: 255

### Web Search Tool 20260318

- `WebSearchTool20260318 object`

  - `type: "web_search_20260318"`

  - `name: "web_search"`

    Name of the tool.

    This is how the tool will be called by the model and in `tool_use` blocks.

  - `allowed_callers: optional array of "direct" or "code_execution_20250825" or "code_execution_20260120" or "code_execution_20260521"`

    - `"direct"`

    - `"code_execution_20250825"`

    - `"code_execution_20260120"`

    - `"code_execution_20260521"`

  - `allowed_domains: optional array of string or null`

    If provided, only these domains will be included in results. Cannot be used alongside `blocked_domains`.

  - `blocked_domains: optional array of string or null`

    If provided, these domains will never appear in results. Cannot be used alongside `allowed_domains`.

  - `cache_control: optional CacheControlEphemeral or null`

    Create a cache control breakpoint at this content block.

    - `type: "ephemeral"`

    - `ttl: optional "5m" or "1h"`

      The time-to-live for the cache control breakpoint.

      This may be one the following values:

      - `5m`: 5 minutes
      - `1h`: 1 hour

      Defaults to `5m`. See [prompt caching pricing](https://platform.claude.com/docs/en/build-with-claude/prompt-caching?sdk=http) for details.

      - `"5m"`

      - `"1h"`

  - `defer_loading: optional boolean`

    If true, tool will not be included in initial system prompt. Only loaded when returned via tool_reference from tool search.

  - `max_uses: optional number or null`

    Maximum number of times the tool can be used in the API request.

    minimum: 1

  - `response_inclusion: optional "full" or "excluded"`

    How this tool's result blocks appear in the API response when the result was consumed by a completed code_execution call in the same turn. 'full' returns the complete content (default). 'excluded' drops the nested server_tool_use and result block pair entirely. Results from direct calls, or from code_execution calls that paused before completing, are always returned in full so they can be sent back on the next turn.

    - `"full"`

    - `"excluded"`

  - `strict: optional boolean`

    When true, guarantees schema validation on tool names and inputs

  - `user_location: optional UserLocation or null`

    Parameters for the user's location. Used to provide more relevant search results.

    - `type: "approximate"`

    - `city: optional string or null`

      The city of the user.

      minLength: 1, maxLength: 255

    - `country: optional string or null`

      The two letter [ISO country code](https://en.wikipedia.org/wiki/ISO_3166-1_alpha-2) of the user.

      minLength: 2, maxLength: 2

    - `region: optional string or null`

      The region of the user.

      minLength: 1, maxLength: 255

    - `timezone: optional string or null`

      The [IANA timezone](https://nodatime.org/TimeZones) of the user.

      minLength: 1, maxLength: 255

### Web Search Tool Request Error Object

- `WebSearchToolRequestErrorObject object`

  - `type: "web_search_tool_result_error"`

  - `error_code: WebSearchToolResultErrorCode`

    - `"invalid_tool_input"`

    - `"unavailable"`

    - `"max_uses_exceeded"`

    - `"too_many_requests"`

    - `"query_too_long"`

    - `"request_too_large"`

### Web Search Tool Result Block

- `WebSearchToolResultBlock object`

  - `type: "web_search_tool_result"`

    default: web_search_tool_result

  - `caller: DirectCaller or ServerToolCaller or ServerToolCaller20260120`

    default: {"type":"direct"}

    - `DirectCaller object`

      Tool invocation directly from the model.

      - `type: "direct"`

    - `ServerToolCaller object`

      Tool invocation generated by a server-side tool.

      - `type: "code_execution_20250825"`

      - `tool_id: string`

        pattern: ^srvtoolu_[a-zA-Z0-9_]+$

    - `ServerToolCaller20260120 object`

      - `type: "code_execution_20260120"`

      - `tool_id: string`

        pattern: ^srvtoolu_[a-zA-Z0-9_]+$

  - `content: WebSearchToolResultBlockContent`

    - `WebSearchToolResultErrorObject object`

      - `type: "web_search_tool_result_error"`

        default: web_search_tool_result_error

      - `error_code: WebSearchToolResultErrorCode`

        - `"invalid_tool_input"`

        - `"unavailable"`

        - `"max_uses_exceeded"`

        - `"too_many_requests"`

        - `"query_too_long"`

        - `"request_too_large"`

    - `array of WebSearchResultBlock`

      - `type: "web_search_result"`

        default: web_search_result

      - `encrypted_content: string`

      - `page_age: string or null`

      - `title: string`

      - `url: string`

  - `tool_use_id: string`

    pattern: ^srvtoolu_[a-zA-Z0-9_]+$

### Web Search Tool Result Block Content

- `WebSearchToolResultBlockContent = WebSearchToolResultErrorObject or array of WebSearchResultBlock`

  - `WebSearchToolResultErrorObject object`

    - `type: "web_search_tool_result_error"`

      default: web_search_tool_result_error

    - `error_code: WebSearchToolResultErrorCode`

      - `"invalid_tool_input"`

      - `"unavailable"`

      - `"max_uses_exceeded"`

      - `"too_many_requests"`

      - `"query_too_long"`

      - `"request_too_large"`

  - `array of WebSearchResultBlock`

    - `type: "web_search_result"`

      default: web_search_result

    - `encrypted_content: string`

    - `page_age: string or null`

    - `title: string`

    - `url: string`

### Web Search Tool Result Block Param

- `WebSearchToolResultBlockParam object`

  - `type: "web_search_tool_result"`

  - `content: WebSearchToolResultBlockParamContent`

    - `WebSearchToolResultBlockItem = array of WebSearchResultBlockParam`

      - `type: "web_search_result"`

      - `encrypted_content: string`

      - `title: string`

      - `url: string`

      - `page_age: optional string or null`

    - `WebSearchToolRequestErrorObject object`

      - `type: "web_search_tool_result_error"`

      - `error_code: WebSearchToolResultErrorCode`

        - `"invalid_tool_input"`

        - `"unavailable"`

        - `"max_uses_exceeded"`

        - `"too_many_requests"`

        - `"query_too_long"`

        - `"request_too_large"`

  - `tool_use_id: string`

    pattern: ^srvtoolu_[a-zA-Z0-9_]+$

  - `cache_control: optional CacheControlEphemeral or null`

    Create a cache control breakpoint at this content block.

    - `type: "ephemeral"`

    - `ttl: optional "5m" or "1h"`

      The time-to-live for the cache control breakpoint.

      This may be one the following values:

      - `5m`: 5 minutes
      - `1h`: 1 hour

      Defaults to `5m`. See [prompt caching pricing](https://platform.claude.com/docs/en/build-with-claude/prompt-caching?sdk=http) for details.

      - `"5m"`

      - `"1h"`

  - `caller: optional DirectCaller or ServerToolCaller or ServerToolCaller20260120`

    - `DirectCaller object`

      Tool invocation directly from the model.

      - `type: "direct"`

    - `ServerToolCaller object`

      Tool invocation generated by a server-side tool.

      - `type: "code_execution_20250825"`

      - `tool_id: string`

        pattern: ^srvtoolu_[a-zA-Z0-9_]+$

    - `ServerToolCaller20260120 object`

      - `type: "code_execution_20260120"`

      - `tool_id: string`

        pattern: ^srvtoolu_[a-zA-Z0-9_]+$

### Web Search Tool Result Block Param Content

- `WebSearchToolResultBlockParamContent = array of WebSearchResultBlockParam or WebSearchToolRequestErrorObject`

  - `WebSearchToolResultBlockItem = array of WebSearchResultBlockParam`

    - `type: "web_search_result"`

    - `encrypted_content: string`

    - `title: string`

    - `url: string`

    - `page_age: optional string or null`

  - `WebSearchToolRequestErrorObject object`

    - `type: "web_search_tool_result_error"`

    - `error_code: WebSearchToolResultErrorCode`

      - `"invalid_tool_input"`

      - `"unavailable"`

      - `"max_uses_exceeded"`

      - `"too_many_requests"`

      - `"query_too_long"`

      - `"request_too_large"`

### Web Search Tool Result Error Code

- `WebSearchToolResultErrorCode = "invalid_tool_input" or "unavailable" or "max_uses_exceeded" or 3 more`

  - `"invalid_tool_input"`

  - `"unavailable"`

  - `"max_uses_exceeded"`

  - `"too_many_requests"`

  - `"query_too_long"`

  - `"request_too_large"`

### Web Search Tool Result Error Object

- `WebSearchToolResultErrorObject object`

  - `type: "web_search_tool_result_error"`

    default: web_search_tool_result_error

  - `error_code: WebSearchToolResultErrorCode`

    - `"invalid_tool_input"`

    - `"unavailable"`

    - `"max_uses_exceeded"`

    - `"too_many_requests"`

    - `"query_too_long"`

    - `"request_too_large"`

## Errors

### available_tools_limit_exceeded

HTTP status 400

- `error_code: "available_tools_limit_exceeded"`

  The tools available after a message exceed a limit on their number or their size.

  - `details: AvailableToolsLimitExceededErrorDetails`

    - `error_code: "available_tools_limit_exceeded"`

### compaction_block_ambiguous

HTTP status 400

- `error_code: "compaction_block_ambiguous"`

  `messages` holds more than one `compaction` block with content. Send only the block the conversation returned last.

  - `details: CompactionBlockAmbiguousErrorDetails`

    - `error_code: "compaction_block_ambiguous"`

### compaction_block_misplaced

HTTP status 400

- `error_code: "compaction_block_misplaced"`

  The `compaction` block is not the first block of the conversation, or is in a `system` message.

  - `details: CompactionBlockMisplacedErrorDetails`

    - `error_code: "compaction_block_misplaced"`

### compaction_content_mismatch

HTTP status 400

- `error_code: "compaction_content_mismatch"`

  The `compaction` block's `content` differs from the text its `signature` recorded.

  - `details: CompactionContentMismatchErrorDetails`

    - `error_code: "compaction_content_mismatch"`

### compaction_incomplete_turn

HTTP status 400

- `error_code: "compaction_incomplete_turn"`

  The compaction request ends on an `assistant` turn that is not finished.

  - `details: CompactionIncompleteTurnErrorDetails`

    - `error_code: "compaction_incomplete_turn"`

### compaction_nothing_to_summarize

HTTP status 400

- `error_code: "compaction_nothing_to_summarize"`

  `messages` holds no `user` or `assistant` content to summarize or adopt.

  - `details: CompactionNothingToSummarizeErrorDetails`

    - `error_code: "compaction_nothing_to_summarize"`

### compaction_signature_invalid

HTTP status 400

- `error_code: "compaction_signature_invalid"`

  The `compaction` block's `signature` does not verify.

  - `details: CompactionSignatureInvalidErrorDetails`

    - `error_code: "compaction_signature_invalid"`

### compaction_too_many_tool_references

HTTP status 400

- `error_code: "compaction_too_many_tool_references"`

  The conversation references more distinct tools than a `compaction` block can record.

  - `details: CompactionTooManyToolReferencesErrorDetails`

    - `error_code: "compaction_too_many_tool_references"`

### compaction_tool_changes_mismatch

HTTP status 400

- `error_code: "compaction_tool_changes_mismatch"`

  The `compaction` block's `tool_changes` differs from what was returned with the block.

  - `details: CompactionToolChangesMismatchErrorDetails`

    - `error_code: "compaction_tool_changes_mismatch"`

### document_text_limit_exceeded

HTTP status 400

- `error_code: "document_text_limit_exceeded"`

  The request's PDFs hold too much text, or its cited documents and web search results could be split into too many sentences. Send less text.

  - `details: DocumentTextLimitExceededErrorDetails`

    - `error_code: "document_text_limit_exceeded"`

### image_dimensions_too_large

HTTP status 400

- `error_code: "image_dimensions_too_large"`

  The longest side of one or more images in the request exceeds the image size limit. Scale each image in `paths` so that neither side exceeds `max_side_length_pixels`, or remove it, then retry.

  - `details: ImageDimensionsTooLargeErrorDetails`

    - `error_code: "image_dimensions_too_large"`

    - `max_side_length_pixels: number`

      The limit the images exceeded: the largest width or height, in pixels, that an image on this request may have.

    - `paths: array of string`

      The position of every image over the limit, in the order you sent them, nested blocks included, such as `messages.0.content.1`, or `messages.0.content.1.content.0` for an image in a `tool_result` block.

### media_download_failed

HTTP status 400

- `error_code: "media_download_failed"`

  One or more images or documents in the request could not be downloaded from their URLs, and trying again is not expected to help. Fix the URL of each block in `paths`, send its content another way, or remove it, then retry.

  - `details: MediaDownloadFailedErrorDetails`

    - `error_code: "media_download_failed"`

    - `paths: array of string`

      The position of every image or document block you sent that failed with this code, in the order you sent them, nested blocks included, such as `messages.0.content.1`, or `messages.0.content.1.content.0` for a block in a `tool_result` block.

### media_processing_failed

HTTP status 400

- `error_code: "media_processing_failed"`

  The content of one or more images or documents in the request is corrupt, is not the kind of file that the block takes, or cannot be rendered. Replace or remove each block in `paths`, then retry. Token counting stops at the first PDF that fails, and then lists only that block.

  - `details: MediaProcessingFailedErrorDetails`

    - `error_code: "media_processing_failed"`

    - `paths: array of string`

      The position of every image or document block you sent that failed with this code, in the order you sent them, nested blocks included, such as `messages.0.content.1`, or `messages.0.content.1.content.0` for a block in a `tool_result` block.

### thread_already_continued

HTTP status 400

- `error_code: "thread_already_continued"`

  The response that `previous_message_id` names has already been continued, and each response can be continued only once. Continue from the Thread's most recent response `id`.

  - `details: ThreadAlreadyContinuedErrorDetails`

    - `error_code: "thread_already_continued"`

### thread_continue_in_flight

HTTP status 400

- `error_code: "thread_continue_in_flight"`

  Another request is still continuing from the same `previous_message_id`. Wait for it to complete and continue from its response `id`, or replay the full conversation with `thread: {"type": "create"}`.

  - `details: ThreadContinueInFlightErrorDetails`

    - `error_code: "thread_continue_in_flight"`

### thread_fingerprint_mismatch

HTTP status 400

- `error_code: "thread_fingerprint_mismatch"`

  A field that must stay the same across a Thread's turns differs from the value stored with the Thread; the message names each such field. Send the stored values, or replay the full conversation with `thread: {"type": "create"}` to change them.

  - `details: ThreadFingerprintMismatchErrorDetails`

    - `error_code: "thread_fingerprint_mismatch"`

### thread_unsupported_request

HTTP status 400

- `error_code: "thread_unsupported_request"`

  The request combines `thread` with a request field or an organization setting that Threads do not support; `unsupported`, when present, names it. Send the full conversation without `thread`, or change that field.

  - `details: ThreadUnsupportedRequestErrorDetails`

    - `error_code: "thread_unsupported_request"`

    - `unsupported: optional array of ThreadUnsupportedFeatureName or null`

      Each entry names a request field or an organization setting that Threads do not support. On a value you do not recognize, send the full conversation without `thread`.

      - `"cache_control"`

      - `"context_management"`

      - `"fallbacks"`

      - `"hipaa"`

      - `"inference_hooks"`

      - `"thinking"`

### tool_name_conflict

HTTP status 400

- `error_code: "tool_name_conflict"`

  A tool made available in `messages` takes a name that an available tool of another kind, or of another MCP server, already holds.

  - `details: ToolNameConflictErrorDetails`

    - `error_code: "tool_name_conflict"`

### tool_reference_unresolved

HTTP status 400

- `error_code: "tool_reference_unresolved"`

  A tool change or MCP tool listing references a tool or MCP server that is not defined at that position in the conversation.

  - `details: ToolReferenceUnresolvedErrorDetails`

    - `error_code: "tool_reference_unresolved"`

### thread_not_found

HTTP status 404

- `error_code: "thread_not_found"`

  No usable Thread state was found for `previous_message_id`. Replay the full conversation with `thread: {"type": "create"}` to start a new Thread.

  - `details: ThreadNotFoundErrorDetails`

    - `error_code: "thread_not_found"`

### schema_compilation_rate_limit_exceeded

HTTP status 429

- `error_code: "schema_compilation_rate_limit_exceeded"`

  The request's JSON schemas can't be compiled now, usually because the organization reached its schema compilation limit. Retry after the time in the `retry-after` header.

  - `details: SchemaCompilationRateLimitExceededErrorDetails`

    - `error_code: "schema_compilation_rate_limit_exceeded"`

### compaction_unavailable

HTTP status 529

- `error_code: "compaction_unavailable"`

  The compaction could not be completed for a transient server reason. Retry the request.

  - `details: CompactionUnavailableErrorDetails`

    - `error_code: "compaction_unavailable"`

## Messages › Batches

### Create a Message Batch

**POST** `/v1/messages/batches`

Send a batch of Message creation requests.

The Message Batches API can be used to process multiple Messages API requests at once. Once a Message Batch is created, it begins processing immediately. Batches can take up to 24 hours to complete.

Learn more about the Message Batches API in our [user guide](https://platform.claude.com/docs/en/build-with-claude/batch-processing?sdk=http)

#### Headers

- `"anthropic-version": optional string`

  The version of the Claude API you want to use.

  Read more about versioning and our version history [here](https://platform.claude.com/docs/en/api/versioning?sdk=http).

- `"anthropic-user-profile-id": optional string`

  The user profile ID to attribute the requests in this batch to. Use when acting on behalf of a party other than your organization. Applies to every request in the batch; an individual request whose `user_profile_id` body field conflicts with this header is errored.

- `"anthropic-workspace-id": optional string`

  Optional header to select the Workspace for this request. The value is a Workspace ID (for example, `wrkspc_011CZkZaBF1tNoB5wlCeusgy`).

  Only needed for credentials that can act on more than one Workspace. A credential that belongs to a specific Workspace may omit it; if sent, it must match that Workspace.

#### Body parameters

- `requests: array of object`

  List of requests for prompt completion. Each is an individual request to create a Message.

  minItems: 1, maxItems: 100000

  - `custom_id: string`

    Developer-provided ID created for each request in a Message Batch. Useful for matching results to requests, as results may be given out of request order.

    Must be unique for each request within the Message Batch.

    minLength: 1, maxLength: 64, pattern: ^[a-zA-Z0-9_-]{1,64}$

  - `params: object`

    Messages API creation parameters for the individual request.

    See the [Messages API reference](https://platform.claude.com/docs/en/api/messages?sdk=http) for full documentation on available parameters.

    - `max_tokens: number`

      The maximum number of tokens to generate before stopping.

      Note that our models may stop _before_ reaching this maximum. The limit applies to each call to the requested model. A request that uses server tools can call the model more than once, so `usage.output_tokens` can exceed `max_tokens`.

      Set to `0` to populate the [prompt cache](https://platform.claude.com/docs/en/build-with-claude/prompt-caching?sdk=http#pre-warming-the-cache) without generating a response.

      Different models have different maximum values for this parameter.  See [models](https://platform.claude.com/docs/en/about-claude/models/overview?sdk=http) for details.

      minimum: 0

    - `messages: array of MessageParam`

      Input messages.

      Our models are trained to operate on alternating `user` and `assistant` conversational turns. When creating a new `Message`, you specify the prior conversational turns with the `messages` parameter, and the model then generates the next `Message` in the conversation. Consecutive `user` or `assistant` turns in your request will be combined into a single turn.

      Each input message must be an object with a `role` and `content`. You can specify a single `user`-role message, or you can include multiple `user` and `assistant` messages.

      If the final message uses the `assistant` role, the response content will continue immediately from the content in that message. This can be used to constrain part of the model's response. This is called prefill. On models that don't support prefill, creating a message that ends with a partial `assistant` response returns a 400 error. See [Prefill not supported](https://platform.claude.com/docs/en/api/errors?sdk=http#prefill-not-supported).

      Example with a single `user` message:

      ```json
      [{"role": "user", "content": "Hello, Claude"}]
      ```

      Example with multiple conversational turns:

      ```json
      [
        {"role": "user", "content": "Hello there."},
        {"role": "assistant", "content": "Hi, I'm Claude. How can I help you?"},
        {"role": "user", "content": "Can you explain LLMs in plain English?"},
      ]
      ```

      Example with a partially-filled response from Claude, for models that support prefill:

      ```json
      [
        {"role": "user", "content": "What's the Greek name for Sun? (A) Sol (B) Helios (C) Sun"},
        {"role": "assistant", "content": "The best answer is ("},
      ]
      ```

      Each input message `content` may be either a single `string` or an array of content blocks, where each block has a specific `type`. Using a `string` for `content` is shorthand for an array of one content block of type `"text"`. The following input messages are equivalent:

      ```json
      {"role": "user", "content": "Hello, Claude"}
      ```

      ```json
      {"role": "user", "content": [{"type": "text", "text": "Hello, Claude"}]}
      ```

      See [input examples](https://platform.claude.com/docs/en/build-with-claude/working-with-messages?sdk=http).

      Note that if you want to include a [system prompt](https://platform.claude.com/docs/en/build-with-claude/prompt-engineering/claude-prompting-best-practices?sdk=http#give-claude-a-role), you can use the top-level `system` parameter.

      There is a limit of 100,000 messages in a single request.

      - `UserMessageParam object`

        - `content: MessageContentParam`

          - `string`

          - `array of ContentBlockParam`

            - `TextBlockParam object`

              - `type: "text"`

              - `text: string`

                minLength: 1

              - `cache_control: optional CacheControlEphemeral or null`

                Create a cache control breakpoint at this content block.

                - `type: "ephemeral"`

                - `ttl: optional "5m" or "1h"`

                  The time-to-live for the cache control breakpoint.

                  This may be one the following values:

                  - `5m`: 5 minutes
                  - `1h`: 1 hour

                  Defaults to `5m`. See [prompt caching pricing](https://platform.claude.com/docs/en/build-with-claude/prompt-caching?sdk=http) for details.

                  - `"5m"`

                  - `"1h"`

              - `citations: optional array of TextCitationParam or null`

                - `CitationCharLocationParam object`

                  - `type: "char_location"`

                  - `cited_text: string`

                  - `document_index: number`

                    minimum: 0

                  - `document_title: string or null`

                    minLength: 1, maxLength: 500

                  - `end_char_index: number`

                  - `start_char_index: number`

                    minimum: 0

                - `CitationPageLocationParam object`

                  - `type: "page_location"`

                  - `cited_text: string`

                  - `document_index: number`

                    minimum: 0

                  - `document_title: string or null`

                    minLength: 1, maxLength: 500

                  - `end_page_number: number`

                  - `start_page_number: number`

                    minimum: 1

                - `CitationContentBlockLocationParam object`

                  - `type: "content_block_location"`

                  - `cited_text: string`

                    The full text of the cited block range, concatenated.

                    Always equals the contents of `content[start_block_index:end_block_index]` joined together. The text block is the minimal citable unit; this field is never a substring of a single block. Not counted toward output tokens, and not counted toward input tokens when sent back in subsequent turns.

                  - `document_index: number`

                    minimum: 0

                  - `document_title: string or null`

                    minLength: 1, maxLength: 500

                  - `end_block_index: number`

                    Exclusive 0-based end index of the cited block range in the source's `content` array.

                    Always greater than `start_block_index`; a single-block citation has `end_block_index = start_block_index + 1`.

                  - `start_block_index: number`

                    0-based index of the first cited block in the source's `content` array.

                    minimum: 0

                - `CitationWebSearchResultLocationParam object`

                  - `type: "web_search_result_location"`

                  - `cited_text: string`

                  - `encrypted_index: string`

                  - `title: string or null`

                    minLength: 1, maxLength: 512

                  - `url: string`

                    minLength: 1

                - `CitationSearchResultLocationParam object`

                  - `type: "search_result_location"`

                  - `cited_text: string`

                    The full text of the cited block range, concatenated.

                    Always equals the contents of `content[start_block_index:end_block_index]` joined together. The text block is the minimal citable unit; this field is never a substring of a single block. Not counted toward output tokens, and not counted toward input tokens when sent back in subsequent turns.

                  - `end_block_index: number`

                    Exclusive 0-based end index of the cited block range in the source's `content` array.

                    Always greater than `start_block_index`; a single-block citation has `end_block_index = start_block_index + 1`.

                  - `search_result_index: number`

                    0-based index of the cited search result among all `search_result` content blocks in the request, in the order they appear across messages and tool results.

                    Counted separately from `document_index`; server-side web search results are not included in this count.

                    minimum: 0

                  - `source: string`

                  - `start_block_index: number`

                    0-based index of the first cited block in the source's `content` array.

                    minimum: 0

                  - `title: string or null`

            - `ImageBlockParam object`

              - `type: "image"`

              - `source: Base64ImageSource or URLImageSource or FileImageSource`

                - `Base64ImageSource object`

                  - `type: "base64"`

                  - `data: string`

                    format: byte

                  - `media_type: "image/jpeg" or "image/png" or "image/gif" or "image/webp"`

                    - `"image/jpeg"`

                    - `"image/png"`

                    - `"image/gif"`

                    - `"image/webp"`

                - `URLImageSource object`

                  - `type: "url"`

                  - `url: string`

                - `FileImageSource object`

                  - `type: "file"`

                  - `file_id: string`

              - `cache_control: optional CacheControlEphemeral or null`

                Create a cache control breakpoint at this content block.

              - `transformations: optional ImageTransformationsParam or null`

                Configures the transformations the server applies to this image before the model observes it. Each key names a condition the server transforms images for; its value selects the transformation applied. Omitted keys keep their default behavior, and an empty object is equivalent to omitting the field.

                - `oversized_image: optional "downsize" or "error"`

                  What the server does when this image exceeds the model's maximum image size. `"downsize"` (the default) scales the image down to fit, which changes the dimensions the model observes without telling you. `"error"` instead rejects the request with a 400 error naming the image's dimensions and the largest dimensions that fit, so you can scale the image deliberately — your image is never silently scaled down.

                  - `"downsize"`

                  - `"error"`

            - `DocumentBlockParam object`

              - `type: "document"`

              - `source: Base64PDFSource or PlainTextSource or ContentBlockSource or 2 more`

                - `Base64PDFSource object`

                  - `type: "base64"`

                  - `data: string`

                    format: byte

                  - `media_type: "application/pdf"`

                - `PlainTextSource object`

                  - `type: "text"`

                  - `data: string`

                  - `media_type: "text/plain"`

                - `ContentBlockSource object`

                  - `type: "content"`

                  - `content: string or array of ContentBlockSourceContent`

                    - `string`

                    - `ContentBlockSourceContent = array of ContentBlockSourceContent`

                      - `TextBlockParam object`

                      - `ImageBlockParam object`

                - `URLPDFSource object`

                  - `type: "url"`

                  - `url: string`

                - `FileDocumentSource object`

                  - `type: "file"`

                  - `file_id: string`

              - `cache_control: optional CacheControlEphemeral or null`

                Create a cache control breakpoint at this content block.

              - `citations: optional CitationsConfigParam or null`

                - `enabled: optional boolean`

              - `context: optional string or null`

                minLength: 1

              - `title: optional string or null`

                minLength: 1, maxLength: 500

            - `SearchResultBlockParam object`

              - `type: "search_result"`

              - `content: array of TextBlockParam`

                - `type: "text"`

                - `text: string`

                  minLength: 1

                - `cache_control: optional CacheControlEphemeral or null`

                  Create a cache control breakpoint at this content block.

                - `citations: optional array of TextCitationParam or null`

              - `source: string`

              - `title: string`

              - `cache_control: optional CacheControlEphemeral or null`

                Create a cache control breakpoint at this content block.

              - `citations: optional CitationsConfigParam`

            - `ThinkingBlockParam object`

              - `type: "thinking"`

              - `signature: string`

                The `signature` value of this thinking block, exactly as returned by the API in a previous response. Used to verify that the block was generated by Claude.

                Thinking blocks must be passed back unmodified and in their original order; a modified block results in a 400 `invalid_request_error`.

              - `thinking: string`

                The `thinking` text of this block as returned by the API.

            - `RedactedThinkingBlockParam object`

              - `type: "redacted_thinking"`

              - `data: string`

                The `data` value of this redacted thinking block, exactly as returned by the API in a previous response. Opaque and encrypted; pass it back unchanged.

            - `ToolUseBlockParam object`

              - `type: "tool_use"`

              - `id: string`

                pattern: ^[a-zA-Z0-9_-]+$

              - `input: map[unknown]`

              - `name: string`

                minLength: 1, maxLength: 200

              - `cache_control: optional CacheControlEphemeral or null`

                Create a cache control breakpoint at this content block.

              - `caller: optional DirectCaller or ServerToolCaller or ServerToolCaller20260120`

                - `DirectCaller object`

                  Tool invocation directly from the model.

                  - `type: "direct"`

                - `ServerToolCaller object`

                  Tool invocation generated by a server-side tool.

                  - `type: "code_execution_20250825"`

                  - `tool_id: string`

                    pattern: ^srvtoolu_[a-zA-Z0-9_]+$

                - `ServerToolCaller20260120 object`

                  - `type: "code_execution_20260120"`

                  - `tool_id: string`

                    pattern: ^srvtoolu_[a-zA-Z0-9_]+$

              - `toolset_name: optional string or null`

                For a toolset member tool_use, the toolset family this member belongs to.

                minLength: 1, maxLength: 64, pattern: ^[a-zA-Z0-9_-]+$

            - `ToolResultBlockParam object`

              - `type: "tool_result"`

              - `tool_use_id: string`

                pattern: ^[a-zA-Z0-9_-]+$

              - `cache_control: optional CacheControlEphemeral or null`

                Create a cache control breakpoint at this content block.

              - `content: optional string or array of TextBlockParam or ImageBlockParam or SearchResultBlockParam or 3 more`

                - `string`

                - `array of TextBlockParam or ImageBlockParam or SearchResultBlockParam or 3 more`

                  - `TextBlockParam object`

                  - `ImageBlockParam object`

                  - `SearchResultBlockParam object`

                  - `DocumentBlockParam object`

                  - `ToolReferenceBlockParam object`

                    Tool reference block that can be included in tool_result content.

                    - `type: "tool_reference"`

                    - `tool_name: string`

                      minLength: 1, maxLength: 256, pattern: ^[a-zA-Z0-9_-]{1,256}$

                    - `cache_control: optional CacheControlEphemeral or null`

                      Create a cache control breakpoint at this content block.

                  - `BrowserStateBlockParam object`

                    The caller's browser state after a browser toolset member call —
                    the full inventory of open tabs, which tab is active, and any side
                    effects (tabs opened, download state changes) the call produced.

                    At most one per `tool_result`, only on a non-error result answering a
                    browser toolset member `tool_use`. The server renders the
                    model-visible text from it; the model never sees the raw fields.

                    - `type: "browser_state"`

                    - `tabs: array of BrowserStateTabEntry`

                      All tabs open in the browser after this call — the full inventory, not a delta. May be empty. Whenever non-empty, exactly one entry carries `active: true`.

                      maxItems: 100

                      - `tab_id: string`

                        The caller-assigned identifier for this tab, unique within the inventory.

                        minLength: 1, maxLength: 4096, pattern: ^[^\x00-\x1f\x7f-\x9f\u2028\u2029]*$

                      - `title: string`

                        The title of the page the tab is showing. May be empty.

                        maxLength: 4096, pattern: ^[^\x00-\x1f\x7f-\x9f\u2028\u2029]*$

                      - `url: string`

                        The URL of the page the tab is showing. May be empty.

                        maxLength: 4096, pattern: ^[^\x00-\x1f\x7f-\x9f\u2028\u2029]*$

                      - `active: optional boolean`

                        Whether this tab is the active tab after this call. Whenever `tabs` is non-empty, exactly one entry is marked `active: true`.

                    - `cache_control: optional CacheControlEphemeral or null`

                      Create a cache control breakpoint at this content block.

                    - `state_changes: optional array of BrowserStateChange or null`

                      Tabs opened and download state changes during this call. "Nothing to report" is expressed by omitting the field, never by an empty list.

                      minItems: 1, maxItems: 200

                      - `BrowserStateChangeTabOpened object`

                        A tab this call's execution opened that remains open at its end —
                        the creation delta of the `tabs` inventory, not an event log.

                        Carries only the `tab_id`; the tab's `title` and `url` live on its
                        `tabs` entry, which must include the same `tab_id`. A tab opened
                        during a failed call gets no deferred `tab_opened`; it simply appears
                        in the next result's `tabs` inventory.

                        - `type: "tab_opened"`

                        - `tab_id: string`

                          The `tab_id` of the opened tab, present in `tabs`.

                          minLength: 1, maxLength: 4096, pattern: ^[^\x00-\x1f\x7f-\x9f\u2028\u2029]*$

                      - `BrowserStateChangeDownloadStarted object`

                        A file download that started during this call.

                        - `type: "download_started"`

                        - `download_id: string`

                          The caller-assigned identifier for this download, stable across the state changes reporting it.

                          minLength: 1, maxLength: 4096, pattern: ^[^\x00-\x1f\x7f-\x9f\u2028\u2029]*$

                        - `url: string`

                          The final post-redirect URL the download was served from.

                          maxLength: 4096, pattern: ^[^\x00-\x1f\x7f-\x9f\u2028\u2029]*$

                      - `BrowserStateChangeDownloadCompleted object`

                        A file download that finished during this call, reported with the
                        same `download_id` as its `download_started` — or without a prior
                        `download_started`, when the download finished during the call that
                        started it (at most one state change per `download_id` per result).

                        - `type: "download_completed"`

                        - `download_id: string`

                          The caller-assigned identifier for this download, stable across the state changes reporting it.

                          minLength: 1, maxLength: 4096, pattern: ^[^\x00-\x1f\x7f-\x9f\u2028\u2029]*$

                        - `url: string`

                          The final post-redirect URL the download was served from.

                          maxLength: 4096, pattern: ^[^\x00-\x1f\x7f-\x9f\u2028\u2029]*$

                        - `path: optional string or null`

                          Where the executor saved the file, on the executor's filesystem. Only included when another tool in the same environment can read the file at that path.

                          maxLength: 4096, pattern: ^[^\x00-\x1f\x7f-\x9f\u2028\u2029]*$

                        - `size_bytes: optional number or null`

                          The completed download's size.

                          minimum: 0

                      - `BrowserStateChangeDownloadFailed object`

                        A file download that failed — or was cancelled — during this call.

                        - `type: "download_failed"`

                        - `download_id: string`

                          The caller-assigned identifier for this download, stable across the state changes reporting it.

                          minLength: 1, maxLength: 4096, pattern: ^[^\x00-\x1f\x7f-\x9f\u2028\u2029]*$

                        - `url: string`

                          The final post-redirect URL the download was served from.

                          maxLength: 4096, pattern: ^[^\x00-\x1f\x7f-\x9f\u2028\u2029]*$

                        - `error: optional string or null`

                          The failure or cancellation detail, when known.

                          maxLength: 4096, pattern: ^[^\x00-\x1f\x7f-\x9f\u2028\u2029]*$

              - `is_error: optional boolean`

              - `status: optional "running" or "completed" or "failed"`

                The state of the tool call after this result. `running` keeps the call open, so that later `user` messages can send more results for it. `running` works only for a call to a custom tool that the request defines, and only when the model made that call directly, not from code execution. The request must then declare the `wait_20261101` tool. `completed` and `failed` end the call, and `failed` means the same as `is_error: true`. `status` and `is_error` cannot be sent together. Without `status`, the call ends as `failed` if `is_error` is true, and as `completed` otherwise.

                - `"running"`

                - `"completed"`

                - `"failed"`

              - `toolset_name: optional string or null`

                For a toolset member tool_result, the toolset family of the paired tool_use.

                minLength: 1, maxLength: 64, pattern: ^[a-zA-Z0-9_-]+$

            - `ServerToolUseBlockParam object`

              - `type: "server_tool_use"`

              - `id: string`

                pattern: ^srvtoolu_[a-zA-Z0-9_]+$

              - `input: map[unknown]`

              - `name: "web_search" or "web_fetch" or "code_execution" or 4 more`

                - `"web_search"`

                - `"web_fetch"`

                - `"code_execution"`

                - `"bash_code_execution"`

                - `"text_editor_code_execution"`

                - `"tool_search_tool_regex"`

                - `"tool_search_tool_bm25"`

              - `cache_control: optional CacheControlEphemeral or null`

                Create a cache control breakpoint at this content block.

              - `caller: optional DirectCaller or ServerToolCaller or ServerToolCaller20260120`

                - `DirectCaller object`

                  Tool invocation directly from the model.

                - `ServerToolCaller object`

                  Tool invocation generated by a server-side tool.

                - `ServerToolCaller20260120 object`

            - `WebSearchToolResultBlockParam object`

              - `type: "web_search_tool_result"`

              - `content: WebSearchToolResultBlockParamContent`

                - `WebSearchToolResultBlockItem = array of WebSearchResultBlockParam`

                  - `type: "web_search_result"`

                  - `encrypted_content: string`

                  - `title: string`

                  - `url: string`

                  - `page_age: optional string or null`

                - `WebSearchToolRequestErrorObject object`

                  - `type: "web_search_tool_result_error"`

                  - `error_code: WebSearchToolResultErrorCode`

                    - `"invalid_tool_input"`

                    - `"unavailable"`

                    - `"max_uses_exceeded"`

                    - `"too_many_requests"`

                    - `"query_too_long"`

                    - `"request_too_large"`

              - `tool_use_id: string`

                pattern: ^srvtoolu_[a-zA-Z0-9_]+$

              - `cache_control: optional CacheControlEphemeral or null`

                Create a cache control breakpoint at this content block.

              - `caller: optional DirectCaller or ServerToolCaller or ServerToolCaller20260120`

                - `DirectCaller object`

                  Tool invocation directly from the model.

                - `ServerToolCaller object`

                  Tool invocation generated by a server-side tool.

                - `ServerToolCaller20260120 object`

            - `WebFetchToolResultBlockParam object`

              - `type: "web_fetch_tool_result"`

              - `content: WebFetchToolResultErrorBlockParam or WebFetchBlockParam`

                - `WebFetchToolResultErrorBlockParam object`

                  - `type: "web_fetch_tool_result_error"`

                  - `error_code: WebFetchToolResultErrorCode`

                    - `"invalid_tool_input"`

                    - `"url_too_long"`

                    - `"url_not_allowed"`

                    - `"url_not_in_prior_context"`

                    - `"url_not_accessible"`

                    - `"unsupported_content_type"`

                    - `"too_many_requests"`

                    - `"max_uses_exceeded"`

                    - `"unavailable"`

                    - `"content_too_large"`

                - `WebFetchBlockParam object`

                  - `type: "web_fetch_result"`

                  - `content: DocumentBlockParam`

                  - `url: string`

                    Fetched content URL

                  - `retrieved_at: optional string or null`

                    ISO 8601 timestamp when the content was retrieved

              - `tool_use_id: string`

                pattern: ^srvtoolu_[a-zA-Z0-9_]+$

              - `cache_control: optional CacheControlEphemeral or null`

                Create a cache control breakpoint at this content block.

              - `caller: optional DirectCaller or ServerToolCaller or ServerToolCaller20260120`

                - `DirectCaller object`

                  Tool invocation directly from the model.

                - `ServerToolCaller object`

                  Tool invocation generated by a server-side tool.

                - `ServerToolCaller20260120 object`

            - `CodeExecutionToolResultBlockParam object`

              - `type: "code_execution_tool_result"`

              - `content: CodeExecutionToolResultBlockParamContent`

                - `CodeExecutionToolResultErrorParam object`

                  - `type: "code_execution_tool_result_error"`

                  - `error_code: CodeExecutionToolResultErrorCode`

                    - `"invalid_tool_input"`

                    - `"unavailable"`

                    - `"too_many_requests"`

                    - `"execution_time_exceeded"`

                - `CodeExecutionResultBlockParam object`

                  - `type: "code_execution_result"`

                  - `content: array of CodeExecutionOutputBlockParam`

                    - `type: "code_execution_output"`

                    - `file_id: string`

                  - `return_code: number`

                  - `stderr: string`

                  - `stdout: string`

                - `EncryptedCodeExecutionResultBlockParam object`

                  The output and exit code of Python code that Claude ran with the code execution tool, with standard output in encrypted form, sent back in a later request.

                  - `type: "encrypted_code_execution_result"`

                  - `content: array of CodeExecutionOutputBlockParam`

                    - `type: "code_execution_output"`

                    - `file_id: string`

                  - `encrypted_stdout: string`

                  - `return_code: number`

                  - `stderr: string`

              - `tool_use_id: string`

                pattern: ^srvtoolu_[a-zA-Z0-9_]+$

              - `cache_control: optional CacheControlEphemeral or null`

                Create a cache control breakpoint at this content block.

            - `BashCodeExecutionToolResultBlockParam object`

              - `type: "bash_code_execution_tool_result"`

              - `content: BashCodeExecutionToolResultErrorParam or BashCodeExecutionResultBlockParam`

                - `BashCodeExecutionToolResultErrorParam object`

                  - `type: "bash_code_execution_tool_result_error"`

                  - `error_code: BashCodeExecutionToolResultErrorCode`

                    - `"invalid_tool_input"`

                    - `"unavailable"`

                    - `"too_many_requests"`

                    - `"execution_time_exceeded"`

                    - `"output_file_too_large"`

                - `BashCodeExecutionResultBlockParam object`

                  - `type: "bash_code_execution_result"`

                  - `content: array of BashCodeExecutionOutputBlockParam`

                    - `type: "bash_code_execution_output"`

                    - `file_id: string`

                  - `return_code: number`

                  - `stderr: string`

                  - `stdout: string`

              - `tool_use_id: string`

                pattern: ^srvtoolu_[a-zA-Z0-9_]+$

              - `cache_control: optional CacheControlEphemeral or null`

                Create a cache control breakpoint at this content block.

            - `TextEditorCodeExecutionToolResultBlockParam object`

              - `type: "text_editor_code_execution_tool_result"`

              - `content: TextEditorCodeExecutionToolResultErrorParam or TextEditorCodeExecutionViewResultBlockParam or TextEditorCodeExecutionCreateResultBlockParam or TextEditorCodeExecutionStrReplaceResultBlockParam`

                - `TextEditorCodeExecutionToolResultErrorParam object`

                  - `type: "text_editor_code_execution_tool_result_error"`

                  - `error_code: TextEditorCodeExecutionToolResultErrorCode`

                    - `"invalid_tool_input"`

                    - `"unavailable"`

                    - `"too_many_requests"`

                    - `"execution_time_exceeded"`

                    - `"file_not_found"`

                  - `error_message: optional string or null`

                - `TextEditorCodeExecutionViewResultBlockParam object`

                  - `type: "text_editor_code_execution_view_result"`

                  - `content: string`

                  - `file_type: "text" or "image" or "pdf"`

                    - `"text"`

                    - `"image"`

                    - `"pdf"`

                  - `num_lines: optional number or null`

                  - `start_line: optional number or null`

                  - `total_lines: optional number or null`

                - `TextEditorCodeExecutionCreateResultBlockParam object`

                  - `type: "text_editor_code_execution_create_result"`

                  - `is_file_update: boolean`

                - `TextEditorCodeExecutionStrReplaceResultBlockParam object`

                  - `type: "text_editor_code_execution_str_replace_result"`

                  - `lines: optional array of string or null`

                  - `new_lines: optional number or null`

                  - `new_start: optional number or null`

                  - `old_lines: optional number or null`

                  - `old_start: optional number or null`

              - `tool_use_id: string`

                pattern: ^srvtoolu_[a-zA-Z0-9_]+$

              - `cache_control: optional CacheControlEphemeral or null`

                Create a cache control breakpoint at this content block.

            - `ToolSearchToolResultBlockParam object`

              - `type: "tool_search_tool_result"`

              - `content: ToolSearchToolResultErrorParam or ToolSearchToolSearchResultBlockParam`

                - `ToolSearchToolResultErrorParam object`

                  - `type: "tool_search_tool_result_error"`

                  - `error_code: ToolSearchToolResultErrorCode`

                    - `"invalid_tool_input"`

                    - `"unavailable"`

                    - `"too_many_requests"`

                    - `"execution_time_exceeded"`

                  - `error_message: optional string or null`

                - `ToolSearchToolSearchResultBlockParam object`

                  - `type: "tool_search_tool_search_result"`

                  - `tool_references: array of ToolReferenceBlockParam`

                    - `type: "tool_reference"`

                    - `tool_name: string`

                      minLength: 1, maxLength: 256, pattern: ^[a-zA-Z0-9_-]{1,256}$

                    - `cache_control: optional CacheControlEphemeral or null`

                      Create a cache control breakpoint at this content block.

              - `tool_use_id: string`

                pattern: ^srvtoolu_[a-zA-Z0-9_]+$

              - `cache_control: optional CacheControlEphemeral or null`

                Create a cache control breakpoint at this content block.

            - `ContainerUploadBlockParam object`

              A content block that represents a file to be uploaded to the container
              Files uploaded via this block will be available in the container's input directory.

              - `type: "container_upload"`

              - `file_id: string`

              - `cache_control: optional CacheControlEphemeral or null`

                Create a cache control breakpoint at this content block.

        - `role: "user"`

      - `AssistantMessageParam object`

        - `content: MessageContentParam`

        - `role: "assistant"`

      - `SystemMessageParam object`

        - `content: string or array of TextBlockParam`

          - `string`

          - `Blocks = array of TextBlockParam`

            - `type: "text"`

            - `text: string`

              minLength: 1

            - `cache_control: optional CacheControlEphemeral or null`

              Create a cache control breakpoint at this content block.

            - `citations: optional array of TextCitationParam or null`

        - `role: "system"`

    - `model: Model`

      The model that will complete your prompt.

      See [models](https://docs.anthropic.com/en/docs/models-overview) for additional details and options.

      - `"claude-opus-5-6"`

        Powerful intelligence for coding, knowledge work, and long-running agents

      - `"claude-sonnet-5-6"`

        Efficient model for coding and agents

      - `"claude-fable-5-2"`

        Built for the most ambitious work in coding, enterprise workflows, and the sciences

      - `"claude-mythos-5-2"`

        Built for the most demanding cybersecurity and life sciences research, available through verification programs

      - `"claude-haiku-5-5"`

        Fastest model for high-volume, real-time tasks

      - `"claude-sonnet-5-5"`

        Efficient model for coding and agents

      - `"claude-fable-5-1"`

        Frontier intelligence for ambitious tasks across coding, scientific discovery, and enterprise workflows

      - `"claude-opus-5-5"`

        Powerful intelligence for coding, knowledge work, and long-running agents

      - `"claude-mythos-5-1"`

        Our most capable model for cybersecurity and biology research, available through trusted access programs

      - `"claude-sonnet-5"`

        Efficient model for coding and agents

      - `"claude-fable-5"`

        Next generation of intelligence for the hardest knowledge work and coding problems

      - `"claude-mythos-5"`

        Most capable model for cybersecurity and biology research

      - `"claude-opus-5"`

        Powerful intelligence for long-running agents and coding

      - `"claude-opus-4-8"`

        Powerful intelligence for long-running agents and coding

      - `"claude-opus-4-7"`

        Powerful intelligence for long-running agents and coding

      - `"claude-opus-4-6"`

        Powerful intelligence for long-running agents and coding

      - `"claude-sonnet-4-6"`

        Best combination of speed and intelligence

      - `"claude-haiku-4-5"`

      - `"claude-haiku-4-5-20251001"`

      - `"claude-opus-4-5"`

        **Deprecated**: Will reach end-of-life on January 22, 2027. Please migrate to claude-opus-5-5. Visit https://docs.anthropic.com/en/docs/resources/model-deprecations for more information.

        Powerful intelligence for long-running agents and coding

      - `"claude-opus-4-5-20251101"`

        **Deprecated**: Will reach end-of-life on January 22, 2027. Please migrate to claude-opus-5-5. Visit https://docs.anthropic.com/en/docs/resources/model-deprecations for more information.

        Powerful intelligence for long-running agents and coding

      - `string`

    - `cache_control: optional CacheControlEphemeral or null`

      Top-level cache control automatically applies a cache_control marker to the last cacheable block in the request.

    - `container: optional MessageCreateParamsContainer or null`

      Container identifier for reuse across requests.

      - `ContainerParams object`

        Container parameters with skills to be loaded.

        - `id: optional string or null`

          Container id

        - `skills: optional array of SkillParams or null`

          List of skills to load in the container

          maxItems: 20

          - `type: "anthropic" or "custom"`

            Type of skill - either 'anthropic' (built-in) or 'custom' (user-defined)

            - `"anthropic"`

            - `"custom"`

          - `skill_id: string`

            Skill ID

            minLength: 1, maxLength: 64

          - `version: optional string`

            Skill version or 'latest' for most recent version

            minLength: 1, maxLength: 64

      - `string`

    - `diagnostics: optional DiagnosticsParam or null`

      Request-level diagnostics. Supply `previous_message_id` to have the response include `diagnostics.cache_miss_reason` explaining any prompt-cache divergence from that prior request.

      - `previous_message_id: optional string or null`

        The `id` (`msg_...`) from this client's previous /v1/messages response. The server compares that request's prompt fingerprint against this one and returns `diagnostics.cache_miss_reason` when the prompt-cache prefix could not be reused. Pass `null` on the first turn to opt in without a prior message to compare.

        maxLength: 256

    - `inference_geo: optional string or null`

      Specifies the geographic region for inference processing. If not specified, the workspace's `default_inference_geo` is used.

    - `metadata: optional Metadata`

      An object describing metadata about the request.

      - `user_id: optional string or null`

        An external identifier for the user who is associated with the request.

        This should be a uuid, hash value, or other opaque identifier. Anthropic may use this id to help detect abuse. Do not include any identifying information such as name, email address, or phone number.

        maxLength: 512

    - `output_config: optional OutputConfig`

      Configuration options for the model's output, such as the output format.

      - `effort: optional "low" or "medium" or "high" or 2 more or null`

        How much effort the model should put into its response. Higher effort levels may result in more thorough analysis but take longer.

        Valid values are `low`, `medium`, `high`, `xhigh`, or `max`.

        - `"low"`

        - `"medium"`

        - `"high"`

        - `"xhigh"`

        - `"max"`

      - `format: optional JSONOutputFormat or null`

        A schema to specify Claude's output format in responses. See [structured outputs](https://platform.claude.com/docs/en/build-with-claude/structured-outputs?sdk=http)

        - `type: "json_schema"`

        - `schema: map[unknown]`

          The JSON schema of the format

    - `service_tier: optional "auto" or "standard_only"`

      Determines whether to use priority capacity (if available) or standard capacity for this request.

      Anthropic offers different levels of service for your API requests. See [service-tiers](https://platform.claude.com/docs/en/api/service-tiers?sdk=http) for details.

      - `"auto"`

      - `"standard_only"`

    - `speed: optional "standard" or "fast" or null`

      The inference speed mode for this request. `"fast"` enables high output-tokens-per-second inference.

      Some models require the `fast-mode-2026-02-01` beta header when `speed` is `"fast"`. See [fast mode](https://platform.claude.com/docs/en/build-with-claude/fast-mode?sdk=http) for which models.

      - `"standard"`

      - `"fast"`

    - `stop_sequences: optional array of string`

      Custom text sequences that will cause the model to stop generating.

      Our models will normally stop when they have naturally completed their turn, which will result in a response `stop_reason` of `"end_turn"`.

      If you want the model to stop generating when it encounters custom strings of text, you can use the `stop_sequences` parameter. If the model encounters one of the custom sequences, the response `stop_reason` value will be `"stop_sequence"` and the response `stop_sequence` value will contain the matched stop sequence.

    - `stream: optional boolean`

      Whether to incrementally stream the response using server-sent events. When `true`, SDKs return a raw event stream.

      In the TypeScript, Python and Ruby SDKs, the recommended way to stream is `messages.stream()`. It sets `stream` for you and accumulates the events into the final message. See [Streaming with SDKs](https://platform.claude.com/docs/en/build-with-claude/streaming?sdk=http#streaming-with-sdks) for an example in each language.

    - `system: optional string or array of TextBlockParam`

      System prompt.

      A system prompt is a way of providing context and instructions to Claude, such as specifying a particular goal or role. See our [guide to system prompts](https://platform.claude.com/docs/en/build-with-claude/prompt-engineering/claude-prompting-best-practices?sdk=http#give-claude-a-role).

      - `string`

      - `array of TextBlockParam`

        - `type: "text"`

        - `text: string`

          minLength: 1

        - `cache_control: optional CacheControlEphemeral or null`

          Create a cache control breakpoint at this content block.

        - `citations: optional array of TextCitationParam or null`

    - `thinking: optional ThinkingConfigParam`

      Configuration for Claude's thinking.

      With `{"type": "adaptive"}`, Claude decides when and how much to think. With `{"type": "enabled"}` (manual extended thinking), you set a `budget_tokens` of at least 1,024. Thinking tokens count toward your `max_tokens` limit.

      Which `type` values are accepted, and what happens when you omit `thinking`, depend on the model. See [thinking](https://platform.claude.com/docs/en/build-with-claude/thinking?sdk=http#configuring-thinking) for each model's behavior.

      - `ThinkingConfigEnabled object`

        - `type: "enabled"`

        - `budget_tokens: number`

          Determines how many tokens Claude can use for its internal reasoning process. Larger budgets can enable more thorough analysis for complex problems, improving response quality.

          Must be ≥1024 and less than `max_tokens`.

          See [extended thinking](https://platform.claude.com/docs/en/build-with-claude/extended-thinking?sdk=http) for details.

          minimum: 1024

        - `display: optional "summarized" or "omitted" or null`

          Controls how thinking content appears in the response. When set to `summarized`, thinking is returned normally. When set to `omitted`, thinking content is redacted but a signature is returned for multi-turn continuity. The default depends on the model; see [Controlling thinking display](https://platform.claude.com/docs/en/build-with-claude/thinking?sdk=http#controlling-thinking-display).

          - `"summarized"`

          - `"omitted"`

      - `ThinkingConfigDisabled object`

        - `type: "disabled"`

      - `ThinkingConfigBetweenTools object`

        - `type: "between_tools"`

      - `ThinkingConfigAdaptive object`

        - `type: "adaptive"`

        - `display: optional "summarized" or "omitted" or null`

          Controls how thinking content appears in the response. When set to `summarized`, thinking is returned normally. When set to `omitted`, thinking content is redacted but a signature is returned for multi-turn continuity. The default depends on the model; see [Controlling thinking display](https://platform.claude.com/docs/en/build-with-claude/thinking?sdk=http#controlling-thinking-display).

          - `"summarized"`

          - `"omitted"`

    - `tool_choice: optional ToolChoice`

      How the model should use the provided tools. The model can use a specific tool, any available tool, decide by itself, or not use tools at all.

      - `ToolChoiceAuto object`

        The model will automatically decide whether to use tools.

        - `type: "auto"`

        - `disable_parallel_tool_use: optional boolean`

          Whether to disable parallel tool use.

          Defaults to `false`. If set to `true`, the model will output at most one tool use.

      - `ToolChoiceAny object`

        The model will use any available tools.

        - `type: "any"`

        - `disable_parallel_tool_use: optional boolean`

          Whether to disable parallel tool use.

          Defaults to `false`. If set to `true`, the model will output exactly one tool use.

      - `ToolChoiceTool object`

        The model will use the specified tool with `tool_choice.name`.

        - `type: "tool"`

        - `name: string`

          The name of the tool to use.

        - `disable_parallel_tool_use: optional boolean`

          Whether to disable parallel tool use.

          Defaults to `false`. If set to `true`, the model will output exactly one tool use.

      - `ToolChoiceNone object`

        The model will not be allowed to use tools.

        - `type: "none"`

    - `tools: optional array of ToolUnion`

      Definitions of tools that the model may use.

      If you include `tools` in your API request, the model may return `tool_use` content blocks that represent the model's use of those tools. You can then run those tools using the tool input generated by the model and then optionally return results back to the model using `tool_result` content blocks.

      There are two types of tools: **client tools** and **server tools**. The behavior described below applies to client tools. For [server tools](https://platform.claude.com/docs/en/agents-and-tools/tool-use/server-tools?sdk=http), see their individual documentation as each has its own behavior (e.g., the [web search tool](https://platform.claude.com/docs/en/agents-and-tools/tool-use/web-search-tool?sdk=http)).

      Each tool definition includes:

      * `name`: Name of the tool.
      * `description`: Optional, but strongly-recommended description of the tool.
      * `input_schema`: [JSON schema](https://json-schema.org/draft/2020-12) for the tool `input` shape that the model will produce in `tool_use` output content blocks.

      For example, if you defined `tools` as:

      ```json
      [
        {
          "name": "get_stock_price",
          "description": "Get the current stock price for a given ticker symbol.",
          "input_schema": {
            "type": "object",
            "properties": {
              "ticker": {
                "type": "string",
                "description": "The stock ticker symbol, e.g. AAPL for Apple Inc."
              }
            },
            "required": ["ticker"]
          }
        }
      ]
      ```

      And then asked the model "What's the S&P 500 at today?", the model might produce `tool_use` content blocks in the response like this:

      ```json
      [
        {
          "type": "tool_use",
          "id": "toolu_01D7FLrfh4GYq7yT1ULFeyMV",
          "name": "get_stock_price",
          "input": { "ticker": "^GSPC" }
        }
      ]
      ```

      You might then run your `get_stock_price` tool with `{"ticker": "^GSPC"}` as an input, and return the following back to the model in a subsequent `user` message:

      ```json
      [
        {
          "type": "tool_result",
          "tool_use_id": "toolu_01D7FLrfh4GYq7yT1ULFeyMV",
          "content": "259.75 USD"
        }
      ]
      ```

      Tools can be used for workflows that include running client-side tools and functions, or more generally whenever you want the model to produce a particular JSON structure of output.

      See our [guide](https://platform.claude.com/docs/en/agents-and-tools/tool-use/overview?sdk=http) for more details.

      - `Tool object`

        - `type: optional "custom" or null`

        - `input_schema: object`

          [JSON schema](https://json-schema.org/draft/2020-12) for this tool's input.

          This defines the shape of the `input` that your tool accepts and that the model will produce.

          - `type: "object"`

          - `properties: optional map[unknown] or null`

          - `required: optional array of string or null`

        - `name: string`

          Name of the tool.

          This is how the tool will be called by the model and in `tool_use` blocks.

          minLength: 1, maxLength: 128, pattern: ^[a-zA-Z0-9_-]{1,128}$

        - `allowed_callers: optional array of "direct" or "code_execution_20250825" or "code_execution_20260120" or "code_execution_20260521"`

          - `"direct"`

          - `"code_execution_20250825"`

          - `"code_execution_20260120"`

          - `"code_execution_20260521"`

        - `cache_control: optional CacheControlEphemeral or null`

          Create a cache control breakpoint at this content block.

        - `defer_loading: optional boolean`

          If true, tool will not be included in initial system prompt. Only loaded when returned via tool_reference from tool search.

        - `description: optional string`

          Description of what this tool does.

          Tool descriptions should be as detailed as possible. The more information that the model has about what the tool is and how to use it, the better it will perform. You can use natural language descriptions to reinforce important aspects of the tool input JSON schema.

        - `eager_input_streaming: optional boolean or null`

          Enable eager input streaming for this tool. When true, tool input parameters will be streamed incrementally as they are generated, and types will be inferred on-the-fly rather than buffering the full JSON output. When false, streaming is disabled for this tool even if the fine-grained-tool-streaming beta is active. When null (default), uses the default behavior based on beta headers.

        - `input_examples: optional array of map[unknown]`

        - `strict: optional boolean`

          When true, guarantees schema validation on tool names and inputs

      - `ToolBash20250124 object`

        - `type: "bash_20250124"`

        - `name: "bash"`

          Name of the tool.

          This is how the tool will be called by the model and in `tool_use` blocks.

        - `allowed_callers: optional array of "direct" or "code_execution_20250825" or "code_execution_20260120" or "code_execution_20260521"`

          - `"direct"`

          - `"code_execution_20250825"`

          - `"code_execution_20260120"`

          - `"code_execution_20260521"`

        - `cache_control: optional CacheControlEphemeral or null`

          Create a cache control breakpoint at this content block.

        - `defer_loading: optional boolean`

          If true, tool will not be included in initial system prompt. Only loaded when returned via tool_reference from tool search.

        - `input_examples: optional array of map[unknown]`

        - `strict: optional boolean`

          When true, guarantees schema validation on tool names and inputs

      - `CodeExecutionTool20250522 object`

        - `type: "code_execution_20250522"`

        - `name: "code_execution"`

          Name of the tool.

          This is how the tool will be called by the model and in `tool_use` blocks.

        - `allowed_callers: optional array of "direct" or "code_execution_20250825" or "code_execution_20260120" or "code_execution_20260521"`

          - `"direct"`

          - `"code_execution_20250825"`

          - `"code_execution_20260120"`

          - `"code_execution_20260521"`

        - `cache_control: optional CacheControlEphemeral or null`

          Create a cache control breakpoint at this content block.

        - `defer_loading: optional boolean`

          If true, tool will not be included in initial system prompt. Only loaded when returned via tool_reference from tool search.

        - `strict: optional boolean`

          When true, guarantees schema validation on tool names and inputs

      - `CodeExecutionTool20250825 object`

        - `type: "code_execution_20250825"`

        - `name: "code_execution"`

          Name of the tool.

          This is how the tool will be called by the model and in `tool_use` blocks.

        - `allowed_callers: optional array of "direct" or "code_execution_20250825" or "code_execution_20260120" or "code_execution_20260521"`

          - `"direct"`

          - `"code_execution_20250825"`

          - `"code_execution_20260120"`

          - `"code_execution_20260521"`

        - `cache_control: optional CacheControlEphemeral or null`

          Create a cache control breakpoint at this content block.

        - `defer_loading: optional boolean`

          If true, tool will not be included in initial system prompt. Only loaded when returned via tool_reference from tool search.

        - `strict: optional boolean`

          When true, guarantees schema validation on tool names and inputs

      - `CodeExecutionTool20260120 object`

        A `tools` entry for the code execution tool, version `code_execution_20260120`. It adds REPL state persistence to version `code_execution_20250825`.

        REPL state persistence applies with programmatic tool calling. With it, the Python interpreter state, such as variable bindings, persists across requests that reuse the container.

        See the [code execution tool guide](https://platform.claude.com/docs/en/agents-and-tools/tool-use/code-execution-tool?sdk=http#tool-versions) to learn what each tool version adds.

        - `type: "code_execution_20260120"`

        - `name: "code_execution"`

          Name of the tool.

          This is how the tool will be called by the model and in `tool_use` blocks.

        - `allowed_callers: optional array of "direct" or "code_execution_20250825" or "code_execution_20260120" or "code_execution_20260521"`

          - `"direct"`

          - `"code_execution_20250825"`

          - `"code_execution_20260120"`

          - `"code_execution_20260521"`

        - `cache_control: optional CacheControlEphemeral or null`

          Create a cache control breakpoint at this content block.

        - `defer_loading: optional boolean`

          If true, tool will not be included in initial system prompt. Only loaded when returned via tool_reference from tool search.

        - `strict: optional boolean`

          When true, guarantees schema validation on tool names and inputs

      - `CodeExecutionTool20260521 object`

        Code execution tool with REPL state persistence.

        - `type: "code_execution_20260521"`

        - `name: "code_execution"`

          Name of the tool.

          This is how the tool will be called by the model and in `tool_use` blocks.

        - `allowed_callers: optional array of "direct" or "code_execution_20250825" or "code_execution_20260120" or "code_execution_20260521"`

          - `"direct"`

          - `"code_execution_20250825"`

          - `"code_execution_20260120"`

          - `"code_execution_20260521"`

        - `cache_control: optional CacheControlEphemeral or null`

          Create a cache control breakpoint at this content block.

        - `defer_loading: optional boolean`

          If true, tool will not be included in initial system prompt. Only loaded when returned via tool_reference from tool search.

        - `strict: optional boolean`

          When true, guarantees schema validation on tool names and inputs

      - `BrowserToolset20260801 object`

        The browser toolset: a single `tools[]` entry (carrying no
        `name`) that declares the browser tool family. The model is served
        the family's tool with any members disabled via `configs` removed
        from its schema.

        - `type: "browser_toolset_20260801"`

        - `cache_control: optional CacheControlEphemeral or null`

          Create a cache control breakpoint at this content block.

        - `configs: optional BrowserToolsetConfigs or null`

          Sparse per-member overrides, keyed by member name. Absent, null, and {} are equivalent; a member's defaults apply wherever its key is absent.

          - `type: optional BrowserTypeConfig or null`

            `type`'s config overrides.

            - `defer_loading: optional boolean or null`

              Defer loading for this member. Must resolve to the same value on every enabled member of the toolset.

            - `enabled: optional boolean or null`

              Whether this member is offered to the model. Default is per member, per the toolset's documentation. A member whose enabled resolves false is withheld from the served schema.

          - `close_tab: optional BrowserCloseTabConfig or null`

            `close_tab`'s config overrides.

            - `defer_loading: optional boolean or null`

              Defer loading for this member. Must resolve to the same value on every enabled member of the toolset.

            - `enabled: optional boolean or null`

              Whether this member is offered to the model. Default is per member, per the toolset's documentation. A member whose enabled resolves false is withheld from the served schema.

          - `double_click: optional BrowserDoubleClickConfig or null`

            `double_click`'s config overrides.

            - `defer_loading: optional boolean or null`

              Defer loading for this member. Must resolve to the same value on every enabled member of the toolset.

            - `enabled: optional boolean or null`

              Whether this member is offered to the model. Default is per member, per the toolset's documentation. A member whose enabled resolves false is withheld from the served schema.

          - `file_upload: optional BrowserFileUploadConfig or null`

            `file_upload`'s config overrides.

            - `defer_loading: optional boolean or null`

              Defer loading for this member. Must resolve to the same value on every enabled member of the toolset.

            - `enabled: optional boolean or null`

              Whether this member is offered to the model. Default is per member, per the toolset's documentation. A member whose enabled resolves false is withheld from the served schema.

          - `find: optional BrowserFindConfig or null`

            `find`'s config overrides.

            - `defer_loading: optional boolean or null`

              Defer loading for this member. Must resolve to the same value on every enabled member of the toolset.

            - `enabled: optional boolean or null`

              Whether this member is offered to the model. Default is per member, per the toolset's documentation. A member whose enabled resolves false is withheld from the served schema.

          - `form_input: optional BrowserFormInputConfig or null`

            `form_input`'s config overrides.

            - `defer_loading: optional boolean or null`

              Defer loading for this member. Must resolve to the same value on every enabled member of the toolset.

            - `enabled: optional boolean or null`

              Whether this member is offered to the model. Default is per member, per the toolset's documentation. A member whose enabled resolves false is withheld from the served schema.

          - `get_page_text: optional BrowserGetPageTextConfig or null`

            `get_page_text`'s config overrides.

            - `defer_loading: optional boolean or null`

              Defer loading for this member. Must resolve to the same value on every enabled member of the toolset.

            - `enabled: optional boolean or null`

              Whether this member is offered to the model. Default is per member, per the toolset's documentation. A member whose enabled resolves false is withheld from the served schema.

          - `hold_key: optional BrowserHoldKeyConfig or null`

            `hold_key`'s config overrides.

            - `defer_loading: optional boolean or null`

              Defer loading for this member. Must resolve to the same value on every enabled member of the toolset.

            - `enabled: optional boolean or null`

              Whether this member is offered to the model. Default is per member, per the toolset's documentation. A member whose enabled resolves false is withheld from the served schema.

          - `hover: optional BrowserHoverConfig or null`

            `hover`'s config overrides.

            - `defer_loading: optional boolean or null`

              Defer loading for this member. Must resolve to the same value on every enabled member of the toolset.

            - `enabled: optional boolean or null`

              Whether this member is offered to the model. Default is per member, per the toolset's documentation. A member whose enabled resolves false is withheld from the served schema.

          - `javascript_exec: optional BrowserJavaScriptExecConfig or null`

            `javascript_exec`'s config overrides.

            - `defer_loading: optional boolean or null`

              Defer loading for this member. Must resolve to the same value on every enabled member of the toolset.

            - `enabled: optional boolean or null`

              Whether this member is offered to the model. Default is per member, per the toolset's documentation. A member whose enabled resolves false is withheld from the served schema.

          - `key: optional BrowserKeyConfig or null`

            `key`'s config overrides.

            - `defer_loading: optional boolean or null`

              Defer loading for this member. Must resolve to the same value on every enabled member of the toolset.

            - `enabled: optional boolean or null`

              Whether this member is offered to the model. Default is per member, per the toolset's documentation. A member whose enabled resolves false is withheld from the served schema.

          - `left_click: optional BrowserLeftClickConfig or null`

            `left_click`'s config overrides.

            - `defer_loading: optional boolean or null`

              Defer loading for this member. Must resolve to the same value on every enabled member of the toolset.

            - `enabled: optional boolean or null`

              Whether this member is offered to the model. Default is per member, per the toolset's documentation. A member whose enabled resolves false is withheld from the served schema.

          - `left_click_drag: optional BrowserLeftClickDragConfig or null`

            `left_click_drag`'s config overrides.

            - `defer_loading: optional boolean or null`

              Defer loading for this member. Must resolve to the same value on every enabled member of the toolset.

            - `enabled: optional boolean or null`

              Whether this member is offered to the model. Default is per member, per the toolset's documentation. A member whose enabled resolves false is withheld from the served schema.

          - `left_mouse_down: optional BrowserLeftMouseDownConfig or null`

            `left_mouse_down`'s config overrides.

            - `defer_loading: optional boolean or null`

              Defer loading for this member. Must resolve to the same value on every enabled member of the toolset.

            - `enabled: optional boolean or null`

              Whether this member is offered to the model. Default is per member, per the toolset's documentation. A member whose enabled resolves false is withheld from the served schema.

          - `left_mouse_up: optional BrowserLeftMouseUpConfig or null`

            `left_mouse_up`'s config overrides.

            - `defer_loading: optional boolean or null`

              Defer loading for this member. Must resolve to the same value on every enabled member of the toolset.

            - `enabled: optional boolean or null`

              Whether this member is offered to the model. Default is per member, per the toolset's documentation. A member whose enabled resolves false is withheld from the served schema.

          - `list_tabs: optional BrowserListTabsConfig or null`

            `list_tabs`'s config overrides.

            - `defer_loading: optional boolean or null`

              Defer loading for this member. Must resolve to the same value on every enabled member of the toolset.

            - `enabled: optional boolean or null`

              Whether this member is offered to the model. Default is per member, per the toolset's documentation. A member whose enabled resolves false is withheld from the served schema.

          - `middle_click: optional BrowserMiddleClickConfig or null`

            `middle_click`'s config overrides.

            - `defer_loading: optional boolean or null`

              Defer loading for this member. Must resolve to the same value on every enabled member of the toolset.

            - `enabled: optional boolean or null`

              Whether this member is offered to the model. Default is per member, per the toolset's documentation. A member whose enabled resolves false is withheld from the served schema.

          - `mouse_move: optional BrowserMouseMoveConfig or null`

            `mouse_move`'s config overrides.

            - `defer_loading: optional boolean or null`

              Defer loading for this member. Must resolve to the same value on every enabled member of the toolset.

            - `enabled: optional boolean or null`

              Whether this member is offered to the model. Default is per member, per the toolset's documentation. A member whose enabled resolves false is withheld from the served schema.

          - `navigate: optional BrowserNavigateConfig or null`

            `navigate`'s config overrides.

            - `defer_loading: optional boolean or null`

              Defer loading for this member. Must resolve to the same value on every enabled member of the toolset.

            - `enabled: optional boolean or null`

              Whether this member is offered to the model. Default is per member, per the toolset's documentation. A member whose enabled resolves false is withheld from the served schema.

          - `new_tab: optional BrowserNewTabConfig or null`

            `new_tab`'s config overrides.

            - `defer_loading: optional boolean or null`

              Defer loading for this member. Must resolve to the same value on every enabled member of the toolset.

            - `enabled: optional boolean or null`

              Whether this member is offered to the model. Default is per member, per the toolset's documentation. A member whose enabled resolves false is withheld from the served schema.

          - `read_console: optional BrowserReadConsoleConfig or null`

            `read_console`'s config overrides.

            - `defer_loading: optional boolean or null`

              Defer loading for this member. Must resolve to the same value on every enabled member of the toolset.

            - `enabled: optional boolean or null`

              Whether this member is offered to the model. Default is per member, per the toolset's documentation. A member whose enabled resolves false is withheld from the served schema.

          - `read_network: optional BrowserReadNetworkConfig or null`

            `read_network`'s config overrides.

            - `defer_loading: optional boolean or null`

              Defer loading for this member. Must resolve to the same value on every enabled member of the toolset.

            - `enabled: optional boolean or null`

              Whether this member is offered to the model. Default is per member, per the toolset's documentation. A member whose enabled resolves false is withheld from the served schema.

          - `read_page: optional BrowserReadPageConfig or null`

            `read_page`'s config overrides.

            - `defer_loading: optional boolean or null`

              Defer loading for this member. Must resolve to the same value on every enabled member of the toolset.

            - `enabled: optional boolean or null`

              Whether this member is offered to the model. Default is per member, per the toolset's documentation. A member whose enabled resolves false is withheld from the served schema.

          - `right_click: optional BrowserRightClickConfig or null`

            `right_click`'s config overrides.

            - `defer_loading: optional boolean or null`

              Defer loading for this member. Must resolve to the same value on every enabled member of the toolset.

            - `enabled: optional boolean or null`

              Whether this member is offered to the model. Default is per member, per the toolset's documentation. A member whose enabled resolves false is withheld from the served schema.

          - `screenshot: optional BrowserScreenshotConfig or null`

            `screenshot`'s config overrides.

            - `defer_loading: optional boolean or null`

              Defer loading for this member. Must resolve to the same value on every enabled member of the toolset.

            - `enabled: optional boolean or null`

              Whether this member is offered to the model. Default is per member, per the toolset's documentation. A member whose enabled resolves false is withheld from the served schema.

          - `scroll: optional BrowserScrollConfig or null`

            `scroll`'s config overrides.

            - `defer_loading: optional boolean or null`

              Defer loading for this member. Must resolve to the same value on every enabled member of the toolset.

            - `enabled: optional boolean or null`

              Whether this member is offered to the model. Default is per member, per the toolset's documentation. A member whose enabled resolves false is withheld from the served schema.

          - `scroll_to: optional BrowserScrollToConfig or null`

            `scroll_to`'s config overrides.

            - `defer_loading: optional boolean or null`

              Defer loading for this member. Must resolve to the same value on every enabled member of the toolset.

            - `enabled: optional boolean or null`

              Whether this member is offered to the model. Default is per member, per the toolset's documentation. A member whose enabled resolves false is withheld from the served schema.

          - `switch_tab: optional BrowserSwitchTabConfig or null`

            `switch_tab`'s config overrides.

            - `defer_loading: optional boolean or null`

              Defer loading for this member. Must resolve to the same value on every enabled member of the toolset.

            - `enabled: optional boolean or null`

              Whether this member is offered to the model. Default is per member, per the toolset's documentation. A member whose enabled resolves false is withheld from the served schema.

          - `triple_click: optional BrowserTripleClickConfig or null`

            `triple_click`'s config overrides.

            - `defer_loading: optional boolean or null`

              Defer loading for this member. Must resolve to the same value on every enabled member of the toolset.

            - `enabled: optional boolean or null`

              Whether this member is offered to the model. Default is per member, per the toolset's documentation. A member whose enabled resolves false is withheld from the served schema.

          - `wait: optional BrowserWaitConfig or null`

            `wait`'s config overrides.

            - `defer_loading: optional boolean or null`

              Defer loading for this member. Must resolve to the same value on every enabled member of the toolset.

            - `enabled: optional boolean or null`

              Whether this member is offered to the model. Default is per member, per the toolset's documentation. A member whose enabled resolves false is withheld from the served schema.

          - `zoom: optional BrowserZoomConfig or null`

            `zoom`'s config overrides.

            - `defer_loading: optional boolean or null`

              Defer loading for this member. Must resolve to the same value on every enabled member of the toolset.

            - `enabled: optional boolean or null`

              Whether this member is offered to the model. Default is per member, per the toolset's documentation. A member whose enabled resolves false is withheld from the served schema.

      - `MemoryTool20250818 object`

        - `type: "memory_20250818"`

        - `name: "memory"`

          Name of the tool.

          This is how the tool will be called by the model and in `tool_use` blocks.

        - `allowed_callers: optional array of "direct" or "code_execution_20250825" or "code_execution_20260120" or "code_execution_20260521"`

          - `"direct"`

          - `"code_execution_20250825"`

          - `"code_execution_20260120"`

          - `"code_execution_20260521"`

        - `cache_control: optional CacheControlEphemeral or null`

          Create a cache control breakpoint at this content block.

        - `defer_loading: optional boolean`

          If true, tool will not be included in initial system prompt. Only loaded when returned via tool_reference from tool search.

        - `input_examples: optional array of map[unknown]`

        - `strict: optional boolean`

          When true, guarantees schema validation on tool names and inputs

      - `ComputerToolset20260801 object`

        The computer toolset: a single `tools[]` entry (carrying no
        `name`) that declares the computer tool family. The model is
        served the family's tool with any members disabled via `configs`
        removed from its schema. Every member is enabled by default, zoom
        included. The single-tool options `display_number` and
        `enable_zoom` are not fields of a toolset entry — it carries only
        `type`, `configs`, and `cache_control`; zoom is controlled
        via `configs.zoom.enabled`.

        - `type: "computer_toolset_20260801"`

        - `cache_control: optional CacheControlEphemeral or null`

          Create a cache control breakpoint at this content block.

        - `configs: optional ComputerToolsetConfigs or null`

          Sparse per-member overrides, keyed by member name. Absent, null, and {} are equivalent; a member's defaults apply wherever its key is absent.

          - `type: optional ComputerTypeConfig or null`

            `type`'s config overrides.

            - `defer_loading: optional boolean or null`

              Defer loading for this member. Must resolve to the same value on every enabled member of the toolset.

            - `enabled: optional boolean or null`

              Whether this member is offered to the model. Default is per member, per the toolset's documentation. A member whose enabled resolves false is withheld from the served schema.

          - `cursor_position: optional ComputerCursorPositionConfig or null`

            `cursor_position`'s config overrides.

            - `defer_loading: optional boolean or null`

              Defer loading for this member. Must resolve to the same value on every enabled member of the toolset.

            - `enabled: optional boolean or null`

              Whether this member is offered to the model. Default is per member, per the toolset's documentation. A member whose enabled resolves false is withheld from the served schema.

          - `double_click: optional ComputerDoubleClickConfig or null`

            `double_click`'s config overrides.

            - `defer_loading: optional boolean or null`

              Defer loading for this member. Must resolve to the same value on every enabled member of the toolset.

            - `enabled: optional boolean or null`

              Whether this member is offered to the model. Default is per member, per the toolset's documentation. A member whose enabled resolves false is withheld from the served schema.

          - `hold_key: optional ComputerHoldKeyConfig or null`

            `hold_key`'s config overrides.

            - `defer_loading: optional boolean or null`

              Defer loading for this member. Must resolve to the same value on every enabled member of the toolset.

            - `enabled: optional boolean or null`

              Whether this member is offered to the model. Default is per member, per the toolset's documentation. A member whose enabled resolves false is withheld from the served schema.

          - `key: optional ComputerKeyConfig or null`

            `key`'s config overrides.

            - `defer_loading: optional boolean or null`

              Defer loading for this member. Must resolve to the same value on every enabled member of the toolset.

            - `enabled: optional boolean or null`

              Whether this member is offered to the model. Default is per member, per the toolset's documentation. A member whose enabled resolves false is withheld from the served schema.

          - `left_click: optional ComputerLeftClickConfig or null`

            `left_click`'s config overrides.

            - `defer_loading: optional boolean or null`

              Defer loading for this member. Must resolve to the same value on every enabled member of the toolset.

            - `enabled: optional boolean or null`

              Whether this member is offered to the model. Default is per member, per the toolset's documentation. A member whose enabled resolves false is withheld from the served schema.

          - `left_click_drag: optional ComputerLeftClickDragConfig or null`

            `left_click_drag`'s config overrides.

            - `defer_loading: optional boolean or null`

              Defer loading for this member. Must resolve to the same value on every enabled member of the toolset.

            - `enabled: optional boolean or null`

              Whether this member is offered to the model. Default is per member, per the toolset's documentation. A member whose enabled resolves false is withheld from the served schema.

          - `left_mouse_down: optional ComputerLeftMouseDownConfig or null`

            `left_mouse_down`'s config overrides.

            - `defer_loading: optional boolean or null`

              Defer loading for this member. Must resolve to the same value on every enabled member of the toolset.

            - `enabled: optional boolean or null`

              Whether this member is offered to the model. Default is per member, per the toolset's documentation. A member whose enabled resolves false is withheld from the served schema.

          - `left_mouse_up: optional ComputerLeftMouseUpConfig or null`

            `left_mouse_up`'s config overrides.

            - `defer_loading: optional boolean or null`

              Defer loading for this member. Must resolve to the same value on every enabled member of the toolset.

            - `enabled: optional boolean or null`

              Whether this member is offered to the model. Default is per member, per the toolset's documentation. A member whose enabled resolves false is withheld from the served schema.

          - `middle_click: optional ComputerMiddleClickConfig or null`

            `middle_click`'s config overrides.

            - `defer_loading: optional boolean or null`

              Defer loading for this member. Must resolve to the same value on every enabled member of the toolset.

            - `enabled: optional boolean or null`

              Whether this member is offered to the model. Default is per member, per the toolset's documentation. A member whose enabled resolves false is withheld from the served schema.

          - `mouse_move: optional ComputerMouseMoveConfig or null`

            `mouse_move`'s config overrides.

            - `defer_loading: optional boolean or null`

              Defer loading for this member. Must resolve to the same value on every enabled member of the toolset.

            - `enabled: optional boolean or null`

              Whether this member is offered to the model. Default is per member, per the toolset's documentation. A member whose enabled resolves false is withheld from the served schema.

          - `right_click: optional ComputerRightClickConfig or null`

            `right_click`'s config overrides.

            - `defer_loading: optional boolean or null`

              Defer loading for this member. Must resolve to the same value on every enabled member of the toolset.

            - `enabled: optional boolean or null`

              Whether this member is offered to the model. Default is per member, per the toolset's documentation. A member whose enabled resolves false is withheld from the served schema.

          - `screenshot: optional ComputerScreenshotConfig or null`

            `screenshot`'s config overrides.

            - `defer_loading: optional boolean or null`

              Defer loading for this member. Must resolve to the same value on every enabled member of the toolset.

            - `enabled: optional boolean or null`

              Whether this member is offered to the model. Default is per member, per the toolset's documentation. A member whose enabled resolves false is withheld from the served schema.

          - `scroll: optional ComputerScrollConfig or null`

            `scroll`'s config overrides.

            - `defer_loading: optional boolean or null`

              Defer loading for this member. Must resolve to the same value on every enabled member of the toolset.

            - `enabled: optional boolean or null`

              Whether this member is offered to the model. Default is per member, per the toolset's documentation. A member whose enabled resolves false is withheld from the served schema.

          - `triple_click: optional ComputerTripleClickConfig or null`

            `triple_click`'s config overrides.

            - `defer_loading: optional boolean or null`

              Defer loading for this member. Must resolve to the same value on every enabled member of the toolset.

            - `enabled: optional boolean or null`

              Whether this member is offered to the model. Default is per member, per the toolset's documentation. A member whose enabled resolves false is withheld from the served schema.

          - `wait: optional ComputerWaitConfig or null`

            `wait`'s config overrides.

            - `defer_loading: optional boolean or null`

              Defer loading for this member. Must resolve to the same value on every enabled member of the toolset.

            - `enabled: optional boolean or null`

              Whether this member is offered to the model. Default is per member, per the toolset's documentation. A member whose enabled resolves false is withheld from the served schema.

          - `zoom: optional ComputerZoomConfig or null`

            `zoom`'s config overrides.

            - `defer_loading: optional boolean or null`

              Defer loading for this member. Must resolve to the same value on every enabled member of the toolset.

            - `enabled: optional boolean or null`

              Whether this member is offered to the model. Default is per member, per the toolset's documentation. A member whose enabled resolves false is withheld from the served schema.

      - `ToolTextEditor20250124 object`

        - `type: "text_editor_20250124"`

        - `name: "str_replace_editor"`

          Name of the tool.

          This is how the tool will be called by the model and in `tool_use` blocks.

        - `allowed_callers: optional array of "direct" or "code_execution_20250825" or "code_execution_20260120" or "code_execution_20260521"`

          - `"direct"`

          - `"code_execution_20250825"`

          - `"code_execution_20260120"`

          - `"code_execution_20260521"`

        - `cache_control: optional CacheControlEphemeral or null`

          Create a cache control breakpoint at this content block.

        - `defer_loading: optional boolean`

          If true, tool will not be included in initial system prompt. Only loaded when returned via tool_reference from tool search.

        - `input_examples: optional array of map[unknown]`

        - `strict: optional boolean`

          When true, guarantees schema validation on tool names and inputs

      - `ToolTextEditor20250429 object`

        - `type: "text_editor_20250429"`

        - `name: "str_replace_based_edit_tool"`

          Name of the tool.

          This is how the tool will be called by the model and in `tool_use` blocks.

        - `allowed_callers: optional array of "direct" or "code_execution_20250825" or "code_execution_20260120" or "code_execution_20260521"`

          - `"direct"`

          - `"code_execution_20250825"`

          - `"code_execution_20260120"`

          - `"code_execution_20260521"`

        - `cache_control: optional CacheControlEphemeral or null`

          Create a cache control breakpoint at this content block.

        - `defer_loading: optional boolean`

          If true, tool will not be included in initial system prompt. Only loaded when returned via tool_reference from tool search.

        - `input_examples: optional array of map[unknown]`

        - `strict: optional boolean`

          When true, guarantees schema validation on tool names and inputs

      - `ToolTextEditor20250728 object`

        - `type: "text_editor_20250728"`

        - `name: "str_replace_based_edit_tool"`

          Name of the tool.

          This is how the tool will be called by the model and in `tool_use` blocks.

        - `allowed_callers: optional array of "direct" or "code_execution_20250825" or "code_execution_20260120" or "code_execution_20260521"`

          - `"direct"`

          - `"code_execution_20250825"`

          - `"code_execution_20260120"`

          - `"code_execution_20260521"`

        - `cache_control: optional CacheControlEphemeral or null`

          Create a cache control breakpoint at this content block.

        - `defer_loading: optional boolean`

          If true, tool will not be included in initial system prompt. Only loaded when returned via tool_reference from tool search.

        - `input_examples: optional array of map[unknown]`

        - `max_characters: optional number or null`

          Maximum number of characters to display when viewing a file. If not specified, defaults to displaying the full file.

          minimum: 1

        - `strict: optional boolean`

          When true, guarantees schema validation on tool names and inputs

      - `WebSearchTool20250305 object`

        - `type: "web_search_20250305"`

        - `name: "web_search"`

          Name of the tool.

          This is how the tool will be called by the model and in `tool_use` blocks.

        - `allowed_callers: optional array of "direct" or "code_execution_20250825" or "code_execution_20260120" or "code_execution_20260521"`

          - `"direct"`

          - `"code_execution_20250825"`

          - `"code_execution_20260120"`

          - `"code_execution_20260521"`

        - `allowed_domains: optional array of string or null`

          If provided, only these domains will be included in results. Cannot be used alongside `blocked_domains`.

        - `blocked_domains: optional array of string or null`

          If provided, these domains will never appear in results. Cannot be used alongside `allowed_domains`.

        - `cache_control: optional CacheControlEphemeral or null`

          Create a cache control breakpoint at this content block.

        - `defer_loading: optional boolean`

          If true, tool will not be included in initial system prompt. Only loaded when returned via tool_reference from tool search.

        - `max_uses: optional number or null`

          Maximum number of times the tool can be used in the API request.

          minimum: 1

        - `strict: optional boolean`

          When true, guarantees schema validation on tool names and inputs

        - `user_location: optional UserLocation or null`

          Parameters for the user's location. Used to provide more relevant search results.

          - `type: "approximate"`

          - `city: optional string or null`

            The city of the user.

            minLength: 1, maxLength: 255

          - `country: optional string or null`

            The two letter [ISO country code](https://en.wikipedia.org/wiki/ISO_3166-1_alpha-2) of the user.

            minLength: 2, maxLength: 2

          - `region: optional string or null`

            The region of the user.

            minLength: 1, maxLength: 255

          - `timezone: optional string or null`

            The [IANA timezone](https://nodatime.org/TimeZones) of the user.

            minLength: 1, maxLength: 255

      - `WebFetchTool20250910 object`

        - `type: "web_fetch_20250910"`

        - `name: "web_fetch"`

          Name of the tool.

          This is how the tool will be called by the model and in `tool_use` blocks.

        - `allowed_callers: optional array of "direct" or "code_execution_20250825" or "code_execution_20260120" or "code_execution_20260521"`

          - `"direct"`

          - `"code_execution_20250825"`

          - `"code_execution_20260120"`

          - `"code_execution_20260521"`

        - `allowed_domains: optional array of string or null`

          List of domains to allow fetching from

        - `blocked_domains: optional array of string or null`

          List of domains to block fetching from

        - `cache_control: optional CacheControlEphemeral or null`

          Create a cache control breakpoint at this content block.

        - `citations: optional CitationsConfigParam or null`

          Citations configuration for fetched documents. Citations are disabled by default.

        - `defer_loading: optional boolean`

          If true, tool will not be included in initial system prompt. Only loaded when returned via tool_reference from tool search.

        - `max_content_tokens: optional number or null`

          Maximum number of tokens used by including web page text content in the context. The limit is approximate and does not apply to binary content such as PDFs.

          minimum: 1

        - `max_uses: optional number or null`

          Maximum number of times the tool can be used in the API request.

          minimum: 1

        - `strict: optional boolean`

          When true, guarantees schema validation on tool names and inputs

        - `url_sources: optional WebFetchURLSources or null`

          Which sources contribute to the set of URLs the tool may fetch. Omitted means every source.

          - `client_tool_results: optional WebFetchURLSourceAll or WebFetchURLSourceNone or WebFetchURLSourceOnly or WebFetchURLSourceExcept`

            Which client tools' results contribute fetchable URLs: "all", "none", or an only or except list of client tool names from tools[].

            - `WebFetchURLSourceAll object`

              The `url_sources` variant under which a source contributes in
              full: every result of the tool filter's source, or all user input.

              - `type: "all"`

            - `WebFetchURLSourceNone object`

              The `url_sources` variant under which a source contributes nothing:
              no result of the tool filter's source, or no user input.

              - `type: "none"`

            - `WebFetchURLSourceOnly object`

              The tool filter variant under which only the named tools' results
              contribute.

              - `type: "only"`

              - `tools: array of WebFetchURLSourceToolReference`

                - `type: "tool_reference"`

                - `name: string`

            - `WebFetchURLSourceExcept object`

              The tool filter variant under which every result but the named
              tools' contributes.

              - `type: "except"`

              - `tools: array of WebFetchURLSourceToolReference`

                - `type: "tool_reference"`

                - `name: string`

          - `server_tool_results: optional WebFetchURLSourceAll or WebFetchURLSourceNone or WebFetchURLSourceOnly or WebFetchURLSourceExcept`

            Which server tools' results contribute fetchable URLs: "all", "none", or an only or except list of server tool names from tools[]; only web_search and web_fetch results ever contribute.

            - `WebFetchURLSourceAll object`

              The `url_sources` variant under which a source contributes in
              full: every result of the tool filter's source, or all user input.

            - `WebFetchURLSourceNone object`

              The `url_sources` variant under which a source contributes nothing:
              no result of the tool filter's source, or no user input.

            - `WebFetchURLSourceOnly object`

              The tool filter variant under which only the named tools' results
              contribute.

            - `WebFetchURLSourceExcept object`

              The tool filter variant under which every result but the named
              tools' contributes.

          - `user_input: optional WebFetchURLSourceAll or WebFetchURLSourceNone`

            Whether URLs in user messages are fetchable: "all" or "none".

            - `WebFetchURLSourceAll object`

              The `url_sources` variant under which a source contributes in
              full: every result of the tool filter's source, or all user input.

            - `WebFetchURLSourceNone object`

              The `url_sources` variant under which a source contributes nothing:
              no result of the tool filter's source, or no user input.

      - `WebSearchTool20260209 object`

        - `type: "web_search_20260209"`

        - `name: "web_search"`

          Name of the tool.

          This is how the tool will be called by the model and in `tool_use` blocks.

        - `allowed_callers: optional array of "direct" or "code_execution_20250825" or "code_execution_20260120" or "code_execution_20260521"`

          - `"direct"`

          - `"code_execution_20250825"`

          - `"code_execution_20260120"`

          - `"code_execution_20260521"`

        - `allowed_domains: optional array of string or null`

          If provided, only these domains will be included in results. Cannot be used alongside `blocked_domains`.

        - `blocked_domains: optional array of string or null`

          If provided, these domains will never appear in results. Cannot be used alongside `allowed_domains`.

        - `cache_control: optional CacheControlEphemeral or null`

          Create a cache control breakpoint at this content block.

        - `defer_loading: optional boolean`

          If true, tool will not be included in initial system prompt. Only loaded when returned via tool_reference from tool search.

        - `max_uses: optional number or null`

          Maximum number of times the tool can be used in the API request.

          minimum: 1

        - `strict: optional boolean`

          When true, guarantees schema validation on tool names and inputs

        - `user_location: optional UserLocation or null`

          Parameters for the user's location. Used to provide more relevant search results.

      - `WebFetchTool20260209 object`

        - `type: "web_fetch_20260209"`

        - `name: "web_fetch"`

          Name of the tool.

          This is how the tool will be called by the model and in `tool_use` blocks.

        - `allowed_callers: optional array of "direct" or "code_execution_20250825" or "code_execution_20260120" or "code_execution_20260521"`

          - `"direct"`

          - `"code_execution_20250825"`

          - `"code_execution_20260120"`

          - `"code_execution_20260521"`

        - `allowed_domains: optional array of string or null`

          List of domains to allow fetching from

        - `blocked_domains: optional array of string or null`

          List of domains to block fetching from

        - `cache_control: optional CacheControlEphemeral or null`

          Create a cache control breakpoint at this content block.

        - `citations: optional CitationsConfigParam or null`

          Citations configuration for fetched documents. Citations are disabled by default.

        - `defer_loading: optional boolean`

          If true, tool will not be included in initial system prompt. Only loaded when returned via tool_reference from tool search.

        - `max_content_tokens: optional number or null`

          Maximum number of tokens used by including web page text content in the context. The limit is approximate and does not apply to binary content such as PDFs.

          minimum: 1

        - `max_uses: optional number or null`

          Maximum number of times the tool can be used in the API request.

          minimum: 1

        - `strict: optional boolean`

          When true, guarantees schema validation on tool names and inputs

        - `url_sources: optional WebFetchURLSources or null`

          Which sources contribute to the set of URLs the tool may fetch. Omitted means every source.

      - `WebFetchTool20260309 object`

        Web fetch tool with use_cache parameter for bypassing cached content.

        - `type: "web_fetch_20260309"`

        - `name: "web_fetch"`

          Name of the tool.

          This is how the tool will be called by the model and in `tool_use` blocks.

        - `allowed_callers: optional array of "direct" or "code_execution_20250825" or "code_execution_20260120" or "code_execution_20260521"`

          - `"direct"`

          - `"code_execution_20250825"`

          - `"code_execution_20260120"`

          - `"code_execution_20260521"`

        - `allowed_domains: optional array of string or null`

          List of domains to allow fetching from

        - `blocked_domains: optional array of string or null`

          List of domains to block fetching from

        - `cache_control: optional CacheControlEphemeral or null`

          Create a cache control breakpoint at this content block.

        - `citations: optional CitationsConfigParam or null`

          Citations configuration for fetched documents. Citations are disabled by default.

        - `defer_loading: optional boolean`

          If true, tool will not be included in initial system prompt. Only loaded when returned via tool_reference from tool search.

        - `max_content_tokens: optional number or null`

          Maximum number of tokens used by including web page text content in the context. The limit is approximate and does not apply to binary content such as PDFs.

          minimum: 1

        - `max_uses: optional number or null`

          Maximum number of times the tool can be used in the API request.

          minimum: 1

        - `strict: optional boolean`

          When true, guarantees schema validation on tool names and inputs

        - `url_sources: optional WebFetchURLSources or null`

          Which sources contribute to the set of URLs the tool may fetch. Omitted means every source.

        - `use_cache: optional boolean`

          Whether to use cached content. Set to false to bypass the cache and fetch fresh content. Only set to false when the user explicitly requests fresh content or when fetching rapidly-changing sources.

      - `WebSearchTool20260318 object`

        - `type: "web_search_20260318"`

        - `name: "web_search"`

          Name of the tool.

          This is how the tool will be called by the model and in `tool_use` blocks.

        - `allowed_callers: optional array of "direct" or "code_execution_20250825" or "code_execution_20260120" or "code_execution_20260521"`

          - `"direct"`

          - `"code_execution_20250825"`

          - `"code_execution_20260120"`

          - `"code_execution_20260521"`

        - `allowed_domains: optional array of string or null`

          If provided, only these domains will be included in results. Cannot be used alongside `blocked_domains`.

        - `blocked_domains: optional array of string or null`

          If provided, these domains will never appear in results. Cannot be used alongside `allowed_domains`.

        - `cache_control: optional CacheControlEphemeral or null`

          Create a cache control breakpoint at this content block.

        - `defer_loading: optional boolean`

          If true, tool will not be included in initial system prompt. Only loaded when returned via tool_reference from tool search.

        - `max_uses: optional number or null`

          Maximum number of times the tool can be used in the API request.

          minimum: 1

        - `response_inclusion: optional "full" or "excluded"`

          How this tool's result blocks appear in the API response when the result was consumed by a completed code_execution call in the same turn. 'full' returns the complete content (default). 'excluded' drops the nested server_tool_use and result block pair entirely. Results from direct calls, or from code_execution calls that paused before completing, are always returned in full so they can be sent back on the next turn.

          - `"full"`

          - `"excluded"`

        - `strict: optional boolean`

          When true, guarantees schema validation on tool names and inputs

        - `user_location: optional UserLocation or null`

          Parameters for the user's location. Used to provide more relevant search results.

      - `WebFetchTool20260318 object`

        - `type: "web_fetch_20260318"`

        - `name: "web_fetch"`

          Name of the tool.

          This is how the tool will be called by the model and in `tool_use` blocks.

        - `allowed_callers: optional array of "direct" or "code_execution_20250825" or "code_execution_20260120" or "code_execution_20260521"`

          - `"direct"`

          - `"code_execution_20250825"`

          - `"code_execution_20260120"`

          - `"code_execution_20260521"`

        - `allowed_domains: optional array of string or null`

          List of domains to allow fetching from

        - `blocked_domains: optional array of string or null`

          List of domains to block fetching from

        - `cache_control: optional CacheControlEphemeral or null`

          Create a cache control breakpoint at this content block.

        - `citations: optional CitationsConfigParam or null`

          Citations configuration for fetched documents. Citations are disabled by default.

        - `defer_loading: optional boolean`

          If true, tool will not be included in initial system prompt. Only loaded when returned via tool_reference from tool search.

        - `max_content_tokens: optional number or null`

          Maximum number of tokens used by including web page text content in the context. The limit is approximate and does not apply to binary content such as PDFs.

          minimum: 1

        - `max_uses: optional number or null`

          Maximum number of times the tool can be used in the API request.

          minimum: 1

        - `response_inclusion: optional "full" or "excluded"`

          How this tool's result blocks appear in the API response when the result was consumed by a completed code_execution call in the same turn. 'full' returns the complete content (default). 'excluded' drops the nested server_tool_use and result block pair entirely. Results from direct calls, or from code_execution calls that paused before completing, are always returned in full so they can be sent back on the next turn.

          - `"full"`

          - `"excluded"`

        - `strict: optional boolean`

          When true, guarantees schema validation on tool names and inputs

        - `url_sources: optional WebFetchURLSources or null`

          Which sources contribute to the set of URLs the tool may fetch. Omitted means every source.

        - `use_cache: optional boolean`

          Whether to use cached content. Set to false to bypass the cache and fetch fresh content. Only set to false when the user explicitly requests fresh content or when fetching rapidly-changing sources.

      - `ToolSearchToolBM25_20251119 object`

        - `type: "tool_search_tool_bm25_20251119" or "tool_search_tool_bm25"`

          - `"tool_search_tool_bm25_20251119"`

          - `"tool_search_tool_bm25"`

        - `name: "tool_search_tool_bm25"`

          Name of the tool.

          This is how the tool will be called by the model and in `tool_use` blocks.

        - `allowed_callers: optional array of "direct" or "code_execution_20250825" or "code_execution_20260120" or "code_execution_20260521"`

          - `"direct"`

          - `"code_execution_20250825"`

          - `"code_execution_20260120"`

          - `"code_execution_20260521"`

        - `cache_control: optional CacheControlEphemeral or null`

          Create a cache control breakpoint at this content block.

        - `defer_loading: optional boolean`

          If true, tool will not be included in initial system prompt. Only loaded when returned via tool_reference from tool search.

        - `strict: optional boolean`

          When true, guarantees schema validation on tool names and inputs

      - `ToolSearchToolRegex20251119 object`

        - `type: "tool_search_tool_regex_20251119" or "tool_search_tool_regex"`

          - `"tool_search_tool_regex_20251119"`

          - `"tool_search_tool_regex"`

        - `name: "tool_search_tool_regex"`

          Name of the tool.

          This is how the tool will be called by the model and in `tool_use` blocks.

        - `allowed_callers: optional array of "direct" or "code_execution_20250825" or "code_execution_20260120" or "code_execution_20260521"`

          - `"direct"`

          - `"code_execution_20250825"`

          - `"code_execution_20260120"`

          - `"code_execution_20260521"`

        - `cache_control: optional CacheControlEphemeral or null`

          Create a cache control breakpoint at this content block.

        - `defer_loading: optional boolean`

          If true, tool will not be included in initial system prompt. Only loaded when returned via tool_reference from tool search.

        - `strict: optional boolean`

          When true, guarantees schema validation on tool names and inputs

      - `WaitTool20261101 object`

        The tool that the model calls when it has nothing to do until a running
        tool call has a result.

        Declare it from the first request of a conversation, so that `tools` does not
        change midway. A request must declare it once `messages` holds a `tool_result`
        whose `status` is `running`, or a later result for the same call.

        The API does not wait. After a `wait` call, send your next request when a
        result is ready, or when any `timeout_seconds` in the `wait` call's input or
        your `max_wait_seconds` has passed. In that request, answer the `wait` call
        with a `tool_result` of its own, and send each ready result as a `tool_result`
        with the `tool_use_id` of the call that it belongs to.

        - `type: "wait_20261101"`

        - `name: "wait"`

          Name of the tool.

          This is how the tool will be called by the model and in `tool_use` blocks.

        - `cache_control: optional CacheControlEphemeral or null`

          Create a cache control breakpoint at this content block.

        - `max_wait_seconds: optional number`

          The longest that one wait may last, in seconds. The model is told this limit. The API does not enforce it, so your code must end the wait.

          minimum: 1, maximum: 86400

#### Returns

- `MessageBatch object`

  - `type: "message_batch"`

    Object type.

    For Message Batches, this is always `"message_batch"`.

    default: message_batch

  - `id: string`

    Unique object identifier.

    The format and length of IDs may change over time.

  - `archived_at: string or null`

    RFC 3339 datetime string representing the time at which the Message Batch was archived and its results became unavailable.

    format: date-time

  - `cancel_initiated_at: string or null`

    RFC 3339 datetime string representing the time at which cancellation was initiated for the Message Batch. Specified only if cancellation was initiated.

    format: date-time

  - `created_at: string`

    RFC 3339 datetime string representing the time at which the Message Batch was created.

    format: date-time

  - `ended_at: string or null`

    RFC 3339 datetime string representing the time at which processing for the Message Batch ended. Specified only once processing ends.

    Processing ends when every request in a Message Batch has either succeeded, errored, canceled, or expired.

    format: date-time

  - `expires_at: string`

    RFC 3339 datetime string representing the time at which the Message Batch will expire and end processing, which is 24 hours after creation.

    format: date-time

  - `processing_status: "in_progress" or "canceling" or "ended"`

    Processing status of the Message Batch.

    - `"in_progress"`

    - `"canceling"`

    - `"ended"`

  - `request_counts: MessageBatchRequestCounts`

    Tallies requests within the Message Batch, categorized by their status.

    Requests start as `processing` and move to one of the other statuses only once processing of the entire batch ends. The sum of all values always matches the total number of requests in the batch.

    - `canceled: number`

      Number of requests in the Message Batch that have been canceled.

      This is zero until processing of the entire Message Batch has ended.

      default: 0

    - `errored: number`

      Number of requests in the Message Batch that encountered an error.

      This is zero until processing of the entire Message Batch has ended.

      default: 0

    - `expired: number`

      Number of requests in the Message Batch that have expired.

      This is zero until processing of the entire Message Batch has ended.

      default: 0

    - `processing: number`

      Number of requests in the Message Batch that are processing.

      default: 0

    - `succeeded: number`

      Number of requests in the Message Batch that have completed successfully.

      This is zero until processing of the entire Message Batch has ended.

      default: 0

  - `results_url: string or null`

    URL to a `.jsonl` file containing the results of the Message Batch requests. Specified only once processing ends.

    Results in the file are not guaranteed to be in the same order as requests. Use the `custom_id` field to match results to requests.

#### Errors

Any method can also return the general [HTTP errors](https://platform.claude.com/docs/en/api/errors?sdk=http).

Each code below is the value of `error.details.error_code` in the response body.

- `claude_code_key_creator_not_member` (HTTP status 400)

  The API key belongs to the Claude Code workspace, and the user who created it is no longer a member of the organization or of that workspace.

- `cmek_key_disabled` (HTTP status 400)

  The workspace's customer-managed encryption key is disabled or revoked. Re-enable the key, then retry.

- `organization_on_hold` (HTTP status 400)

  Anthropic has disabled the organization for trust and safety reasons. An organization disabled for any other reason, such as billing, does not get this code. `appeal_url`, when present, is where the organization can appeal.

- `workspace_human_review_disabled` (HTTP status 400)

  The request's Workspace has Human Review turned off, and this operation is not available there. Use a Workspace with Human Review on.

- `linked_billing_required` (HTTP status 403)

  The organization can only send requests that are billed to a customer through Linked billing. This request doesn't bill a user profile, or it bills one that's linked to the organization itself. Set `billing_policy.bill_to` to `"user_profile"` and name the customer's user profile in the `anthropic-user-profile-id` header.

- `enforced_spend_limit_reached` (HTTP status 429)

  The organization has crossed the monthly API usage threshold of its API tier.

#### Example

```bash
curl https://api.anthropic.com/v1/messages/batches \
    -H 'Content-Type: application/json' \
    -H 'anthropic-version: 2026-10-21' \
    -H "Authorization: Bearer $ANTHROPIC_API_KEY" \
    -d '{
          "requests": [
            {
              "custom_id": "my-custom-id-1",
              "params": {
                "max_tokens": 1024,
                "messages": [
                  {
                    "content": "Hello, world",
                    "role": "user"
                  }
                ],
                "model": "claude-opus-5-5"
              }
            }
          ]
        }'
```

##### Response (200)

```json
{
  "id": "msgbatch_013Zva2CMHLNnXjNJJKqJ2EF",
  "archived_at": "2024-08-20T18:37:24.100435Z",
  "cancel_initiated_at": "2024-08-20T18:37:24.100435Z",
  "created_at": "2024-08-20T18:37:24.100435Z",
  "ended_at": "2024-08-20T18:37:24.100435Z",
  "expires_at": "2024-08-20T18:37:24.100435Z",
  "processing_status": "in_progress",
  "request_counts": {
    "canceled": 10,
    "errored": 30,
    "expired": 10,
    "processing": 100,
    "succeeded": 50
  },
  "results_url": "https://api.anthropic.com/v1/messages/batches/msgbatch_013Zva2CMHLNnXjNJJKqJ2EF/results",
  "type": "message_batch"
}
```

#### Example (Claude Platform on AWS)

```bash
curl https://aws-external-anthropic.$AWS_REGION.api.aws/v1/messages/batches \
    -H 'Content-Type: application/json' \
    -H 'anthropic-version: 2026-10-21' \
    --aws-sigv4 "aws:amz:$AWS_REGION:aws-external-anthropic" \
    --user "$AWS_ACCESS_KEY_ID:$AWS_SECRET_ACCESS_KEY" \
    -H "x-amz-security-token: $AWS_SESSION_TOKEN" \
    -H "anthropic-workspace-id: $ANTHROPIC_AWS_WORKSPACE_ID" \
    -d '{
          "requests": [
            {
              "custom_id": "my-custom-id-1",
              "params": {
                "max_tokens": 1024,
                "messages": [
                  {
                    "content": "Hello, world",
                    "role": "user"
                  }
                ],
                "model": "claude-opus-5-5"
              }
            }
          ]
        }'
```

#### Example (Google Cloud, Anthropic managed)

```bash
curl https://claude.googleapis.com/v1/projects/$ANTHROPIC_GOOGLE_CLOUD_PROJECT/locations/global/workspaces/$ANTHROPIC_GOOGLE_CLOUD_WORKSPACE_ID/invoke/v1/messages/batches \
    -H 'Content-Type: application/json' \
    -H 'anthropic-version: 2026-10-21' \
    -H "Authorization: Bearer $(gcloud auth application-default print-access-token)" \
    -d '{
          "requests": [
            {
              "custom_id": "my-custom-id-1",
              "params": {
                "max_tokens": 1024,
                "messages": [
                  {
                    "content": "Hello, world",
                    "role": "user"
                  }
                ],
                "model": "claude-opus-5-5"
              }
            }
          ]
        }'
```

### Retrieve a Message Batch

**GET** `/v1/messages/batches/{message_batch_id}`

This endpoint is idempotent and can be used to poll for Message Batch completion. To access the results of a Message Batch, make a request to the `results_url` field in the response.

Learn more about the Message Batches API in our [user guide](https://platform.claude.com/docs/en/build-with-claude/batch-processing?sdk=http)

#### Path parameters

- `message_batch_id: string`

  ID of the Message Batch.

#### Headers

- `"anthropic-version": optional string`

  The version of the Claude API you want to use.

  Read more about versioning and our version history [here](https://platform.claude.com/docs/en/api/versioning?sdk=http).

- `"anthropic-workspace-id": optional string`

  Optional header to select the Workspace for this request. The value is a Workspace ID (for example, `wrkspc_011CZkZaBF1tNoB5wlCeusgy`).

  Only needed for credentials that can act on more than one Workspace. A credential that belongs to a specific Workspace may omit it; if sent, it must match that Workspace.

#### Returns

- `MessageBatch object`

  - `type: "message_batch"`

    Object type.

    For Message Batches, this is always `"message_batch"`.

    default: message_batch

  - `id: string`

    Unique object identifier.

    The format and length of IDs may change over time.

  - `archived_at: string or null`

    RFC 3339 datetime string representing the time at which the Message Batch was archived and its results became unavailable.

    format: date-time

  - `cancel_initiated_at: string or null`

    RFC 3339 datetime string representing the time at which cancellation was initiated for the Message Batch. Specified only if cancellation was initiated.

    format: date-time

  - `created_at: string`

    RFC 3339 datetime string representing the time at which the Message Batch was created.

    format: date-time

  - `ended_at: string or null`

    RFC 3339 datetime string representing the time at which processing for the Message Batch ended. Specified only once processing ends.

    Processing ends when every request in a Message Batch has either succeeded, errored, canceled, or expired.

    format: date-time

  - `expires_at: string`

    RFC 3339 datetime string representing the time at which the Message Batch will expire and end processing, which is 24 hours after creation.

    format: date-time

  - `processing_status: "in_progress" or "canceling" or "ended"`

    Processing status of the Message Batch.

    - `"in_progress"`

    - `"canceling"`

    - `"ended"`

  - `request_counts: MessageBatchRequestCounts`

    Tallies requests within the Message Batch, categorized by their status.

    Requests start as `processing` and move to one of the other statuses only once processing of the entire batch ends. The sum of all values always matches the total number of requests in the batch.

    - `canceled: number`

      Number of requests in the Message Batch that have been canceled.

      This is zero until processing of the entire Message Batch has ended.

      default: 0

    - `errored: number`

      Number of requests in the Message Batch that encountered an error.

      This is zero until processing of the entire Message Batch has ended.

      default: 0

    - `expired: number`

      Number of requests in the Message Batch that have expired.

      This is zero until processing of the entire Message Batch has ended.

      default: 0

    - `processing: number`

      Number of requests in the Message Batch that are processing.

      default: 0

    - `succeeded: number`

      Number of requests in the Message Batch that have completed successfully.

      This is zero until processing of the entire Message Batch has ended.

      default: 0

  - `results_url: string or null`

    URL to a `.jsonl` file containing the results of the Message Batch requests. Specified only once processing ends.

    Results in the file are not guaranteed to be in the same order as requests. Use the `custom_id` field to match results to requests.

#### Errors

Any method can also return the general [HTTP errors](https://platform.claude.com/docs/en/api/errors?sdk=http).

Each code below is the value of `error.details.error_code` in the response body.

- `claude_code_key_creator_not_member` (HTTP status 400)

  The API key belongs to the Claude Code workspace, and the user who created it is no longer a member of the organization or of that workspace.

- `organization_on_hold` (HTTP status 400)

  Anthropic has disabled the organization for trust and safety reasons. An organization disabled for any other reason, such as billing, does not get this code. `appeal_url`, when present, is where the organization can appeal.

#### Example

```bash
curl https://api.anthropic.com/v1/messages/batches/$MESSAGE_BATCH_ID \
    -H 'anthropic-version: 2026-10-21' \
    -H "Authorization: Bearer $ANTHROPIC_API_KEY"
```

##### Response (200)

```json
{
  "id": "msgbatch_013Zva2CMHLNnXjNJJKqJ2EF",
  "archived_at": "2024-08-20T18:37:24.100435Z",
  "cancel_initiated_at": "2024-08-20T18:37:24.100435Z",
  "created_at": "2024-08-20T18:37:24.100435Z",
  "ended_at": "2024-08-20T18:37:24.100435Z",
  "expires_at": "2024-08-20T18:37:24.100435Z",
  "processing_status": "in_progress",
  "request_counts": {
    "canceled": 10,
    "errored": 30,
    "expired": 10,
    "processing": 100,
    "succeeded": 50
  },
  "results_url": "https://api.anthropic.com/v1/messages/batches/msgbatch_013Zva2CMHLNnXjNJJKqJ2EF/results",
  "type": "message_batch"
}
```

#### Example (Claude Platform on AWS)

```bash
curl https://aws-external-anthropic.$AWS_REGION.api.aws/v1/messages/batches/$MESSAGE_BATCH_ID \
    -H 'anthropic-version: 2026-10-21' \
    --aws-sigv4 "aws:amz:$AWS_REGION:aws-external-anthropic" \
    --user "$AWS_ACCESS_KEY_ID:$AWS_SECRET_ACCESS_KEY" \
    -H "x-amz-security-token: $AWS_SESSION_TOKEN" \
    -H "anthropic-workspace-id: $ANTHROPIC_AWS_WORKSPACE_ID"
```

#### Example (Google Cloud, Anthropic managed)

```bash
curl https://claude.googleapis.com/v1/projects/$ANTHROPIC_GOOGLE_CLOUD_PROJECT/locations/global/workspaces/$ANTHROPIC_GOOGLE_CLOUD_WORKSPACE_ID/invoke/v1/messages/batches/$MESSAGE_BATCH_ID \
    -H 'anthropic-version: 2026-10-21' \
    -H "Authorization: Bearer $(gcloud auth application-default print-access-token)"
```

### List Message Batches

**GET** `/v1/messages/batches`

List all Message Batches within a Workspace. Most recently created batches are returned first.

Learn more about the Message Batches API in our [user guide](https://platform.claude.com/docs/en/build-with-claude/batch-processing?sdk=http)

#### Query parameters

- `after_id: optional string`

  ID of the object to use as a cursor for pagination. When provided, returns the page of results immediately after this object.

- `before_id: optional string`

  ID of the object to use as a cursor for pagination. When provided, returns the page of results immediately before this object.

- `limit: optional number`

  Number of items to return per page.

  Defaults to `20`. Ranges from `1` to `1000`.

  default: 20, minimum: 1, maximum: 1000

#### Headers

- `"anthropic-version": optional string`

  The version of the Claude API you want to use.

  Read more about versioning and our version history [here](https://platform.claude.com/docs/en/api/versioning?sdk=http).

- `"anthropic-workspace-id": optional string`

  Optional header to select the Workspace for this request. The value is a Workspace ID (for example, `wrkspc_011CZkZaBF1tNoB5wlCeusgy`).

  Only needed for credentials that can act on more than one Workspace. A credential that belongs to a specific Workspace may omit it; if sent, it must match that Workspace.

#### Returns

- `data: array of MessageBatch`

  - `type: "message_batch"`

    Object type.

    For Message Batches, this is always `"message_batch"`.

    default: message_batch

  - `id: string`

    Unique object identifier.

    The format and length of IDs may change over time.

  - `archived_at: string or null`

    RFC 3339 datetime string representing the time at which the Message Batch was archived and its results became unavailable.

    format: date-time

  - `cancel_initiated_at: string or null`

    RFC 3339 datetime string representing the time at which cancellation was initiated for the Message Batch. Specified only if cancellation was initiated.

    format: date-time

  - `created_at: string`

    RFC 3339 datetime string representing the time at which the Message Batch was created.

    format: date-time

  - `ended_at: string or null`

    RFC 3339 datetime string representing the time at which processing for the Message Batch ended. Specified only once processing ends.

    Processing ends when every request in a Message Batch has either succeeded, errored, canceled, or expired.

    format: date-time

  - `expires_at: string`

    RFC 3339 datetime string representing the time at which the Message Batch will expire and end processing, which is 24 hours after creation.

    format: date-time

  - `processing_status: "in_progress" or "canceling" or "ended"`

    Processing status of the Message Batch.

    - `"in_progress"`

    - `"canceling"`

    - `"ended"`

  - `request_counts: MessageBatchRequestCounts`

    Tallies requests within the Message Batch, categorized by their status.

    Requests start as `processing` and move to one of the other statuses only once processing of the entire batch ends. The sum of all values always matches the total number of requests in the batch.

    - `canceled: number`

      Number of requests in the Message Batch that have been canceled.

      This is zero until processing of the entire Message Batch has ended.

      default: 0

    - `errored: number`

      Number of requests in the Message Batch that encountered an error.

      This is zero until processing of the entire Message Batch has ended.

      default: 0

    - `expired: number`

      Number of requests in the Message Batch that have expired.

      This is zero until processing of the entire Message Batch has ended.

      default: 0

    - `processing: number`

      Number of requests in the Message Batch that are processing.

      default: 0

    - `succeeded: number`

      Number of requests in the Message Batch that have completed successfully.

      This is zero until processing of the entire Message Batch has ended.

      default: 0

  - `results_url: string or null`

    URL to a `.jsonl` file containing the results of the Message Batch requests. Specified only once processing ends.

    Results in the file are not guaranteed to be in the same order as requests. Use the `custom_id` field to match results to requests.

- `first_id: string or null`

  First ID in the `data` list. Can be used as the `before_id` for the previous page.

- `has_more: boolean`

  Indicates if there are more results in the requested page direction.

- `last_id: string or null`

  Last ID in the `data` list. Can be used as the `after_id` for the next page.

#### Errors

Any method can also return the general [HTTP errors](https://platform.claude.com/docs/en/api/errors?sdk=http).

Each code below is the value of `error.details.error_code` in the response body.

- `claude_code_key_creator_not_member` (HTTP status 400)

  The API key belongs to the Claude Code workspace, and the user who created it is no longer a member of the organization or of that workspace.

- `organization_on_hold` (HTTP status 400)

  Anthropic has disabled the organization for trust and safety reasons. An organization disabled for any other reason, such as billing, does not get this code. `appeal_url`, when present, is where the organization can appeal.

#### Example

```bash
curl https://api.anthropic.com/v1/messages/batches \
    -H 'anthropic-version: 2026-10-21' \
    -H "Authorization: Bearer $ANTHROPIC_API_KEY"
```

##### Response (200)

```json
{
  "data": [
    {
      "id": "msgbatch_013Zva2CMHLNnXjNJJKqJ2EF",
      "archived_at": "2024-08-20T18:37:24.100435Z",
      "cancel_initiated_at": "2024-08-20T18:37:24.100435Z",
      "created_at": "2024-08-20T18:37:24.100435Z",
      "ended_at": "2024-08-20T18:37:24.100435Z",
      "expires_at": "2024-08-20T18:37:24.100435Z",
      "processing_status": "in_progress",
      "request_counts": {
        "canceled": 10,
        "errored": 30,
        "expired": 10,
        "processing": 100,
        "succeeded": 50
      },
      "results_url": "https://api.anthropic.com/v1/messages/batches/msgbatch_013Zva2CMHLNnXjNJJKqJ2EF/results",
      "type": "message_batch"
    }
  ],
  "first_id": "first_id",
  "has_more": true,
  "last_id": "last_id"
}
```

#### Example (Claude Platform on AWS)

```bash
curl https://aws-external-anthropic.$AWS_REGION.api.aws/v1/messages/batches \
    -H 'anthropic-version: 2026-10-21' \
    --aws-sigv4 "aws:amz:$AWS_REGION:aws-external-anthropic" \
    --user "$AWS_ACCESS_KEY_ID:$AWS_SECRET_ACCESS_KEY" \
    -H "x-amz-security-token: $AWS_SESSION_TOKEN" \
    -H "anthropic-workspace-id: $ANTHROPIC_AWS_WORKSPACE_ID"
```

#### Example (Google Cloud, Anthropic managed)

```bash
curl https://claude.googleapis.com/v1/projects/$ANTHROPIC_GOOGLE_CLOUD_PROJECT/locations/global/workspaces/$ANTHROPIC_GOOGLE_CLOUD_WORKSPACE_ID/invoke/v1/messages/batches \
    -H 'anthropic-version: 2026-10-21' \
    -H "Authorization: Bearer $(gcloud auth application-default print-access-token)"
```

### Cancel a Message Batch

**POST** `/v1/messages/batches/{message_batch_id}/cancel`

Batches may be canceled any time before processing ends. Once cancellation is initiated, the batch enters a `canceling` state, at which time the system may complete any in-progress, non-interruptible requests before finalizing cancellation.

The number of canceled requests is specified in `request_counts`. To determine which requests were canceled, check the individual results within the batch. Note that cancellation may not result in any canceled requests if they were non-interruptible.

Learn more about the Message Batches API in our [user guide](https://platform.claude.com/docs/en/build-with-claude/batch-processing?sdk=http)

#### Path parameters

- `message_batch_id: string`

  ID of the Message Batch.

#### Headers

- `"anthropic-version": optional string`

  The version of the Claude API you want to use.

  Read more about versioning and our version history [here](https://platform.claude.com/docs/en/api/versioning?sdk=http).

- `"anthropic-workspace-id": optional string`

  Optional header to select the Workspace for this request. The value is a Workspace ID (for example, `wrkspc_011CZkZaBF1tNoB5wlCeusgy`).

  Only needed for credentials that can act on more than one Workspace. A credential that belongs to a specific Workspace may omit it; if sent, it must match that Workspace.

#### Returns

- `MessageBatch object`

  - `type: "message_batch"`

    Object type.

    For Message Batches, this is always `"message_batch"`.

    default: message_batch

  - `id: string`

    Unique object identifier.

    The format and length of IDs may change over time.

  - `archived_at: string or null`

    RFC 3339 datetime string representing the time at which the Message Batch was archived and its results became unavailable.

    format: date-time

  - `cancel_initiated_at: string or null`

    RFC 3339 datetime string representing the time at which cancellation was initiated for the Message Batch. Specified only if cancellation was initiated.

    format: date-time

  - `created_at: string`

    RFC 3339 datetime string representing the time at which the Message Batch was created.

    format: date-time

  - `ended_at: string or null`

    RFC 3339 datetime string representing the time at which processing for the Message Batch ended. Specified only once processing ends.

    Processing ends when every request in a Message Batch has either succeeded, errored, canceled, or expired.

    format: date-time

  - `expires_at: string`

    RFC 3339 datetime string representing the time at which the Message Batch will expire and end processing, which is 24 hours after creation.

    format: date-time

  - `processing_status: "in_progress" or "canceling" or "ended"`

    Processing status of the Message Batch.

    - `"in_progress"`

    - `"canceling"`

    - `"ended"`

  - `request_counts: MessageBatchRequestCounts`

    Tallies requests within the Message Batch, categorized by their status.

    Requests start as `processing` and move to one of the other statuses only once processing of the entire batch ends. The sum of all values always matches the total number of requests in the batch.

    - `canceled: number`

      Number of requests in the Message Batch that have been canceled.

      This is zero until processing of the entire Message Batch has ended.

      default: 0

    - `errored: number`

      Number of requests in the Message Batch that encountered an error.

      This is zero until processing of the entire Message Batch has ended.

      default: 0

    - `expired: number`

      Number of requests in the Message Batch that have expired.

      This is zero until processing of the entire Message Batch has ended.

      default: 0

    - `processing: number`

      Number of requests in the Message Batch that are processing.

      default: 0

    - `succeeded: number`

      Number of requests in the Message Batch that have completed successfully.

      This is zero until processing of the entire Message Batch has ended.

      default: 0

  - `results_url: string or null`

    URL to a `.jsonl` file containing the results of the Message Batch requests. Specified only once processing ends.

    Results in the file are not guaranteed to be in the same order as requests. Use the `custom_id` field to match results to requests.

#### Errors

Any method can also return the general [HTTP errors](https://platform.claude.com/docs/en/api/errors?sdk=http).

Each code below is the value of `error.details.error_code` in the response body.

- `claude_code_key_creator_not_member` (HTTP status 400)

  The API key belongs to the Claude Code workspace, and the user who created it is no longer a member of the organization or of that workspace.

- `organization_on_hold` (HTTP status 400)

  Anthropic has disabled the organization for trust and safety reasons. An organization disabled for any other reason, such as billing, does not get this code. `appeal_url`, when present, is where the organization can appeal.

#### Example

```bash
curl https://api.anthropic.com/v1/messages/batches/$MESSAGE_BATCH_ID/cancel \
    -X POST \
    -H 'Content-Length: 0' \
    -H 'anthropic-version: 2026-10-21' \
    -H "Authorization: Bearer $ANTHROPIC_API_KEY"
```

##### Response (200)

```json
{
  "id": "msgbatch_013Zva2CMHLNnXjNJJKqJ2EF",
  "archived_at": "2024-08-20T18:37:24.100435Z",
  "cancel_initiated_at": "2024-08-20T18:37:24.100435Z",
  "created_at": "2024-08-20T18:37:24.100435Z",
  "ended_at": "2024-08-20T18:37:24.100435Z",
  "expires_at": "2024-08-20T18:37:24.100435Z",
  "processing_status": "in_progress",
  "request_counts": {
    "canceled": 10,
    "errored": 30,
    "expired": 10,
    "processing": 100,
    "succeeded": 50
  },
  "results_url": "https://api.anthropic.com/v1/messages/batches/msgbatch_013Zva2CMHLNnXjNJJKqJ2EF/results",
  "type": "message_batch"
}
```

#### Example (Claude Platform on AWS)

```bash
curl https://aws-external-anthropic.$AWS_REGION.api.aws/v1/messages/batches/$MESSAGE_BATCH_ID/cancel \
    -X POST \
    -H 'anthropic-version: 2026-10-21' \
    --aws-sigv4 "aws:amz:$AWS_REGION:aws-external-anthropic" \
    --user "$AWS_ACCESS_KEY_ID:$AWS_SECRET_ACCESS_KEY" \
    -H "x-amz-security-token: $AWS_SESSION_TOKEN" \
    -H "anthropic-workspace-id: $ANTHROPIC_AWS_WORKSPACE_ID"
```

#### Example (Google Cloud, Anthropic managed)

```bash
curl https://claude.googleapis.com/v1/projects/$ANTHROPIC_GOOGLE_CLOUD_PROJECT/locations/global/workspaces/$ANTHROPIC_GOOGLE_CLOUD_WORKSPACE_ID/invoke/v1/messages/batches/$MESSAGE_BATCH_ID/cancel \
    -X POST \
    -H 'Content-Length: 0' \
    -H 'anthropic-version: 2026-10-21' \
    -H "Authorization: Bearer $(gcloud auth application-default print-access-token)"
```

### Delete a Message Batch

**DELETE** `/v1/messages/batches/{message_batch_id}`

Delete a Message Batch.

Message Batches can only be deleted once they've finished processing. If you'd like to delete an in-progress batch, you must first cancel it.

Learn more about the Message Batches API in our [user guide](https://platform.claude.com/docs/en/build-with-claude/batch-processing?sdk=http)

#### Path parameters

- `message_batch_id: string`

  ID of the Message Batch.

#### Headers

- `"anthropic-version": optional string`

  The version of the Claude API you want to use.

  Read more about versioning and our version history [here](https://platform.claude.com/docs/en/api/versioning?sdk=http).

- `"anthropic-workspace-id": optional string`

  Optional header to select the Workspace for this request. The value is a Workspace ID (for example, `wrkspc_011CZkZaBF1tNoB5wlCeusgy`).

  Only needed for credentials that can act on more than one Workspace. A credential that belongs to a specific Workspace may omit it; if sent, it must match that Workspace.

#### Returns

- `DeletedMessageBatch object`

  - `type: "message_batch_deleted"`

    Deleted object type.

    For Message Batches, this is always `"message_batch_deleted"`.

    default: message_batch_deleted

  - `message_batch_id: string`

    ID of the Message Batch.

  - `id: string`

    **Deprecated**: Use `message_batch_id` instead; `id` always has the same value.

    ID of the Message Batch.

#### Errors

Any method can also return the general [HTTP errors](https://platform.claude.com/docs/en/api/errors?sdk=http).

Each code below is the value of `error.details.error_code` in the response body.

- `claude_code_key_creator_not_member` (HTTP status 400)

  The API key belongs to the Claude Code workspace, and the user who created it is no longer a member of the organization or of that workspace.

- `organization_on_hold` (HTTP status 400)

  Anthropic has disabled the organization for trust and safety reasons. An organization disabled for any other reason, such as billing, does not get this code. `appeal_url`, when present, is where the organization can appeal.

#### Example

```bash
curl https://api.anthropic.com/v1/messages/batches/$MESSAGE_BATCH_ID \
    -X DELETE \
    -H 'anthropic-version: 2026-10-21' \
    -H "Authorization: Bearer $ANTHROPIC_API_KEY"
```

##### Response (200)

```json
{
  "id": "msgbatch_013Zva2CMHLNnXjNJJKqJ2EF",
  "message_batch_id": "msgbatch_013Zva2CMHLNnXjNJJKqJ2EF",
  "type": "message_batch_deleted"
}
```

#### Example (Claude Platform on AWS)

```bash
curl https://aws-external-anthropic.$AWS_REGION.api.aws/v1/messages/batches/$MESSAGE_BATCH_ID \
    -X DELETE \
    -H 'anthropic-version: 2026-10-21' \
    --aws-sigv4 "aws:amz:$AWS_REGION:aws-external-anthropic" \
    --user "$AWS_ACCESS_KEY_ID:$AWS_SECRET_ACCESS_KEY" \
    -H "x-amz-security-token: $AWS_SESSION_TOKEN" \
    -H "anthropic-workspace-id: $ANTHROPIC_AWS_WORKSPACE_ID"
```

#### Example (Google Cloud, Anthropic managed)

```bash
curl https://claude.googleapis.com/v1/projects/$ANTHROPIC_GOOGLE_CLOUD_PROJECT/locations/global/workspaces/$ANTHROPIC_GOOGLE_CLOUD_WORKSPACE_ID/invoke/v1/messages/batches/$MESSAGE_BATCH_ID \
    -X DELETE \
    -H 'anthropic-version: 2026-10-21' \
    -H "Authorization: Bearer $(gcloud auth application-default print-access-token)"
```

### Retrieve Message Batch results

**GET** `/v1/messages/batches/{message_batch_id}/results`

Streams the results of a Message Batch as a `.jsonl` file.

Each line in the file is a JSON object containing the result of a single request in the Message Batch. Results are not guaranteed to be in the same order as requests. Use the `custom_id` field to match results to requests.

Learn more about the Message Batches API in our [user guide](https://platform.claude.com/docs/en/build-with-claude/batch-processing?sdk=http)

#### Path parameters

- `message_batch_id: string`

  ID of the Message Batch.

#### Headers

- `"anthropic-version": optional string`

  The version of the Claude API you want to use.

  Read more about versioning and our version history [here](https://platform.claude.com/docs/en/api/versioning?sdk=http).

- `"anthropic-workspace-id": optional string`

  Optional header to select the Workspace for this request. The value is a Workspace ID (for example, `wrkspc_011CZkZaBF1tNoB5wlCeusgy`).

  Only needed for credentials that can act on more than one Workspace. A credential that belongs to a specific Workspace may omit it; if sent, it must match that Workspace.

#### Returns

- `MessageBatchIndividualResponse object`

  This is a single line in the response `.jsonl` file and does not represent the response as a whole.

  - `custom_id: string`

    Developer-provided ID created for each request in a Message Batch. Useful for matching results to requests, as results may be given out of request order.

    Must be unique for each request within the Message Batch.

  - `result: MessageBatchResult`

    Processing result for this request.

    Contains a Message output if processing was successful, an error response if processing failed, or the reason why processing was not attempted, such as cancellation or expiration.

    - `MessageBatchSucceededResult object`

      - `type: "succeeded"`

        default: succeeded

      - `message: Message`

        - `type: "message"`

          Object type.

          For Messages, this is always `"message"`.

          default: message

        - `id: string`

          Unique object identifier.

          The format and length of IDs may change over time.

        - `container: Container or null`

          Information about the container used in this request.

          This will be non-null if a container tool (e.g. code execution) was used.

          - `id: string`

            Identifier for the container used in this request

          - `expires_at: string`

            The time at which the container will expire.

            format: date-time

          - `skills: array of ContainerSkill or null`

            Skills loaded in the container

            - `type: "anthropic" or "custom"`

              Type of skill - either 'anthropic' (built-in) or 'custom' (user-defined)

              - `"anthropic"`

              - `"custom"`

            - `skill_id: string`

              Skill ID

              minLength: 1, maxLength: 64

            - `version: string`

              The resolved version: a skill version ID for custom skills.

              minLength: 1, maxLength: 64

        - `content: array of ContentBlock`

          Content generated by the model.

          This is an array of content blocks, each of which has a `type` that determines its shape.

          Example:

          ```json
          [{"type": "text", "text": "Hi, I'm Claude."}]
          ```

          If the request input `messages` ended with an `assistant` turn, then the response `content` will continue directly from that last turn. You can use this to constrain the model's output.

          For example, if the input `messages` were:

          ```json
          [
            {"role": "user", "content": "What's the Greek name for Sun? (A) Sol (B) Helios (C) Sun"},
            {"role": "assistant", "content": "The best answer is ("}
          ]
          ```

          Then the response `content` might be:

          ```json
          [{"type": "text", "text": "B)"}]
          ```

          - `TextBlock object`

            - `type: "text"`

              default: text

            - `citations: array of TextCitation or null`

              Citations supporting the text block.

              The type of citation returned will depend on the type of document being cited. Citing a PDF results in `page_location`, plain text results in `char_location`, and content document results in `content_block_location`.

              - `CitationCharLocation object`

                - `type: "char_location"`

                  default: char_location

                - `cited_text: string`

                - `document_index: number`

                  minimum: 0

                - `document_title: string or null`

                - `end_char_index: number`

                - `file_id: string or null`

                - `start_char_index: number`

                  minimum: 0

              - `CitationPageLocation object`

                - `type: "page_location"`

                  default: page_location

                - `cited_text: string`

                - `document_index: number`

                  minimum: 0

                - `document_title: string or null`

                - `end_page_number: number`

                - `file_id: string or null`

                - `start_page_number: number`

                  minimum: 1

              - `CitationContentBlockLocation object`

                - `type: "content_block_location"`

                  default: content_block_location

                - `cited_text: string`

                  The full text of the cited block range, concatenated.

                  Always equals the contents of `content[start_block_index:end_block_index]` joined together. The text block is the minimal citable unit; this field is never a substring of a single block. Not counted toward output tokens, and not counted toward input tokens when sent back in subsequent turns.

                - `document_index: number`

                  minimum: 0

                - `document_title: string or null`

                - `end_block_index: number`

                  Exclusive 0-based end index of the cited block range in the source's `content` array.

                  Always greater than `start_block_index`; a single-block citation has `end_block_index = start_block_index + 1`.

                - `file_id: string or null`

                - `start_block_index: number`

                  0-based index of the first cited block in the source's `content` array.

                  minimum: 0

              - `CitationsWebSearchResultLocation object`

                - `type: "web_search_result_location"`

                  default: web_search_result_location

                - `cited_text: string`

                - `encrypted_index: string`

                - `title: string or null`

                  maxLength: 512

                - `url: string`

              - `CitationsSearchResultLocation object`

                - `type: "search_result_location"`

                  default: search_result_location

                - `cited_text: string`

                  The full text of the cited block range, concatenated.

                  Always equals the contents of `content[start_block_index:end_block_index]` joined together. The text block is the minimal citable unit; this field is never a substring of a single block. Not counted toward output tokens, and not counted toward input tokens when sent back in subsequent turns.

                - `end_block_index: number`

                  Exclusive 0-based end index of the cited block range in the source's `content` array.

                  Always greater than `start_block_index`; a single-block citation has `end_block_index = start_block_index + 1`.

                - `search_result_index: number`

                  0-based index of the cited search result among all `search_result` content blocks in the request, in the order they appear across messages and tool results.

                  Counted separately from `document_index`; server-side web search results are not included in this count.

                  minimum: 0

                - `source: string`

                - `start_block_index: number`

                  0-based index of the first cited block in the source's `content` array.

                  minimum: 0

                - `title: string or null`

            - `text: string`

          - `ThinkingBlock object`

            - `type: "thinking"`

              default: thinking

            - `signature: string`

              A value used to verify that this thinking block was generated by Claude when it is passed back to the API.

              This is an opaque field and should not be interpreted or parsed. When passing thinking blocks back to the API (required when using tools with extended thinking), pass them back exactly as received, with this field intact.

              See [extended thinking](https://platform.claude.com/docs/en/build-with-claude/extended-thinking?sdk=http) for details.

            - `thinking: string`

              The text of Claude's thinking process for this block.

          - `RedactedThinkingBlock object`

            - `type: "redacted_thinking"`

              default: redacted_thinking

            - `data: string`

              The contents of this redacted thinking block, returned when portions of the model's thinking were safety-redacted. This field is opaque and encrypted, with no readable content.

              Pass `redacted_thinking` blocks back to the API unchanged when continuing a multi-turn conversation.

              See [extended thinking](https://platform.claude.com/docs/en/build-with-claude/extended-thinking?sdk=http#redacted-thinking-blocks) for details.

          - `ToolUseBlock object`

            - `type: "tool_use"`

              default: tool_use

            - `id: string`

              pattern: ^[a-zA-Z0-9_-]+$

            - `caller: DirectCaller or ServerToolCaller or ServerToolCaller20260120`

              default: {"type":"direct"}

              - `DirectCaller object`

                Tool invocation directly from the model.

                - `type: "direct"`

              - `ServerToolCaller object`

                Tool invocation generated by a server-side tool.

                - `type: "code_execution_20250825"`

                - `tool_id: string`

                  pattern: ^srvtoolu_[a-zA-Z0-9_]+$

              - `ServerToolCaller20260120 object`

                - `type: "code_execution_20260120"`

                - `tool_id: string`

                  pattern: ^srvtoolu_[a-zA-Z0-9_]+$

            - `input: map[unknown]`

            - `name: string`

              minLength: 1

            - `toolset_name: optional string or null`

              For a toolset member tool_use, the toolset family.

              minLength: 1, maxLength: 64, pattern: ^[a-zA-Z0-9_-]+$

          - `ServerToolUseBlock object`

            - `type: "server_tool_use"`

              default: server_tool_use

            - `id: string`

              pattern: ^srvtoolu_[a-zA-Z0-9_]+$

            - `caller: DirectCaller or ServerToolCaller or ServerToolCaller20260120`

              default: {"type":"direct"}

              - `DirectCaller object`

                Tool invocation directly from the model.

              - `ServerToolCaller object`

                Tool invocation generated by a server-side tool.

              - `ServerToolCaller20260120 object`

            - `input: map[unknown]`

            - `name: "web_search" or "web_fetch" or "code_execution" or 4 more`

              - `"web_search"`

              - `"web_fetch"`

              - `"code_execution"`

              - `"bash_code_execution"`

              - `"text_editor_code_execution"`

              - `"tool_search_tool_regex"`

              - `"tool_search_tool_bm25"`

          - `WebSearchToolResultBlock object`

            - `type: "web_search_tool_result"`

              default: web_search_tool_result

            - `caller: DirectCaller or ServerToolCaller or ServerToolCaller20260120`

              default: {"type":"direct"}

              - `DirectCaller object`

                Tool invocation directly from the model.

              - `ServerToolCaller object`

                Tool invocation generated by a server-side tool.

              - `ServerToolCaller20260120 object`

            - `content: WebSearchToolResultBlockContent`

              - `WebSearchToolResultErrorObject object`

                - `type: "web_search_tool_result_error"`

                  default: web_search_tool_result_error

                - `error_code: WebSearchToolResultErrorCode`

                  - `"invalid_tool_input"`

                  - `"unavailable"`

                  - `"max_uses_exceeded"`

                  - `"too_many_requests"`

                  - `"query_too_long"`

                  - `"request_too_large"`

              - `array of WebSearchResultBlock`

                - `type: "web_search_result"`

                  default: web_search_result

                - `encrypted_content: string`

                - `page_age: string or null`

                - `title: string`

                - `url: string`

            - `tool_use_id: string`

              pattern: ^srvtoolu_[a-zA-Z0-9_]+$

          - `WebFetchToolResultBlock object`

            - `type: "web_fetch_tool_result"`

              default: web_fetch_tool_result

            - `caller: DirectCaller or ServerToolCaller or ServerToolCaller20260120`

              default: {"type":"direct"}

              - `DirectCaller object`

                Tool invocation directly from the model.

              - `ServerToolCaller object`

                Tool invocation generated by a server-side tool.

              - `ServerToolCaller20260120 object`

            - `content: WebFetchToolResultErrorBlock or WebFetchBlock`

              - `WebFetchToolResultErrorBlock object`

                - `type: "web_fetch_tool_result_error"`

                  default: web_fetch_tool_result_error

                - `error_code: WebFetchToolResultErrorCode`

                  - `"invalid_tool_input"`

                  - `"url_too_long"`

                  - `"url_not_allowed"`

                  - `"url_not_in_prior_context"`

                  - `"url_not_accessible"`

                  - `"unsupported_content_type"`

                  - `"too_many_requests"`

                  - `"max_uses_exceeded"`

                  - `"unavailable"`

                  - `"content_too_large"`

              - `WebFetchBlock object`

                - `type: "web_fetch_result"`

                  default: web_fetch_result

                - `content: DocumentBlock`

                  - `type: "document"`

                    default: document

                  - `citations: CitationsConfig or null`

                    Citation configuration for the document

                    - `enabled: boolean`

                      default: false

                  - `source: Base64PDFSource or PlainTextSource`

                    - `Base64PDFSource object`

                      - `type: "base64"`

                      - `data: string`

                        format: byte

                      - `media_type: "application/pdf"`

                    - `PlainTextSource object`

                      - `type: "text"`

                      - `data: string`

                      - `media_type: "text/plain"`

                  - `title: string or null`

                    The title of the document

                - `retrieved_at: string or null`

                  ISO 8601 timestamp when the content was retrieved

                - `url: string`

                  Fetched content URL

            - `tool_use_id: string`

              pattern: ^srvtoolu_[a-zA-Z0-9_]+$

          - `CodeExecutionToolResultBlock object`

            - `type: "code_execution_tool_result"`

              default: code_execution_tool_result

            - `content: CodeExecutionToolResultBlockContent`

              - `CodeExecutionToolResultErrorObject object`

                - `type: "code_execution_tool_result_error"`

                  default: code_execution_tool_result_error

                - `error_code: CodeExecutionToolResultErrorCode`

                  - `"invalid_tool_input"`

                  - `"unavailable"`

                  - `"too_many_requests"`

                  - `"execution_time_exceeded"`

              - `CodeExecutionResultBlock object`

                - `type: "code_execution_result"`

                  default: code_execution_result

                - `content: array of CodeExecutionOutputBlock`

                  - `type: "code_execution_output"`

                    default: code_execution_output

                  - `file_id: string`

                - `return_code: number`

                - `stderr: string`

                - `stdout: string`

              - `EncryptedCodeExecutionResultBlock object`

                The output and exit code of Python code that Claude ran with the code execution tool, with standard output in encrypted form.

                The API returns this block in place of `code_execution_result` when the code called the web search tool.

                See the [programmatic tool calling guide](https://platform.claude.com/docs/en/agents-and-tools/tool-use/programmatic-tool-calling?sdk=http) to learn more about programmatic tool calling.

                - `type: "encrypted_code_execution_result"`

                  default: encrypted_code_execution_result

                - `content: array of CodeExecutionOutputBlock`

                  - `type: "code_execution_output"`

                    default: code_execution_output

                  - `file_id: string`

                - `encrypted_stdout: string`

                - `return_code: number`

                - `stderr: string`

            - `tool_use_id: string`

              pattern: ^srvtoolu_[a-zA-Z0-9_]+$

          - `BashCodeExecutionToolResultBlock object`

            - `type: "bash_code_execution_tool_result"`

              default: bash_code_execution_tool_result

            - `content: BashCodeExecutionToolResultErrorObject or BashCodeExecutionResultBlock`

              - `BashCodeExecutionToolResultErrorObject object`

                - `type: "bash_code_execution_tool_result_error"`

                  default: bash_code_execution_tool_result_error

                - `error_code: BashCodeExecutionToolResultErrorCode`

                  - `"invalid_tool_input"`

                  - `"unavailable"`

                  - `"too_many_requests"`

                  - `"execution_time_exceeded"`

                  - `"output_file_too_large"`

              - `BashCodeExecutionResultBlock object`

                - `type: "bash_code_execution_result"`

                  default: bash_code_execution_result

                - `content: array of BashCodeExecutionOutputBlock`

                  - `type: "bash_code_execution_output"`

                    default: bash_code_execution_output

                  - `file_id: string`

                - `return_code: number`

                - `stderr: string`

                - `stdout: string`

            - `tool_use_id: string`

              pattern: ^srvtoolu_[a-zA-Z0-9_]+$

          - `TextEditorCodeExecutionToolResultBlock object`

            - `type: "text_editor_code_execution_tool_result"`

              default: text_editor_code_execution_tool_result

            - `content: TextEditorCodeExecutionToolResultErrorObject or TextEditorCodeExecutionViewResultBlock or TextEditorCodeExecutionCreateResultBlock or TextEditorCodeExecutionStrReplaceResultBlock`

              - `TextEditorCodeExecutionToolResultErrorObject object`

                - `type: "text_editor_code_execution_tool_result_error"`

                  default: text_editor_code_execution_tool_result_error

                - `error_code: TextEditorCodeExecutionToolResultErrorCode`

                  - `"invalid_tool_input"`

                  - `"unavailable"`

                  - `"too_many_requests"`

                  - `"execution_time_exceeded"`

                  - `"file_not_found"`

                - `error_message: string or null`

              - `TextEditorCodeExecutionViewResultBlock object`

                - `type: "text_editor_code_execution_view_result"`

                  default: text_editor_code_execution_view_result

                - `content: string`

                - `file_type: "text" or "image" or "pdf"`

                  - `"text"`

                  - `"image"`

                  - `"pdf"`

                - `num_lines: number or null`

                - `start_line: number or null`

                - `total_lines: number or null`

              - `TextEditorCodeExecutionCreateResultBlock object`

                - `type: "text_editor_code_execution_create_result"`

                  default: text_editor_code_execution_create_result

                - `is_file_update: boolean`

              - `TextEditorCodeExecutionStrReplaceResultBlock object`

                - `type: "text_editor_code_execution_str_replace_result"`

                  default: text_editor_code_execution_str_replace_result

                - `lines: array of string or null`

                - `new_lines: number or null`

                - `new_start: number or null`

                - `old_lines: number or null`

                - `old_start: number or null`

            - `tool_use_id: string`

              pattern: ^srvtoolu_[a-zA-Z0-9_]+$

          - `ToolSearchToolResultBlock object`

            - `type: "tool_search_tool_result"`

              default: tool_search_tool_result

            - `content: ToolSearchToolResultErrorObject or ToolSearchToolSearchResultBlock`

              - `ToolSearchToolResultErrorObject object`

                - `type: "tool_search_tool_result_error"`

                  default: tool_search_tool_result_error

                - `error_code: ToolSearchToolResultErrorCode`

                  - `"invalid_tool_input"`

                  - `"unavailable"`

                  - `"too_many_requests"`

                  - `"execution_time_exceeded"`

                - `error_message: string or null`

              - `ToolSearchToolSearchResultBlock object`

                - `type: "tool_search_tool_search_result"`

                  default: tool_search_tool_search_result

                - `tool_references: array of ToolReferenceBlock`

                  - `type: "tool_reference"`

                    default: tool_reference

                  - `tool_name: string`

                    minLength: 1, maxLength: 256, pattern: ^[a-zA-Z0-9_-]{1,256}$

            - `tool_use_id: string`

              pattern: ^srvtoolu_[a-zA-Z0-9_]+$

          - `ContainerUploadBlock object`

            Response model for a file uploaded to the container.

            - `type: "container_upload"`

              default: container_upload

            - `file_id: string`

        - `diagnostics: Diagnostics or null`

          Request-level diagnostics. `null` when the request did not supply `diagnostics`, or when it did and no prompt-cache divergence was detected.

          - `cache_miss_reason: CacheMissReason or null`

            Explains why the prompt cache could not fully reuse the prefix from the request identified by `diagnostics.previous_message_id`. `null` means diagnosis is still pending — the response was serialized before the background comparison completed.

            - `CacheMissModelChanged object`

              A `cache_miss_reason` for a request whose `model` or `speed` differs from the previous request's.

              See the [cache diagnostics guide](https://platform.claude.com/docs/en/build-with-claude/cache-diagnostics?sdk=http#cache-miss-reason-types) to learn what to change for each reason.

              - `type: "model_changed"`

                default: model_changed

              - `cache_missed_input_tokens: number`

                Approximate number of input tokens that would have been read from cache had the prefix matched the previous request.

            - `CacheMissSystemChanged object`

              A `cache_miss_reason` for a request whose `system` differs from the previous request's.

              See the [cache diagnostics guide](https://platform.claude.com/docs/en/build-with-claude/cache-diagnostics?sdk=http#cache-miss-reason-types) to learn what to change for each reason.

              - `type: "system_changed"`

                default: system_changed

              - `cache_missed_input_tokens: number`

                Approximate number of input tokens that would have been read from cache had the prefix matched the previous request.

            - `CacheMissToolsChanged object`

              A `cache_miss_reason` for a request whose `tools` differ from the previous request's, for example because tools were added, removed, or reordered.

              See the [cache diagnostics guide](https://platform.claude.com/docs/en/build-with-claude/cache-diagnostics?sdk=http#cache-miss-reason-types) to learn what to change for each reason.

              - `type: "tools_changed"`

                default: tools_changed

              - `cache_missed_input_tokens: number`

                Approximate number of input tokens that would have been read from cache had the prefix matched the previous request.

            - `CacheMissMessagesChanged object`

              A `cache_miss_reason` for a request whose `messages` differ from the previous request's in an earlier entry, instead of only having entries appended. The `model`, `system`, and `tools` match.

              See the [cache diagnostics guide](https://platform.claude.com/docs/en/build-with-claude/cache-diagnostics?sdk=http#cache-miss-reason-types) to learn what to change for each reason.

              - `type: "messages_changed"`

                default: messages_changed

              - `cache_missed_input_tokens: number`

                Approximate number of input tokens that would have been read from cache had the prefix matched the previous request.

            - `CacheMissPreviousMessageNotFound object`

              A `cache_miss_reason` for when the API doesn't have a stored record of the request that `diagnostics.previous_message_id` references.

              This doesn't mean that this request changed.

              See the [cache diagnostics guide](https://platform.claude.com/docs/en/build-with-claude/cache-diagnostics?sdk=http#cache-miss-reason-types) to learn what to change for each reason.

              - `type: "previous_message_not_found"`

                default: previous_message_not_found

            - `CacheMissUnavailable object`

              A `cache_miss_reason` for when the API can't give a diagnosis. The request itself was processed normally.

              This includes a request whose `model`, `system`, and `tools` match the previous request's but whose other prompt-affecting parameters, such as `thinking` or `tool_choice`, differ.

              See the [cache diagnostics guide](https://platform.claude.com/docs/en/build-with-claude/cache-diagnostics?sdk=http#cache-miss-reason-types) to learn what to change for each reason.

              - `type: "unavailable"`

                default: unavailable

        - `model: Model`

          The model that will complete your prompt.

          See [models](https://docs.anthropic.com/en/docs/models-overview) for additional details and options.

          - `"claude-opus-5-6"`

            Powerful intelligence for coding, knowledge work, and long-running agents

          - `"claude-sonnet-5-6"`

            Efficient model for coding and agents

          - `"claude-fable-5-2"`

            Built for the most ambitious work in coding, enterprise workflows, and the sciences

          - `"claude-mythos-5-2"`

            Built for the most demanding cybersecurity and life sciences research, available through verification programs

          - `"claude-haiku-5-5"`

            Fastest model for high-volume, real-time tasks

          - `"claude-sonnet-5-5"`

            Efficient model for coding and agents

          - `"claude-fable-5-1"`

            Frontier intelligence for ambitious tasks across coding, scientific discovery, and enterprise workflows

          - `"claude-opus-5-5"`

            Powerful intelligence for coding, knowledge work, and long-running agents

          - `"claude-mythos-5-1"`

            Our most capable model for cybersecurity and biology research, available through trusted access programs

          - `"claude-sonnet-5"`

            Efficient model for coding and agents

          - `"claude-fable-5"`

            Next generation of intelligence for the hardest knowledge work and coding problems

          - `"claude-mythos-5"`

            Most capable model for cybersecurity and biology research

          - `"claude-opus-5"`

            Powerful intelligence for long-running agents and coding

          - `"claude-opus-4-8"`

            Powerful intelligence for long-running agents and coding

          - `"claude-opus-4-7"`

            Powerful intelligence for long-running agents and coding

          - `"claude-opus-4-6"`

            Powerful intelligence for long-running agents and coding

          - `"claude-sonnet-4-6"`

            Best combination of speed and intelligence

          - `"claude-haiku-4-5"`

          - `"claude-haiku-4-5-20251001"`

          - `"claude-opus-4-5"`

            **Deprecated**: Will reach end-of-life on January 22, 2027. Please migrate to claude-opus-5-5. Visit https://docs.anthropic.com/en/docs/resources/model-deprecations for more information.

            Powerful intelligence for long-running agents and coding

          - `"claude-opus-4-5-20251101"`

            **Deprecated**: Will reach end-of-life on January 22, 2027. Please migrate to claude-opus-5-5. Visit https://docs.anthropic.com/en/docs/resources/model-deprecations for more information.

            Powerful intelligence for long-running agents and coding

          - `string`

        - `role: "assistant"`

          Conversational role of the generated message.

          This will always be `"assistant"`.

          default: assistant

        - `stop_details: RefusalStopDetails or null`

          Structured information about why model output stopped.

          This is `null` when the `stop_reason` has no additional detail to report.

          - `type: "refusal"`

            default: refusal

          - `category: "cyber" or "bio" or "frontier_llm" or 3 more or null`

            The policy category that triggered the refusal.

            `null` when the refusal doesn't map to a named category.

            - `"cyber"`

              The request could enable cyber harm, such as malware or exploit development. Benign cybersecurity work can also trigger this category.

            - `"bio"`

              The request could enable biological harm, such as dangerous lab methods. Beneficial life sciences work can also trigger this category.

            - `"frontier_llm"`

              The request may involve work that could speed up frontier AI development. Adjacent AI research work can also trigger this category.

            - `"reasoning_extraction"`

              The request asks the model to reproduce its internal reasoning in the response text. To get reasoning in a structured form instead, use [adaptive thinking](https://platform.claude.com/docs/en/build-with-claude/adaptive-thinking?sdk=http).

            - `"general_harms"`

              The request could be related to an area that was determined as harmful. Benign work might sometimes trigger this category.

            - `"cryptanalysis"`

              The request could help with research aimed at breaking widely used cryptography deployed in real-world systems, including legacy or deprecated schemes, or at solving the math problems that this cryptography relies on. Benign math and cybersecurity work can also trigger this category.

          - `explanation: string or null`

            Human-readable explanation of the refusal.

            This text is not guaranteed to be stable. `null` when no explanation is available for the category.

        - `stop_reason: StopReason or null`

          The reason the response stopped.

          Possible values:

          * `"end_turn"`: The model reached a natural stopping point.
          * `"max_tokens"`: The response reached your `max_tokens` limit or the model's maximum.
          * `"stop_sequence"`: The model generated one of your `stop_sequences`.
          * `"tool_use"`: The model called one or more tools.
          * `"pause_turn"`: The API paused a long-running turn. To continue, send the response back as-is in another request.
          * `"refusal"`: Streaming classifiers intervened to handle a possible policy violation.
          * `"model_context_window_exceeded"`: The model reached its context window limit.
          * `"schema_enforcement_failed"`: The model's output didn't match the schema of your output format or strict tool. Discard the response, and don't run its tool calls.

          This value is null only in the `message_start` event of a streaming response.

          - `"end_turn"`

          - `"max_tokens"`

          - `"stop_sequence"`

          - `"tool_use"`

          - `"pause_turn"`

          - `"refusal"`

          - `"model_context_window_exceeded"`

          - `"schema_enforcement_failed"`

        - `stop_sequence: string or null`

          Which custom stop sequence was generated, if any.

          This value will be a non-null string if one of your custom stop sequences was generated.

        - `usage: Usage`

          Billing and rate-limit usage.

          Anthropic's API bills and rate-limits by token counts, as tokens represent the underlying cost to our systems.

          Under the hood, the API transforms requests into a format suitable for the model. The model's output then goes through a parsing stage before becoming an API response. As a result, the token counts in `usage` will not match one-to-one with the exact visible content of an API request or response.

          For example, `output_tokens` will be non-zero, even for an empty string response from Claude.

          Total input tokens in a request is the summation of `input_tokens`, `cache_creation_input_tokens`, and `cache_read_input_tokens`.

          - `cache_creation: CacheCreation or null`

            Breakdown of cached tokens by TTL

            - `ephemeral_1h_input_tokens: number`

              The number of input tokens used to create the 1 hour cache entry.

              default: 0, minimum: 0

            - `ephemeral_5m_input_tokens: number`

              The number of input tokens used to create the 5 minute cache entry.

              default: 0, minimum: 0

          - `cache_creation_input_tokens: number or null`

            The number of input tokens used to create the cache entry.

            minimum: 0

          - `cache_read_input_tokens: number or null`

            The number of input tokens read from the cache.

            minimum: 0

          - `inference_geo: string or null`

            The geographic region where inference was performed for this request.

          - `input_tokens: number`

            The number of input tokens which were used.

            minimum: 0

          - `output_tokens: number`

            The number of output tokens which were used.

            minimum: 0

          - `output_tokens_details: OutputTokensDetails or null`

            Breakdown of output tokens by category.

            `output_tokens` remains the inclusive, authoritative total used for billing.
            This object provides a read-only decomposition for observability — for example,
            how many of the billed output tokens were spent on internal reasoning that may
            have been summarized before being returned to you.

            - `thinking_tokens: number`

              Number of output tokens the model generated as internal reasoning, including
              the thinking-block delimiter tokens.

              Reflects the raw reasoning the model produced, not the (possibly shorter)
              summarized thinking text returned in the response body. It may differ from the model's exact
              generation count by a small number of tokens. Always ≤ `output_tokens`;
              `output_tokens - thinking_tokens` approximates the non-reasoning output.

              default: 0, minimum: 0

          - `server_tool_use: ServerToolUsage or null`

            The number of server tool requests.

            - `web_fetch_requests: number`

              The number of web fetch tool requests.

              default: 0, minimum: 0

            - `web_search_requests: number`

              The number of web search tool requests.

              default: 0, minimum: 0

          - `service_tier: "standard" or "priority" or "batch" or null`

            If the request used the priority, standard, or batch tier.

            - `"standard"`

            - `"priority"`

            - `"batch"`

          - `speed: "standard" or "fast" or null`

            The inference speed mode used for this request.

            - `"standard"`

            - `"fast"`

    - `MessageBatchErroredResult object`

      - `type: "errored"`

        default: errored

      - `error: ErrorResponse`

        - `type: "error"`

          default: error

        - `error: ErrorObject`

          - `InvalidRequestErrorObject object`

            - `type: "invalid_request_error"`

              The broad category of the error.

              default: invalid_request_error

            - `message: string`

              A human-readable explanation of the error. Its wording can change, so don't match on it.

              default: Invalid request

          - `AuthenticationErrorObject object`

            - `type: "authentication_error"`

              The broad category of the error.

              default: authentication_error

            - `message: string`

              A human-readable explanation of the error. Its wording can change, so don't match on it.

              default: Authentication error

          - `BillingErrorObject object`

            - `type: "billing_error"`

              The broad category of the error.

              default: billing_error

            - `message: string`

              A human-readable explanation of the error. Its wording can change, so don't match on it.

              default: Billing error

          - `PermissionErrorObject object`

            - `type: "permission_error"`

              The broad category of the error.

              default: permission_error

            - `message: string`

              A human-readable explanation of the error. Its wording can change, so don't match on it.

              default: Permission denied

          - `NotFoundErrorObject object`

            - `type: "not_found_error"`

              The broad category of the error.

              default: not_found_error

            - `message: string`

              A human-readable explanation of the error. Its wording can change, so don't match on it.

              default: Not found

          - `RateLimitErrorObject object`

            - `type: "rate_limit_error"`

              The broad category of the error.

              default: rate_limit_error

            - `message: string`

              A human-readable explanation of the error. Its wording can change, so don't match on it.

              default: Rate limited

          - `GatewayTimeoutErrorObject object`

            - `type: "timeout_error"`

              The broad category of the error.

              default: timeout_error

            - `message: string`

              A human-readable explanation of the error. Its wording can change, so don't match on it.

              default: Request timeout

          - `APIErrorObject object`

            - `type: "api_error"`

              The broad category of the error.

              default: api_error

            - `message: string`

              A human-readable explanation of the error. Its wording can change, so don't match on it.

              default: Internal server error

          - `OverloadedErrorObject object`

            - `type: "overloaded_error"`

              The broad category of the error.

              default: overloaded_error

            - `message: string`

              A human-readable explanation of the error. Its wording can change, so don't match on it.

              default: Overloaded

        - `request_id: string or null`

    - `MessageBatchCanceledResult object`

      - `type: "canceled"`

        default: canceled

    - `MessageBatchExpiredResult object`

      - `type: "expired"`

        default: expired

#### Errors

Any method can also return the general [HTTP errors](https://platform.claude.com/docs/en/api/errors?sdk=http).

Each code below is the value of `error.details.error_code` in the response body.

- `claude_code_key_creator_not_member` (HTTP status 400)

  The API key belongs to the Claude Code workspace, and the user who created it is no longer a member of the organization or of that workspace.

- `cmek_key_disabled` (HTTP status 400)

  The workspace's customer-managed encryption key is disabled or revoked. Re-enable the key, then retry.

- `organization_on_hold` (HTTP status 400)

  Anthropic has disabled the organization for trust and safety reasons. An organization disabled for any other reason, such as billing, does not get this code. `appeal_url`, when present, is where the organization can appeal.

#### Example

```bash
curl https://api.anthropic.com/v1/messages/batches/$MESSAGE_BATCH_ID/results \
    -H 'anthropic-version: 2026-10-21' \
    -H "Authorization: Bearer $ANTHROPIC_API_KEY"
```

#### Example (Claude Platform on AWS)

```bash
curl https://aws-external-anthropic.$AWS_REGION.api.aws/v1/messages/batches/$MESSAGE_BATCH_ID/results \
    -H 'anthropic-version: 2026-10-21' \
    --aws-sigv4 "aws:amz:$AWS_REGION:aws-external-anthropic" \
    --user "$AWS_ACCESS_KEY_ID:$AWS_SECRET_ACCESS_KEY" \
    -H "x-amz-security-token: $AWS_SESSION_TOKEN" \
    -H "anthropic-workspace-id: $ANTHROPIC_AWS_WORKSPACE_ID"
```

#### Example (Google Cloud, Anthropic managed)

```bash
curl https://claude.googleapis.com/v1/projects/$ANTHROPIC_GOOGLE_CLOUD_PROJECT/locations/global/workspaces/$ANTHROPIC_GOOGLE_CLOUD_WORKSPACE_ID/invoke/v1/messages/batches/$MESSAGE_BATCH_ID/results \
    -H 'anthropic-version: 2026-10-21' \
    -H "Authorization: Bearer $(gcloud auth application-default print-access-token)"
```