---
title: Models
url: https://platform.claude.com/docs/en/api/models
---

# Models

## List Models

**GET** `/v1/models`

List available models.

The Models API response can be used to determine which models are available for use in the API. More recently released models are listed first.

### Query parameters

- `after_id: optional string`

  ID of the object to use as a cursor for pagination. When provided, returns the page of results immediately after this object.

- `before_id: optional string`

  ID of the object to use as a cursor for pagination. When provided, returns the page of results immediately before this object.

- `"lifecycle[]": optional array of "active" or "deprecated" or "retired"`

  Filter the list to models in any of the given lifecycle stages (`active`, `deprecated`, or `retired`). Up to 3 values. When omitted, the list contains the `active` and `deprecated` models; `retired` models appear only when `retired` is requested explicitly.

  maxItems: 3

  - `"active"`

  - `"deprecated"`

  - `"retired"`

- `limit: optional number`

  Number of items to return per page.

  Defaults to `20`. Ranges from `1` to `1000`.

  default: 20, minimum: 1, maximum: 1000

### Headers

- `"anthropic-version": optional string`

  The version of the Claude API you want to use.

  Read more about versioning and our version history [here](https://platform.claude.com/docs/en/api/versioning?sdk=http).

- `"anthropic-workspace-id": optional string`

  Optional header to select the Workspace for this request. The value is a Workspace ID (for example, `wrkspc_011CZkZaBF1tNoB5wlCeusgy`).

  Only needed for credentials that can act on more than one Workspace. A credential that belongs to a specific Workspace may omit it; if sent, it must match that Workspace.

### Returns

- `data: array of ModelInfo`

  - `type: "model"`

    Object type.

    For Models, this is always `"model"`.

    default: model

  - `id: string`

    Unique model identifier.

  - `capabilities: ModelCapabilities or null`

    Object mapping capability names to their support details. Keys are always present for all known capabilities.

    - `async_tools: CapabilitySupport`

      Whether the model accepts async tools: the `wait_20261101` tool, a `tool_result` whose `status` is `running`, and later results for the same tool call. When `supported` is false, a request that uses any of them gets a 400 from this model.

      - `supported: boolean`

        Whether this capability is supported by the model.

    - `batch: CapabilitySupport`

      Whether the model supports the Batch API.

    - `citations: CapabilitySupport`

      Whether the model supports citation generation.

    - `code_execution: CapabilitySupport`

      Whether code that the model runs in the code execution tool can call the request's other tools, as in programmatic tool calling and dynamic filtering for web search and web fetch. Support for the code execution tool itself is in `server_tools.code_execution`.

    - `context_management: ContextManagementCapability`

      Context management support and available strategies.

      - `clear_thinking_20251015: CapabilitySupport or null`

        Whether the clear_thinking_20251015 strategy is supported.

      - `clear_tool_uses_20250919: CapabilitySupport or null`

        Whether the clear_tool_uses_20250919 strategy is supported.

      - `compact_20260112: CapabilitySupport or null`

        Whether the compact_20260112 strategy is supported.

      - `supported: boolean`

        Whether this capability is supported by the model.

    - `effort: EffortCapability`

      Effort (reasoning_effort) support and available levels.

      - `high: CapabilitySupport`

        Whether the model supports high effort level.

      - `low: CapabilitySupport`

        Whether the model supports low effort level.

      - `max: CapabilitySupport`

        Whether the model supports max effort level.

      - `medium: CapabilitySupport`

        Whether the model supports medium effort level.

      - `supported: boolean`

        Whether this capability is supported by the model.

      - `xhigh: CapabilitySupport or null`

        Whether the model supports xhigh effort level.

    - `image_input: CapabilitySupport`

      Whether the model accepts image content blocks.

    - `pdf_input: CapabilitySupport`

      Whether the model accepts PDF content blocks.

    - `server_tools: ServerToolsCapability`

      Whether this model supports the web search and code execution server tools. `supported` is true when the model supports at least one of the tools. A supported tool can still be rejected for your organization, for example when an admin has turned web search off.

      - `code_execution: CapabilitySupport`

        Whether the model supports the code execution tool: true when the model supports at least one version of the tool, not necessarily every version.

      - `supported: boolean`

        Whether this capability is supported by the model.

      - `web_search: CapabilitySupport`

        Whether the model supports the web search tool: true when the model supports at least one version of the tool, not necessarily every version.

    - `structured_outputs: CapabilitySupport`

      Whether the model supports structured output / JSON mode / strict tool schemas.

    - `thinking: ThinkingCapability`

      Thinking capability and supported type configurations.

      - `supported: boolean`

        Whether this capability is supported by the model.

      - `types: ThinkingTypes`

        Supported thinking type configurations.

        - `adaptive: CapabilitySupport`

          Whether the model accepts thinking with type 'adaptive' (the model decides whether and how much to think).

        - `between_tools: CapabilitySupport`

          Whether the model accepts thinking with type 'between_tools' (thinking turned off, and any short progress updates the model writes between tool calls come back as thinking blocks). False exactly when a request that sends it gets a 400 from this model. A request that sends 'between_tools' can still be rejected for another reason, such as an effort level the model does not allow with thinking off.

        - `disabled: CapabilitySupport`

          Whether the model accepts thinking with type 'disabled' (thinking turned off). False exactly when a request that sends it gets a 400 from this model. True on a model that does not support thinking. A request that sends 'disabled' can still be rejected for another reason, such as an effort level the model does not allow with thinking off.

        - `enabled: CapabilitySupport`

          Whether the model accepts thinking with type 'enabled' (extended thinking with a caller-set `budget_tokens`).

  - `created_at: string`

    RFC 3339 datetime string representing the time at which the model was released. May be set to an epoch value if the release date is unknown.

    format: date-time

  - `deprecated_at: string or null`

    RFC 3339 datetime string representing the time of the model's most recent deprecation. Populated for `deprecated` and `retired` models; `null` while the model is `active`.

    format: date-time

  - `display_name: string`

    A human-readable name for the model.

  - `lifecycle: "active" or "deprecated" or "retired"`

    The model's current lifecycle stage.

    - `active`: The model is available for use, open to new adopters, and not scheduled for retirement.
    - `deprecated`: The model remains callable for organizations with existing access, but is headed for retirement and closed to new adopters.
    - `retired`: The model is no longer available for use; inference requests naming it fail. It remains in the catalogue as the historical record of its retirement.

    default: active

    - `"active"`

    - `"deprecated"`

    - `"retired"`

  - `line: ModelLine or null`

    The model line this model belongs to, such as `opus` for both Claude Opus 4.5 and Claude Opus 4.6. More lines may be added. `null` when the model belongs to no line; do not infer a line from the `id`.

    - `"haiku"`

    - `"sonnet"`

    - `"opus"`

    - `"fable"`

    - `"mythos"`

  - `max_input_tokens: number or null`

    Maximum input context window size in tokens for this model.

  - `max_tokens: number or null`

    Maximum value for the `max_tokens` parameter when using this model.

  - `retires_at: string or null`

    RFC 3339 datetime string representing the model's currently scheduled retirement date. The schedule can be revised until retirement occurs; `null` while the model is `active` or while no retirement is scheduled. A past date on a `deprecated` model means retirement is overdue, not that it has occurred: `lifecycle` is the retirement signal.

    format: date-time

- `first_id: string or null`

  First ID in the `data` list. Can be used as the `before_id` for the previous page.

- `has_more: boolean`

  Indicates if there are more results in the requested page direction.

- `last_id: string or null`

  Last ID in the `data` list. Can be used as the `after_id` for the next page.

### Errors

Any method can also return the general [HTTP errors](https://platform.claude.com/docs/en/api/errors?sdk=http).

Each code below is the value of `error.details.error_code` in the response body.

- `claude_code_key_creator_not_member` (HTTP status 400)

  The API key belongs to the Claude Code workspace, and the user who created it is no longer a member of the organization or of that workspace.

- `organization_on_hold` (HTTP status 400)

  Anthropic has disabled the organization for trust and safety reasons. An organization disabled for any other reason, such as billing, does not get this code. `appeal_url`, when present, is where the organization can appeal.

### Example

```bash
curl https://api.anthropic.com/v1/models \
    -H 'anthropic-version: 2026-10-21' \
    -H "Authorization: Bearer $ANTHROPIC_API_KEY"
```

#### Response (200)

```json
{
  "data": [
    {
      "id": "claude-opus-5-5",
      "capabilities": {
        "async_tools": {
          "supported": true
        },
        "batch": {
          "supported": true
        },
        "citations": {
          "supported": true
        },
        "code_execution": {
          "supported": true
        },
        "context_management": {
          "clear_thinking_20251015": {
            "supported": true
          },
          "clear_tool_uses_20250919": {
            "supported": true
          },
          "compact_20260112": {
            "supported": true
          },
          "supported": true
        },
        "effort": {
          "high": {
            "supported": true
          },
          "low": {
            "supported": true
          },
          "max": {
            "supported": true
          },
          "medium": {
            "supported": true
          },
          "supported": true,
          "xhigh": {
            "supported": true
          }
        },
        "image_input": {
          "supported": true
        },
        "pdf_input": {
          "supported": true
        },
        "server_tools": {
          "code_execution": {
            "supported": true
          },
          "supported": true,
          "web_search": {
            "supported": true
          }
        },
        "structured_outputs": {
          "supported": true
        },
        "thinking": {
          "supported": true,
          "types": {
            "adaptive": {
              "supported": true
            },
            "between_tools": {
              "supported": true
            },
            "disabled": {
              "supported": true
            },
            "enabled": {
              "supported": true
            }
          }
        }
      },
      "created_at": "2026-09-21T00:00:00Z",
      "deprecated_at": "2019-12-27T18:11:19.117Z",
      "display_name": "Claude Opus 5.5",
      "lifecycle": "active",
      "line": "opus",
      "max_input_tokens": 0,
      "max_tokens": 0,
      "retires_at": "2019-12-27T18:11:19.117Z",
      "type": "model"
    }
  ],
  "first_id": "first_id",
  "has_more": true,
  "last_id": "last_id"
}
```

### Example (Claude Platform on AWS)

```bash
curl https://aws-external-anthropic.$AWS_REGION.api.aws/v1/models \
    -H 'anthropic-version: 2026-10-21' \
    --aws-sigv4 "aws:amz:$AWS_REGION:aws-external-anthropic" \
    --user "$AWS_ACCESS_KEY_ID:$AWS_SECRET_ACCESS_KEY" \
    -H "x-amz-security-token: $AWS_SESSION_TOKEN" \
    -H "anthropic-workspace-id: $ANTHROPIC_AWS_WORKSPACE_ID"
```

### Example (Google Cloud, Anthropic managed)

```bash
curl https://claude.googleapis.com/v1/projects/$ANTHROPIC_GOOGLE_CLOUD_PROJECT/locations/global/workspaces/$ANTHROPIC_GOOGLE_CLOUD_WORKSPACE_ID/invoke/v1/models \
    -H 'anthropic-version: 2026-10-21' \
    -H "Authorization: Bearer $(gcloud auth application-default print-access-token)"
```

## Get a Model

**GET** `/v1/models/{model_id}`

Get a specific model.

The Models API response can be used to determine information about a specific model or resolve a model alias to a model ID.

### Path parameters

- `model_id: string`

  Model identifier or alias.

### Headers

- `"anthropic-version": optional string`

  The version of the Claude API you want to use.

  Read more about versioning and our version history [here](https://platform.claude.com/docs/en/api/versioning?sdk=http).

- `"anthropic-workspace-id": optional string`

  Optional header to select the Workspace for this request. The value is a Workspace ID (for example, `wrkspc_011CZkZaBF1tNoB5wlCeusgy`).

  Only needed for credentials that can act on more than one Workspace. A credential that belongs to a specific Workspace may omit it; if sent, it must match that Workspace.

### Returns

- `ModelInfo object`

  - `type: "model"`

    Object type.

    For Models, this is always `"model"`.

    default: model

  - `id: string`

    Unique model identifier.

  - `capabilities: ModelCapabilities or null`

    Object mapping capability names to their support details. Keys are always present for all known capabilities.

    - `async_tools: CapabilitySupport`

      Whether the model accepts async tools: the `wait_20261101` tool, a `tool_result` whose `status` is `running`, and later results for the same tool call. When `supported` is false, a request that uses any of them gets a 400 from this model.

      - `supported: boolean`

        Whether this capability is supported by the model.

    - `batch: CapabilitySupport`

      Whether the model supports the Batch API.

    - `citations: CapabilitySupport`

      Whether the model supports citation generation.

    - `code_execution: CapabilitySupport`

      Whether code that the model runs in the code execution tool can call the request's other tools, as in programmatic tool calling and dynamic filtering for web search and web fetch. Support for the code execution tool itself is in `server_tools.code_execution`.

    - `context_management: ContextManagementCapability`

      Context management support and available strategies.

      - `clear_thinking_20251015: CapabilitySupport or null`

        Whether the clear_thinking_20251015 strategy is supported.

      - `clear_tool_uses_20250919: CapabilitySupport or null`

        Whether the clear_tool_uses_20250919 strategy is supported.

      - `compact_20260112: CapabilitySupport or null`

        Whether the compact_20260112 strategy is supported.

      - `supported: boolean`

        Whether this capability is supported by the model.

    - `effort: EffortCapability`

      Effort (reasoning_effort) support and available levels.

      - `high: CapabilitySupport`

        Whether the model supports high effort level.

      - `low: CapabilitySupport`

        Whether the model supports low effort level.

      - `max: CapabilitySupport`

        Whether the model supports max effort level.

      - `medium: CapabilitySupport`

        Whether the model supports medium effort level.

      - `supported: boolean`

        Whether this capability is supported by the model.

      - `xhigh: CapabilitySupport or null`

        Whether the model supports xhigh effort level.

    - `image_input: CapabilitySupport`

      Whether the model accepts image content blocks.

    - `pdf_input: CapabilitySupport`

      Whether the model accepts PDF content blocks.

    - `server_tools: ServerToolsCapability`

      Whether this model supports the web search and code execution server tools. `supported` is true when the model supports at least one of the tools. A supported tool can still be rejected for your organization, for example when an admin has turned web search off.

      - `code_execution: CapabilitySupport`

        Whether the model supports the code execution tool: true when the model supports at least one version of the tool, not necessarily every version.

      - `supported: boolean`

        Whether this capability is supported by the model.

      - `web_search: CapabilitySupport`

        Whether the model supports the web search tool: true when the model supports at least one version of the tool, not necessarily every version.

    - `structured_outputs: CapabilitySupport`

      Whether the model supports structured output / JSON mode / strict tool schemas.

    - `thinking: ThinkingCapability`

      Thinking capability and supported type configurations.

      - `supported: boolean`

        Whether this capability is supported by the model.

      - `types: ThinkingTypes`

        Supported thinking type configurations.

        - `adaptive: CapabilitySupport`

          Whether the model accepts thinking with type 'adaptive' (the model decides whether and how much to think).

        - `between_tools: CapabilitySupport`

          Whether the model accepts thinking with type 'between_tools' (thinking turned off, and any short progress updates the model writes between tool calls come back as thinking blocks). False exactly when a request that sends it gets a 400 from this model. A request that sends 'between_tools' can still be rejected for another reason, such as an effort level the model does not allow with thinking off.

        - `disabled: CapabilitySupport`

          Whether the model accepts thinking with type 'disabled' (thinking turned off). False exactly when a request that sends it gets a 400 from this model. True on a model that does not support thinking. A request that sends 'disabled' can still be rejected for another reason, such as an effort level the model does not allow with thinking off.

        - `enabled: CapabilitySupport`

          Whether the model accepts thinking with type 'enabled' (extended thinking with a caller-set `budget_tokens`).

  - `created_at: string`

    RFC 3339 datetime string representing the time at which the model was released. May be set to an epoch value if the release date is unknown.

    format: date-time

  - `deprecated_at: string or null`

    RFC 3339 datetime string representing the time of the model's most recent deprecation. Populated for `deprecated` and `retired` models; `null` while the model is `active`.

    format: date-time

  - `display_name: string`

    A human-readable name for the model.

  - `lifecycle: "active" or "deprecated" or "retired"`

    The model's current lifecycle stage.

    - `active`: The model is available for use, open to new adopters, and not scheduled for retirement.
    - `deprecated`: The model remains callable for organizations with existing access, but is headed for retirement and closed to new adopters.
    - `retired`: The model is no longer available for use; inference requests naming it fail. It remains in the catalogue as the historical record of its retirement.

    default: active

    - `"active"`

    - `"deprecated"`

    - `"retired"`

  - `line: ModelLine or null`

    The model line this model belongs to, such as `opus` for both Claude Opus 4.5 and Claude Opus 4.6. More lines may be added. `null` when the model belongs to no line; do not infer a line from the `id`.

    - `"haiku"`

    - `"sonnet"`

    - `"opus"`

    - `"fable"`

    - `"mythos"`

  - `max_input_tokens: number or null`

    Maximum input context window size in tokens for this model.

  - `max_tokens: number or null`

    Maximum value for the `max_tokens` parameter when using this model.

  - `retires_at: string or null`

    RFC 3339 datetime string representing the model's currently scheduled retirement date. The schedule can be revised until retirement occurs; `null` while the model is `active` or while no retirement is scheduled. A past date on a `deprecated` model means retirement is overdue, not that it has occurred: `lifecycle` is the retirement signal.

    format: date-time

### Errors

Any method can also return the general [HTTP errors](https://platform.claude.com/docs/en/api/errors?sdk=http).

Each code below is the value of `error.details.error_code` in the response body.

- `claude_code_key_creator_not_member` (HTTP status 400)

  The API key belongs to the Claude Code workspace, and the user who created it is no longer a member of the organization or of that workspace.

- `organization_on_hold` (HTTP status 400)

  Anthropic has disabled the organization for trust and safety reasons. An organization disabled for any other reason, such as billing, does not get this code. `appeal_url`, when present, is where the organization can appeal.

### Example

```bash
curl https://api.anthropic.com/v1/models/$MODEL_ID \
    -H 'anthropic-version: 2026-10-21' \
    -H "Authorization: Bearer $ANTHROPIC_API_KEY"
```

#### Response (200)

```json
{
  "id": "claude-opus-5-5",
  "capabilities": {
    "async_tools": {
      "supported": true
    },
    "batch": {
      "supported": true
    },
    "citations": {
      "supported": true
    },
    "code_execution": {
      "supported": true
    },
    "context_management": {
      "clear_thinking_20251015": {
        "supported": true
      },
      "clear_tool_uses_20250919": {
        "supported": true
      },
      "compact_20260112": {
        "supported": true
      },
      "supported": true
    },
    "effort": {
      "high": {
        "supported": true
      },
      "low": {
        "supported": true
      },
      "max": {
        "supported": true
      },
      "medium": {
        "supported": true
      },
      "supported": true,
      "xhigh": {
        "supported": true
      }
    },
    "image_input": {
      "supported": true
    },
    "pdf_input": {
      "supported": true
    },
    "server_tools": {
      "code_execution": {
        "supported": true
      },
      "supported": true,
      "web_search": {
        "supported": true
      }
    },
    "structured_outputs": {
      "supported": true
    },
    "thinking": {
      "supported": true,
      "types": {
        "adaptive": {
          "supported": true
        },
        "between_tools": {
          "supported": true
        },
        "disabled": {
          "supported": true
        },
        "enabled": {
          "supported": true
        }
      }
    }
  },
  "created_at": "2026-09-21T00:00:00Z",
  "deprecated_at": "2019-12-27T18:11:19.117Z",
  "display_name": "Claude Opus 5.5",
  "lifecycle": "active",
  "line": "opus",
  "max_input_tokens": 0,
  "max_tokens": 0,
  "retires_at": "2019-12-27T18:11:19.117Z",
  "type": "model"
}
```

### Example (Claude Platform on AWS)

```bash
curl https://aws-external-anthropic.$AWS_REGION.api.aws/v1/models/$MODEL_ID \
    -H 'anthropic-version: 2026-10-21' \
    --aws-sigv4 "aws:amz:$AWS_REGION:aws-external-anthropic" \
    --user "$AWS_ACCESS_KEY_ID:$AWS_SECRET_ACCESS_KEY" \
    -H "x-amz-security-token: $AWS_SESSION_TOKEN" \
    -H "anthropic-workspace-id: $ANTHROPIC_AWS_WORKSPACE_ID"
```

### Example (Google Cloud, Anthropic managed)

```bash
curl https://claude.googleapis.com/v1/projects/$ANTHROPIC_GOOGLE_CLOUD_PROJECT/locations/global/workspaces/$ANTHROPIC_GOOGLE_CLOUD_WORKSPACE_ID/invoke/v1/models/$MODEL_ID \
    -H 'anthropic-version: 2026-10-21' \
    -H "Authorization: Bearer $(gcloud auth application-default print-access-token)"
```

## Domain types

### Capability Support

- `CapabilitySupport object`

  Indicates whether a capability is supported.

  - `supported: boolean`

    Whether this capability is supported by the model.

### Context Management Capability

- `ContextManagementCapability object`

  Context management capability details.

  - `clear_thinking_20251015: CapabilitySupport or null`

    Whether the clear_thinking_20251015 strategy is supported.

    - `supported: boolean`

      Whether this capability is supported by the model.

  - `clear_tool_uses_20250919: CapabilitySupport or null`

    Whether the clear_tool_uses_20250919 strategy is supported.

  - `compact_20260112: CapabilitySupport or null`

    Whether the compact_20260112 strategy is supported.

  - `supported: boolean`

    Whether this capability is supported by the model.

### Effort Capability

- `EffortCapability object`

  Effort (reasoning_effort) capability details.

  - `high: CapabilitySupport`

    Whether the model supports high effort level.

    - `supported: boolean`

      Whether this capability is supported by the model.

  - `low: CapabilitySupport`

    Whether the model supports low effort level.

  - `max: CapabilitySupport`

    Whether the model supports max effort level.

  - `medium: CapabilitySupport`

    Whether the model supports medium effort level.

  - `supported: boolean`

    Whether this capability is supported by the model.

  - `xhigh: CapabilitySupport or null`

    Whether the model supports xhigh effort level.

### Model Capabilities

- `ModelCapabilities object`

  Model capability information.

  - `async_tools: CapabilitySupport`

    Whether the model accepts async tools: the `wait_20261101` tool, a `tool_result` whose `status` is `running`, and later results for the same tool call. When `supported` is false, a request that uses any of them gets a 400 from this model.

    - `supported: boolean`

      Whether this capability is supported by the model.

  - `batch: CapabilitySupport`

    Whether the model supports the Batch API.

  - `citations: CapabilitySupport`

    Whether the model supports citation generation.

  - `code_execution: CapabilitySupport`

    Whether code that the model runs in the code execution tool can call the request's other tools, as in programmatic tool calling and dynamic filtering for web search and web fetch. Support for the code execution tool itself is in `server_tools.code_execution`.

  - `context_management: ContextManagementCapability`

    Context management support and available strategies.

    - `clear_thinking_20251015: CapabilitySupport or null`

      Whether the clear_thinking_20251015 strategy is supported.

    - `clear_tool_uses_20250919: CapabilitySupport or null`

      Whether the clear_tool_uses_20250919 strategy is supported.

    - `compact_20260112: CapabilitySupport or null`

      Whether the compact_20260112 strategy is supported.

    - `supported: boolean`

      Whether this capability is supported by the model.

  - `effort: EffortCapability`

    Effort (reasoning_effort) support and available levels.

    - `high: CapabilitySupport`

      Whether the model supports high effort level.

    - `low: CapabilitySupport`

      Whether the model supports low effort level.

    - `max: CapabilitySupport`

      Whether the model supports max effort level.

    - `medium: CapabilitySupport`

      Whether the model supports medium effort level.

    - `supported: boolean`

      Whether this capability is supported by the model.

    - `xhigh: CapabilitySupport or null`

      Whether the model supports xhigh effort level.

  - `image_input: CapabilitySupport`

    Whether the model accepts image content blocks.

  - `pdf_input: CapabilitySupport`

    Whether the model accepts PDF content blocks.

  - `server_tools: ServerToolsCapability`

    Whether this model supports the web search and code execution server tools. `supported` is true when the model supports at least one of the tools. A supported tool can still be rejected for your organization, for example when an admin has turned web search off.

    - `code_execution: CapabilitySupport`

      Whether the model supports the code execution tool: true when the model supports at least one version of the tool, not necessarily every version.

    - `supported: boolean`

      Whether this capability is supported by the model.

    - `web_search: CapabilitySupport`

      Whether the model supports the web search tool: true when the model supports at least one version of the tool, not necessarily every version.

  - `structured_outputs: CapabilitySupport`

    Whether the model supports structured output / JSON mode / strict tool schemas.

  - `thinking: ThinkingCapability`

    Thinking capability and supported type configurations.

    - `supported: boolean`

      Whether this capability is supported by the model.

    - `types: ThinkingTypes`

      Supported thinking type configurations.

      - `adaptive: CapabilitySupport`

        Whether the model accepts thinking with type 'adaptive' (the model decides whether and how much to think).

      - `between_tools: CapabilitySupport`

        Whether the model accepts thinking with type 'between_tools' (thinking turned off, and any short progress updates the model writes between tool calls come back as thinking blocks). False exactly when a request that sends it gets a 400 from this model. A request that sends 'between_tools' can still be rejected for another reason, such as an effort level the model does not allow with thinking off.

      - `disabled: CapabilitySupport`

        Whether the model accepts thinking with type 'disabled' (thinking turned off). False exactly when a request that sends it gets a 400 from this model. True on a model that does not support thinking. A request that sends 'disabled' can still be rejected for another reason, such as an effort level the model does not allow with thinking off.

      - `enabled: CapabilitySupport`

        Whether the model accepts thinking with type 'enabled' (extended thinking with a caller-set `budget_tokens`).

### Model Info

- `ModelInfo object`

  - `type: "model"`

    Object type.

    For Models, this is always `"model"`.

    default: model

  - `id: string`

    Unique model identifier.

  - `capabilities: ModelCapabilities or null`

    Object mapping capability names to their support details. Keys are always present for all known capabilities.

    - `async_tools: CapabilitySupport`

      Whether the model accepts async tools: the `wait_20261101` tool, a `tool_result` whose `status` is `running`, and later results for the same tool call. When `supported` is false, a request that uses any of them gets a 400 from this model.

      - `supported: boolean`

        Whether this capability is supported by the model.

    - `batch: CapabilitySupport`

      Whether the model supports the Batch API.

    - `citations: CapabilitySupport`

      Whether the model supports citation generation.

    - `code_execution: CapabilitySupport`

      Whether code that the model runs in the code execution tool can call the request's other tools, as in programmatic tool calling and dynamic filtering for web search and web fetch. Support for the code execution tool itself is in `server_tools.code_execution`.

    - `context_management: ContextManagementCapability`

      Context management support and available strategies.

      - `clear_thinking_20251015: CapabilitySupport or null`

        Whether the clear_thinking_20251015 strategy is supported.

      - `clear_tool_uses_20250919: CapabilitySupport or null`

        Whether the clear_tool_uses_20250919 strategy is supported.

      - `compact_20260112: CapabilitySupport or null`

        Whether the compact_20260112 strategy is supported.

      - `supported: boolean`

        Whether this capability is supported by the model.

    - `effort: EffortCapability`

      Effort (reasoning_effort) support and available levels.

      - `high: CapabilitySupport`

        Whether the model supports high effort level.

      - `low: CapabilitySupport`

        Whether the model supports low effort level.

      - `max: CapabilitySupport`

        Whether the model supports max effort level.

      - `medium: CapabilitySupport`

        Whether the model supports medium effort level.

      - `supported: boolean`

        Whether this capability is supported by the model.

      - `xhigh: CapabilitySupport or null`

        Whether the model supports xhigh effort level.

    - `image_input: CapabilitySupport`

      Whether the model accepts image content blocks.

    - `pdf_input: CapabilitySupport`

      Whether the model accepts PDF content blocks.

    - `server_tools: ServerToolsCapability`

      Whether this model supports the web search and code execution server tools. `supported` is true when the model supports at least one of the tools. A supported tool can still be rejected for your organization, for example when an admin has turned web search off.

      - `code_execution: CapabilitySupport`

        Whether the model supports the code execution tool: true when the model supports at least one version of the tool, not necessarily every version.

      - `supported: boolean`

        Whether this capability is supported by the model.

      - `web_search: CapabilitySupport`

        Whether the model supports the web search tool: true when the model supports at least one version of the tool, not necessarily every version.

    - `structured_outputs: CapabilitySupport`

      Whether the model supports structured output / JSON mode / strict tool schemas.

    - `thinking: ThinkingCapability`

      Thinking capability and supported type configurations.

      - `supported: boolean`

        Whether this capability is supported by the model.

      - `types: ThinkingTypes`

        Supported thinking type configurations.

        - `adaptive: CapabilitySupport`

          Whether the model accepts thinking with type 'adaptive' (the model decides whether and how much to think).

        - `between_tools: CapabilitySupport`

          Whether the model accepts thinking with type 'between_tools' (thinking turned off, and any short progress updates the model writes between tool calls come back as thinking blocks). False exactly when a request that sends it gets a 400 from this model. A request that sends 'between_tools' can still be rejected for another reason, such as an effort level the model does not allow with thinking off.

        - `disabled: CapabilitySupport`

          Whether the model accepts thinking with type 'disabled' (thinking turned off). False exactly when a request that sends it gets a 400 from this model. True on a model that does not support thinking. A request that sends 'disabled' can still be rejected for another reason, such as an effort level the model does not allow with thinking off.

        - `enabled: CapabilitySupport`

          Whether the model accepts thinking with type 'enabled' (extended thinking with a caller-set `budget_tokens`).

  - `created_at: string`

    RFC 3339 datetime string representing the time at which the model was released. May be set to an epoch value if the release date is unknown.

    format: date-time

  - `deprecated_at: string or null`

    RFC 3339 datetime string representing the time of the model's most recent deprecation. Populated for `deprecated` and `retired` models; `null` while the model is `active`.

    format: date-time

  - `display_name: string`

    A human-readable name for the model.

  - `lifecycle: "active" or "deprecated" or "retired"`

    The model's current lifecycle stage.

    - `active`: The model is available for use, open to new adopters, and not scheduled for retirement.
    - `deprecated`: The model remains callable for organizations with existing access, but is headed for retirement and closed to new adopters.
    - `retired`: The model is no longer available for use; inference requests naming it fail. It remains in the catalogue as the historical record of its retirement.

    default: active

    - `"active"`

    - `"deprecated"`

    - `"retired"`

  - `line: ModelLine or null`

    The model line this model belongs to, such as `opus` for both Claude Opus 4.5 and Claude Opus 4.6. More lines may be added. `null` when the model belongs to no line; do not infer a line from the `id`.

    - `"haiku"`

    - `"sonnet"`

    - `"opus"`

    - `"fable"`

    - `"mythos"`

  - `max_input_tokens: number or null`

    Maximum input context window size in tokens for this model.

  - `max_tokens: number or null`

    Maximum value for the `max_tokens` parameter when using this model.

  - `retires_at: string or null`

    RFC 3339 datetime string representing the model's currently scheduled retirement date. The schedule can be revised until retirement occurs; `null` while the model is `active` or while no retirement is scheduled. A past date on a `deprecated` model means retirement is overdue, not that it has occurred: `lifecycle` is the retirement signal.

    format: date-time

### Model Line

- `ModelLine = "haiku" or "sonnet" or "opus" or 2 more`

  A Claude model line, such as `opus` or `sonnet`. More lines may be added as new values.

  - `"haiku"`

  - `"sonnet"`

  - `"opus"`

  - `"fable"`

  - `"mythos"`

### Server Tools Capability

- `ServerToolsCapability object`

  Web search and code execution tool support, with one entry per tool.

  - `code_execution: CapabilitySupport`

    Whether the model supports the code execution tool: true when the model supports at least one version of the tool, not necessarily every version.

    - `supported: boolean`

      Whether this capability is supported by the model.

  - `supported: boolean`

    Whether this capability is supported by the model.

  - `web_search: CapabilitySupport`

    Whether the model supports the web search tool: true when the model supports at least one version of the tool, not necessarily every version.

### Thinking Capability

- `ThinkingCapability object`

  Thinking capability details.

  - `supported: boolean`

    Whether this capability is supported by the model.

  - `types: ThinkingTypes`

    Supported thinking type configurations.

    - `adaptive: CapabilitySupport`

      Whether the model accepts thinking with type 'adaptive' (the model decides whether and how much to think).

      - `supported: boolean`

        Whether this capability is supported by the model.

    - `between_tools: CapabilitySupport`

      Whether the model accepts thinking with type 'between_tools' (thinking turned off, and any short progress updates the model writes between tool calls come back as thinking blocks). False exactly when a request that sends it gets a 400 from this model. A request that sends 'between_tools' can still be rejected for another reason, such as an effort level the model does not allow with thinking off.

    - `disabled: CapabilitySupport`

      Whether the model accepts thinking with type 'disabled' (thinking turned off). False exactly when a request that sends it gets a 400 from this model. True on a model that does not support thinking. A request that sends 'disabled' can still be rejected for another reason, such as an effort level the model does not allow with thinking off.

    - `enabled: CapabilitySupport`

      Whether the model accepts thinking with type 'enabled' (extended thinking with a caller-set `budget_tokens`).

### Thinking Types

- `ThinkingTypes object`

  Which `thinking.type` values the model accepts on requests. Read each key on its own: for example, `enabled` can be false while `disabled` is true.

  - `adaptive: CapabilitySupport`

    Whether the model accepts thinking with type 'adaptive' (the model decides whether and how much to think).

    - `supported: boolean`

      Whether this capability is supported by the model.

  - `between_tools: CapabilitySupport`

    Whether the model accepts thinking with type 'between_tools' (thinking turned off, and any short progress updates the model writes between tool calls come back as thinking blocks). False exactly when a request that sends it gets a 400 from this model. A request that sends 'between_tools' can still be rejected for another reason, such as an effort level the model does not allow with thinking off.

  - `disabled: CapabilitySupport`

    Whether the model accepts thinking with type 'disabled' (thinking turned off). False exactly when a request that sends it gets a 400 from this model. True on a model that does not support thinking. A request that sends 'disabled' can still be rejected for another reason, such as an effort level the model does not allow with thinking off.

  - `enabled: CapabilitySupport`

    Whether the model accepts thinking with type 'enabled' (extended thinking with a caller-set `budget_tokens`).