---
title: Organization
url: https://platform.claude.com/docs/en/api/organization
---

# Organization

## Get Current Organization

**GET** `/v1/organizations/me`

Retrieve information about the organization associated with the authenticated API key.

### Headers

- `"anthropic-version": optional string`

  The version of the Claude API you want to use.

  Read more about versioning and our version history [here](https://platform.claude.com/docs/en/api/versioning?sdk=http).

### Returns

- `OrganizationInfo object`

  - `type: "organization"`

    Object type.

    For Organizations, this is always `"organization"`.

    default: organization

  - `id: string`

    ID of the Organization.

    format: uuid

  - `name: string`

    Name of the Organization.

### Example

```bash
curl https://api.anthropic.com/v1/organizations/me \
    -H 'anthropic-version: 2026-10-21' \
    -H "Authorization: Bearer $ANTHROPIC_API_KEY"
```

#### Response (200)

```json
{
  "id": "12345678-1234-5678-1234-567812345678",
  "name": "Organization Name",
  "type": "organization"
}
```

## Domain types

### API Key Requester Unconfirmed Error Details

- `APIKeyRequesterUnconfirmedErrorDetails object`

  - `error_code: "api_key_requester_unconfirmed"`

### Change Outcome Unknown Error Details

- `ChangeOutcomeUnknownErrorDetails object`

  - `error_code: "change_outcome_unknown"`

### Concurrent Membership Change Error Details

- `ConcurrentMembershipChangeErrorDetails object`

  - `error_code: "concurrent_membership_change"`

### Org Member Limit Exceeded Error Details

- `OrgMemberLimitExceededErrorDetails object`

  - `error_code: "org_member_limit_exceeded"`

### Organization Info

- `OrganizationInfo object`

  - `type: "organization"`

    Object type.

    For Organizations, this is always `"organization"`.

    default: organization

  - `id: string`

    ID of the Organization.

    format: uuid

  - `name: string`

    Name of the Organization.

### Organization Role

- `OrganizationRole = "admin" or "billing" or "claude_code_user" or 6 more`

  - `"admin"`

  - `"billing"`

  - `"claude_code_user"`

  - `"developer"`

  - `"managed"`

  - `"membership_admin"`

  - `"owner"`

  - `"primary_owner"`

  - `"user"`

### RBAC Role Not Found Error Details

- `RBACRoleNotFoundErrorDetails object`

  - `error_code: "rbac_role_not_found"`

## Errors

### org_member_limit_exceeded

HTTP status 400

- `error_code: "org_member_limit_exceeded"`

  The organization has reached the member limit that Anthropic set for it. Pending invites count toward the limit.

  - `details: OrgMemberLimitExceededErrorDetails`

    - `error_code: "org_member_limit_exceeded"`

### api_key_requester_unconfirmed

HTTP status 403

- `error_code: "api_key_requester_unconfirmed"`

  The API could not confirm that this request came from your organization, so it refused a change to an API key. If you were updating an API key, the key did not change. If you were archiving a service account, it is archived, but some of its API keys are not. If you were removing a user, they are still a member, but they may be signed out and some of their API keys may be turned off. It is safe to send the same request again. If the error continues, contact Anthropic support and give them the `request_id` from this response.

  - `details: APIKeyRequesterUnconfirmedErrorDetails`

    - `error_code: "api_key_requester_unconfirmed"`

### rbac_role_not_found

HTTP status 404

- `error_code: "rbac_role_not_found"`

  No RBAC Role with this ID was found.

  - `details: RBACRoleNotFoundErrorDetails`

    - `error_code: "rbac_role_not_found"`

### concurrent_membership_change

HTTP status 409

- `error_code: "concurrent_membership_change"`

  Another change to the organization's members is in progress. Retry the request once it completes.

  - `details: ConcurrentMembershipChangeErrorDetails`

    - `error_code: "concurrent_membership_change"`

### change_outcome_unknown

HTTP status 503

- `error_code: "change_outcome_unknown"`

  Some of the request's changes may have been saved and others not. Send the same request again to finish it; changes already saved aren't repeated.

  - `details: ChangeOutcomeUnknownErrorDetails`

    - `error_code: "change_outcome_unknown"`

## Organization › API Keys

### List API Keys

**GET** `/v1/organizations/api_keys`

List API Keys

#### Query parameters

- `after_id: optional string`

  ID of the object to use as a cursor for pagination. When provided, returns the page of results immediately after this object.

- `before_id: optional string`

  ID of the object to use as a cursor for pagination. When provided, returns the page of results immediately before this object.

- `created_by_user_id: optional string`

  Filter by the ID of the User who created the object.

- `"key_types[]": optional array of APIKeyType`

  Filter by type of API key. Admin API keys are listed only if you ask for them.

  - `"legacy_admin"`

  - `"legacy_workspace"`

  - `"service_account"`

  - `"user"`

- `limit: optional number`

  Number of items to return per page.

  Defaults to `20`. Ranges from `1` to `1000`.

  default: 20, minimum: 1, maximum: 1000

- `"principal_ids[]": optional array of string`

  Filter by the ID of the user or service account that the API key acts as.
  An empty value matches the API keys that act as neither.

- `status: optional "active" or "archived" or "expired" or "inactive"`

  Filter by API key status.

  - `"active"`

  - `"archived"`

  - `"expired"`

  - `"inactive"`

- `workspace_id: optional string`

  Filter by Workspace ID.

#### Headers

- `"anthropic-version": optional string`

  The version of the Claude API you want to use.

  Read more about versioning and our version history [here](https://platform.claude.com/docs/en/api/versioning?sdk=http).

#### Returns

- `data: array of APIKey`

  - `type: "api_key"`

    Object type.

    For API Keys, this is always `"api_key"`.

    default: api_key

  - `id: string`

    ID of the API key.

  - `created_at: string`

    RFC 3339 datetime string indicating when the API Key was created.

    format: date-time

  - `created_by: APIKeyCreatedBy or null`

    The ID and type of the actor that created the API key, or `null` when the
    creator is not recorded (legacy, workload-identity-federated, or
    system-created keys).

    - `type: "service_account" or "user"`

      Type of the actor that created the object.

      - `"service_account"`

      - `"user"`

    - `id: string`

      ID of the actor that created the object.

  - `expires_at: string or null`

    RFC 3339 datetime string indicating when the API Key expires, or `null` if it never expires.

    format: date-time

  - `key_type: APIKeyType`

    Type of the API key.

    - `"user"` or `"service_account"`: acts as the user or service account in `principal`.
    - `"legacy_workspace"`: has a Workspace and no `principal`.
    - `"legacy_admin"`: an Admin API key, which has no Workspace and no `principal`.

    No type will ever need more data, because `principal` and `scope` hold it.

    - `"legacy_admin"`

    - `"legacy_workspace"`

    - `"service_account"`

    - `"user"`

  - `name: string`

    Name of the API key.

  - `partial_key_hint: string or null`

    Partially redacted hint for the API key.

  - `principal: APIKeyUserActor or APIKeyServiceAccountActor or null`

    The principal the API key acts as (a User or a Service Account), or `null` if the API key is not bound to a principal.

    - `APIKeyUserActor object`

      - `type: "user_actor"`

        Principal type. Always `"user_actor"` for a User.

        default: user_actor

      - `user_id: string`

        ID of the User the API key acts as.

    - `APIKeyServiceAccountActor object`

      - `type: "service_account_actor"`

        Principal type. Always `"service_account_actor"` for a Service Account.

        default: service_account_actor

      - `service_account_id: string`

        ID of the Service Account the API key acts as.

  - `scope: APIKeyOrganizationScope or APIKeyWorkspaceScope`

    Where the API key belongs: its Workspace (`{"type": "workspace", "workspace_id": "wrkspc_..."}`, with the Workspace's real ID even when it is the organization's default Workspace), or the organization (`{"type": "organization"}`) for an Admin API key or a principal-bound API key that has no Workspace.

    - `APIKeyOrganizationScope object`

      - `type: "organization"`

        Scope type. Always `"organization"`: the API key has no Workspace. Only a principal-bound API key or an Admin API key can have this scope.

        default: organization

    - `APIKeyWorkspaceScope object`

      - `type: "workspace"`

        Scope type. Always `"workspace"`: the API key belongs to one Workspace.

        default: workspace

      - `workspace_id: string`

        ID of the Workspace the API key belongs to, including when it is the organization's default Workspace.

  - `status: "active" or "archived" or "expired" or "inactive"`

    Status of the API key.

    - `"active"`

    - `"archived"`

    - `"expired"`

    - `"inactive"`

- `first_id: string or null`

  First ID in the `data` list. Can be used as the `before_id` for the previous page.

- `has_more: boolean`

  Indicates if there are more results in the requested page direction.

- `last_id: string or null`

  Last ID in the `data` list. Can be used as the `after_id` for the next page.

#### Example

```bash
curl https://api.anthropic.com/v1/organizations/api_keys \
    -H 'anthropic-version: 2026-10-21' \
    -H "Authorization: Bearer $ANTHROPIC_API_KEY"
```

##### Response (200)

```json
{
  "data": [
    {
      "id": "apikey_01BcDeFgHjKmNpQrStUvWxYz",
      "created_at": "2024-10-30T23:58:27.427722Z",
      "created_by": {
        "id": "user_01WxYzAbCdEfGhJkMnPqRsTu",
        "type": "user"
      },
      "expires_at": "2024-10-30T23:58:27.427722Z",
      "key_type": "user",
      "name": "Developer Key",
      "partial_key_hint": "sk-ant-api03-R2D...igAA",
      "principal": {
        "type": "user_actor",
        "user_id": "user_01WxYzAbCdEfGhJkMnPqRsTu"
      },
      "scope": {
        "type": "workspace",
        "workspace_id": "wrkspc_01AbCdEfGhJkLmNpQrStUvWx"
      },
      "status": "active",
      "type": "api_key"
    }
  ],
  "first_id": "first_id",
  "has_more": true,
  "last_id": "last_id"
}
```

### Retrieve API Key (Admin API)

**GET** `/v1/organizations/api_keys/{api_key_id}`

Retrieve information about a single API key in your organization, looked up by its ID. This Admin API endpoint requires an Admin API key, is intended for programmatic key management, and never returns the key's secret value. To view or create your own API keys, go to [API keys](https://platform.claude.com/keys/api-keys) in the Claude Console.

#### Path parameters

- `api_key_id: string`

  ID of the API key.

#### Headers

- `"anthropic-version": optional string`

  The version of the Claude API you want to use.

  Read more about versioning and our version history [here](https://platform.claude.com/docs/en/api/versioning?sdk=http).

#### Returns

- `APIKey object`

  - `type: "api_key"`

    Object type.

    For API Keys, this is always `"api_key"`.

    default: api_key

  - `id: string`

    ID of the API key.

  - `created_at: string`

    RFC 3339 datetime string indicating when the API Key was created.

    format: date-time

  - `created_by: APIKeyCreatedBy or null`

    The ID and type of the actor that created the API key, or `null` when the
    creator is not recorded (legacy, workload-identity-federated, or
    system-created keys).

    - `type: "service_account" or "user"`

      Type of the actor that created the object.

      - `"service_account"`

      - `"user"`

    - `id: string`

      ID of the actor that created the object.

  - `expires_at: string or null`

    RFC 3339 datetime string indicating when the API Key expires, or `null` if it never expires.

    format: date-time

  - `key_type: APIKeyType`

    Type of the API key.

    - `"user"` or `"service_account"`: acts as the user or service account in `principal`.
    - `"legacy_workspace"`: has a Workspace and no `principal`.
    - `"legacy_admin"`: an Admin API key, which has no Workspace and no `principal`.

    No type will ever need more data, because `principal` and `scope` hold it.

    - `"legacy_admin"`

    - `"legacy_workspace"`

    - `"service_account"`

    - `"user"`

  - `name: string`

    Name of the API key.

  - `partial_key_hint: string or null`

    Partially redacted hint for the API key.

  - `principal: APIKeyUserActor or APIKeyServiceAccountActor or null`

    The principal the API key acts as (a User or a Service Account), or `null` if the API key is not bound to a principal.

    - `APIKeyUserActor object`

      - `type: "user_actor"`

        Principal type. Always `"user_actor"` for a User.

        default: user_actor

      - `user_id: string`

        ID of the User the API key acts as.

    - `APIKeyServiceAccountActor object`

      - `type: "service_account_actor"`

        Principal type. Always `"service_account_actor"` for a Service Account.

        default: service_account_actor

      - `service_account_id: string`

        ID of the Service Account the API key acts as.

  - `scope: APIKeyOrganizationScope or APIKeyWorkspaceScope`

    Where the API key belongs: its Workspace (`{"type": "workspace", "workspace_id": "wrkspc_..."}`, with the Workspace's real ID even when it is the organization's default Workspace), or the organization (`{"type": "organization"}`) for an Admin API key or a principal-bound API key that has no Workspace.

    - `APIKeyOrganizationScope object`

      - `type: "organization"`

        Scope type. Always `"organization"`: the API key has no Workspace. Only a principal-bound API key or an Admin API key can have this scope.

        default: organization

    - `APIKeyWorkspaceScope object`

      - `type: "workspace"`

        Scope type. Always `"workspace"`: the API key belongs to one Workspace.

        default: workspace

      - `workspace_id: string`

        ID of the Workspace the API key belongs to, including when it is the organization's default Workspace.

  - `status: "active" or "archived" or "expired" or "inactive"`

    Status of the API key.

    - `"active"`

    - `"archived"`

    - `"expired"`

    - `"inactive"`

#### Example

```bash
curl https://api.anthropic.com/v1/organizations/api_keys/$API_KEY_ID \
    -H 'anthropic-version: 2026-10-21' \
    -H "Authorization: Bearer $ANTHROPIC_API_KEY"
```

##### Response (200)

```json
{
  "id": "apikey_01BcDeFgHjKmNpQrStUvWxYz",
  "created_at": "2024-10-30T23:58:27.427722Z",
  "created_by": {
    "id": "user_01WxYzAbCdEfGhJkMnPqRsTu",
    "type": "user"
  },
  "expires_at": "2024-10-30T23:58:27.427722Z",
  "key_type": "user",
  "name": "Developer Key",
  "partial_key_hint": "sk-ant-api03-R2D...igAA",
  "principal": {
    "type": "user_actor",
    "user_id": "user_01WxYzAbCdEfGhJkMnPqRsTu"
  },
  "scope": {
    "type": "workspace",
    "workspace_id": "wrkspc_01AbCdEfGhJkLmNpQrStUvWx"
  },
  "status": "active",
  "type": "api_key"
}
```

### Update API Key

**POST** `/v1/organizations/api_keys/{api_key_id}`

Update API Key

#### Path parameters

- `api_key_id: string`

  ID of the API key.

#### Headers

- `"anthropic-version": optional string`

  The version of the Claude API you want to use.

  Read more about versioning and our version history [here](https://platform.claude.com/docs/en/api/versioning?sdk=http).

#### Body parameters

- `name: optional string or null`

  Name of the API key.

  minLength: 1, maxLength: 500

- `status: optional "active" or "archived" or "inactive" or null`

  Status of the API key.

  - `"active"`

  - `"archived"`

  - `"inactive"`

#### Returns

- `APIKey object`

  - `type: "api_key"`

    Object type.

    For API Keys, this is always `"api_key"`.

    default: api_key

  - `id: string`

    ID of the API key.

  - `created_at: string`

    RFC 3339 datetime string indicating when the API Key was created.

    format: date-time

  - `created_by: APIKeyCreatedBy or null`

    The ID and type of the actor that created the API key, or `null` when the
    creator is not recorded (legacy, workload-identity-federated, or
    system-created keys).

    - `type: "service_account" or "user"`

      Type of the actor that created the object.

      - `"service_account"`

      - `"user"`

    - `id: string`

      ID of the actor that created the object.

  - `expires_at: string or null`

    RFC 3339 datetime string indicating when the API Key expires, or `null` if it never expires.

    format: date-time

  - `key_type: APIKeyType`

    Type of the API key.

    - `"user"` or `"service_account"`: acts as the user or service account in `principal`.
    - `"legacy_workspace"`: has a Workspace and no `principal`.
    - `"legacy_admin"`: an Admin API key, which has no Workspace and no `principal`.

    No type will ever need more data, because `principal` and `scope` hold it.

    - `"legacy_admin"`

    - `"legacy_workspace"`

    - `"service_account"`

    - `"user"`

  - `name: string`

    Name of the API key.

  - `partial_key_hint: string or null`

    Partially redacted hint for the API key.

  - `principal: APIKeyUserActor or APIKeyServiceAccountActor or null`

    The principal the API key acts as (a User or a Service Account), or `null` if the API key is not bound to a principal.

    - `APIKeyUserActor object`

      - `type: "user_actor"`

        Principal type. Always `"user_actor"` for a User.

        default: user_actor

      - `user_id: string`

        ID of the User the API key acts as.

    - `APIKeyServiceAccountActor object`

      - `type: "service_account_actor"`

        Principal type. Always `"service_account_actor"` for a Service Account.

        default: service_account_actor

      - `service_account_id: string`

        ID of the Service Account the API key acts as.

  - `scope: APIKeyOrganizationScope or APIKeyWorkspaceScope`

    Where the API key belongs: its Workspace (`{"type": "workspace", "workspace_id": "wrkspc_..."}`, with the Workspace's real ID even when it is the organization's default Workspace), or the organization (`{"type": "organization"}`) for an Admin API key or a principal-bound API key that has no Workspace.

    - `APIKeyOrganizationScope object`

      - `type: "organization"`

        Scope type. Always `"organization"`: the API key has no Workspace. Only a principal-bound API key or an Admin API key can have this scope.

        default: organization

    - `APIKeyWorkspaceScope object`

      - `type: "workspace"`

        Scope type. Always `"workspace"`: the API key belongs to one Workspace.

        default: workspace

      - `workspace_id: string`

        ID of the Workspace the API key belongs to, including when it is the organization's default Workspace.

  - `status: "active" or "archived" or "expired" or "inactive"`

    Status of the API key.

    - `"active"`

    - `"archived"`

    - `"expired"`

    - `"inactive"`

#### Errors

Any method can also return the general [HTTP errors](https://platform.claude.com/docs/en/api/errors?sdk=http).

Each code below is the value of `error.details.error_code` in the response body.

- `org_api_key_limit_exceeded` (HTTP status 400)

  The organization has reached its limit of active API keys.

- `workspace_api_key_limit_exceeded` (HTTP status 400)

  The workspace has reached its limit of active API keys.

- `api_key_requester_unconfirmed` (HTTP status 403)

  The API could not confirm that this request came from your organization, so it refused a change to an API key. If you were updating an API key, the key did not change. If you were archiving a service account, it is archived, but some of its API keys are not. If you were removing a user, they are still a member, but they may be signed out and some of their API keys may be turned off. It is safe to send the same request again. If the error continues, contact Anthropic support and give them the `request_id` from this response.

- `sandbox_egress_restricted` (HTTP status 403)

  The request came from a Claude sandbox with restricted network access, which is not allowed to make this request. Send it from outside the sandbox, or from a sandbox with unrestricted network access.

#### Example

```bash
curl https://api.anthropic.com/v1/organizations/api_keys/$API_KEY_ID \
    -H 'Content-Type: application/json' \
    -H 'anthropic-version: 2026-10-21' \
    -H "Authorization: Bearer $ANTHROPIC_API_KEY" \
    -d '{}'
```

##### Response (200)

```json
{
  "id": "apikey_01BcDeFgHjKmNpQrStUvWxYz",
  "created_at": "2024-10-30T23:58:27.427722Z",
  "created_by": {
    "id": "user_01WxYzAbCdEfGhJkMnPqRsTu",
    "type": "user"
  },
  "expires_at": "2024-10-30T23:58:27.427722Z",
  "key_type": "user",
  "name": "Developer Key",
  "partial_key_hint": "sk-ant-api03-R2D...igAA",
  "principal": {
    "type": "user_actor",
    "user_id": "user_01WxYzAbCdEfGhJkMnPqRsTu"
  },
  "scope": {
    "type": "workspace",
    "workspace_id": "wrkspc_01AbCdEfGhJkLmNpQrStUvWx"
  },
  "status": "active",
  "type": "api_key"
}
```

### Enable API Key

**POST** `/v1/organizations/api_keys/{api_key_id}/enable`

Turn a disabled API key back on.

Its `status` becomes `active`. An archived or expired API key can't be turned back
on, and a disabled Admin API key can be turned back on only in the Console.

#### Path parameters

- `api_key_id: string`

  ID of the API key.

#### Headers

- `"anthropic-version": optional string`

  The version of the Claude API you want to use.

  Read more about versioning and our version history [here](https://platform.claude.com/docs/en/api/versioning?sdk=http).

#### Returns

- `APIKey object`

  - `type: "api_key"`

    Object type.

    For API Keys, this is always `"api_key"`.

    default: api_key

  - `id: string`

    ID of the API key.

  - `created_at: string`

    RFC 3339 datetime string indicating when the API Key was created.

    format: date-time

  - `created_by: APIKeyCreatedBy or null`

    The ID and type of the actor that created the API key, or `null` when the
    creator is not recorded (legacy, workload-identity-federated, or
    system-created keys).

    - `type: "service_account" or "user"`

      Type of the actor that created the object.

      - `"service_account"`

      - `"user"`

    - `id: string`

      ID of the actor that created the object.

  - `expires_at: string or null`

    RFC 3339 datetime string indicating when the API Key expires, or `null` if it never expires.

    format: date-time

  - `key_type: APIKeyType`

    Type of the API key.

    - `"user"` or `"service_account"`: acts as the user or service account in `principal`.
    - `"legacy_workspace"`: has a Workspace and no `principal`.
    - `"legacy_admin"`: an Admin API key, which has no Workspace and no `principal`.

    No type will ever need more data, because `principal` and `scope` hold it.

    - `"legacy_admin"`

    - `"legacy_workspace"`

    - `"service_account"`

    - `"user"`

  - `name: string`

    Name of the API key.

  - `partial_key_hint: string or null`

    Partially redacted hint for the API key.

  - `principal: APIKeyUserActor or APIKeyServiceAccountActor or null`

    The principal the API key acts as (a User or a Service Account), or `null` if the API key is not bound to a principal.

    - `APIKeyUserActor object`

      - `type: "user_actor"`

        Principal type. Always `"user_actor"` for a User.

        default: user_actor

      - `user_id: string`

        ID of the User the API key acts as.

    - `APIKeyServiceAccountActor object`

      - `type: "service_account_actor"`

        Principal type. Always `"service_account_actor"` for a Service Account.

        default: service_account_actor

      - `service_account_id: string`

        ID of the Service Account the API key acts as.

  - `scope: APIKeyOrganizationScope or APIKeyWorkspaceScope`

    Where the API key belongs: its Workspace (`{"type": "workspace", "workspace_id": "wrkspc_..."}`, with the Workspace's real ID even when it is the organization's default Workspace), or the organization (`{"type": "organization"}`) for an Admin API key or a principal-bound API key that has no Workspace.

    - `APIKeyOrganizationScope object`

      - `type: "organization"`

        Scope type. Always `"organization"`: the API key has no Workspace. Only a principal-bound API key or an Admin API key can have this scope.

        default: organization

    - `APIKeyWorkspaceScope object`

      - `type: "workspace"`

        Scope type. Always `"workspace"`: the API key belongs to one Workspace.

        default: workspace

      - `workspace_id: string`

        ID of the Workspace the API key belongs to, including when it is the organization's default Workspace.

  - `status: "active" or "archived" or "expired" or "inactive"`

    Status of the API key.

    - `"active"`

    - `"archived"`

    - `"expired"`

    - `"inactive"`

#### Errors

Any method can also return the general [HTTP errors](https://platform.claude.com/docs/en/api/errors?sdk=http).

Each code below is the value of `error.details.error_code` in the response body.

- `org_api_key_limit_exceeded` (HTTP status 400)

  The organization has reached its limit of active API keys.

- `workspace_api_key_limit_exceeded` (HTTP status 400)

  The workspace has reached its limit of active API keys.

- `api_key_requester_unconfirmed` (HTTP status 403)

  The API could not confirm that this request came from your organization, so it refused a change to an API key. If you were updating an API key, the key did not change. If you were archiving a service account, it is archived, but some of its API keys are not. If you were removing a user, they are still a member, but they may be signed out and some of their API keys may be turned off. It is safe to send the same request again. If the error continues, contact Anthropic support and give them the `request_id` from this response.

- `sandbox_egress_restricted` (HTTP status 403)

  The request came from a Claude sandbox with restricted network access, which is not allowed to make this request. Send it from outside the sandbox, or from a sandbox with unrestricted network access.

#### Example

```bash
curl https://api.anthropic.com/v1/organizations/api_keys/$API_KEY_ID/enable \
    -X POST \
    -H 'Content-Length: 0' \
    -H 'anthropic-version: 2026-10-21' \
    -H "Authorization: Bearer $ANTHROPIC_API_KEY"
```

##### Response (200)

```json
{
  "id": "apikey_01BcDeFgHjKmNpQrStUvWxYz",
  "created_at": "2024-10-30T23:58:27.427722Z",
  "created_by": {
    "id": "user_01WxYzAbCdEfGhJkMnPqRsTu",
    "type": "user"
  },
  "expires_at": "2024-10-30T23:58:27.427722Z",
  "key_type": "user",
  "name": "Developer Key",
  "partial_key_hint": "sk-ant-api03-R2D...igAA",
  "principal": {
    "type": "user_actor",
    "user_id": "user_01WxYzAbCdEfGhJkMnPqRsTu"
  },
  "scope": {
    "type": "workspace",
    "workspace_id": "wrkspc_01AbCdEfGhJkLmNpQrStUvWx"
  },
  "status": "active",
  "type": "api_key"
}
```

### Disable API Key

**POST** `/v1/organizations/api_keys/{api_key_id}/disable`

Turn an API key off until it's enabled again.

Its `status` becomes `inactive`, and requests that use it are refused.

#### Path parameters

- `api_key_id: string`

  ID of the API key.

#### Headers

- `"anthropic-version": optional string`

  The version of the Claude API you want to use.

  Read more about versioning and our version history [here](https://platform.claude.com/docs/en/api/versioning?sdk=http).

#### Returns

- `APIKey object`

  - `type: "api_key"`

    Object type.

    For API Keys, this is always `"api_key"`.

    default: api_key

  - `id: string`

    ID of the API key.

  - `created_at: string`

    RFC 3339 datetime string indicating when the API Key was created.

    format: date-time

  - `created_by: APIKeyCreatedBy or null`

    The ID and type of the actor that created the API key, or `null` when the
    creator is not recorded (legacy, workload-identity-federated, or
    system-created keys).

    - `type: "service_account" or "user"`

      Type of the actor that created the object.

      - `"service_account"`

      - `"user"`

    - `id: string`

      ID of the actor that created the object.

  - `expires_at: string or null`

    RFC 3339 datetime string indicating when the API Key expires, or `null` if it never expires.

    format: date-time

  - `key_type: APIKeyType`

    Type of the API key.

    - `"user"` or `"service_account"`: acts as the user or service account in `principal`.
    - `"legacy_workspace"`: has a Workspace and no `principal`.
    - `"legacy_admin"`: an Admin API key, which has no Workspace and no `principal`.

    No type will ever need more data, because `principal` and `scope` hold it.

    - `"legacy_admin"`

    - `"legacy_workspace"`

    - `"service_account"`

    - `"user"`

  - `name: string`

    Name of the API key.

  - `partial_key_hint: string or null`

    Partially redacted hint for the API key.

  - `principal: APIKeyUserActor or APIKeyServiceAccountActor or null`

    The principal the API key acts as (a User or a Service Account), or `null` if the API key is not bound to a principal.

    - `APIKeyUserActor object`

      - `type: "user_actor"`

        Principal type. Always `"user_actor"` for a User.

        default: user_actor

      - `user_id: string`

        ID of the User the API key acts as.

    - `APIKeyServiceAccountActor object`

      - `type: "service_account_actor"`

        Principal type. Always `"service_account_actor"` for a Service Account.

        default: service_account_actor

      - `service_account_id: string`

        ID of the Service Account the API key acts as.

  - `scope: APIKeyOrganizationScope or APIKeyWorkspaceScope`

    Where the API key belongs: its Workspace (`{"type": "workspace", "workspace_id": "wrkspc_..."}`, with the Workspace's real ID even when it is the organization's default Workspace), or the organization (`{"type": "organization"}`) for an Admin API key or a principal-bound API key that has no Workspace.

    - `APIKeyOrganizationScope object`

      - `type: "organization"`

        Scope type. Always `"organization"`: the API key has no Workspace. Only a principal-bound API key or an Admin API key can have this scope.

        default: organization

    - `APIKeyWorkspaceScope object`

      - `type: "workspace"`

        Scope type. Always `"workspace"`: the API key belongs to one Workspace.

        default: workspace

      - `workspace_id: string`

        ID of the Workspace the API key belongs to, including when it is the organization's default Workspace.

  - `status: "active" or "archived" or "expired" or "inactive"`

    Status of the API key.

    - `"active"`

    - `"archived"`

    - `"expired"`

    - `"inactive"`

#### Errors

Any method can also return the general [HTTP errors](https://platform.claude.com/docs/en/api/errors?sdk=http).

Each code below is the value of `error.details.error_code` in the response body.

- `api_key_requester_unconfirmed` (HTTP status 403)

  The API could not confirm that this request came from your organization, so it refused a change to an API key. If you were updating an API key, the key did not change. If you were archiving a service account, it is archived, but some of its API keys are not. If you were removing a user, they are still a member, but they may be signed out and some of their API keys may be turned off. It is safe to send the same request again. If the error continues, contact Anthropic support and give them the `request_id` from this response.

- `sandbox_egress_restricted` (HTTP status 403)

  The request came from a Claude sandbox with restricted network access, which is not allowed to make this request. Send it from outside the sandbox, or from a sandbox with unrestricted network access.

#### Example

```bash
curl https://api.anthropic.com/v1/organizations/api_keys/$API_KEY_ID/disable \
    -X POST \
    -H 'Content-Length: 0' \
    -H 'anthropic-version: 2026-10-21' \
    -H "Authorization: Bearer $ANTHROPIC_API_KEY"
```

##### Response (200)

```json
{
  "id": "apikey_01BcDeFgHjKmNpQrStUvWxYz",
  "created_at": "2024-10-30T23:58:27.427722Z",
  "created_by": {
    "id": "user_01WxYzAbCdEfGhJkMnPqRsTu",
    "type": "user"
  },
  "expires_at": "2024-10-30T23:58:27.427722Z",
  "key_type": "user",
  "name": "Developer Key",
  "partial_key_hint": "sk-ant-api03-R2D...igAA",
  "principal": {
    "type": "user_actor",
    "user_id": "user_01WxYzAbCdEfGhJkMnPqRsTu"
  },
  "scope": {
    "type": "workspace",
    "workspace_id": "wrkspc_01AbCdEfGhJkLmNpQrStUvWx"
  },
  "status": "active",
  "type": "api_key"
}
```

### Revoke API Key

**POST** `/v1/organizations/api_keys/{api_key_id}/revoke`

Turn an API key off for good. This can't be undone.

Its `status` becomes `archived`, and requests that use it are refused. If this
returns a 5xx error, the API key might still work, so send the request again.

#### Path parameters

- `api_key_id: string`

  ID of the API key.

#### Headers

- `"anthropic-version": optional string`

  The version of the Claude API you want to use.

  Read more about versioning and our version history [here](https://platform.claude.com/docs/en/api/versioning?sdk=http).

#### Returns

- `APIKey object`

  - `type: "api_key"`

    Object type.

    For API Keys, this is always `"api_key"`.

    default: api_key

  - `id: string`

    ID of the API key.

  - `created_at: string`

    RFC 3339 datetime string indicating when the API Key was created.

    format: date-time

  - `created_by: APIKeyCreatedBy or null`

    The ID and type of the actor that created the API key, or `null` when the
    creator is not recorded (legacy, workload-identity-federated, or
    system-created keys).

    - `type: "service_account" or "user"`

      Type of the actor that created the object.

      - `"service_account"`

      - `"user"`

    - `id: string`

      ID of the actor that created the object.

  - `expires_at: string or null`

    RFC 3339 datetime string indicating when the API Key expires, or `null` if it never expires.

    format: date-time

  - `key_type: APIKeyType`

    Type of the API key.

    - `"user"` or `"service_account"`: acts as the user or service account in `principal`.
    - `"legacy_workspace"`: has a Workspace and no `principal`.
    - `"legacy_admin"`: an Admin API key, which has no Workspace and no `principal`.

    No type will ever need more data, because `principal` and `scope` hold it.

    - `"legacy_admin"`

    - `"legacy_workspace"`

    - `"service_account"`

    - `"user"`

  - `name: string`

    Name of the API key.

  - `partial_key_hint: string or null`

    Partially redacted hint for the API key.

  - `principal: APIKeyUserActor or APIKeyServiceAccountActor or null`

    The principal the API key acts as (a User or a Service Account), or `null` if the API key is not bound to a principal.

    - `APIKeyUserActor object`

      - `type: "user_actor"`

        Principal type. Always `"user_actor"` for a User.

        default: user_actor

      - `user_id: string`

        ID of the User the API key acts as.

    - `APIKeyServiceAccountActor object`

      - `type: "service_account_actor"`

        Principal type. Always `"service_account_actor"` for a Service Account.

        default: service_account_actor

      - `service_account_id: string`

        ID of the Service Account the API key acts as.

  - `scope: APIKeyOrganizationScope or APIKeyWorkspaceScope`

    Where the API key belongs: its Workspace (`{"type": "workspace", "workspace_id": "wrkspc_..."}`, with the Workspace's real ID even when it is the organization's default Workspace), or the organization (`{"type": "organization"}`) for an Admin API key or a principal-bound API key that has no Workspace.

    - `APIKeyOrganizationScope object`

      - `type: "organization"`

        Scope type. Always `"organization"`: the API key has no Workspace. Only a principal-bound API key or an Admin API key can have this scope.

        default: organization

    - `APIKeyWorkspaceScope object`

      - `type: "workspace"`

        Scope type. Always `"workspace"`: the API key belongs to one Workspace.

        default: workspace

      - `workspace_id: string`

        ID of the Workspace the API key belongs to, including when it is the organization's default Workspace.

  - `status: "active" or "archived" or "expired" or "inactive"`

    Status of the API key.

    - `"active"`

    - `"archived"`

    - `"expired"`

    - `"inactive"`

#### Errors

Any method can also return the general [HTTP errors](https://platform.claude.com/docs/en/api/errors?sdk=http).

Each code below is the value of `error.details.error_code` in the response body.

- `api_key_requester_unconfirmed` (HTTP status 403)

  The API could not confirm that this request came from your organization, so it refused a change to an API key. If you were updating an API key, the key did not change. If you were archiving a service account, it is archived, but some of its API keys are not. If you were removing a user, they are still a member, but they may be signed out and some of their API keys may be turned off. It is safe to send the same request again. If the error continues, contact Anthropic support and give them the `request_id` from this response.

- `sandbox_egress_restricted` (HTTP status 403)

  The request came from a Claude sandbox with restricted network access, which is not allowed to make this request. Send it from outside the sandbox, or from a sandbox with unrestricted network access.

#### Example

```bash
curl https://api.anthropic.com/v1/organizations/api_keys/$API_KEY_ID/revoke \
    -X POST \
    -H 'Content-Length: 0' \
    -H 'anthropic-version: 2026-10-21' \
    -H "Authorization: Bearer $ANTHROPIC_API_KEY"
```

##### Response (200)

```json
{
  "id": "apikey_01BcDeFgHjKmNpQrStUvWxYz",
  "created_at": "2024-10-30T23:58:27.427722Z",
  "created_by": {
    "id": "user_01WxYzAbCdEfGhJkMnPqRsTu",
    "type": "user"
  },
  "expires_at": "2024-10-30T23:58:27.427722Z",
  "key_type": "user",
  "name": "Developer Key",
  "partial_key_hint": "sk-ant-api03-R2D...igAA",
  "principal": {
    "type": "user_actor",
    "user_id": "user_01WxYzAbCdEfGhJkMnPqRsTu"
  },
  "scope": {
    "type": "workspace",
    "workspace_id": "wrkspc_01AbCdEfGhJkLmNpQrStUvWx"
  },
  "status": "active",
  "type": "api_key"
}
```

## Organization › External Keys

### Create External Key

**POST** `/v1/organizations/external_keys`

Create an external key config owned by the caller's organization.

#### Headers

- `"anthropic-version": optional string`

  The version of the Claude API you want to use.

  Read more about versioning and our version history [here](https://platform.claude.com/docs/en/api/versioning?sdk=http).

#### Body parameters

- `provider_config: AWSExternalKeyConfig or GCPExternalKeyConfig or AzureExternalKeyConfigParam`

  KMS provider identity and auth coordinates.

  - `AWSExternalKeyConfig object`

    - `type: "aws"`

    - `kms_arn: string`

      Full ARN of the AWS KMS key. On Claude Platform on AWS, alias ARNs are rejected, and your organization's own key must be a single-Region key.

      maxLength: 2048

    - `region: optional string or null`

      AWS region. Derived from `kms_arn` if omitted.

    - `role_arn: optional string or null`

      **Deprecated**: Leave this field out.

      IAM role ARN. This field is ignored.

  - `GCPExternalKeyConfig object`

    - `type: "gcp"`

    - `key_name: string`

      Full resource name of the Cloud KMS key.

  - `AzureExternalKeyConfigParam object`

    Azure Key Vault provider configuration.

    - `type: "azure"`

    - `key_name: string`

      Name of the key within the vault.

    - `tenant_id: string`

      Azure AD tenant ID.

    - `vault_uri: string`

      Key Vault data-plane URI — `https://{vault-name}.vault.azure.net` or `https://{hsm-name}.managedhsm.azure.net`.

    - `client_id: optional string or null`

      Azure AD application (client) ID. Omit to use Anthropic's multitenant app. Provide only if using a single-tenant app registration in the customer's directory.

- `display_name: optional string or null`

  Human-friendly display name.

  minLength: 1, maxLength: 255

- `geo: optional "us"`

  Data residency geo. Only `us` is supported.

- `user_profile_id: optional string or null`

  ID of a user profile to bind the key to. A user profile represents one of your customers: bind a customer's key to that customer's user profile. A key bound to a user profile can only be attached to a Workspace that has the same user profile, and the binding cannot be changed later. Omit this field only for your organization's own key, never a customer's. A key created without a user profile ID can't be attached to a Workspace that has a user profile, and you can't add one to the key later.

#### Returns

- `ExternalKey object`

  CMEK external key config belonging to the caller's organization.

  Configs are organization-scoped. Workspaces attach to a config; once any
  workspace references it, the provider fields become effectively immutable
  (existing encrypted data needs the config for decrypt).

  - `type: "external_key"`

    default: external_key

  - `id: string`

    Identifier of the external key config: a tagged ID prefixed `ekey_`, or, on Claude Platform on AWS, an AWS KMS key's ARN.

  - `attachment: ExternalKeyAttachedAttachment or ExternalKeyUnattachedAttachment`

    Whether any workspace uses this config to encrypt its data — counting live and archived workspaces (an archived workspace's data remains encrypted under the config), excluding deleted ones. Only an attached config is used by the encryption path; an `unattached` config is inert and can be deleted.

    - `ExternalKeyAttachedAttachment object`

      - `type: "attached"`

        default: attached

    - `ExternalKeyUnattachedAttachment object`

      - `type: "unattached"`

        default: unattached

  - `created_at: string`

    format: date-time

  - `display_name: string or null`

    Human-friendly display name. Null if none was set.

  - `geo: string`

    Data residency geo. Selects the region this key is used in.

  - `provider_config: AWSExternalKeyConfig or GCPExternalKeyConfig or AzureExternalKeyConfig`

    KMS provider identity and auth coordinates.

    - `AWSExternalKeyConfig object`

      - `type: "aws"`

      - `kms_arn: string`

        Full ARN of the AWS KMS key. On Claude Platform on AWS, alias ARNs are rejected, and your organization's own key must be a single-Region key.

        maxLength: 2048

      - `region: optional string or null`

        AWS region. Derived from `kms_arn` if omitted.

      - `role_arn: optional string or null`

        **Deprecated**: Leave this field out.

        IAM role ARN. This field is ignored.

    - `GCPExternalKeyConfig object`

      - `type: "gcp"`

      - `key_name: string`

        Full resource name of the Cloud KMS key.

    - `AzureExternalKeyConfig object`

      - `type: "azure"`

      - `key_name: string`

        Name of the key within the vault.

      - `tenant_id: string`

        Azure AD tenant ID.

      - `vault_uri: string`

        Key Vault data-plane URI — `https://{vault-name}.vault.azure.net` or `https://{hsm-name}.managedhsm.azure.net`.

      - `client_id: optional string or null`

        Azure AD application (client) ID. Omit to use Anthropic's multitenant app. Provide only if using a single-tenant app registration in the customer's directory.

  - `updated_at: string`

    format: date-time

  - `user_profile_id: string or null`

    ID of the user profile the key is bound to, or null if the key is not bound to one. A key bound to a user profile can only be attached to a Workspace that has the same user profile. A key that isn't bound can only be attached to a Workspace that has no user profile.

#### Errors

Any method can also return the general [HTTP errors](https://platform.claude.com/docs/en/api/errors?sdk=http).

Each code below is the value of `error.details.error_code` in the response body.

- `user_profile_not_found` (HTTP status 400)

  The request depends on a user profile that does not exist in the organization or is no longer active. The request either names this user profile by ID, or names a resource, such as an External Key, that is bound to it.

- `sandbox_egress_restricted` (HTTP status 403)

  The request came from a Claude sandbox with restricted network access, which is not allowed to make this request. Send it from outside the sandbox, or from a sandbox with unrestricted network access.

#### Example

```bash
curl https://api.anthropic.com/v1/organizations/external_keys \
    -H 'Content-Type: application/json' \
    -H 'anthropic-version: 2026-10-21' \
    -H "Authorization: Bearer $ANTHROPIC_API_KEY" \
    -d '{
          "provider_config": {
            "kms_arn": "arn:aws:kms:us-east-1:111122223333:key/abcd1234-5678-90ab-cdef-000011112222",
            "type": "aws"
          },
          "user_profile_id": "uprof_01SDCCSbTxrXDpWc1phhtcfK"
        }'
```

##### Response (200)

```json
{
  "id": "ekey_01SDCCSbTxrXDpWc1phhtcfK",
  "attachment": {
    "type": "attached"
  },
  "created_at": "2024-10-30T23:58:27.427722Z",
  "display_name": "prod-us-key",
  "geo": "us",
  "provider_config": {
    "kms_arn": "arn:aws:kms:us-east-1:111122223333:key/abcd1234-5678-90ab-cdef-000011112222",
    "type": "aws",
    "region": "us-east-1",
    "role_arn": "arn:aws:iam::111122223333:role/anthropic-cmek"
  },
  "type": "external_key",
  "updated_at": "2024-10-30T23:58:27.427722Z",
  "user_profile_id": "uprof_01SDCCSbTxrXDpWc1phhtcfK"
}
```

#### Example (Claude Platform on AWS)

```bash
curl https://aws-external-anthropic.$AWS_REGION.api.aws/v1/organizations/external_keys \
    -H 'Content-Type: application/json' \
    -H 'anthropic-version: 2026-10-21' \
    --aws-sigv4 "aws:amz:$AWS_REGION:aws-external-anthropic" \
    --user "$AWS_ACCESS_KEY_ID:$AWS_SECRET_ACCESS_KEY" \
    -H "x-amz-security-token: $AWS_SESSION_TOKEN" \
    -H "anthropic-workspace-id: $ANTHROPIC_AWS_WORKSPACE_ID" \
    -d '{
          "provider_config": {
            "kms_arn": "arn:aws:kms:us-east-1:111122223333:key/abcd1234-5678-90ab-cdef-000011112222",
            "type": "aws"
          },
          "user_profile_id": "uprof_01SDCCSbTxrXDpWc1phhtcfK"
        }'
```

#### Example (Google Cloud, Anthropic managed)

```bash
curl https://claude.googleapis.com/v1/projects/$ANTHROPIC_GOOGLE_CLOUD_PROJECT/locations/global/claudeOrganization/invoke/v1/organizations/external_keys \
    -H 'Content-Type: application/json' \
    -H 'anthropic-version: 2026-10-21' \
    -H "Authorization: Bearer $(gcloud auth application-default print-access-token)" \
    -d '{
          "provider_config": {
            "kms_arn": "arn:aws:kms:us-east-1:111122223333:key/abcd1234-5678-90ab-cdef-000011112222",
            "type": "aws"
          },
          "user_profile_id": "uprof_01SDCCSbTxrXDpWc1phhtcfK"
        }'
```

### List External Keys

**GET** `/v1/organizations/external_keys`

List external key configs in the caller's organization.

Results are ordered by creation time (newest first). Use the
`next_page` cursor from the response to fetch subsequent pages.

#### Query parameters

- `limit: optional number`

  Number of results per page.

  default: 20, minimum: 1, maximum: 100

- `page: optional string`

  Opaque cursor from a previous response's `next_page`.

#### Headers

- `"anthropic-version": optional string`

  The version of the Claude API you want to use.

  Read more about versioning and our version history [here](https://platform.claude.com/docs/en/api/versioning?sdk=http).

#### Returns

- `data: array of ExternalKey`

  - `type: "external_key"`

    default: external_key

  - `id: string`

    Identifier of the external key config: a tagged ID prefixed `ekey_`, or, on Claude Platform on AWS, an AWS KMS key's ARN.

  - `attachment: ExternalKeyAttachedAttachment or ExternalKeyUnattachedAttachment`

    Whether any workspace uses this config to encrypt its data — counting live and archived workspaces (an archived workspace's data remains encrypted under the config), excluding deleted ones. Only an attached config is used by the encryption path; an `unattached` config is inert and can be deleted.

    - `ExternalKeyAttachedAttachment object`

      - `type: "attached"`

        default: attached

    - `ExternalKeyUnattachedAttachment object`

      - `type: "unattached"`

        default: unattached

  - `created_at: string`

    format: date-time

  - `display_name: string or null`

    Human-friendly display name. Null if none was set.

  - `geo: string`

    Data residency geo. Selects the region this key is used in.

  - `provider_config: AWSExternalKeyConfig or GCPExternalKeyConfig or AzureExternalKeyConfig`

    KMS provider identity and auth coordinates.

    - `AWSExternalKeyConfig object`

      - `type: "aws"`

      - `kms_arn: string`

        Full ARN of the AWS KMS key. On Claude Platform on AWS, alias ARNs are rejected, and your organization's own key must be a single-Region key.

        maxLength: 2048

      - `region: optional string or null`

        AWS region. Derived from `kms_arn` if omitted.

      - `role_arn: optional string or null`

        **Deprecated**: Leave this field out.

        IAM role ARN. This field is ignored.

    - `GCPExternalKeyConfig object`

      - `type: "gcp"`

      - `key_name: string`

        Full resource name of the Cloud KMS key.

    - `AzureExternalKeyConfig object`

      - `type: "azure"`

      - `key_name: string`

        Name of the key within the vault.

      - `tenant_id: string`

        Azure AD tenant ID.

      - `vault_uri: string`

        Key Vault data-plane URI — `https://{vault-name}.vault.azure.net` or `https://{hsm-name}.managedhsm.azure.net`.

      - `client_id: optional string or null`

        Azure AD application (client) ID. Omit to use Anthropic's multitenant app. Provide only if using a single-tenant app registration in the customer's directory.

  - `updated_at: string`

    format: date-time

  - `user_profile_id: string or null`

    ID of the user profile the key is bound to, or null if the key is not bound to one. A key bound to a user profile can only be attached to a Workspace that has the same user profile. A key that isn't bound can only be attached to a Workspace that has no user profile.

- `next_page: string or null`

  Opaque cursor for the next page, or null if no more results. Pass as `?page=` to fetch the next page.

#### Example

```bash
curl https://api.anthropic.com/v1/organizations/external_keys \
    -H 'anthropic-version: 2026-10-21' \
    -H "Authorization: Bearer $ANTHROPIC_API_KEY"
```

##### Response (200)

```json
{
  "data": [
    {
      "id": "ekey_01SDCCSbTxrXDpWc1phhtcfK",
      "attachment": {
        "type": "attached"
      },
      "created_at": "2024-10-30T23:58:27.427722Z",
      "display_name": "prod-us-key",
      "geo": "us",
      "provider_config": {
        "kms_arn": "arn:aws:kms:us-east-1:111122223333:key/abcd1234-5678-90ab-cdef-000011112222",
        "type": "aws",
        "region": "us-east-1",
        "role_arn": "arn:aws:iam::111122223333:role/anthropic-cmek"
      },
      "type": "external_key",
      "updated_at": "2024-10-30T23:58:27.427722Z",
      "user_profile_id": "uprof_01SDCCSbTxrXDpWc1phhtcfK"
    }
  ],
  "next_page": "next_page"
}
```

#### Example (Claude Platform on AWS)

```bash
curl https://aws-external-anthropic.$AWS_REGION.api.aws/v1/organizations/external_keys \
    -H 'anthropic-version: 2026-10-21' \
    --aws-sigv4 "aws:amz:$AWS_REGION:aws-external-anthropic" \
    --user "$AWS_ACCESS_KEY_ID:$AWS_SECRET_ACCESS_KEY" \
    -H "x-amz-security-token: $AWS_SESSION_TOKEN" \
    -H "anthropic-workspace-id: $ANTHROPIC_AWS_WORKSPACE_ID"
```

#### Example (Google Cloud, Anthropic managed)

```bash
curl https://claude.googleapis.com/v1/projects/$ANTHROPIC_GOOGLE_CLOUD_PROJECT/locations/global/claudeOrganization/invoke/v1/organizations/external_keys \
    -H 'anthropic-version: 2026-10-21' \
    -H "Authorization: Bearer $(gcloud auth application-default print-access-token)"
```

### Get External Key

**GET** `/v1/organizations/external_keys/{external_key_id}`

Retrieve a single external key config in the caller's organization by ID.

#### Path parameters

- `external_key_id: string`

  ID of the External Key.

  maxLength: 2048

#### Headers

- `"anthropic-version": optional string`

  The version of the Claude API you want to use.

  Read more about versioning and our version history [here](https://platform.claude.com/docs/en/api/versioning?sdk=http).

#### Returns

- `ExternalKey object`

  CMEK external key config belonging to the caller's organization.

  Configs are organization-scoped. Workspaces attach to a config; once any
  workspace references it, the provider fields become effectively immutable
  (existing encrypted data needs the config for decrypt).

  - `type: "external_key"`

    default: external_key

  - `id: string`

    Identifier of the external key config: a tagged ID prefixed `ekey_`, or, on Claude Platform on AWS, an AWS KMS key's ARN.

  - `attachment: ExternalKeyAttachedAttachment or ExternalKeyUnattachedAttachment`

    Whether any workspace uses this config to encrypt its data — counting live and archived workspaces (an archived workspace's data remains encrypted under the config), excluding deleted ones. Only an attached config is used by the encryption path; an `unattached` config is inert and can be deleted.

    - `ExternalKeyAttachedAttachment object`

      - `type: "attached"`

        default: attached

    - `ExternalKeyUnattachedAttachment object`

      - `type: "unattached"`

        default: unattached

  - `created_at: string`

    format: date-time

  - `display_name: string or null`

    Human-friendly display name. Null if none was set.

  - `geo: string`

    Data residency geo. Selects the region this key is used in.

  - `provider_config: AWSExternalKeyConfig or GCPExternalKeyConfig or AzureExternalKeyConfig`

    KMS provider identity and auth coordinates.

    - `AWSExternalKeyConfig object`

      - `type: "aws"`

      - `kms_arn: string`

        Full ARN of the AWS KMS key. On Claude Platform on AWS, alias ARNs are rejected, and your organization's own key must be a single-Region key.

        maxLength: 2048

      - `region: optional string or null`

        AWS region. Derived from `kms_arn` if omitted.

      - `role_arn: optional string or null`

        **Deprecated**: Leave this field out.

        IAM role ARN. This field is ignored.

    - `GCPExternalKeyConfig object`

      - `type: "gcp"`

      - `key_name: string`

        Full resource name of the Cloud KMS key.

    - `AzureExternalKeyConfig object`

      - `type: "azure"`

      - `key_name: string`

        Name of the key within the vault.

      - `tenant_id: string`

        Azure AD tenant ID.

      - `vault_uri: string`

        Key Vault data-plane URI — `https://{vault-name}.vault.azure.net` or `https://{hsm-name}.managedhsm.azure.net`.

      - `client_id: optional string or null`

        Azure AD application (client) ID. Omit to use Anthropic's multitenant app. Provide only if using a single-tenant app registration in the customer's directory.

  - `updated_at: string`

    format: date-time

  - `user_profile_id: string or null`

    ID of the user profile the key is bound to, or null if the key is not bound to one. A key bound to a user profile can only be attached to a Workspace that has the same user profile. A key that isn't bound can only be attached to a Workspace that has no user profile.

#### Example

```bash
curl https://api.anthropic.com/v1/organizations/external_keys/$EXTERNAL_KEY_ID \
    -H 'anthropic-version: 2026-10-21' \
    -H "Authorization: Bearer $ANTHROPIC_API_KEY"
```

##### Response (200)

```json
{
  "id": "ekey_01SDCCSbTxrXDpWc1phhtcfK",
  "attachment": {
    "type": "attached"
  },
  "created_at": "2024-10-30T23:58:27.427722Z",
  "display_name": "prod-us-key",
  "geo": "us",
  "provider_config": {
    "kms_arn": "arn:aws:kms:us-east-1:111122223333:key/abcd1234-5678-90ab-cdef-000011112222",
    "type": "aws",
    "region": "us-east-1",
    "role_arn": "arn:aws:iam::111122223333:role/anthropic-cmek"
  },
  "type": "external_key",
  "updated_at": "2024-10-30T23:58:27.427722Z",
  "user_profile_id": "uprof_01SDCCSbTxrXDpWc1phhtcfK"
}
```

#### Example (Claude Platform on AWS)

```bash
curl https://aws-external-anthropic.$AWS_REGION.api.aws/v1/organizations/external_keys/$EXTERNAL_KEY_ID \
    -H 'anthropic-version: 2026-10-21' \
    --aws-sigv4 "aws:amz:$AWS_REGION:aws-external-anthropic" \
    --user "$AWS_ACCESS_KEY_ID:$AWS_SECRET_ACCESS_KEY" \
    -H "x-amz-security-token: $AWS_SESSION_TOKEN" \
    -H "anthropic-workspace-id: $ANTHROPIC_AWS_WORKSPACE_ID"
```

#### Example (Google Cloud, Anthropic managed)

```bash
curl https://claude.googleapis.com/v1/projects/$ANTHROPIC_GOOGLE_CLOUD_PROJECT/locations/global/claudeOrganization/invoke/v1/organizations/external_keys/$EXTERNAL_KEY_ID \
    -H 'anthropic-version: 2026-10-21' \
    -H "Authorization: Bearer $(gcloud auth application-default print-access-token)"
```

### Update External Key

**POST** `/v1/organizations/external_keys/{external_key_id}`

Partially update an external key config. Omitted fields are left unchanged.

`display_name` is always editable. `geo` and `provider_config` cannot
be changed once any workspace references this config, and a Google Cloud
key's provider and `key_name` cannot be changed at all.

#### Path parameters

- `external_key_id: string`

  ID of the External Key.

  maxLength: 2048

#### Headers

- `"anthropic-version": optional string`

  The version of the Claude API you want to use.

  Read more about versioning and our version history [here](https://platform.claude.com/docs/en/api/versioning?sdk=http).

#### Body parameters

- `display_name: optional string or null`

  Human-friendly display name.

  minLength: 1, maxLength: 255

- `geo: optional "us" or null`

  Data residency geo. Only `us` is supported.

- `provider_config: optional AWSExternalKeyConfig or GCPExternalKeyConfig or AzureExternalKeyConfigParam or null`

  KMS provider identity and auth coordinates.

  - `AWSExternalKeyConfig object`

    - `type: "aws"`

    - `kms_arn: string`

      Full ARN of the AWS KMS key. On Claude Platform on AWS, alias ARNs are rejected, and your organization's own key must be a single-Region key.

      maxLength: 2048

    - `region: optional string or null`

      AWS region. Derived from `kms_arn` if omitted.

    - `role_arn: optional string or null`

      **Deprecated**: Leave this field out.

      IAM role ARN. This field is ignored.

  - `GCPExternalKeyConfig object`

    - `type: "gcp"`

    - `key_name: string`

      Full resource name of the Cloud KMS key.

  - `AzureExternalKeyConfigParam object`

    Azure Key Vault provider configuration.

    - `type: "azure"`

    - `key_name: string`

      Name of the key within the vault.

    - `tenant_id: string`

      Azure AD tenant ID.

    - `vault_uri: string`

      Key Vault data-plane URI — `https://{vault-name}.vault.azure.net` or `https://{hsm-name}.managedhsm.azure.net`.

    - `client_id: optional string or null`

      Azure AD application (client) ID. Omit to use Anthropic's multitenant app. Provide only if using a single-tenant app registration in the customer's directory.

#### Returns

- `ExternalKey object`

  CMEK external key config belonging to the caller's organization.

  Configs are organization-scoped. Workspaces attach to a config; once any
  workspace references it, the provider fields become effectively immutable
  (existing encrypted data needs the config for decrypt).

  - `type: "external_key"`

    default: external_key

  - `id: string`

    Identifier of the external key config: a tagged ID prefixed `ekey_`, or, on Claude Platform on AWS, an AWS KMS key's ARN.

  - `attachment: ExternalKeyAttachedAttachment or ExternalKeyUnattachedAttachment`

    Whether any workspace uses this config to encrypt its data — counting live and archived workspaces (an archived workspace's data remains encrypted under the config), excluding deleted ones. Only an attached config is used by the encryption path; an `unattached` config is inert and can be deleted.

    - `ExternalKeyAttachedAttachment object`

      - `type: "attached"`

        default: attached

    - `ExternalKeyUnattachedAttachment object`

      - `type: "unattached"`

        default: unattached

  - `created_at: string`

    format: date-time

  - `display_name: string or null`

    Human-friendly display name. Null if none was set.

  - `geo: string`

    Data residency geo. Selects the region this key is used in.

  - `provider_config: AWSExternalKeyConfig or GCPExternalKeyConfig or AzureExternalKeyConfig`

    KMS provider identity and auth coordinates.

    - `AWSExternalKeyConfig object`

      - `type: "aws"`

      - `kms_arn: string`

        Full ARN of the AWS KMS key. On Claude Platform on AWS, alias ARNs are rejected, and your organization's own key must be a single-Region key.

        maxLength: 2048

      - `region: optional string or null`

        AWS region. Derived from `kms_arn` if omitted.

      - `role_arn: optional string or null`

        **Deprecated**: Leave this field out.

        IAM role ARN. This field is ignored.

    - `GCPExternalKeyConfig object`

      - `type: "gcp"`

      - `key_name: string`

        Full resource name of the Cloud KMS key.

    - `AzureExternalKeyConfig object`

      - `type: "azure"`

      - `key_name: string`

        Name of the key within the vault.

      - `tenant_id: string`

        Azure AD tenant ID.

      - `vault_uri: string`

        Key Vault data-plane URI — `https://{vault-name}.vault.azure.net` or `https://{hsm-name}.managedhsm.azure.net`.

      - `client_id: optional string or null`

        Azure AD application (client) ID. Omit to use Anthropic's multitenant app. Provide only if using a single-tenant app registration in the customer's directory.

  - `updated_at: string`

    format: date-time

  - `user_profile_id: string or null`

    ID of the user profile the key is bound to, or null if the key is not bound to one. A key bound to a user profile can only be attached to a Workspace that has the same user profile. A key that isn't bound can only be attached to a Workspace that has no user profile.

#### Errors

Any method can also return the general [HTTP errors](https://platform.claude.com/docs/en/api/errors?sdk=http).

Each code below is the value of `error.details.error_code` in the response body.

- `external_key_in_workspace_policy` (HTTP status 400)

  The External Key can't be deleted or reconfigured while the organization's Workspace Policy lists it as an allowed key.

- `sandbox_egress_restricted` (HTTP status 403)

  The request came from a Claude sandbox with restricted network access, which is not allowed to make this request. Send it from outside the sandbox, or from a sandbox with unrestricted network access.

#### Example

```bash
curl https://api.anthropic.com/v1/organizations/external_keys/$EXTERNAL_KEY_ID \
    -H 'Content-Type: application/json' \
    -H 'anthropic-version: 2026-10-21' \
    -H "Authorization: Bearer $ANTHROPIC_API_KEY" \
    -d '{}'
```

##### Response (200)

```json
{
  "id": "ekey_01SDCCSbTxrXDpWc1phhtcfK",
  "attachment": {
    "type": "attached"
  },
  "created_at": "2024-10-30T23:58:27.427722Z",
  "display_name": "prod-us-key",
  "geo": "us",
  "provider_config": {
    "kms_arn": "arn:aws:kms:us-east-1:111122223333:key/abcd1234-5678-90ab-cdef-000011112222",
    "type": "aws",
    "region": "us-east-1",
    "role_arn": "arn:aws:iam::111122223333:role/anthropic-cmek"
  },
  "type": "external_key",
  "updated_at": "2024-10-30T23:58:27.427722Z",
  "user_profile_id": "uprof_01SDCCSbTxrXDpWc1phhtcfK"
}
```

#### Example (Claude Platform on AWS)

```bash
curl https://aws-external-anthropic.$AWS_REGION.api.aws/v1/organizations/external_keys/$EXTERNAL_KEY_ID \
    -H 'Content-Type: application/json' \
    -H 'anthropic-version: 2026-10-21' \
    --aws-sigv4 "aws:amz:$AWS_REGION:aws-external-anthropic" \
    --user "$AWS_ACCESS_KEY_ID:$AWS_SECRET_ACCESS_KEY" \
    -H "x-amz-security-token: $AWS_SESSION_TOKEN" \
    -H "anthropic-workspace-id: $ANTHROPIC_AWS_WORKSPACE_ID" \
    -d '{}'
```

#### Example (Google Cloud, Anthropic managed)

```bash
curl https://claude.googleapis.com/v1/projects/$ANTHROPIC_GOOGLE_CLOUD_PROJECT/locations/global/claudeOrganization/invoke/v1/organizations/external_keys/$EXTERNAL_KEY_ID \
    -H 'Content-Type: application/json' \
    -H 'anthropic-version: 2026-10-21' \
    -H "Authorization: Bearer $(gcloud auth application-default print-access-token)" \
    -d '{}'
```

### Delete External Key

**DELETE** `/v1/organizations/external_keys/{external_key_id}`

Delete an external key config.

The request is rejected if any workspace still references this config.

#### Path parameters

- `external_key_id: string`

  ID of the External Key.

  maxLength: 2048

#### Headers

- `"anthropic-version": optional string`

  The version of the Claude API you want to use.

  Read more about versioning and our version history [here](https://platform.claude.com/docs/en/api/versioning?sdk=http).

#### Returns

- `type: "external_key_deleted"`

  default: external_key_deleted

- `external_key_id: string`

  ID of the deleted External Key.

- `id: string`

  **Deprecated**: Use `external_key_id` instead; `id` always has the same value.

  ID of the deleted External Key.

#### Errors

Any method can also return the general [HTTP errors](https://platform.claude.com/docs/en/api/errors?sdk=http).

Each code below is the value of `error.details.error_code` in the response body.

- `external_key_in_workspace_policy` (HTTP status 400)

  The External Key can't be deleted or reconfigured while the organization's Workspace Policy lists it as an allowed key.

- `sandbox_egress_restricted` (HTTP status 403)

  The request came from a Claude sandbox with restricted network access, which is not allowed to make this request. Send it from outside the sandbox, or from a sandbox with unrestricted network access.

#### Example

```bash
curl https://api.anthropic.com/v1/organizations/external_keys/$EXTERNAL_KEY_ID \
    -X DELETE \
    -H 'anthropic-version: 2026-10-21' \
    -H "Authorization: Bearer $ANTHROPIC_API_KEY"
```

##### Response (200)

```json
{
  "id": "ekey_01AbCdEfGhIjKlMnOpQrStUv",
  "external_key_id": "ekey_01AbCdEfGhIjKlMnOpQrStUv",
  "type": "external_key_deleted"
}
```

#### Example (Claude Platform on AWS)

```bash
curl https://aws-external-anthropic.$AWS_REGION.api.aws/v1/organizations/external_keys/$EXTERNAL_KEY_ID \
    -X DELETE \
    -H 'anthropic-version: 2026-10-21' \
    --aws-sigv4 "aws:amz:$AWS_REGION:aws-external-anthropic" \
    --user "$AWS_ACCESS_KEY_ID:$AWS_SECRET_ACCESS_KEY" \
    -H "x-amz-security-token: $AWS_SESSION_TOKEN" \
    -H "anthropic-workspace-id: $ANTHROPIC_AWS_WORKSPACE_ID"
```

#### Example (Google Cloud, Anthropic managed)

```bash
curl https://claude.googleapis.com/v1/projects/$ANTHROPIC_GOOGLE_CLOUD_PROJECT/locations/global/claudeOrganization/invoke/v1/organizations/external_keys/$EXTERNAL_KEY_ID \
    -X DELETE \
    -H 'anthropic-version: 2026-10-21' \
    -H "Authorization: Bearer $(gcloud auth application-default print-access-token)"
```

### Validate External Key

**POST** `/v1/organizations/external_keys/{external_key_id}/validate`

Validate an external key config against the customer's KMS.

Anthropic performs an encrypt/decrypt roundtrip against the configured
KMS key and waits up to 30 seconds for the result. The response status is
`success` if the roundtrip succeeded, or `failure` with an error
message if it failed or timed out.

#### Path parameters

- `external_key_id: string`

  ID of the External Key.

  maxLength: 2048

#### Headers

- `"anthropic-version": optional string`

  The version of the Claude API you want to use.

  Read more about versioning and our version history [here](https://platform.claude.com/docs/en/api/versioning?sdk=http).

#### Returns

- `type: "external_key_validation"`

  default: external_key_validation

- `error: string or null`

  Error message when status is `failure`. Null otherwise.

- `status: "failure" or "success"`

  `success` — encrypt/decrypt roundtrip succeeded. `failure` — the roundtrip failed or timed out; see `error`.

  - `"failure"`

  - `"success"`

#### Errors

Any method can also return the general [HTTP errors](https://platform.claude.com/docs/en/api/errors?sdk=http).

Each code below is the value of `error.details.error_code` in the response body.

- `sandbox_egress_restricted` (HTTP status 403)

  The request came from a Claude sandbox with restricted network access, which is not allowed to make this request. Send it from outside the sandbox, or from a sandbox with unrestricted network access.

#### Example

```bash
curl https://api.anthropic.com/v1/organizations/external_keys/$EXTERNAL_KEY_ID/validate \
    -X POST \
    -H 'Content-Length: 0' \
    -H 'anthropic-version: 2026-10-21' \
    -H "Authorization: Bearer $ANTHROPIC_API_KEY"
```

##### Response (200)

```json
{
  "error": "error",
  "status": "failure",
  "type": "external_key_validation"
}
```

#### Example (Google Cloud, Anthropic managed)

```bash
curl https://claude.googleapis.com/v1/projects/$ANTHROPIC_GOOGLE_CLOUD_PROJECT/locations/global/claudeOrganization/invoke/v1/organizations/external_keys/$EXTERNAL_KEY_ID/validate \
    -X POST \
    -H 'Content-Length: 0' \
    -H 'anthropic-version: 2026-10-21' \
    -H "Authorization: Bearer $(gcloud auth application-default print-access-token)"
```

## Organization › Federation › Issuers

### Create Federation Issuer

**POST** `/v1/organizations/federation_issuers`

**Requires an OAuth access token with the `org:admin` scope**, from `ant auth login --scope org:admin` or a workload identity federation rule; Admin API keys are not accepted. See [Manage WIF with the Admin API](https://platform.claude.com/docs/en/manage-claude/wif-admin-api?sdk=http).

Register an OIDC issuer that Anthropic will trust for workload identity
federation in your organization.

The `jwks` field controls how the issuer's signing keys are obtained and
takes one of three shapes selected by `type`: `discovery` (resolve keys
through OIDC discovery), `explicit_url` (fetch keys from a fixed JWKS
URL), or `inline` (provide a static key set). When `jwks.type` is
`discovery` and no `discovery_base` is set, the issuer URL must be
publicly reachable over HTTPS so Anthropic can fetch the discovery
document; for `explicit_url` and `inline` modes the issuer URL is only
matched as the JWT's `iss` claim and is not fetched.

#### Headers

- `"anthropic-version": optional string`

  The version of the Claude API you want to use.

  Read more about versioning and our version history [here](https://platform.claude.com/docs/en/api/versioning?sdk=http).

#### Body parameters

- `issuer_url: string`

  The `iss` claim value to match against.

  minLength: 1

- `name: string`

  Slug identifier (lowercase, digits, hyphens). Unique within the organization; a duplicate name returns 409.

  minLength: 1, maxLength: 255

- `check_jti: optional boolean or null`

  Whether the jwt-bearer exchange enforces JTI single-use (replay protection) for tokens from this issuer. Defaults to true. Applies only to assertions carrying a `jti` claim; tokens without one are accepted without single-use enforcement.

- `jwks: optional JWKSDiscovery or JWKSExplicitURL or JWKSInline`

  How signing keys are obtained. Defaults to OIDC discovery.

  - `JWKSDiscovery object`

    JWKS via the issuer's OIDC discovery document.

    - `type: "discovery"`

    - `ca_cert_pem: optional string or null`

      Optional custom CA (PEM) for TLS verification of the JWKS fetch.

      maxLength: 8192

    - `discovery_base: optional string or null`

      Set when the discovery URL differs from `issuer_url`.

  - `JWKSExplicitURL object`

    JWKS fetched from a fixed endpoint.

    - `type: "explicit_url"`

    - `url: string`

      JWKS endpoint.

      minLength: 1

    - `ca_cert_pem: optional string or null`

      Optional custom CA (PEM) for TLS verification of the JWKS fetch.

      maxLength: 8192

  - `JWKSInline object`

    JWKS supplied directly; no network fetch.

    - `type: "inline"`

    - `keys: array of map[unknown]`

      Inline JWK objects.

      minItems: 1

- `max_jwt_lifetime_seconds: optional number or null`

  Maximum allowed iat→exp spread for assertions from this issuer (1-176400 seconds, i.e. up to 49h). Defaults to 3600 (1h). Assertions must carry both `iat` and `exp`; a missing `iat` is rejected.

  minimum: 1, maximum: 176400

#### Returns

- `FederationIssuer object`

  Registered external OIDC identity provider.

  Records an external IdP the organization trusts for the RFC 7523
  jwt-bearer grant. The `issuer_url` must match the JWT `iss` claim exactly.

  - `type: "federation_issuer"`

    default: federation_issuer

  - `id: string`

    Tagged ID of the federation issuer.

  - `archived_at: string or null`

    If set, all rules referencing this issuer reject token exchange.

    format: date-time

  - `archived_by_actor_id: string or null`

    Tagged ID (`user_`/`svac_`) of the actor that archived this issuer.

  - `check_jti: boolean`

    Whether the jwt-bearer exchange enforces JTI single-use (replay protection) for tokens from this issuer. Applies only to assertions carrying a `jti` claim; tokens without one are accepted without single-use enforcement.

  - `created_at: string`

    When this issuer was created.

    format: date-time

  - `created_by_actor_id: string or null`

    Tagged ID (`user_`/`svac_`) of the actor that created this issuer.

  - `issuer_url: string`

    The `iss` claim value. Incoming JWTs must match exactly.

  - `jwks: JWKSDiscovery or JWKSExplicitURL or JWKSInline`

    How signing keys are obtained for signature verification.

    - `JWKSDiscovery object`

      JWKS via the issuer's OIDC discovery document.

      - `type: "discovery"`

      - `ca_cert_pem: optional string or null`

        Optional custom CA (PEM) for TLS verification of the JWKS fetch.

        maxLength: 8192

      - `discovery_base: optional string or null`

        Set when the discovery URL differs from `issuer_url`.

    - `JWKSExplicitURL object`

      JWKS fetched from a fixed endpoint.

      - `type: "explicit_url"`

      - `url: string`

        JWKS endpoint.

        minLength: 1

      - `ca_cert_pem: optional string or null`

        Optional custom CA (PEM) for TLS verification of the JWKS fetch.

        maxLength: 8192

    - `JWKSInline object`

      JWKS supplied directly; no network fetch.

      - `type: "inline"`

      - `keys: array of map[unknown]`

        Inline JWK objects.

        minItems: 1

  - `jwks_polling_disabled_at: string or null`

    If set, Anthropic's JWKS poller has paused polling for this issuer after repeated fetch failures. Re-enable by sending `jwks_polling_disabled: false` via the issuer update endpoint (POST) once the upstream JWKS endpoint is fixed. You may need a Console session for this if the issuer backs a rule with any scope other than `workspace:developer` or `workspace:inference`. See [Permissions and constraints](https://platform.claude.com/docs/en/manage-claude/wif-admin-api?sdk=http#permissions-and-constraints).

    format: date-time

  - `max_jwt_lifetime_seconds: number`

    Maximum allowed iat→exp spread for assertions from this issuer (1-176400 seconds, i.e. up to 49h). Assertions must carry both `iat` and `exp`; a missing `iat` is rejected.

  - `name: string`

    Admin-chosen slug identifier.

  - `poll_status: FederationIssuerPollStatus or null`

    Live state of Anthropic's JWKS polling for this issuer. Populated on both single-issuer retrieval and list responses, including archived issuers. Typically null for inline-key issuers (no polling), or when poll status is temporarily unavailable or polling has not started yet.

    - `consecutive_failures: number`

      Consecutive fetch failures since the last success.

    - `last_fetched_at: string or null`

      When the last successful fetch completed.

      format: date-time

    - `next_poll_at: string or null`

      When the next fetch is scheduled. Null if paused.

      format: date-time

  - `updated_at: string`

    When this issuer was last updated.

    format: date-time

  - `updated_by_actor_id: string or null`

    Tagged ID (`user_`/`svac_`) of the actor that last updated this issuer.

#### Errors

Any method can also return the general [HTTP errors](https://platform.claude.com/docs/en/api/errors?sdk=http).

Each code below is the value of `error.details.error_code` in the response body.

- `sandbox_egress_restricted` (HTTP status 403)

  The request came from a Claude sandbox with restricted network access, which is not allowed to make this request. Send it from outside the sandbox, or from a sandbox with unrestricted network access.

#### Example

```bash
curl https://api.anthropic.com/v1/organizations/federation_issuers \
    -H 'Content-Type: application/json' \
    -H 'anthropic-version: 2026-10-21' \
    -H "Authorization: Bearer $ANTHROPIC_API_KEY" \
    -d '{
          "issuer_url": "https://token.actions.githubusercontent.com",
          "name": "github-actions"
        }'
```

##### Response (200)

```json
{
  "id": "fdis_01SDCCSbTxrXDpWc1phhtcfK",
  "archived_at": "2019-12-27T18:11:19.117Z",
  "archived_by_actor_id": "archived_by_actor_id",
  "check_jti": true,
  "created_at": "2024-10-30T23:58:27.427722Z",
  "created_by_actor_id": "created_by_actor_id",
  "issuer_url": "https://token.actions.githubusercontent.com",
  "jwks": {
    "type": "discovery",
    "ca_cert_pem": "ca_cert_pem",
    "discovery_base": "discovery_base"
  },
  "jwks_polling_disabled_at": "2019-12-27T18:11:19.117Z",
  "max_jwt_lifetime_seconds": 0,
  "name": "github-actions",
  "poll_status": {
    "consecutive_failures": 0,
    "last_fetched_at": "2019-12-27T18:11:19.117Z",
    "next_poll_at": "2019-12-27T18:11:19.117Z"
  },
  "type": "federation_issuer",
  "updated_at": "2024-10-30T23:58:27.427722Z",
  "updated_by_actor_id": "updated_by_actor_id"
}
```

### List Federation Issuers

**GET** `/v1/organizations/federation_issuers`

**Requires an OAuth access token with the `org:admin` scope**, from `ant auth login --scope org:admin` or a workload identity federation rule; Admin API keys are not accepted. See [Manage WIF with the Admin API](https://platform.claude.com/docs/en/manage-claude/wif-admin-api?sdk=http).

List federation issuers in your organization.

Archived issuers are excluded unless `include_archived=true`.

#### Query parameters

- `include_archived: optional boolean`

  Include archived resources. Defaults to false.

  default: false

- `limit: optional number`

  Number of results per page.

  default: 20, minimum: 1, maximum: 100

- `page: optional string`

  Opaque cursor from a previous response's `next_page`.

#### Headers

- `"anthropic-version": optional string`

  The version of the Claude API you want to use.

  Read more about versioning and our version history [here](https://platform.claude.com/docs/en/api/versioning?sdk=http).

#### Returns

- `data: array of FederationIssuer`

  - `type: "federation_issuer"`

    default: federation_issuer

  - `id: string`

    Tagged ID of the federation issuer.

  - `archived_at: string or null`

    If set, all rules referencing this issuer reject token exchange.

    format: date-time

  - `archived_by_actor_id: string or null`

    Tagged ID (`user_`/`svac_`) of the actor that archived this issuer.

  - `check_jti: boolean`

    Whether the jwt-bearer exchange enforces JTI single-use (replay protection) for tokens from this issuer. Applies only to assertions carrying a `jti` claim; tokens without one are accepted without single-use enforcement.

  - `created_at: string`

    When this issuer was created.

    format: date-time

  - `created_by_actor_id: string or null`

    Tagged ID (`user_`/`svac_`) of the actor that created this issuer.

  - `issuer_url: string`

    The `iss` claim value. Incoming JWTs must match exactly.

  - `jwks: JWKSDiscovery or JWKSExplicitURL or JWKSInline`

    How signing keys are obtained for signature verification.

    - `JWKSDiscovery object`

      JWKS via the issuer's OIDC discovery document.

      - `type: "discovery"`

      - `ca_cert_pem: optional string or null`

        Optional custom CA (PEM) for TLS verification of the JWKS fetch.

        maxLength: 8192

      - `discovery_base: optional string or null`

        Set when the discovery URL differs from `issuer_url`.

    - `JWKSExplicitURL object`

      JWKS fetched from a fixed endpoint.

      - `type: "explicit_url"`

      - `url: string`

        JWKS endpoint.

        minLength: 1

      - `ca_cert_pem: optional string or null`

        Optional custom CA (PEM) for TLS verification of the JWKS fetch.

        maxLength: 8192

    - `JWKSInline object`

      JWKS supplied directly; no network fetch.

      - `type: "inline"`

      - `keys: array of map[unknown]`

        Inline JWK objects.

        minItems: 1

  - `jwks_polling_disabled_at: string or null`

    If set, Anthropic's JWKS poller has paused polling for this issuer after repeated fetch failures. Re-enable by sending `jwks_polling_disabled: false` via the issuer update endpoint (POST) once the upstream JWKS endpoint is fixed. You may need a Console session for this if the issuer backs a rule with any scope other than `workspace:developer` or `workspace:inference`. See [Permissions and constraints](https://platform.claude.com/docs/en/manage-claude/wif-admin-api?sdk=http#permissions-and-constraints).

    format: date-time

  - `max_jwt_lifetime_seconds: number`

    Maximum allowed iat→exp spread for assertions from this issuer (1-176400 seconds, i.e. up to 49h). Assertions must carry both `iat` and `exp`; a missing `iat` is rejected.

  - `name: string`

    Admin-chosen slug identifier.

  - `poll_status: FederationIssuerPollStatus or null`

    Live state of Anthropic's JWKS polling for this issuer. Populated on both single-issuer retrieval and list responses, including archived issuers. Typically null for inline-key issuers (no polling), or when poll status is temporarily unavailable or polling has not started yet.

    - `consecutive_failures: number`

      Consecutive fetch failures since the last success.

    - `last_fetched_at: string or null`

      When the last successful fetch completed.

      format: date-time

    - `next_poll_at: string or null`

      When the next fetch is scheduled. Null if paused.

      format: date-time

  - `updated_at: string`

    When this issuer was last updated.

    format: date-time

  - `updated_by_actor_id: string or null`

    Tagged ID (`user_`/`svac_`) of the actor that last updated this issuer.

- `next_page: string or null`

  Opaque cursor for the next page, or null if no more results.

#### Example

```bash
curl https://api.anthropic.com/v1/organizations/federation_issuers \
    -H 'anthropic-version: 2026-10-21' \
    -H "Authorization: Bearer $ANTHROPIC_API_KEY"
```

##### Response (200)

```json
{
  "data": [
    {
      "id": "fdis_01SDCCSbTxrXDpWc1phhtcfK",
      "archived_at": "2019-12-27T18:11:19.117Z",
      "archived_by_actor_id": "archived_by_actor_id",
      "check_jti": true,
      "created_at": "2024-10-30T23:58:27.427722Z",
      "created_by_actor_id": "created_by_actor_id",
      "issuer_url": "https://token.actions.githubusercontent.com",
      "jwks": {
        "type": "discovery",
        "ca_cert_pem": "ca_cert_pem",
        "discovery_base": "discovery_base"
      },
      "jwks_polling_disabled_at": "2019-12-27T18:11:19.117Z",
      "max_jwt_lifetime_seconds": 0,
      "name": "github-actions",
      "poll_status": {
        "consecutive_failures": 0,
        "last_fetched_at": "2019-12-27T18:11:19.117Z",
        "next_poll_at": "2019-12-27T18:11:19.117Z"
      },
      "type": "federation_issuer",
      "updated_at": "2024-10-30T23:58:27.427722Z",
      "updated_by_actor_id": "updated_by_actor_id"
    }
  ],
  "next_page": "next_page"
}
```

### Get Federation Issuer

**GET** `/v1/organizations/federation_issuers/{federation_issuer_id}`

**Requires an OAuth access token with the `org:admin` scope**, from `ant auth login --scope org:admin` or a workload identity federation rule; Admin API keys are not accepted. See [Manage WIF with the Admin API](https://platform.claude.com/docs/en/manage-claude/wif-admin-api?sdk=http).

Retrieve a federation issuer by its ID (`fdis_...`).

#### Path parameters

- `federation_issuer_id: string`

  ID of the federation issuer.

#### Headers

- `"anthropic-version": optional string`

  The version of the Claude API you want to use.

  Read more about versioning and our version history [here](https://platform.claude.com/docs/en/api/versioning?sdk=http).

#### Returns

- `FederationIssuer object`

  Registered external OIDC identity provider.

  Records an external IdP the organization trusts for the RFC 7523
  jwt-bearer grant. The `issuer_url` must match the JWT `iss` claim exactly.

  - `type: "federation_issuer"`

    default: federation_issuer

  - `id: string`

    Tagged ID of the federation issuer.

  - `archived_at: string or null`

    If set, all rules referencing this issuer reject token exchange.

    format: date-time

  - `archived_by_actor_id: string or null`

    Tagged ID (`user_`/`svac_`) of the actor that archived this issuer.

  - `check_jti: boolean`

    Whether the jwt-bearer exchange enforces JTI single-use (replay protection) for tokens from this issuer. Applies only to assertions carrying a `jti` claim; tokens without one are accepted without single-use enforcement.

  - `created_at: string`

    When this issuer was created.

    format: date-time

  - `created_by_actor_id: string or null`

    Tagged ID (`user_`/`svac_`) of the actor that created this issuer.

  - `issuer_url: string`

    The `iss` claim value. Incoming JWTs must match exactly.

  - `jwks: JWKSDiscovery or JWKSExplicitURL or JWKSInline`

    How signing keys are obtained for signature verification.

    - `JWKSDiscovery object`

      JWKS via the issuer's OIDC discovery document.

      - `type: "discovery"`

      - `ca_cert_pem: optional string or null`

        Optional custom CA (PEM) for TLS verification of the JWKS fetch.

        maxLength: 8192

      - `discovery_base: optional string or null`

        Set when the discovery URL differs from `issuer_url`.

    - `JWKSExplicitURL object`

      JWKS fetched from a fixed endpoint.

      - `type: "explicit_url"`

      - `url: string`

        JWKS endpoint.

        minLength: 1

      - `ca_cert_pem: optional string or null`

        Optional custom CA (PEM) for TLS verification of the JWKS fetch.

        maxLength: 8192

    - `JWKSInline object`

      JWKS supplied directly; no network fetch.

      - `type: "inline"`

      - `keys: array of map[unknown]`

        Inline JWK objects.

        minItems: 1

  - `jwks_polling_disabled_at: string or null`

    If set, Anthropic's JWKS poller has paused polling for this issuer after repeated fetch failures. Re-enable by sending `jwks_polling_disabled: false` via the issuer update endpoint (POST) once the upstream JWKS endpoint is fixed. You may need a Console session for this if the issuer backs a rule with any scope other than `workspace:developer` or `workspace:inference`. See [Permissions and constraints](https://platform.claude.com/docs/en/manage-claude/wif-admin-api?sdk=http#permissions-and-constraints).

    format: date-time

  - `max_jwt_lifetime_seconds: number`

    Maximum allowed iat→exp spread for assertions from this issuer (1-176400 seconds, i.e. up to 49h). Assertions must carry both `iat` and `exp`; a missing `iat` is rejected.

  - `name: string`

    Admin-chosen slug identifier.

  - `poll_status: FederationIssuerPollStatus or null`

    Live state of Anthropic's JWKS polling for this issuer. Populated on both single-issuer retrieval and list responses, including archived issuers. Typically null for inline-key issuers (no polling), or when poll status is temporarily unavailable or polling has not started yet.

    - `consecutive_failures: number`

      Consecutive fetch failures since the last success.

    - `last_fetched_at: string or null`

      When the last successful fetch completed.

      format: date-time

    - `next_poll_at: string or null`

      When the next fetch is scheduled. Null if paused.

      format: date-time

  - `updated_at: string`

    When this issuer was last updated.

    format: date-time

  - `updated_by_actor_id: string or null`

    Tagged ID (`user_`/`svac_`) of the actor that last updated this issuer.

#### Example

```bash
curl https://api.anthropic.com/v1/organizations/federation_issuers/$FEDERATION_ISSUER_ID \
    -H 'anthropic-version: 2026-10-21' \
    -H "Authorization: Bearer $ANTHROPIC_API_KEY"
```

##### Response (200)

```json
{
  "id": "fdis_01SDCCSbTxrXDpWc1phhtcfK",
  "archived_at": "2019-12-27T18:11:19.117Z",
  "archived_by_actor_id": "archived_by_actor_id",
  "check_jti": true,
  "created_at": "2024-10-30T23:58:27.427722Z",
  "created_by_actor_id": "created_by_actor_id",
  "issuer_url": "https://token.actions.githubusercontent.com",
  "jwks": {
    "type": "discovery",
    "ca_cert_pem": "ca_cert_pem",
    "discovery_base": "discovery_base"
  },
  "jwks_polling_disabled_at": "2019-12-27T18:11:19.117Z",
  "max_jwt_lifetime_seconds": 0,
  "name": "github-actions",
  "poll_status": {
    "consecutive_failures": 0,
    "last_fetched_at": "2019-12-27T18:11:19.117Z",
    "next_poll_at": "2019-12-27T18:11:19.117Z"
  },
  "type": "federation_issuer",
  "updated_at": "2024-10-30T23:58:27.427722Z",
  "updated_by_actor_id": "updated_by_actor_id"
}
```

### Update Federation Issuer

**POST** `/v1/organizations/federation_issuers/{federation_issuer_id}`

**Requires an OAuth access token with the `org:admin` scope**, from `ant auth login --scope org:admin` or a workload identity federation rule; Admin API keys are not accepted. See [Manage WIF with the Admin API](https://platform.claude.com/docs/en/manage-claude/wif-admin-api?sdk=http).

Partially update a federation issuer.

Setting `jwks` replaces the full JWKS shape at once. Archived issuers
cannot be updated; this returns 400. Create a new issuer instead.

To update an issuer that backs a rule with a scope other than
`workspace:developer` or `workspace:inference`, you may need a Console
session. See [Permissions and
constraints](https://platform.claude.com/docs/en/manage-claude/wif-admin-api?sdk=http#permissions-and-constraints).

#### Path parameters

- `federation_issuer_id: string`

  ID of the federation issuer to update.

#### Headers

- `"anthropic-version": optional string`

  The version of the Claude API you want to use.

  Read more about versioning and our version history [here](https://platform.claude.com/docs/en/api/versioning?sdk=http).

#### Body parameters

- `check_jti: optional boolean or null`

  Whether the jwt-bearer exchange enforces JTI single-use (replay protection) for tokens from this issuer. Applies only to assertions carrying a `jti` claim; tokens without one are accepted without single-use enforcement.

- `issuer_url: optional string or null`

  Replaces the `iss` claim value to match against. For discovery-mode issuers without a `discovery_base`, this is also the URL Anthropic fetches the OIDC discovery document and signing keys from, so changing it repoints the JWKS source. Changing the issuer URL to a well-known shared platform is rejected while any live rule under this issuer would not constrain tenant identity.

  minLength: 1

- `jwks: optional JWKSDiscovery or JWKSExplicitURL or JWKSInline or null`

  Replaces the entire JWKS configuration.

  - `JWKSDiscovery object`

    JWKS via the issuer's OIDC discovery document.

    - `type: "discovery"`

    - `ca_cert_pem: optional string or null`

      Optional custom CA (PEM) for TLS verification of the JWKS fetch.

      maxLength: 8192

    - `discovery_base: optional string or null`

      Set when the discovery URL differs from `issuer_url`.

  - `JWKSExplicitURL object`

    JWKS fetched from a fixed endpoint.

    - `type: "explicit_url"`

    - `url: string`

      JWKS endpoint.

      minLength: 1

    - `ca_cert_pem: optional string or null`

      Optional custom CA (PEM) for TLS verification of the JWKS fetch.

      maxLength: 8192

  - `JWKSInline object`

    JWKS supplied directly; no network fetch.

    - `type: "inline"`

    - `keys: array of map[unknown]`

      Inline JWK objects.

      minItems: 1

- `jwks_polling_disabled: optional boolean or null`

  Only `false` is accepted, to re-enable polling after the system pauses it. Polling is paused automatically; sending `true` is rejected.

- `max_jwt_lifetime_seconds: optional number or null`

  Maximum allowed iat→exp spread for assertions from this issuer (1-176400 seconds, i.e. up to 49h). Assertions must carry both `iat` and `exp`; a missing `iat` is rejected.

  minimum: 1, maximum: 176400

- `name: optional string or null`

  Replaces the slug identifier (lowercase, digits, hyphens). Unique within the organization; a duplicate name returns 409.

  minLength: 1, maxLength: 255

#### Returns

- `FederationIssuer object`

  Registered external OIDC identity provider.

  Records an external IdP the organization trusts for the RFC 7523
  jwt-bearer grant. The `issuer_url` must match the JWT `iss` claim exactly.

  - `type: "federation_issuer"`

    default: federation_issuer

  - `id: string`

    Tagged ID of the federation issuer.

  - `archived_at: string or null`

    If set, all rules referencing this issuer reject token exchange.

    format: date-time

  - `archived_by_actor_id: string or null`

    Tagged ID (`user_`/`svac_`) of the actor that archived this issuer.

  - `check_jti: boolean`

    Whether the jwt-bearer exchange enforces JTI single-use (replay protection) for tokens from this issuer. Applies only to assertions carrying a `jti` claim; tokens without one are accepted without single-use enforcement.

  - `created_at: string`

    When this issuer was created.

    format: date-time

  - `created_by_actor_id: string or null`

    Tagged ID (`user_`/`svac_`) of the actor that created this issuer.

  - `issuer_url: string`

    The `iss` claim value. Incoming JWTs must match exactly.

  - `jwks: JWKSDiscovery or JWKSExplicitURL or JWKSInline`

    How signing keys are obtained for signature verification.

    - `JWKSDiscovery object`

      JWKS via the issuer's OIDC discovery document.

      - `type: "discovery"`

      - `ca_cert_pem: optional string or null`

        Optional custom CA (PEM) for TLS verification of the JWKS fetch.

        maxLength: 8192

      - `discovery_base: optional string or null`

        Set when the discovery URL differs from `issuer_url`.

    - `JWKSExplicitURL object`

      JWKS fetched from a fixed endpoint.

      - `type: "explicit_url"`

      - `url: string`

        JWKS endpoint.

        minLength: 1

      - `ca_cert_pem: optional string or null`

        Optional custom CA (PEM) for TLS verification of the JWKS fetch.

        maxLength: 8192

    - `JWKSInline object`

      JWKS supplied directly; no network fetch.

      - `type: "inline"`

      - `keys: array of map[unknown]`

        Inline JWK objects.

        minItems: 1

  - `jwks_polling_disabled_at: string or null`

    If set, Anthropic's JWKS poller has paused polling for this issuer after repeated fetch failures. Re-enable by sending `jwks_polling_disabled: false` via the issuer update endpoint (POST) once the upstream JWKS endpoint is fixed. You may need a Console session for this if the issuer backs a rule with any scope other than `workspace:developer` or `workspace:inference`. See [Permissions and constraints](https://platform.claude.com/docs/en/manage-claude/wif-admin-api?sdk=http#permissions-and-constraints).

    format: date-time

  - `max_jwt_lifetime_seconds: number`

    Maximum allowed iat→exp spread for assertions from this issuer (1-176400 seconds, i.e. up to 49h). Assertions must carry both `iat` and `exp`; a missing `iat` is rejected.

  - `name: string`

    Admin-chosen slug identifier.

  - `poll_status: FederationIssuerPollStatus or null`

    Live state of Anthropic's JWKS polling for this issuer. Populated on both single-issuer retrieval and list responses, including archived issuers. Typically null for inline-key issuers (no polling), or when poll status is temporarily unavailable or polling has not started yet.

    - `consecutive_failures: number`

      Consecutive fetch failures since the last success.

    - `last_fetched_at: string or null`

      When the last successful fetch completed.

      format: date-time

    - `next_poll_at: string or null`

      When the next fetch is scheduled. Null if paused.

      format: date-time

  - `updated_at: string`

    When this issuer was last updated.

    format: date-time

  - `updated_by_actor_id: string or null`

    Tagged ID (`user_`/`svac_`) of the actor that last updated this issuer.

#### Errors

Any method can also return the general [HTTP errors](https://platform.claude.com/docs/en/api/errors?sdk=http).

Each code below is the value of `error.details.error_code` in the response body.

- `sandbox_egress_restricted` (HTTP status 403)

  The request came from a Claude sandbox with restricted network access, which is not allowed to make this request. Send it from outside the sandbox, or from a sandbox with unrestricted network access.

#### Example

```bash
curl https://api.anthropic.com/v1/organizations/federation_issuers/$FEDERATION_ISSUER_ID \
    -H 'Content-Type: application/json' \
    -H 'anthropic-version: 2026-10-21' \
    -H "Authorization: Bearer $ANTHROPIC_API_KEY" \
    -d '{}'
```

##### Response (200)

```json
{
  "id": "fdis_01SDCCSbTxrXDpWc1phhtcfK",
  "archived_at": "2019-12-27T18:11:19.117Z",
  "archived_by_actor_id": "archived_by_actor_id",
  "check_jti": true,
  "created_at": "2024-10-30T23:58:27.427722Z",
  "created_by_actor_id": "created_by_actor_id",
  "issuer_url": "https://token.actions.githubusercontent.com",
  "jwks": {
    "type": "discovery",
    "ca_cert_pem": "ca_cert_pem",
    "discovery_base": "discovery_base"
  },
  "jwks_polling_disabled_at": "2019-12-27T18:11:19.117Z",
  "max_jwt_lifetime_seconds": 0,
  "name": "github-actions",
  "poll_status": {
    "consecutive_failures": 0,
    "last_fetched_at": "2019-12-27T18:11:19.117Z",
    "next_poll_at": "2019-12-27T18:11:19.117Z"
  },
  "type": "federation_issuer",
  "updated_at": "2024-10-30T23:58:27.427722Z",
  "updated_by_actor_id": "updated_by_actor_id"
}
```

### Archive Federation Issuer

**POST** `/v1/organizations/federation_issuers/{federation_issuer_id}/archive`

**Requires an OAuth access token with the `org:admin` scope**, from `ant auth login --scope org:admin` or a workload identity federation rule; Admin API keys are not accepted. See [Manage WIF with the Admin API](https://platform.claude.com/docs/en/manage-claude/wif-admin-api?sdk=http).

Archive a federation issuer.

Idempotent; re-archiving returns the issuer with its original
`archived_at`. Rejected with 400 if any live (non-archived) federation
rule still references the issuer; archive those rules first (a rule's
issuer cannot be changed), or recreate them against another issuer.

#### Path parameters

- `federation_issuer_id: string`

  ID of the federation issuer to archive.

#### Headers

- `"anthropic-version": optional string`

  The version of the Claude API you want to use.

  Read more about versioning and our version history [here](https://platform.claude.com/docs/en/api/versioning?sdk=http).

#### Returns

- `FederationIssuer object`

  Registered external OIDC identity provider.

  Records an external IdP the organization trusts for the RFC 7523
  jwt-bearer grant. The `issuer_url` must match the JWT `iss` claim exactly.

  - `type: "federation_issuer"`

    default: federation_issuer

  - `id: string`

    Tagged ID of the federation issuer.

  - `archived_at: string or null`

    If set, all rules referencing this issuer reject token exchange.

    format: date-time

  - `archived_by_actor_id: string or null`

    Tagged ID (`user_`/`svac_`) of the actor that archived this issuer.

  - `check_jti: boolean`

    Whether the jwt-bearer exchange enforces JTI single-use (replay protection) for tokens from this issuer. Applies only to assertions carrying a `jti` claim; tokens without one are accepted without single-use enforcement.

  - `created_at: string`

    When this issuer was created.

    format: date-time

  - `created_by_actor_id: string or null`

    Tagged ID (`user_`/`svac_`) of the actor that created this issuer.

  - `issuer_url: string`

    The `iss` claim value. Incoming JWTs must match exactly.

  - `jwks: JWKSDiscovery or JWKSExplicitURL or JWKSInline`

    How signing keys are obtained for signature verification.

    - `JWKSDiscovery object`

      JWKS via the issuer's OIDC discovery document.

      - `type: "discovery"`

      - `ca_cert_pem: optional string or null`

        Optional custom CA (PEM) for TLS verification of the JWKS fetch.

        maxLength: 8192

      - `discovery_base: optional string or null`

        Set when the discovery URL differs from `issuer_url`.

    - `JWKSExplicitURL object`

      JWKS fetched from a fixed endpoint.

      - `type: "explicit_url"`

      - `url: string`

        JWKS endpoint.

        minLength: 1

      - `ca_cert_pem: optional string or null`

        Optional custom CA (PEM) for TLS verification of the JWKS fetch.

        maxLength: 8192

    - `JWKSInline object`

      JWKS supplied directly; no network fetch.

      - `type: "inline"`

      - `keys: array of map[unknown]`

        Inline JWK objects.

        minItems: 1

  - `jwks_polling_disabled_at: string or null`

    If set, Anthropic's JWKS poller has paused polling for this issuer after repeated fetch failures. Re-enable by sending `jwks_polling_disabled: false` via the issuer update endpoint (POST) once the upstream JWKS endpoint is fixed. You may need a Console session for this if the issuer backs a rule with any scope other than `workspace:developer` or `workspace:inference`. See [Permissions and constraints](https://platform.claude.com/docs/en/manage-claude/wif-admin-api?sdk=http#permissions-and-constraints).

    format: date-time

  - `max_jwt_lifetime_seconds: number`

    Maximum allowed iat→exp spread for assertions from this issuer (1-176400 seconds, i.e. up to 49h). Assertions must carry both `iat` and `exp`; a missing `iat` is rejected.

  - `name: string`

    Admin-chosen slug identifier.

  - `poll_status: FederationIssuerPollStatus or null`

    Live state of Anthropic's JWKS polling for this issuer. Populated on both single-issuer retrieval and list responses, including archived issuers. Typically null for inline-key issuers (no polling), or when poll status is temporarily unavailable or polling has not started yet.

    - `consecutive_failures: number`

      Consecutive fetch failures since the last success.

    - `last_fetched_at: string or null`

      When the last successful fetch completed.

      format: date-time

    - `next_poll_at: string or null`

      When the next fetch is scheduled. Null if paused.

      format: date-time

  - `updated_at: string`

    When this issuer was last updated.

    format: date-time

  - `updated_by_actor_id: string or null`

    Tagged ID (`user_`/`svac_`) of the actor that last updated this issuer.

#### Errors

Any method can also return the general [HTTP errors](https://platform.claude.com/docs/en/api/errors?sdk=http).

Each code below is the value of `error.details.error_code` in the response body.

- `sandbox_egress_restricted` (HTTP status 403)

  The request came from a Claude sandbox with restricted network access, which is not allowed to make this request. Send it from outside the sandbox, or from a sandbox with unrestricted network access.

#### Example

```bash
curl https://api.anthropic.com/v1/organizations/federation_issuers/$FEDERATION_ISSUER_ID/archive \
    -X POST \
    -H 'Content-Length: 0' \
    -H 'anthropic-version: 2026-10-21' \
    -H "Authorization: Bearer $ANTHROPIC_API_KEY"
```

##### Response (200)

```json
{
  "id": "fdis_01SDCCSbTxrXDpWc1phhtcfK",
  "archived_at": "2019-12-27T18:11:19.117Z",
  "archived_by_actor_id": "archived_by_actor_id",
  "check_jti": true,
  "created_at": "2024-10-30T23:58:27.427722Z",
  "created_by_actor_id": "created_by_actor_id",
  "issuer_url": "https://token.actions.githubusercontent.com",
  "jwks": {
    "type": "discovery",
    "ca_cert_pem": "ca_cert_pem",
    "discovery_base": "discovery_base"
  },
  "jwks_polling_disabled_at": "2019-12-27T18:11:19.117Z",
  "max_jwt_lifetime_seconds": 0,
  "name": "github-actions",
  "poll_status": {
    "consecutive_failures": 0,
    "last_fetched_at": "2019-12-27T18:11:19.117Z",
    "next_poll_at": "2019-12-27T18:11:19.117Z"
  },
  "type": "federation_issuer",
  "updated_at": "2024-10-30T23:58:27.427722Z",
  "updated_by_actor_id": "updated_by_actor_id"
}
```

## Organization › Federation › Rules

### Create Federation Rule

**POST** `/v1/organizations/federation_rules`

**Requires an OAuth access token with the `org:admin` scope**, from `ant auth login --scope org:admin` or a workload identity federation rule; Admin API keys are not accepted. See [Manage WIF with the Admin API](https://platform.claude.com/docs/en/manage-claude/wif-admin-api?sdk=http).

Create a federation rule owned by your organization.

The referenced issuer and the target service account must already exist
in the same organization; invalid references are rejected with a 400
error. The workspace reference is validated. Membership is not checked
at rule creation: token exchange resolves a single enabled workspace per
call and is rejected unless the target service account is a member of
that workspace (it is implicitly a member of the default workspace).
Rules on well-known shared issuers (GitHub Actions, GitLab, Buildkite,
Terraform Cloud, Google) must constrain tenant identity via an
identity-bearing claim, a tenant-pinning subject prefix (such as
`repo:YOUR_ORG/...`), or a CEL condition referencing one of those
identity claims (e.g. `claims.repository_owner`). With an OAuth token, you can
manage rules whose `oauth_scope` is `workspace:developer` or
`workspace:inference`. For other scopes, you may need a Console session. See
[Permissions and
constraints](https://platform.claude.com/docs/en/manage-claude/wif-admin-api?sdk=http#permissions-and-constraints).

#### Headers

- `"anthropic-version": optional string`

  The version of the Claude API you want to use.

  Read more about versioning and our version history [here](https://platform.claude.com/docs/en/api/versioning?sdk=http).

#### Body parameters

- `issuer_id: string`

  Tagged ID of the federation issuer.

- `match: FederationRuleMatch`

  Conditions the verified JWT must satisfy for this rule to apply. At least one of `subject_prefix` (other than a wildcard-only value like `*`), `claims`, or `condition` is required; `audience` alone is not sufficient, and neither is an `iss` entry in `claims` that equals the issuer's own `issuer_url`.

  - `audience: optional string or null`

    Exact match against the `aud` claim (any element if array). When omitted, the JWT's `aud` must still equal Anthropic's expected audience for the issuer; setting this field overrides that default.

    maxLength: 1024

  - `claims: optional map[string] or null`

    Exact-match `{claim: value}` pairs against top-level claims. Only string-valued claims can be matched; use `condition` for non-string claims.

  - `condition: optional string or null`

    CEL expression over claims for logic the structural fields can't express. Must evaluate to a boolean and may reference only the `claims` variable; a constant-true expression (such as `true`) is rejected with 400.

    maxLength: 4096

  - `subject_prefix: optional string or null`

    Match the verified JWT `sub` claim. Exact match unless the value ends with `*`, in which case it is a prefix match. Example: `repo:my-org/my-repo:ref:refs/heads/main`.

    maxLength: 1024

- `name: string`

  Slug identifier (lowercase, digits, hyphens). Unique within the organization; a duplicate name returns 409.

  minLength: 1, maxLength: 255

- `oauth_scope: string`

  Space-separated OAuth scopes. With an OAuth token, you can set `workspace:developer` or `workspace:inference`. To set other scopes, such as `org:admin`, you may need a Console session. See [Permissions and constraints](https://platform.claude.com/docs/en/manage-claude/wif-admin-api?sdk=http#permissions-and-constraints).

  minLength: 1

- `target: ServiceAccountTarget`

  Identity that tokens minted via this rule act as. Currently always a `service_account` target.

  - `type: "service_account"`

  - `service_account_id: string`

    Tagged ID of the service account to mint tokens for.

  - `service_account_name: optional string or null`

    Service account's display name at read time. Ignored on writes.

- `applies_to_all_workspaces: optional boolean`

  When true, enable this rule for every workspace in the org (including workspaces created later).

- `attributes: optional map[string] or null`

  CEL expressions `{name: expr}` extracting named values from claims. Not yet supported; any non-empty value is rejected with 400.

- `description: optional string or null`

  Optional free-text description.

  maxLength: 2000

- `token_lifetime_seconds: optional number`

  Lifetime in seconds for access tokens minted via this rule (60-86400). Defaults to 3600 (1h). Minted tokens are capped at `max(60, min(this value, 2 × remaining assertion validity))` seconds.

  minimum: 60, maximum: 86400

- `workspace_id: optional string or null`

  Tagged ID of the workspace to enable this rule for. Required unless `applies_to_all_workspaces` is true. Additional workspaces can be added via the `/federation_rules/{federation_rule_id}/workspaces` sub-resource.

#### Returns

- `FederationRule object`

  Authorization rule binding an external OIDC identity to Anthropic.

  Evaluates the match conditions and mints an OAuth access token for the
  resolved target, scoped to a single workspace where the rule is enabled
  (chosen by the caller at exchange time when the rule is enabled for more
  than one). For rules enabled via `workspace_ids` or
  `applies_to_all_workspaces`, the target service account must be a member
  of that workspace (it is implicitly a member of the default workspace);
  rules carrying only the legacy `workspace_id` binding do not enforce
  this.

  - `type: "federation_rule"`

    default: federation_rule

  - `id: string`

    Tagged ID of the federation rule.

  - `applies_to_all_workspaces: boolean`

    When true, this rule is enabled for every workspace in the org (including ones created after the rule). `workspace_ids` is ignored at exchange time.

  - `archived_at: string or null`

    If set, this rule is archived and rejects token exchange.

    format: date-time

  - `archived_by_actor_id: string or null`

    Tagged ID (`user_`/`svac_`) of the actor that archived this rule.

  - `attributes: map[string] or null`

    CEL expressions extracting named values from claims. Not yet supported; always null.

  - `created_at: string`

    When this rule was created.

    format: date-time

  - `created_by_actor_id: string or null`

    Tagged ID (`user_`/`svac_`) of the actor that created this rule.

  - `description: string or null`

    Optional free-text description.

  - `issuer_id: string`

    Tagged ID of the issuer whose tokens this rule accepts.

  - `issuer_name: string or null`

    Issuer's display name at read time.

  - `match: FederationRuleMatch`

    Conditions the verified JWT must satisfy for this rule to apply. All populated matcher fields must pass.

    - `audience: optional string or null`

      Exact match against the `aud` claim (any element if array). When omitted, the JWT's `aud` must still equal Anthropic's expected audience for the issuer; setting this field overrides that default.

      maxLength: 1024

    - `claims: optional map[string] or null`

      Exact-match `{claim: value}` pairs against top-level claims. Only string-valued claims can be matched; use `condition` for non-string claims.

    - `condition: optional string or null`

      CEL expression over claims for logic the structural fields can't express. Must evaluate to a boolean and may reference only the `claims` variable; a constant-true expression (such as `true`) is rejected with 400.

      maxLength: 4096

    - `subject_prefix: optional string or null`

      Match the verified JWT `sub` claim. Exact match unless the value ends with `*`, in which case it is a prefix match. Example: `repo:my-org/my-repo:ref:refs/heads/main`.

      maxLength: 1024

  - `name: string`

    Admin-chosen slug identifier.

  - `oauth_scope: string`

    Space-separated OAuth scopes granted on the minted token.

  - `target: ServiceAccountTarget`

    What this rule targets. Check `type` before reading the other fields. Tokens minted via a rule whose target `type` is `service_account` act as that service account.

    - `type: "service_account"`

    - `service_account_id: string`

      Tagged ID of the service account to mint tokens for.

    - `service_account_name: optional string or null`

      Service account's display name at read time. Ignored on writes.

  - `token_lifetime_seconds: number`

    Lifetime in seconds of access tokens minted via this rule. Minted tokens are capped at `max(60, min(this value, 2 × remaining assertion validity))` seconds.

  - `updated_at: string`

    When this rule was last updated.

    format: date-time

  - `updated_by_actor_id: string or null`

    Tagged ID (`user_`/`svac_`) of the actor that last updated this rule.

  - `workspace_id: string or null`

    Legacy single-workspace binding. Prefer `workspace_ids` and the `/federation_rules/{federation_rule_id}/workspaces` sub-resource for managing workspace enablement.

  - `workspace_ids: array of string`

    Tagged IDs of the workspaces this rule is enabled for. May be empty for older rules that only carry the legacy `workspace_id` binding. Ignored at exchange time when `applies_to_all_workspaces` is true (the list may still be non-empty).

#### Errors

Any method can also return the general [HTTP errors](https://platform.claude.com/docs/en/api/errors?sdk=http).

Each code below is the value of `error.details.error_code` in the response body.

- `sandbox_egress_restricted` (HTTP status 403)

  The request came from a Claude sandbox with restricted network access, which is not allowed to make this request. Send it from outside the sandbox, or from a sandbox with unrestricted network access.

#### Example

```bash
curl https://api.anthropic.com/v1/organizations/federation_rules \
    -H 'Content-Type: application/json' \
    -H 'anthropic-version: 2026-10-21' \
    -H "Authorization: Bearer $ANTHROPIC_API_KEY" \
    -d '{
          "issuer_id": "fdis_01SDCCSbTxrXDpWc1phhtcfK",
          "match": {
            "claims": {
              "event_name": "push",
              "ref": "refs/heads/main",
              "repository_id": "123456789",
              "repository_owner_id": "987654321"
            }
          },
          "name": "prod-deploy-pipeline",
          "oauth_scope": "workspace:developer",
          "target": {
            "service_account_id": "svac_01SDCCSbTxrXDpWc1phhtcfK",
            "type": "service_account"
          },
          "workspace_id": "wrkspc_01AbCdEfGhJkLmNpQrStUvWx"
        }'
```

##### Response (200)

```json
{
  "id": "fdrl_01SDCCSbTxrXDpWc1phhtcfK",
  "applies_to_all_workspaces": true,
  "archived_at": "2019-12-27T18:11:19.117Z",
  "archived_by_actor_id": "archived_by_actor_id",
  "attributes": {
    "foo": "string"
  },
  "created_at": "2024-10-30T23:58:27.427722Z",
  "created_by_actor_id": "created_by_actor_id",
  "description": "description",
  "issuer_id": "issuer_id",
  "issuer_name": "issuer_name",
  "match": {
    "audience": "audience",
    "claims": {
      "foo": "string"
    },
    "condition": "condition",
    "subject_prefix": "subject_prefix"
  },
  "name": "prod-deploy-pipeline",
  "oauth_scope": "oauth_scope",
  "target": {
    "service_account_id": "svac_01SDCCSbTxrXDpWc1phhtcfK",
    "type": "service_account",
    "service_account_name": "service_account_name"
  },
  "token_lifetime_seconds": 0,
  "type": "federation_rule",
  "updated_at": "2024-10-30T23:58:27.427722Z",
  "updated_by_actor_id": "updated_by_actor_id",
  "workspace_id": "workspace_id",
  "workspace_ids": [
    "string"
  ]
}
```

### List Federation Rules

**GET** `/v1/organizations/federation_rules`

**Requires an OAuth access token with the `org:admin` scope**, from `ant auth login --scope org:admin` or a workload identity federation rule; Admin API keys are not accepted. See [Manage WIF with the Admin API](https://platform.claude.com/docs/en/manage-claude/wif-admin-api?sdk=http).

List federation rules in your organization.

Optionally filter by issuer with `issuer_id`. Archived rules are excluded
unless `include_archived=true`.

#### Query parameters

- `include_archived: optional boolean`

  Include archived resources. Defaults to false.

  default: false

- `issuer_id: optional string`

  Filter to rules referencing this federation issuer.

- `limit: optional number`

  Number of results per page.

  default: 20, minimum: 1, maximum: 100

- `page: optional string`

  Opaque cursor from a previous response's `next_page`.

#### Headers

- `"anthropic-version": optional string`

  The version of the Claude API you want to use.

  Read more about versioning and our version history [here](https://platform.claude.com/docs/en/api/versioning?sdk=http).

#### Returns

- `data: array of FederationRule`

  - `type: "federation_rule"`

    default: federation_rule

  - `id: string`

    Tagged ID of the federation rule.

  - `applies_to_all_workspaces: boolean`

    When true, this rule is enabled for every workspace in the org (including ones created after the rule). `workspace_ids` is ignored at exchange time.

  - `archived_at: string or null`

    If set, this rule is archived and rejects token exchange.

    format: date-time

  - `archived_by_actor_id: string or null`

    Tagged ID (`user_`/`svac_`) of the actor that archived this rule.

  - `attributes: map[string] or null`

    CEL expressions extracting named values from claims. Not yet supported; always null.

  - `created_at: string`

    When this rule was created.

    format: date-time

  - `created_by_actor_id: string or null`

    Tagged ID (`user_`/`svac_`) of the actor that created this rule.

  - `description: string or null`

    Optional free-text description.

  - `issuer_id: string`

    Tagged ID of the issuer whose tokens this rule accepts.

  - `issuer_name: string or null`

    Issuer's display name at read time.

  - `match: FederationRuleMatch`

    Conditions the verified JWT must satisfy for this rule to apply. All populated matcher fields must pass.

    - `audience: optional string or null`

      Exact match against the `aud` claim (any element if array). When omitted, the JWT's `aud` must still equal Anthropic's expected audience for the issuer; setting this field overrides that default.

      maxLength: 1024

    - `claims: optional map[string] or null`

      Exact-match `{claim: value}` pairs against top-level claims. Only string-valued claims can be matched; use `condition` for non-string claims.

    - `condition: optional string or null`

      CEL expression over claims for logic the structural fields can't express. Must evaluate to a boolean and may reference only the `claims` variable; a constant-true expression (such as `true`) is rejected with 400.

      maxLength: 4096

    - `subject_prefix: optional string or null`

      Match the verified JWT `sub` claim. Exact match unless the value ends with `*`, in which case it is a prefix match. Example: `repo:my-org/my-repo:ref:refs/heads/main`.

      maxLength: 1024

  - `name: string`

    Admin-chosen slug identifier.

  - `oauth_scope: string`

    Space-separated OAuth scopes granted on the minted token.

  - `target: ServiceAccountTarget`

    What this rule targets. Check `type` before reading the other fields. Tokens minted via a rule whose target `type` is `service_account` act as that service account.

    - `type: "service_account"`

    - `service_account_id: string`

      Tagged ID of the service account to mint tokens for.

    - `service_account_name: optional string or null`

      Service account's display name at read time. Ignored on writes.

  - `token_lifetime_seconds: number`

    Lifetime in seconds of access tokens minted via this rule. Minted tokens are capped at `max(60, min(this value, 2 × remaining assertion validity))` seconds.

  - `updated_at: string`

    When this rule was last updated.

    format: date-time

  - `updated_by_actor_id: string or null`

    Tagged ID (`user_`/`svac_`) of the actor that last updated this rule.

  - `workspace_id: string or null`

    Legacy single-workspace binding. Prefer `workspace_ids` and the `/federation_rules/{federation_rule_id}/workspaces` sub-resource for managing workspace enablement.

  - `workspace_ids: array of string`

    Tagged IDs of the workspaces this rule is enabled for. May be empty for older rules that only carry the legacy `workspace_id` binding. Ignored at exchange time when `applies_to_all_workspaces` is true (the list may still be non-empty).

- `next_page: string or null`

  Opaque cursor for the next page, or null if no more results.

#### Example

```bash
curl https://api.anthropic.com/v1/organizations/federation_rules \
    -H 'anthropic-version: 2026-10-21' \
    -H "Authorization: Bearer $ANTHROPIC_API_KEY"
```

##### Response (200)

```json
{
  "data": [
    {
      "id": "fdrl_01SDCCSbTxrXDpWc1phhtcfK",
      "applies_to_all_workspaces": true,
      "archived_at": "2019-12-27T18:11:19.117Z",
      "archived_by_actor_id": "archived_by_actor_id",
      "attributes": {
        "foo": "string"
      },
      "created_at": "2024-10-30T23:58:27.427722Z",
      "created_by_actor_id": "created_by_actor_id",
      "description": "description",
      "issuer_id": "issuer_id",
      "issuer_name": "issuer_name",
      "match": {
        "audience": "audience",
        "claims": {
          "foo": "string"
        },
        "condition": "condition",
        "subject_prefix": "subject_prefix"
      },
      "name": "prod-deploy-pipeline",
      "oauth_scope": "oauth_scope",
      "target": {
        "service_account_id": "svac_01SDCCSbTxrXDpWc1phhtcfK",
        "type": "service_account",
        "service_account_name": "service_account_name"
      },
      "token_lifetime_seconds": 0,
      "type": "federation_rule",
      "updated_at": "2024-10-30T23:58:27.427722Z",
      "updated_by_actor_id": "updated_by_actor_id",
      "workspace_id": "workspace_id",
      "workspace_ids": [
        "string"
      ]
    }
  ],
  "next_page": "next_page"
}
```

### Get Federation Rule

**GET** `/v1/organizations/federation_rules/{federation_rule_id}`

**Requires an OAuth access token with the `org:admin` scope**, from `ant auth login --scope org:admin` or a workload identity federation rule; Admin API keys are not accepted. See [Manage WIF with the Admin API](https://platform.claude.com/docs/en/manage-claude/wif-admin-api?sdk=http).

Retrieve a federation rule by its ID (`fdrl_...`).

#### Path parameters

- `federation_rule_id: string`

  ID of the federation rule.

#### Headers

- `"anthropic-version": optional string`

  The version of the Claude API you want to use.

  Read more about versioning and our version history [here](https://platform.claude.com/docs/en/api/versioning?sdk=http).

#### Returns

- `FederationRule object`

  Authorization rule binding an external OIDC identity to Anthropic.

  Evaluates the match conditions and mints an OAuth access token for the
  resolved target, scoped to a single workspace where the rule is enabled
  (chosen by the caller at exchange time when the rule is enabled for more
  than one). For rules enabled via `workspace_ids` or
  `applies_to_all_workspaces`, the target service account must be a member
  of that workspace (it is implicitly a member of the default workspace);
  rules carrying only the legacy `workspace_id` binding do not enforce
  this.

  - `type: "federation_rule"`

    default: federation_rule

  - `id: string`

    Tagged ID of the federation rule.

  - `applies_to_all_workspaces: boolean`

    When true, this rule is enabled for every workspace in the org (including ones created after the rule). `workspace_ids` is ignored at exchange time.

  - `archived_at: string or null`

    If set, this rule is archived and rejects token exchange.

    format: date-time

  - `archived_by_actor_id: string or null`

    Tagged ID (`user_`/`svac_`) of the actor that archived this rule.

  - `attributes: map[string] or null`

    CEL expressions extracting named values from claims. Not yet supported; always null.

  - `created_at: string`

    When this rule was created.

    format: date-time

  - `created_by_actor_id: string or null`

    Tagged ID (`user_`/`svac_`) of the actor that created this rule.

  - `description: string or null`

    Optional free-text description.

  - `issuer_id: string`

    Tagged ID of the issuer whose tokens this rule accepts.

  - `issuer_name: string or null`

    Issuer's display name at read time.

  - `match: FederationRuleMatch`

    Conditions the verified JWT must satisfy for this rule to apply. All populated matcher fields must pass.

    - `audience: optional string or null`

      Exact match against the `aud` claim (any element if array). When omitted, the JWT's `aud` must still equal Anthropic's expected audience for the issuer; setting this field overrides that default.

      maxLength: 1024

    - `claims: optional map[string] or null`

      Exact-match `{claim: value}` pairs against top-level claims. Only string-valued claims can be matched; use `condition` for non-string claims.

    - `condition: optional string or null`

      CEL expression over claims for logic the structural fields can't express. Must evaluate to a boolean and may reference only the `claims` variable; a constant-true expression (such as `true`) is rejected with 400.

      maxLength: 4096

    - `subject_prefix: optional string or null`

      Match the verified JWT `sub` claim. Exact match unless the value ends with `*`, in which case it is a prefix match. Example: `repo:my-org/my-repo:ref:refs/heads/main`.

      maxLength: 1024

  - `name: string`

    Admin-chosen slug identifier.

  - `oauth_scope: string`

    Space-separated OAuth scopes granted on the minted token.

  - `target: ServiceAccountTarget`

    What this rule targets. Check `type` before reading the other fields. Tokens minted via a rule whose target `type` is `service_account` act as that service account.

    - `type: "service_account"`

    - `service_account_id: string`

      Tagged ID of the service account to mint tokens for.

    - `service_account_name: optional string or null`

      Service account's display name at read time. Ignored on writes.

  - `token_lifetime_seconds: number`

    Lifetime in seconds of access tokens minted via this rule. Minted tokens are capped at `max(60, min(this value, 2 × remaining assertion validity))` seconds.

  - `updated_at: string`

    When this rule was last updated.

    format: date-time

  - `updated_by_actor_id: string or null`

    Tagged ID (`user_`/`svac_`) of the actor that last updated this rule.

  - `workspace_id: string or null`

    Legacy single-workspace binding. Prefer `workspace_ids` and the `/federation_rules/{federation_rule_id}/workspaces` sub-resource for managing workspace enablement.

  - `workspace_ids: array of string`

    Tagged IDs of the workspaces this rule is enabled for. May be empty for older rules that only carry the legacy `workspace_id` binding. Ignored at exchange time when `applies_to_all_workspaces` is true (the list may still be non-empty).

#### Example

```bash
curl https://api.anthropic.com/v1/organizations/federation_rules/$FEDERATION_RULE_ID \
    -H 'anthropic-version: 2026-10-21' \
    -H "Authorization: Bearer $ANTHROPIC_API_KEY"
```

##### Response (200)

```json
{
  "id": "fdrl_01SDCCSbTxrXDpWc1phhtcfK",
  "applies_to_all_workspaces": true,
  "archived_at": "2019-12-27T18:11:19.117Z",
  "archived_by_actor_id": "archived_by_actor_id",
  "attributes": {
    "foo": "string"
  },
  "created_at": "2024-10-30T23:58:27.427722Z",
  "created_by_actor_id": "created_by_actor_id",
  "description": "description",
  "issuer_id": "issuer_id",
  "issuer_name": "issuer_name",
  "match": {
    "audience": "audience",
    "claims": {
      "foo": "string"
    },
    "condition": "condition",
    "subject_prefix": "subject_prefix"
  },
  "name": "prod-deploy-pipeline",
  "oauth_scope": "oauth_scope",
  "target": {
    "service_account_id": "svac_01SDCCSbTxrXDpWc1phhtcfK",
    "type": "service_account",
    "service_account_name": "service_account_name"
  },
  "token_lifetime_seconds": 0,
  "type": "federation_rule",
  "updated_at": "2024-10-30T23:58:27.427722Z",
  "updated_by_actor_id": "updated_by_actor_id",
  "workspace_id": "workspace_id",
  "workspace_ids": [
    "string"
  ]
}
```

### Update Federation Rule

**POST** `/v1/organizations/federation_rules/{federation_rule_id}`

**Requires an OAuth access token with the `org:admin` scope**, from `ant auth login --scope org:admin` or a workload identity federation rule; Admin API keys are not accepted. See [Manage WIF with the Admin API](https://platform.claude.com/docs/en/manage-claude/wif-admin-api?sdk=http).

Partially update a federation rule.

`issuer_id` is immutable. `match` and `target` are replaced as whole
objects when set. Referenced service accounts and workspaces must exist
in your organization; invalid references are rejected with a 400 error.
Archived rules cannot be updated; this returns 400. Create a new rule
instead. Rules on well-known shared issuers (GitHub Actions, GitLab,
Buildkite, Terraform Cloud, Google) must constrain tenant identity via
an identity-bearing claim, a tenant-pinning subject prefix (such as
`repo:YOUR_ORG/...`), or a CEL condition referencing one of those
identity claims (e.g. `claims.repository_owner`). On these issuers the
requirement is re-checked on every update; if an existing rule's stored
match does not yet constrain tenant identity, any update (even a rename
or description change) must also supply a conforming `match` in the same
request. With an OAuth token, you can
manage rules whose `oauth_scope` is `workspace:developer` or
`workspace:inference`. For other scopes, you may need a Console session. See
[Permissions and
constraints](https://platform.claude.com/docs/en/manage-claude/wif-admin-api?sdk=http#permissions-and-constraints).

#### Path parameters

- `federation_rule_id: string`

  ID of the federation rule to update.

#### Headers

- `"anthropic-version": optional string`

  The version of the Claude API you want to use.

  Read more about versioning and our version history [here](https://platform.claude.com/docs/en/api/versioning?sdk=http).

#### Body parameters

- `applies_to_all_workspaces: optional boolean or null`

  When true, enables this rule for every workspace in the org (including workspaces created later). Setting `false` is rejected with 400 if no workspace would remain enabled; a rule with only a legacy `workspace_id` binding continues to mint.

- `attributes: optional map[string] or null`

  Replaces the CEL expressions `{name: expr}` extracting named values from claims. Send null to clear them. Not yet supported; any non-empty value is rejected with 400.

- `description: optional string or null`

  Replaces the description. Omit to leave unchanged; send `null` to clear (the field is stored as an empty string).

  maxLength: 2000

- `match: optional FederationRuleMatch or null`

  Replaces the entire match object. All populated matcher fields must pass.

  - `audience: optional string or null`

    Exact match against the `aud` claim (any element if array). When omitted, the JWT's `aud` must still equal Anthropic's expected audience for the issuer; setting this field overrides that default.

    maxLength: 1024

  - `claims: optional map[string] or null`

    Exact-match `{claim: value}` pairs against top-level claims. Only string-valued claims can be matched; use `condition` for non-string claims.

  - `condition: optional string or null`

    CEL expression over claims for logic the structural fields can't express. Must evaluate to a boolean and may reference only the `claims` variable; a constant-true expression (such as `true`) is rejected with 400.

    maxLength: 4096

  - `subject_prefix: optional string or null`

    Match the verified JWT `sub` claim. Exact match unless the value ends with `*`, in which case it is a prefix match. Example: `repo:my-org/my-repo:ref:refs/heads/main`.

    maxLength: 1024

- `name: optional string or null`

  Replaces the slug identifier (lowercase, digits, hyphens). Unique within the organization; a duplicate name returns 409.

  minLength: 1, maxLength: 255

- `oauth_scope: optional string or null`

  Replaces the space-separated OAuth scopes granted on minted tokens. With an OAuth token, you can set `workspace:developer` or `workspace:inference`. To set other scopes, such as `org:admin`, you may need a Console session. See [Permissions and constraints](https://platform.claude.com/docs/en/manage-claude/wif-admin-api?sdk=http#permissions-and-constraints).

  minLength: 1

- `target: optional ServiceAccountTarget or null`

  Replaces the entire target object. Currently always a `service_account` target.

  - `type: "service_account"`

  - `service_account_id: string`

    Tagged ID of the service account to mint tokens for.

  - `service_account_name: optional string or null`

    Service account's display name at read time. Ignored on writes.

- `token_lifetime_seconds: optional number or null`

  Replaces the lifetime in seconds for access tokens minted via this rule (60-86400). Minted tokens are capped at `max(60, min(this value, 2 × remaining assertion validity))` seconds.

  minimum: 60, maximum: 86400

- `workspace_id: optional string or null`

  Replaces the existing single workspace enablement (the previous one is removed). Rejected with 400 if the rule is enabled for more than one workspace; use the `/federation_rules/{federation_rule_id}/workspaces` sub-resource instead.

#### Returns

- `FederationRule object`

  Authorization rule binding an external OIDC identity to Anthropic.

  Evaluates the match conditions and mints an OAuth access token for the
  resolved target, scoped to a single workspace where the rule is enabled
  (chosen by the caller at exchange time when the rule is enabled for more
  than one). For rules enabled via `workspace_ids` or
  `applies_to_all_workspaces`, the target service account must be a member
  of that workspace (it is implicitly a member of the default workspace);
  rules carrying only the legacy `workspace_id` binding do not enforce
  this.

  - `type: "federation_rule"`

    default: federation_rule

  - `id: string`

    Tagged ID of the federation rule.

  - `applies_to_all_workspaces: boolean`

    When true, this rule is enabled for every workspace in the org (including ones created after the rule). `workspace_ids` is ignored at exchange time.

  - `archived_at: string or null`

    If set, this rule is archived and rejects token exchange.

    format: date-time

  - `archived_by_actor_id: string or null`

    Tagged ID (`user_`/`svac_`) of the actor that archived this rule.

  - `attributes: map[string] or null`

    CEL expressions extracting named values from claims. Not yet supported; always null.

  - `created_at: string`

    When this rule was created.

    format: date-time

  - `created_by_actor_id: string or null`

    Tagged ID (`user_`/`svac_`) of the actor that created this rule.

  - `description: string or null`

    Optional free-text description.

  - `issuer_id: string`

    Tagged ID of the issuer whose tokens this rule accepts.

  - `issuer_name: string or null`

    Issuer's display name at read time.

  - `match: FederationRuleMatch`

    Conditions the verified JWT must satisfy for this rule to apply. All populated matcher fields must pass.

    - `audience: optional string or null`

      Exact match against the `aud` claim (any element if array). When omitted, the JWT's `aud` must still equal Anthropic's expected audience for the issuer; setting this field overrides that default.

      maxLength: 1024

    - `claims: optional map[string] or null`

      Exact-match `{claim: value}` pairs against top-level claims. Only string-valued claims can be matched; use `condition` for non-string claims.

    - `condition: optional string or null`

      CEL expression over claims for logic the structural fields can't express. Must evaluate to a boolean and may reference only the `claims` variable; a constant-true expression (such as `true`) is rejected with 400.

      maxLength: 4096

    - `subject_prefix: optional string or null`

      Match the verified JWT `sub` claim. Exact match unless the value ends with `*`, in which case it is a prefix match. Example: `repo:my-org/my-repo:ref:refs/heads/main`.

      maxLength: 1024

  - `name: string`

    Admin-chosen slug identifier.

  - `oauth_scope: string`

    Space-separated OAuth scopes granted on the minted token.

  - `target: ServiceAccountTarget`

    What this rule targets. Check `type` before reading the other fields. Tokens minted via a rule whose target `type` is `service_account` act as that service account.

    - `type: "service_account"`

    - `service_account_id: string`

      Tagged ID of the service account to mint tokens for.

    - `service_account_name: optional string or null`

      Service account's display name at read time. Ignored on writes.

  - `token_lifetime_seconds: number`

    Lifetime in seconds of access tokens minted via this rule. Minted tokens are capped at `max(60, min(this value, 2 × remaining assertion validity))` seconds.

  - `updated_at: string`

    When this rule was last updated.

    format: date-time

  - `updated_by_actor_id: string or null`

    Tagged ID (`user_`/`svac_`) of the actor that last updated this rule.

  - `workspace_id: string or null`

    Legacy single-workspace binding. Prefer `workspace_ids` and the `/federation_rules/{federation_rule_id}/workspaces` sub-resource for managing workspace enablement.

  - `workspace_ids: array of string`

    Tagged IDs of the workspaces this rule is enabled for. May be empty for older rules that only carry the legacy `workspace_id` binding. Ignored at exchange time when `applies_to_all_workspaces` is true (the list may still be non-empty).

#### Errors

Any method can also return the general [HTTP errors](https://platform.claude.com/docs/en/api/errors?sdk=http).

Each code below is the value of `error.details.error_code` in the response body.

- `sandbox_egress_restricted` (HTTP status 403)

  The request came from a Claude sandbox with restricted network access, which is not allowed to make this request. Send it from outside the sandbox, or from a sandbox with unrestricted network access.

#### Example

```bash
curl https://api.anthropic.com/v1/organizations/federation_rules/$FEDERATION_RULE_ID \
    -H 'Content-Type: application/json' \
    -H 'anthropic-version: 2026-10-21' \
    -H "Authorization: Bearer $ANTHROPIC_API_KEY" \
    -d '{}'
```

##### Response (200)

```json
{
  "id": "fdrl_01SDCCSbTxrXDpWc1phhtcfK",
  "applies_to_all_workspaces": true,
  "archived_at": "2019-12-27T18:11:19.117Z",
  "archived_by_actor_id": "archived_by_actor_id",
  "attributes": {
    "foo": "string"
  },
  "created_at": "2024-10-30T23:58:27.427722Z",
  "created_by_actor_id": "created_by_actor_id",
  "description": "description",
  "issuer_id": "issuer_id",
  "issuer_name": "issuer_name",
  "match": {
    "audience": "audience",
    "claims": {
      "foo": "string"
    },
    "condition": "condition",
    "subject_prefix": "subject_prefix"
  },
  "name": "prod-deploy-pipeline",
  "oauth_scope": "oauth_scope",
  "target": {
    "service_account_id": "svac_01SDCCSbTxrXDpWc1phhtcfK",
    "type": "service_account",
    "service_account_name": "service_account_name"
  },
  "token_lifetime_seconds": 0,
  "type": "federation_rule",
  "updated_at": "2024-10-30T23:58:27.427722Z",
  "updated_by_actor_id": "updated_by_actor_id",
  "workspace_id": "workspace_id",
  "workspace_ids": [
    "string"
  ]
}
```

### Archive Federation Rule

**POST** `/v1/organizations/federation_rules/{federation_rule_id}/archive`

**Requires an OAuth access token with the `org:admin` scope**, from `ant auth login --scope org:admin` or a workload identity federation rule; Admin API keys are not accepted. See [Manage WIF with the Admin API](https://platform.claude.com/docs/en/manage-claude/wif-admin-api?sdk=http).

Archive a federation rule.

Token exchange through this rule stops immediately. Idempotent;
re-archiving returns the rule with its original `archived_at`. Archiving
clears the rule's workspace targeting (`workspace_id` and
`workspace_ids` are emptied). Tokens already minted before archive
remain valid until they expire. With an OAuth token, you can
manage rules whose `oauth_scope` is `workspace:developer` or
`workspace:inference`. For other scopes, you may need a Console session. See
[Permissions and
constraints](https://platform.claude.com/docs/en/manage-claude/wif-admin-api?sdk=http#permissions-and-constraints).

#### Path parameters

- `federation_rule_id: string`

  ID of the federation rule to archive.

#### Headers

- `"anthropic-version": optional string`

  The version of the Claude API you want to use.

  Read more about versioning and our version history [here](https://platform.claude.com/docs/en/api/versioning?sdk=http).

#### Returns

- `FederationRule object`

  Authorization rule binding an external OIDC identity to Anthropic.

  Evaluates the match conditions and mints an OAuth access token for the
  resolved target, scoped to a single workspace where the rule is enabled
  (chosen by the caller at exchange time when the rule is enabled for more
  than one). For rules enabled via `workspace_ids` or
  `applies_to_all_workspaces`, the target service account must be a member
  of that workspace (it is implicitly a member of the default workspace);
  rules carrying only the legacy `workspace_id` binding do not enforce
  this.

  - `type: "federation_rule"`

    default: federation_rule

  - `id: string`

    Tagged ID of the federation rule.

  - `applies_to_all_workspaces: boolean`

    When true, this rule is enabled for every workspace in the org (including ones created after the rule). `workspace_ids` is ignored at exchange time.

  - `archived_at: string or null`

    If set, this rule is archived and rejects token exchange.

    format: date-time

  - `archived_by_actor_id: string or null`

    Tagged ID (`user_`/`svac_`) of the actor that archived this rule.

  - `attributes: map[string] or null`

    CEL expressions extracting named values from claims. Not yet supported; always null.

  - `created_at: string`

    When this rule was created.

    format: date-time

  - `created_by_actor_id: string or null`

    Tagged ID (`user_`/`svac_`) of the actor that created this rule.

  - `description: string or null`

    Optional free-text description.

  - `issuer_id: string`

    Tagged ID of the issuer whose tokens this rule accepts.

  - `issuer_name: string or null`

    Issuer's display name at read time.

  - `match: FederationRuleMatch`

    Conditions the verified JWT must satisfy for this rule to apply. All populated matcher fields must pass.

    - `audience: optional string or null`

      Exact match against the `aud` claim (any element if array). When omitted, the JWT's `aud` must still equal Anthropic's expected audience for the issuer; setting this field overrides that default.

      maxLength: 1024

    - `claims: optional map[string] or null`

      Exact-match `{claim: value}` pairs against top-level claims. Only string-valued claims can be matched; use `condition` for non-string claims.

    - `condition: optional string or null`

      CEL expression over claims for logic the structural fields can't express. Must evaluate to a boolean and may reference only the `claims` variable; a constant-true expression (such as `true`) is rejected with 400.

      maxLength: 4096

    - `subject_prefix: optional string or null`

      Match the verified JWT `sub` claim. Exact match unless the value ends with `*`, in which case it is a prefix match. Example: `repo:my-org/my-repo:ref:refs/heads/main`.

      maxLength: 1024

  - `name: string`

    Admin-chosen slug identifier.

  - `oauth_scope: string`

    Space-separated OAuth scopes granted on the minted token.

  - `target: ServiceAccountTarget`

    What this rule targets. Check `type` before reading the other fields. Tokens minted via a rule whose target `type` is `service_account` act as that service account.

    - `type: "service_account"`

    - `service_account_id: string`

      Tagged ID of the service account to mint tokens for.

    - `service_account_name: optional string or null`

      Service account's display name at read time. Ignored on writes.

  - `token_lifetime_seconds: number`

    Lifetime in seconds of access tokens minted via this rule. Minted tokens are capped at `max(60, min(this value, 2 × remaining assertion validity))` seconds.

  - `updated_at: string`

    When this rule was last updated.

    format: date-time

  - `updated_by_actor_id: string or null`

    Tagged ID (`user_`/`svac_`) of the actor that last updated this rule.

  - `workspace_id: string or null`

    Legacy single-workspace binding. Prefer `workspace_ids` and the `/federation_rules/{federation_rule_id}/workspaces` sub-resource for managing workspace enablement.

  - `workspace_ids: array of string`

    Tagged IDs of the workspaces this rule is enabled for. May be empty for older rules that only carry the legacy `workspace_id` binding. Ignored at exchange time when `applies_to_all_workspaces` is true (the list may still be non-empty).

#### Errors

Any method can also return the general [HTTP errors](https://platform.claude.com/docs/en/api/errors?sdk=http).

Each code below is the value of `error.details.error_code` in the response body.

- `sandbox_egress_restricted` (HTTP status 403)

  The request came from a Claude sandbox with restricted network access, which is not allowed to make this request. Send it from outside the sandbox, or from a sandbox with unrestricted network access.

#### Example

```bash
curl https://api.anthropic.com/v1/organizations/federation_rules/$FEDERATION_RULE_ID/archive \
    -X POST \
    -H 'Content-Length: 0' \
    -H 'anthropic-version: 2026-10-21' \
    -H "Authorization: Bearer $ANTHROPIC_API_KEY"
```

##### Response (200)

```json
{
  "id": "fdrl_01SDCCSbTxrXDpWc1phhtcfK",
  "applies_to_all_workspaces": true,
  "archived_at": "2019-12-27T18:11:19.117Z",
  "archived_by_actor_id": "archived_by_actor_id",
  "attributes": {
    "foo": "string"
  },
  "created_at": "2024-10-30T23:58:27.427722Z",
  "created_by_actor_id": "created_by_actor_id",
  "description": "description",
  "issuer_id": "issuer_id",
  "issuer_name": "issuer_name",
  "match": {
    "audience": "audience",
    "claims": {
      "foo": "string"
    },
    "condition": "condition",
    "subject_prefix": "subject_prefix"
  },
  "name": "prod-deploy-pipeline",
  "oauth_scope": "oauth_scope",
  "target": {
    "service_account_id": "svac_01SDCCSbTxrXDpWc1phhtcfK",
    "type": "service_account",
    "service_account_name": "service_account_name"
  },
  "token_lifetime_seconds": 0,
  "type": "federation_rule",
  "updated_at": "2024-10-30T23:58:27.427722Z",
  "updated_by_actor_id": "updated_by_actor_id",
  "workspace_id": "workspace_id",
  "workspace_ids": [
    "string"
  ]
}
```

## Organization › Federation › Rules › Workspaces

### Add Federation Rule Workspace

**POST** `/v1/organizations/federation_rules/{federation_rule_id}/workspaces`

**Requires an OAuth access token with the `org:admin` scope**, from `ant auth login --scope org:admin` or a workload identity federation rule; Admin API keys are not accepted. See [Manage WIF with the Admin API](https://platform.claude.com/docs/en/manage-claude/wif-admin-api?sdk=http).

Enable a federation rule for a workspace.

Idempotent; re-enabling returns the existing enablement. The rule and
workspace must both belong to your organization. Membership of the
rule's target service account in this workspace is not checked at
enablement: token exchange into this workspace is rejected unless the
target is a member (it is implicitly a member of the default workspace).
Archived rules are rejected with 400. With an OAuth token, you can
manage rules whose `oauth_scope` is `workspace:developer` or
`workspace:inference`. For other scopes, you may need a Console session. See
[Permissions and
constraints](https://platform.claude.com/docs/en/manage-claude/wif-admin-api?sdk=http#permissions-and-constraints).

#### Path parameters

- `federation_rule_id: string`

  ID of the federation rule.

#### Headers

- `"anthropic-version": optional string`

  The version of the Claude API you want to use.

  Read more about versioning and our version history [here](https://platform.claude.com/docs/en/api/versioning?sdk=http).

#### Body parameters

- `workspace_id: string`

  Tagged ID of the workspace to enable this rule for.

#### Returns

- `FederationRuleWorkspace object`

  - `type: "federation_rule_workspace"`

    default: federation_rule_workspace

  - `created_at: string`

    When this workspace was enabled for the rule.

    format: date-time

  - `created_by_actor_id: string or null`

    Tagged ID (`user_...` or `svac_...`) of the actor that enabled this workspace for the rule, if known.

  - `federation_rule_id: string`

    Tagged ID of the federation rule.

  - `workspace_id: string`

    Tagged ID of the workspace this rule is enabled for.

  - `workspace_name: string or null`

    Workspace display name. Populated when listing; null in the enable response.

#### Errors

Any method can also return the general [HTTP errors](https://platform.claude.com/docs/en/api/errors?sdk=http).

Each code below is the value of `error.details.error_code` in the response body.

- `sandbox_egress_restricted` (HTTP status 403)

  The request came from a Claude sandbox with restricted network access, which is not allowed to make this request. Send it from outside the sandbox, or from a sandbox with unrestricted network access.

#### Example

```bash
curl https://api.anthropic.com/v1/organizations/federation_rules/$FEDERATION_RULE_ID/workspaces \
    -H 'Content-Type: application/json' \
    -H 'anthropic-version: 2026-10-21' \
    -H "Authorization: Bearer $ANTHROPIC_API_KEY" \
    -d '{
          "workspace_id": "wrkspc_01AbCdEfGhJkLmNpQrStUvWx"
        }'
```

##### Response (200)

```json
{
  "created_at": "2024-10-30T23:58:27.427722Z",
  "created_by_actor_id": "created_by_actor_id",
  "federation_rule_id": "federation_rule_id",
  "type": "federation_rule_workspace",
  "workspace_id": "workspace_id",
  "workspace_name": "workspace_name"
}
```

### List Federation Rule Workspaces

**GET** `/v1/organizations/federation_rules/{federation_rule_id}/workspaces`

**Requires an OAuth access token with the `org:admin` scope**, from `ant auth login --scope org:admin` or a workload identity federation rule; Admin API keys are not accepted. See [Manage WIF with the Admin API](https://platform.claude.com/docs/en/manage-claude/wif-admin-api?sdk=http).

List workspaces where this federation rule is enabled.

Returns all workspace enablements in a single response; the `limit` and
`page` parameters are accepted but have no effect, and `next_page` is
always `null`. Returns explicit per-workspace enablements only; for
rules with `applies_to_all_workspaces` or a legacy single
`workspace_id`, check those fields on the rule itself.

#### Path parameters

- `federation_rule_id: string`

  ID of the federation rule.

#### Query parameters

- `limit: optional number`

  Number of results per page.

  default: 20, minimum: 1, maximum: 100

- `page: optional string`

  Opaque cursor from a previous response's `next_page`.

#### Headers

- `"anthropic-version": optional string`

  The version of the Claude API you want to use.

  Read more about versioning and our version history [here](https://platform.claude.com/docs/en/api/versioning?sdk=http).

#### Returns

- `data: array of FederationRuleWorkspace`

  - `type: "federation_rule_workspace"`

    default: federation_rule_workspace

  - `created_at: string`

    When this workspace was enabled for the rule.

    format: date-time

  - `created_by_actor_id: string or null`

    Tagged ID (`user_...` or `svac_...`) of the actor that enabled this workspace for the rule, if known.

  - `federation_rule_id: string`

    Tagged ID of the federation rule.

  - `workspace_id: string`

    Tagged ID of the workspace this rule is enabled for.

  - `workspace_name: string or null`

    Workspace display name. Populated when listing; null in the enable response.

- `next_page: string or null`

  Opaque cursor for the next page; null when there are no more results.

#### Example

```bash
curl https://api.anthropic.com/v1/organizations/federation_rules/$FEDERATION_RULE_ID/workspaces \
    -H 'anthropic-version: 2026-10-21' \
    -H "Authorization: Bearer $ANTHROPIC_API_KEY"
```

##### Response (200)

```json
{
  "data": [
    {
      "created_at": "2024-10-30T23:58:27.427722Z",
      "created_by_actor_id": "created_by_actor_id",
      "federation_rule_id": "federation_rule_id",
      "type": "federation_rule_workspace",
      "workspace_id": "workspace_id",
      "workspace_name": "workspace_name"
    }
  ],
  "next_page": "next_page"
}
```

### Remove Federation Rule Workspace

**DELETE** `/v1/organizations/federation_rules/{federation_rule_id}/workspaces/{workspace_id}`

**Requires an OAuth access token with the `org:admin` scope**, from `ant auth login --scope org:admin` or a workload identity federation rule; Admin API keys are not accepted. See [Manage WIF with the Admin API](https://platform.claude.com/docs/en/manage-claude/wif-admin-api?sdk=http).

Disable a federation rule for a workspace.

Idempotent; succeeds even if the enablement was already removed. With an
OAuth token, you can manage rules whose `oauth_scope` is
`workspace:developer` or `workspace:inference`. For other scopes, you may
need a Console session. See [Permissions and
constraints](https://platform.claude.com/docs/en/manage-claude/wif-admin-api?sdk=http#permissions-and-constraints).

#### Path parameters

- `federation_rule_id: string`

  ID of the federation rule.

- `workspace_id: string`

  ID of the workspace to disable for.

#### Headers

- `"anthropic-version": optional string`

  The version of the Claude API you want to use.

  Read more about versioning and our version history [here](https://platform.claude.com/docs/en/api/versioning?sdk=http).

#### Returns

- `type: "federation_rule_workspace_deleted"`

  default: federation_rule_workspace_deleted

- `federation_rule_id: string`

  Tagged ID of the federation rule.

- `workspace_id: string`

  Tagged ID of the workspace named in the delete request. Removal is idempotent.

#### Errors

Any method can also return the general [HTTP errors](https://platform.claude.com/docs/en/api/errors?sdk=http).

Each code below is the value of `error.details.error_code` in the response body.

- `sandbox_egress_restricted` (HTTP status 403)

  The request came from a Claude sandbox with restricted network access, which is not allowed to make this request. Send it from outside the sandbox, or from a sandbox with unrestricted network access.

#### Example

```bash
curl https://api.anthropic.com/v1/organizations/federation_rules/$FEDERATION_RULE_ID/workspaces/$WORKSPACE_ID \
    -X DELETE \
    -H 'anthropic-version: 2026-10-21' \
    -H "Authorization: Bearer $ANTHROPIC_API_KEY"
```

##### Response (200)

```json
{
  "federation_rule_id": "federation_rule_id",
  "type": "federation_rule_workspace_deleted",
  "workspace_id": "workspace_id"
}
```

## Organization › Invites

### Create Invite

**POST** `/v1/organizations/invites`

Invite a user to join the organization by email.

On plans that draw members from a finite pool of purchased seats, the invite automatically consumes a seat from the lowest tier with availability; there is no seat-tier parameter. When no seat is free the request fails with a 400 error rather than purchasing a seat.

#### Headers

- `"anthropic-version": optional string`

  The version of the Claude API you want to use.

  Read more about versioning and our version history [here](https://platform.claude.com/docs/en/api/versioning?sdk=http).

#### Body parameters

- `email: string`

  Email of the User.

  format: email

- `role: "billing" or "claude_code_user" or "developer" or 2 more`

  Role for the invited User.

  The accepted values depend on the organization type. Console and API organizations accept `user`, `developer`, `billing`, and `claude_code_user`; `admin` cannot be assigned through the API. Claude Enterprise organizations accept `user` and `managed`; inviting with the `managed` role requires the `write:rbac_groups` scope in addition to `write:members`.

  - `"billing"`

  - `"claude_code_user"`

  - `"developer"`

  - `"managed"`

  - `"user"`

- `rbac_group_ids: optional array of string`

  RBAC group IDs to assign to the User when the Invite is accepted. A non-empty array is accepted only for a Claude Enterprise organization with RBAC groups, and requires the key to carry the `write:rbac_groups` scope.

  maxItems: 100

#### Returns

- `OrganizationInvite object`

  - `type: "invite"`

    Object type.

    For Invites, this is always `"invite"`.

    default: invite

  - `id: string`

    ID of the Invite.

  - `accepted_at: string or null`

    RFC 3339 datetime string indicating when the Invite was accepted, or null.

    format: date-time

  - `created_by: OrganizationInviteActor or null`

    Who sent the Invite: a User, a service account, an API key or Anthropic. Null if the sender isn't recorded.

    - `OrganizationInviteUserActor object`

      - `type: "user_actor"`

        Actor type. Always `"user_actor"` for a User.

        default: user_actor

      - `user_id: string`

        ID of the User who sent the Invite.

    - `OrganizationInviteServiceAccountActor object`

      - `type: "service_account_actor"`

        Actor type. Always `"service_account_actor"` for a service account.

        default: service_account_actor

      - `service_account_id: string`

        ID of the service account that sent the Invite.

    - `OrganizationInviteAdminAPIKeyActor object`

      - `type: "admin_api_key_actor"`

        Actor type. Always `"admin_api_key_actor"` for an Admin API key.

        default: admin_api_key_actor

      - `admin_api_key_id: string`

        ID of the Admin API key that sent the Invite.

    - `OrganizationInviteAPIActor object`

      - `type: "api_actor"`

        Actor type. Always `"api_actor"` for an API key.

        default: api_actor

      - `api_key_id: string`

        ID of the API key that sent the Invite.

    - `OrganizationInviteAnthropicActor object`

      - `type: "anthropic_actor"`

        Actor type. Always `"anthropic_actor"` for Anthropic staff.

        default: anthropic_actor

      - `email_address: unknown or null`

        Always null. Anthropic staff aren't named.

  - `email: string`

    Email of the User being invited.

  - `expires_at: string`

    RFC 3339 datetime string indicating when the Invite expires.

    format: date-time

  - `invited_at: string`

    RFC 3339 datetime string indicating when the Invite was created.

    format: date-time

  - `rbac_group_ids: array of string`

    RBAC group IDs recorded on the Invite (Claude Enterprise organizations), to be assigned to the User when the Invite is accepted. `[]` when none.

  - `role: OrganizationRole`

    Organization role of the User.

    - `"admin"`

    - `"billing"`

    - `"claude_code_user"`

    - `"developer"`

    - `"managed"`

    - `"membership_admin"`

    - `"owner"`

    - `"primary_owner"`

    - `"user"`

  - `status: "accepted" or "deleted" or "expired" or "pending"`

    Status of the Invite.

    - `"accepted"`

    - `"deleted"`

    - `"expired"`

    - `"pending"`

#### Errors

Any method can also return the general [HTTP errors](https://platform.claude.com/docs/en/api/errors?sdk=http).

Each code below is the value of `error.details.error_code` in the response body.

- `already_member` (HTTP status 400)

  The email address already belongs to a user in the organization. The message names the user.

- `cannot_invite_emails_with_unverified_domains` (HTTP status 400)

  The email address's domain is not one of the verified domains of the organization's parent organization.

- `email_domain_not_allowed` (HTTP status 400)

  The organization restricts invites to an allowed list of email domains, and the list is empty or does not include the email address's domain.

- `invite_already_exists` (HTTP status 400)

  A pending invite already exists for the email address. The message names the invite.

- `org_member_limit_exceeded` (HTTP status 400)

  The organization has reached the member limit that Anthropic set for it. Pending invites count toward the limit.

- `rbac_group_grants_owner_access` (HTTP status 400)

  A role attached to an RBAC Group in the request grants owner access, so this API does not add members to that group (directly or through an invite), remove its members, or delete it. Make the change in the organization's admin settings in Claude.

- `rbac_group_owner_access_unconfirmed` (HTTP status 400)

  The API could not finish checking whether an RBAC Group in the request grants owner access, so it made no change. Retrying the same request will not help. Make the change in the organization's admin settings in Claude.

- `sandbox_egress_restricted` (HTTP status 403)

  The request came from a Claude sandbox with restricted network access, which is not allowed to make this request. Send it from outside the sandbox, or from a sandbox with unrestricted network access.

#### Example

```bash
curl https://api.anthropic.com/v1/organizations/invites \
    -H 'Content-Type: application/json' \
    -H 'anthropic-version: 2026-10-21' \
    -H "Authorization: Bearer $ANTHROPIC_API_KEY" \
    -d '{
          "email": "user@example.com",
          "role": "user"
        }'
```

##### Response (200)

```json
{
  "id": "invite_015gWxCN9Hfg2QhZwTK7Mdeu",
  "accepted_at": "2019-12-27T18:11:19.117Z",
  "created_by": {
    "type": "user_actor",
    "user_id": "user_01WxYzAbCdEfGhJkMnPqRsTu"
  },
  "email": "user@example.com",
  "expires_at": "2024-11-20T23:58:27.427722Z",
  "invited_at": "2024-10-30T23:58:27.427722Z",
  "rbac_group_ids": [
    "string"
  ],
  "role": "admin",
  "status": "pending",
  "type": "invite"
}
```

### List Invites

**GET** `/v1/organizations/invites`

List the organization's invites.

#### Query parameters

- `after_id: optional string`

  ID of the object to use as a cursor for pagination. When provided, returns the page of results immediately after this object.

- `before_id: optional string`

  ID of the object to use as a cursor for pagination. When provided, returns the page of results immediately before this object.

- `email: optional string`

  Filter by the email address the Invite was sent to. Matches the same way as the Users list's `email` filter (normalized, case-insensitive).

  format: email

- `limit: optional number`

  Number of items to return per page.

  Defaults to `20`. Ranges from `1` to `1000`.

  default: 20, minimum: 1, maximum: 1000

- `"roles[]": optional array of string`

  Filter to items whose `role` equals one of the supplied values. Repeatable; values are OR'ed together.

  Accepted values depend on the organization type: Console and API organizations accept `user`, `developer`, `billing`, `admin`, and `claude_code_user`; Claude Enterprise organizations accept `user`, `owner`, `primary_owner`, `membership_admin`, and `managed`.

- `"statuses[]": optional array of "accepted" or "expired" or "pending"`

  Filter by Invite status. Repeatable; values are OR'ed together. Omit to return `pending`, `accepted`, and `expired` Invites alike.

  - `"accepted"`

  - `"expired"`

  - `"pending"`

#### Headers

- `"anthropic-version": optional string`

  The version of the Claude API you want to use.

  Read more about versioning and our version history [here](https://platform.claude.com/docs/en/api/versioning?sdk=http).

#### Returns

- `data: array of OrganizationInvite`

  - `type: "invite"`

    Object type.

    For Invites, this is always `"invite"`.

    default: invite

  - `id: string`

    ID of the Invite.

  - `accepted_at: string or null`

    RFC 3339 datetime string indicating when the Invite was accepted, or null.

    format: date-time

  - `created_by: OrganizationInviteActor or null`

    Who sent the Invite: a User, a service account, an API key or Anthropic. Null if the sender isn't recorded.

    - `OrganizationInviteUserActor object`

      - `type: "user_actor"`

        Actor type. Always `"user_actor"` for a User.

        default: user_actor

      - `user_id: string`

        ID of the User who sent the Invite.

    - `OrganizationInviteServiceAccountActor object`

      - `type: "service_account_actor"`

        Actor type. Always `"service_account_actor"` for a service account.

        default: service_account_actor

      - `service_account_id: string`

        ID of the service account that sent the Invite.

    - `OrganizationInviteAdminAPIKeyActor object`

      - `type: "admin_api_key_actor"`

        Actor type. Always `"admin_api_key_actor"` for an Admin API key.

        default: admin_api_key_actor

      - `admin_api_key_id: string`

        ID of the Admin API key that sent the Invite.

    - `OrganizationInviteAPIActor object`

      - `type: "api_actor"`

        Actor type. Always `"api_actor"` for an API key.

        default: api_actor

      - `api_key_id: string`

        ID of the API key that sent the Invite.

    - `OrganizationInviteAnthropicActor object`

      - `type: "anthropic_actor"`

        Actor type. Always `"anthropic_actor"` for Anthropic staff.

        default: anthropic_actor

      - `email_address: unknown or null`

        Always null. Anthropic staff aren't named.

  - `email: string`

    Email of the User being invited.

  - `expires_at: string`

    RFC 3339 datetime string indicating when the Invite expires.

    format: date-time

  - `invited_at: string`

    RFC 3339 datetime string indicating when the Invite was created.

    format: date-time

  - `rbac_group_ids: array of string`

    RBAC group IDs recorded on the Invite (Claude Enterprise organizations), to be assigned to the User when the Invite is accepted. `[]` when none.

  - `role: OrganizationRole`

    Organization role of the User.

    - `"admin"`

    - `"billing"`

    - `"claude_code_user"`

    - `"developer"`

    - `"managed"`

    - `"membership_admin"`

    - `"owner"`

    - `"primary_owner"`

    - `"user"`

  - `status: "accepted" or "deleted" or "expired" or "pending"`

    Status of the Invite.

    - `"accepted"`

    - `"deleted"`

    - `"expired"`

    - `"pending"`

- `first_id: string or null`

  First ID in the `data` list. Can be used as the `before_id` for the previous page.

- `has_more: boolean`

  Indicates if there are more results in the requested page direction.

- `last_id: string or null`

  Last ID in the `data` list. Can be used as the `after_id` for the next page.

#### Example

```bash
curl https://api.anthropic.com/v1/organizations/invites \
    -H 'anthropic-version: 2026-10-21' \
    -H "Authorization: Bearer $ANTHROPIC_API_KEY"
```

##### Response (200)

```json
{
  "data": [
    {
      "id": "invite_015gWxCN9Hfg2QhZwTK7Mdeu",
      "accepted_at": "2019-12-27T18:11:19.117Z",
      "created_by": {
        "type": "user_actor",
        "user_id": "user_01WxYzAbCdEfGhJkMnPqRsTu"
      },
      "email": "user@example.com",
      "expires_at": "2024-11-20T23:58:27.427722Z",
      "invited_at": "2024-10-30T23:58:27.427722Z",
      "rbac_group_ids": [
        "string"
      ],
      "role": "admin",
      "status": "pending",
      "type": "invite"
    }
  ],
  "first_id": "first_id",
  "has_more": true,
  "last_id": "last_id"
}
```

### Get Invite

**GET** `/v1/organizations/invites/{invite_id}`

Retrieve an invite by ID.

#### Path parameters

- `invite_id: string`

  ID of the Invite.

#### Headers

- `"anthropic-version": optional string`

  The version of the Claude API you want to use.

  Read more about versioning and our version history [here](https://platform.claude.com/docs/en/api/versioning?sdk=http).

#### Returns

- `OrganizationInvite object`

  - `type: "invite"`

    Object type.

    For Invites, this is always `"invite"`.

    default: invite

  - `id: string`

    ID of the Invite.

  - `accepted_at: string or null`

    RFC 3339 datetime string indicating when the Invite was accepted, or null.

    format: date-time

  - `created_by: OrganizationInviteActor or null`

    Who sent the Invite: a User, a service account, an API key or Anthropic. Null if the sender isn't recorded.

    - `OrganizationInviteUserActor object`

      - `type: "user_actor"`

        Actor type. Always `"user_actor"` for a User.

        default: user_actor

      - `user_id: string`

        ID of the User who sent the Invite.

    - `OrganizationInviteServiceAccountActor object`

      - `type: "service_account_actor"`

        Actor type. Always `"service_account_actor"` for a service account.

        default: service_account_actor

      - `service_account_id: string`

        ID of the service account that sent the Invite.

    - `OrganizationInviteAdminAPIKeyActor object`

      - `type: "admin_api_key_actor"`

        Actor type. Always `"admin_api_key_actor"` for an Admin API key.

        default: admin_api_key_actor

      - `admin_api_key_id: string`

        ID of the Admin API key that sent the Invite.

    - `OrganizationInviteAPIActor object`

      - `type: "api_actor"`

        Actor type. Always `"api_actor"` for an API key.

        default: api_actor

      - `api_key_id: string`

        ID of the API key that sent the Invite.

    - `OrganizationInviteAnthropicActor object`

      - `type: "anthropic_actor"`

        Actor type. Always `"anthropic_actor"` for Anthropic staff.

        default: anthropic_actor

      - `email_address: unknown or null`

        Always null. Anthropic staff aren't named.

  - `email: string`

    Email of the User being invited.

  - `expires_at: string`

    RFC 3339 datetime string indicating when the Invite expires.

    format: date-time

  - `invited_at: string`

    RFC 3339 datetime string indicating when the Invite was created.

    format: date-time

  - `rbac_group_ids: array of string`

    RBAC group IDs recorded on the Invite (Claude Enterprise organizations), to be assigned to the User when the Invite is accepted. `[]` when none.

  - `role: OrganizationRole`

    Organization role of the User.

    - `"admin"`

    - `"billing"`

    - `"claude_code_user"`

    - `"developer"`

    - `"managed"`

    - `"membership_admin"`

    - `"owner"`

    - `"primary_owner"`

    - `"user"`

  - `status: "accepted" or "deleted" or "expired" or "pending"`

    Status of the Invite.

    - `"accepted"`

    - `"deleted"`

    - `"expired"`

    - `"pending"`

#### Example

```bash
curl https://api.anthropic.com/v1/organizations/invites/$INVITE_ID \
    -H 'anthropic-version: 2026-10-21' \
    -H "Authorization: Bearer $ANTHROPIC_API_KEY"
```

##### Response (200)

```json
{
  "id": "invite_015gWxCN9Hfg2QhZwTK7Mdeu",
  "accepted_at": "2019-12-27T18:11:19.117Z",
  "created_by": {
    "type": "user_actor",
    "user_id": "user_01WxYzAbCdEfGhJkMnPqRsTu"
  },
  "email": "user@example.com",
  "expires_at": "2024-11-20T23:58:27.427722Z",
  "invited_at": "2024-10-30T23:58:27.427722Z",
  "rbac_group_ids": [
    "string"
  ],
  "role": "admin",
  "status": "pending",
  "type": "invite"
}
```

### Delete Invite

**DELETE** `/v1/organizations/invites/{invite_id}`

Delete a pending invite.

#### Path parameters

- `invite_id: string`

  ID of the Invite.

#### Headers

- `"anthropic-version": optional string`

  The version of the Claude API you want to use.

  Read more about versioning and our version history [here](https://platform.claude.com/docs/en/api/versioning?sdk=http).

#### Returns

- `type: "invite_deleted"`

  Deleted object type.

  For Invites, this is always `"invite_deleted"`.

  default: invite_deleted

- `invite_id: string`

  ID of the Invite.

- `id: string`

  **Deprecated**: Use `invite_id` instead; `id` always has the same value.

  ID of the Invite.

#### Errors

Any method can also return the general [HTTP errors](https://platform.claude.com/docs/en/api/errors?sdk=http).

Each code below is the value of `error.details.error_code` in the response body.

- `sandbox_egress_restricted` (HTTP status 403)

  The request came from a Claude sandbox with restricted network access, which is not allowed to make this request. Send it from outside the sandbox, or from a sandbox with unrestricted network access.

#### Example

```bash
curl https://api.anthropic.com/v1/organizations/invites/$INVITE_ID \
    -X DELETE \
    -H 'anthropic-version: 2026-10-21' \
    -H "Authorization: Bearer $ANTHROPIC_API_KEY"
```

##### Response (200)

```json
{
  "id": "invite_015gWxCN9Hfg2QhZwTK7Mdeu",
  "invite_id": "invite_015gWxCN9Hfg2QhZwTK7Mdeu",
  "type": "invite_deleted"
}
```

## Organization › Service Accounts

### Create Service Account

**POST** `/v1/organizations/service_accounts`

**Requires an OAuth access token with the `org:admin` scope**, from `ant auth login --scope org:admin` or a workload identity federation rule; Admin API keys are not accepted. See [Manage WIF with the Admin API](https://platform.claude.com/docs/en/manage-claude/wif-admin-api?sdk=http).

Create a service account.

A service account is a named workload identity that federation rules
target. `organization_role` is `developer` (default) or `admin`. A token
with `org:admin` scope can do only what the service account's roles allow.
To create an `admin`-role service account, you may need an interactive
credential (a user OAuth token or a Console session). See [Permissions and
constraints](https://platform.claude.com/docs/en/manage-claude/wif-admin-api?sdk=http#permissions-and-constraints).

#### Headers

- `"anthropic-version": optional string`

  The version of the Claude API you want to use.

  Read more about versioning and our version history [here](https://platform.claude.com/docs/en/api/versioning?sdk=http).

#### Body parameters

- `name: string`

  Slug identifier (lowercase, digits, hyphens). Unique within the organization; a duplicate name returns 409.

  minLength: 1, maxLength: 255

- `description: optional string or null`

  Optional free-text description.

  maxLength: 2000

- `organization_role: optional "admin" or "developer"`

  Org-level role. Defaults to `developer`.

  - `"admin"`

  - `"developer"`

#### Returns

- `ServiceAccount object`

  Named non-human identity within the caller's organization.

  A service account is a pure identity: name + org. Authorization lives on
  whatever references it (federation rules).

  - `type: "service_account"`

    default: service_account

  - `id: string`

    Tagged ID of the service account.

  - `archived_at: string or null`

    If set, this service account is archived.

    format: date-time

  - `archived_by_actor_id: string or null`

    Tagged ID (`user_`/`svac_`) of the actor that archived this service account.

  - `created_at: string`

    When this service account was created.

    format: date-time

  - `created_by_actor_id: string or null`

    Tagged ID (`user_`/`svac_`) of the actor that created this service account.

  - `description: string or null`

    Optional free-text description.

  - `name: string`

    Admin-chosen slug identifier.

  - `organization_role: "admin" or "developer"`

    Org-level role. A token with `org:admin` scope can do only what the service account's roles allow. Rules granting `org:admin` are managed in the Console.

    - `"admin"`

    - `"developer"`

  - `updated_at: string`

    When this service account was last updated.

    format: date-time

  - `updated_by_actor_id: string or null`

    Tagged ID (`user_`/`svac_`) of the actor that last updated this service account.

#### Errors

Any method can also return the general [HTTP errors](https://platform.claude.com/docs/en/api/errors?sdk=http).

Each code below is the value of `error.details.error_code` in the response body.

- `sandbox_egress_restricted` (HTTP status 403)

  The request came from a Claude sandbox with restricted network access, which is not allowed to make this request. Send it from outside the sandbox, or from a sandbox with unrestricted network access.

#### Example

```bash
curl https://api.anthropic.com/v1/organizations/service_accounts \
    -H 'Content-Type: application/json' \
    -H 'anthropic-version: 2026-10-21' \
    -H "Authorization: Bearer $ANTHROPIC_API_KEY" \
    -d '{
          "name": "ci-deploy-bot"
        }'
```

##### Response (200)

```json
{
  "id": "svac_01SDCCSbTxrXDpWc1phhtcfK",
  "archived_at": "2019-12-27T18:11:19.117Z",
  "archived_by_actor_id": "archived_by_actor_id",
  "created_at": "2024-10-30T23:58:27.427722Z",
  "created_by_actor_id": "created_by_actor_id",
  "description": "description",
  "name": "ci-deploy-bot",
  "organization_role": "admin",
  "type": "service_account",
  "updated_at": "2024-10-30T23:58:27.427722Z",
  "updated_by_actor_id": "updated_by_actor_id"
}
```

### List Service Accounts

**GET** `/v1/organizations/service_accounts`

**Requires an OAuth access token with the `org:admin` scope**, from `ant auth login --scope org:admin` or a workload identity federation rule; Admin API keys are not accepted. See [Manage WIF with the Admin API](https://platform.claude.com/docs/en/manage-claude/wif-admin-api?sdk=http).

List service accounts in the caller's organization.

Results are ordered by creation time, newest first. Use `limit` and the
`next_page` cursor to paginate; set `include_archived=true` to include
archived service accounts.

#### Query parameters

- `include_archived: optional boolean`

  Include archived resources. Defaults to false.

  default: false

- `limit: optional number`

  Number of results per page.

  default: 20, minimum: 1, maximum: 100

- `page: optional string`

  Opaque cursor from a previous response's `next_page`.

#### Headers

- `"anthropic-version": optional string`

  The version of the Claude API you want to use.

  Read more about versioning and our version history [here](https://platform.claude.com/docs/en/api/versioning?sdk=http).

#### Returns

- `data: array of ServiceAccount`

  - `type: "service_account"`

    default: service_account

  - `id: string`

    Tagged ID of the service account.

  - `archived_at: string or null`

    If set, this service account is archived.

    format: date-time

  - `archived_by_actor_id: string or null`

    Tagged ID (`user_`/`svac_`) of the actor that archived this service account.

  - `created_at: string`

    When this service account was created.

    format: date-time

  - `created_by_actor_id: string or null`

    Tagged ID (`user_`/`svac_`) of the actor that created this service account.

  - `description: string or null`

    Optional free-text description.

  - `name: string`

    Admin-chosen slug identifier.

  - `organization_role: "admin" or "developer"`

    Org-level role. A token with `org:admin` scope can do only what the service account's roles allow. Rules granting `org:admin` are managed in the Console.

    - `"admin"`

    - `"developer"`

  - `updated_at: string`

    When this service account was last updated.

    format: date-time

  - `updated_by_actor_id: string or null`

    Tagged ID (`user_`/`svac_`) of the actor that last updated this service account.

- `next_page: string or null`

  Opaque cursor for the next page, or null if no more results.

#### Example

```bash
curl https://api.anthropic.com/v1/organizations/service_accounts \
    -H 'anthropic-version: 2026-10-21' \
    -H "Authorization: Bearer $ANTHROPIC_API_KEY"
```

##### Response (200)

```json
{
  "data": [
    {
      "id": "svac_01SDCCSbTxrXDpWc1phhtcfK",
      "archived_at": "2019-12-27T18:11:19.117Z",
      "archived_by_actor_id": "archived_by_actor_id",
      "created_at": "2024-10-30T23:58:27.427722Z",
      "created_by_actor_id": "created_by_actor_id",
      "description": "description",
      "name": "ci-deploy-bot",
      "organization_role": "admin",
      "type": "service_account",
      "updated_at": "2024-10-30T23:58:27.427722Z",
      "updated_by_actor_id": "updated_by_actor_id"
    }
  ],
  "next_page": "next_page"
}
```

### Get Service Account

**GET** `/v1/organizations/service_accounts/{service_account_id}`

**Requires an OAuth access token with the `org:admin` scope**, from `ant auth login --scope org:admin` or a workload identity federation rule; Admin API keys are not accepted. See [Manage WIF with the Admin API](https://platform.claude.com/docs/en/manage-claude/wif-admin-api?sdk=http).

Retrieve a service account by its ID (`svac_...`).

#### Path parameters

- `service_account_id: string`

  ID of the service account.

#### Headers

- `"anthropic-version": optional string`

  The version of the Claude API you want to use.

  Read more about versioning and our version history [here](https://platform.claude.com/docs/en/api/versioning?sdk=http).

#### Returns

- `ServiceAccount object`

  Named non-human identity within the caller's organization.

  A service account is a pure identity: name + org. Authorization lives on
  whatever references it (federation rules).

  - `type: "service_account"`

    default: service_account

  - `id: string`

    Tagged ID of the service account.

  - `archived_at: string or null`

    If set, this service account is archived.

    format: date-time

  - `archived_by_actor_id: string or null`

    Tagged ID (`user_`/`svac_`) of the actor that archived this service account.

  - `created_at: string`

    When this service account was created.

    format: date-time

  - `created_by_actor_id: string or null`

    Tagged ID (`user_`/`svac_`) of the actor that created this service account.

  - `description: string or null`

    Optional free-text description.

  - `name: string`

    Admin-chosen slug identifier.

  - `organization_role: "admin" or "developer"`

    Org-level role. A token with `org:admin` scope can do only what the service account's roles allow. Rules granting `org:admin` are managed in the Console.

    - `"admin"`

    - `"developer"`

  - `updated_at: string`

    When this service account was last updated.

    format: date-time

  - `updated_by_actor_id: string or null`

    Tagged ID (`user_`/`svac_`) of the actor that last updated this service account.

#### Example

```bash
curl https://api.anthropic.com/v1/organizations/service_accounts/$SERVICE_ACCOUNT_ID \
    -H 'anthropic-version: 2026-10-21' \
    -H "Authorization: Bearer $ANTHROPIC_API_KEY"
```

##### Response (200)

```json
{
  "id": "svac_01SDCCSbTxrXDpWc1phhtcfK",
  "archived_at": "2019-12-27T18:11:19.117Z",
  "archived_by_actor_id": "archived_by_actor_id",
  "created_at": "2024-10-30T23:58:27.427722Z",
  "created_by_actor_id": "created_by_actor_id",
  "description": "description",
  "name": "ci-deploy-bot",
  "organization_role": "admin",
  "type": "service_account",
  "updated_at": "2024-10-30T23:58:27.427722Z",
  "updated_by_actor_id": "updated_by_actor_id"
}
```

### Update Service Account

**POST** `/v1/organizations/service_accounts/{service_account_id}`

**Requires an OAuth access token with the `org:admin` scope**, from `ant auth login --scope org:admin` or a workload identity federation rule; Admin API keys are not accepted. See [Manage WIF with the Admin API](https://platform.claude.com/docs/en/manage-claude/wif-admin-api?sdk=http).

Update a service account.

Only `description` and `organization_role` are mutable; `name` cannot be
changed. Archived service accounts cannot be updated; this returns 400.
To set `organization_role` to `admin` (even when unchanged), you may need an
interactive credential (a user OAuth token or a Console session). See
[Permissions and
constraints](https://platform.claude.com/docs/en/manage-claude/wif-admin-api?sdk=http#permissions-and-constraints).

#### Path parameters

- `service_account_id: string`

  ID of the service account to update.

#### Headers

- `"anthropic-version": optional string`

  The version of the Claude API you want to use.

  Read more about versioning and our version history [here](https://platform.claude.com/docs/en/api/versioning?sdk=http).

#### Body parameters

- `description: optional string or null`

  Replaces the description. Omit to leave unchanged; send `null` to clear (the field is stored as an empty string).

  maxLength: 2000

- `organization_role: optional "admin" or "developer" or null`

  Replaces the org-level role. Omit or send `null` to leave unchanged.

  - `"admin"`

  - `"developer"`

#### Returns

- `ServiceAccount object`

  Named non-human identity within the caller's organization.

  A service account is a pure identity: name + org. Authorization lives on
  whatever references it (federation rules).

  - `type: "service_account"`

    default: service_account

  - `id: string`

    Tagged ID of the service account.

  - `archived_at: string or null`

    If set, this service account is archived.

    format: date-time

  - `archived_by_actor_id: string or null`

    Tagged ID (`user_`/`svac_`) of the actor that archived this service account.

  - `created_at: string`

    When this service account was created.

    format: date-time

  - `created_by_actor_id: string or null`

    Tagged ID (`user_`/`svac_`) of the actor that created this service account.

  - `description: string or null`

    Optional free-text description.

  - `name: string`

    Admin-chosen slug identifier.

  - `organization_role: "admin" or "developer"`

    Org-level role. A token with `org:admin` scope can do only what the service account's roles allow. Rules granting `org:admin` are managed in the Console.

    - `"admin"`

    - `"developer"`

  - `updated_at: string`

    When this service account was last updated.

    format: date-time

  - `updated_by_actor_id: string or null`

    Tagged ID (`user_`/`svac_`) of the actor that last updated this service account.

#### Errors

Any method can also return the general [HTTP errors](https://platform.claude.com/docs/en/api/errors?sdk=http).

Each code below is the value of `error.details.error_code` in the response body.

- `sandbox_egress_restricted` (HTTP status 403)

  The request came from a Claude sandbox with restricted network access, which is not allowed to make this request. Send it from outside the sandbox, or from a sandbox with unrestricted network access.

#### Example

```bash
curl https://api.anthropic.com/v1/organizations/service_accounts/$SERVICE_ACCOUNT_ID \
    -H 'Content-Type: application/json' \
    -H 'anthropic-version: 2026-10-21' \
    -H "Authorization: Bearer $ANTHROPIC_API_KEY" \
    -d '{}'
```

##### Response (200)

```json
{
  "id": "svac_01SDCCSbTxrXDpWc1phhtcfK",
  "archived_at": "2019-12-27T18:11:19.117Z",
  "archived_by_actor_id": "archived_by_actor_id",
  "created_at": "2024-10-30T23:58:27.427722Z",
  "created_by_actor_id": "created_by_actor_id",
  "description": "description",
  "name": "ci-deploy-bot",
  "organization_role": "admin",
  "type": "service_account",
  "updated_at": "2024-10-30T23:58:27.427722Z",
  "updated_by_actor_id": "updated_by_actor_id"
}
```

### Archive Service Account

**POST** `/v1/organizations/service_accounts/{service_account_id}/archive`

**Requires an OAuth access token with the `org:admin` scope**, from `ant auth login --scope org:admin` or a workload identity federation rule; Admin API keys are not accepted. See [Manage WIF with the Admin API](https://platform.claude.com/docs/en/manage-claude/wif-admin-api?sdk=http).

Archive a service account.

Idempotent; re-archiving returns the service account with its original
`archived_at`. Rejected with 400 if any live (non-archived) federation
rule still targets this service account, same as issuer archival; archive
those rules first or change their target to another service account.

#### Path parameters

- `service_account_id: string`

  ID of the service account to archive.

#### Headers

- `"anthropic-version": optional string`

  The version of the Claude API you want to use.

  Read more about versioning and our version history [here](https://platform.claude.com/docs/en/api/versioning?sdk=http).

#### Returns

- `ServiceAccount object`

  Named non-human identity within the caller's organization.

  A service account is a pure identity: name + org. Authorization lives on
  whatever references it (federation rules).

  - `type: "service_account"`

    default: service_account

  - `id: string`

    Tagged ID of the service account.

  - `archived_at: string or null`

    If set, this service account is archived.

    format: date-time

  - `archived_by_actor_id: string or null`

    Tagged ID (`user_`/`svac_`) of the actor that archived this service account.

  - `created_at: string`

    When this service account was created.

    format: date-time

  - `created_by_actor_id: string or null`

    Tagged ID (`user_`/`svac_`) of the actor that created this service account.

  - `description: string or null`

    Optional free-text description.

  - `name: string`

    Admin-chosen slug identifier.

  - `organization_role: "admin" or "developer"`

    Org-level role. A token with `org:admin` scope can do only what the service account's roles allow. Rules granting `org:admin` are managed in the Console.

    - `"admin"`

    - `"developer"`

  - `updated_at: string`

    When this service account was last updated.

    format: date-time

  - `updated_by_actor_id: string or null`

    Tagged ID (`user_`/`svac_`) of the actor that last updated this service account.

#### Errors

Any method can also return the general [HTTP errors](https://platform.claude.com/docs/en/api/errors?sdk=http).

Each code below is the value of `error.details.error_code` in the response body.

- `api_key_requester_unconfirmed` (HTTP status 403)

  The API could not confirm that this request came from your organization, so it refused a change to an API key. If you were updating an API key, the key did not change. If you were archiving a service account, it is archived, but some of its API keys are not. If you were removing a user, they are still a member, but they may be signed out and some of their API keys may be turned off. It is safe to send the same request again. If the error continues, contact Anthropic support and give them the `request_id` from this response.

- `sandbox_egress_restricted` (HTTP status 403)

  The request came from a Claude sandbox with restricted network access, which is not allowed to make this request. Send it from outside the sandbox, or from a sandbox with unrestricted network access.

#### Example

```bash
curl https://api.anthropic.com/v1/organizations/service_accounts/$SERVICE_ACCOUNT_ID/archive \
    -X POST \
    -H 'Content-Length: 0' \
    -H 'anthropic-version: 2026-10-21' \
    -H "Authorization: Bearer $ANTHROPIC_API_KEY"
```

##### Response (200)

```json
{
  "id": "svac_01SDCCSbTxrXDpWc1phhtcfK",
  "archived_at": "2019-12-27T18:11:19.117Z",
  "archived_by_actor_id": "archived_by_actor_id",
  "created_at": "2024-10-30T23:58:27.427722Z",
  "created_by_actor_id": "created_by_actor_id",
  "description": "description",
  "name": "ci-deploy-bot",
  "organization_role": "admin",
  "type": "service_account",
  "updated_at": "2024-10-30T23:58:27.427722Z",
  "updated_by_actor_id": "updated_by_actor_id"
}
```

## Organization › Service Accounts › Workspaces

### Add Workspace To Service Account

**POST** `/v1/organizations/service_accounts/{service_account_id}/workspaces`

**Requires an OAuth access token with the `org:admin` scope**, from `ant auth login --scope org:admin` or a workload identity federation rule; Admin API keys are not accepted. See [Manage WIF with the Admin API](https://platform.claude.com/docs/en/manage-claude/wif-admin-api?sdk=http).

Add a service account to a workspace with the given `workspace_role`.

Mirror of `POST /workspaces/{workspace_id}/service_accounts`, addressed
from the service-account side; both create the same membership. If the
service account is already an explicit member of the workspace, its
`workspace_role` is replaced with the value supplied here. Archived
workspaces return 400. Archived service accounts cannot be added and are
rejected.

#### Path parameters

- `service_account_id: string`

  ID of the service account.

#### Headers

- `"anthropic-version": optional string`

  The version of the Claude API you want to use.

  Read more about versioning and our version history [here](https://platform.claude.com/docs/en/api/versioning?sdk=http).

#### Body parameters

- `workspace_id: string`

  Tagged workspace ID to add the service account to.

- `workspace_role: NoBillingWorkspaceRole`

  Role to assign to the service account in this workspace.

  - `"workspace_admin"`

  - `"workspace_developer"`

  - `"workspace_restricted_developer"`

  - `"workspace_user"`

#### Returns

- `ServiceAccountWorkspaceMember object`

  - `type: "service_account_workspace_member"`

    default: service_account_workspace_member

  - `created_by_actor_id: string or null`

    Tagged ID (`user_...`/`svac_...`) of the actor who created this membership.

  - `implicit: boolean or null`

    True when this is the implicit default-workspace membership every service account has when no explicit membership exists. Implicit memberships have role `workspace_user` and cannot be removed.

  - `service_account_id: string`

    Tagged service account ID (`svac_...`).

  - `workspace_id: string`

    Tagged workspace ID (`wrkspc_...`).

  - `workspace_role: WorkspaceRole`

    Role of the service account in this workspace. Service accounts cannot hold the `workspace_billing` role.

    - `"workspace_admin"`

    - `"workspace_billing"`

    - `"workspace_developer"`

    - `"workspace_restricted_developer"`

    - `"workspace_user"`

#### Errors

Any method can also return the general [HTTP errors](https://platform.claude.com/docs/en/api/errors?sdk=http).

Each code below is the value of `error.details.error_code` in the response body.

- `sandbox_egress_restricted` (HTTP status 403)

  The request came from a Claude sandbox with restricted network access, which is not allowed to make this request. Send it from outside the sandbox, or from a sandbox with unrestricted network access.

#### Example

```bash
curl https://api.anthropic.com/v1/organizations/service_accounts/$SERVICE_ACCOUNT_ID/workspaces \
    -H 'Content-Type: application/json' \
    -H 'anthropic-version: 2026-10-21' \
    -H "Authorization: Bearer $ANTHROPIC_API_KEY" \
    -d '{
          "workspace_id": "workspace_id",
          "workspace_role": "workspace_admin"
        }'
```

##### Response (200)

```json
{
  "created_by_actor_id": "created_by_actor_id",
  "implicit": true,
  "service_account_id": "service_account_id",
  "type": "service_account_workspace_member",
  "workspace_id": "workspace_id",
  "workspace_role": "workspace_admin"
}
```

### List Workspaces For Service Account

**GET** `/v1/organizations/service_accounts/{service_account_id}/workspaces`

**Requires an OAuth access token with the `org:admin` scope**, from `ant auth login --scope org:admin` or a workload identity federation rule; Admin API keys are not accepted. See [Manage WIF with the Admin API](https://platform.claude.com/docs/en/manage-claude/wif-admin-api?sdk=http).

List the workspaces a service account is a member of.

Each entry includes the service account's `workspace_role` in that
workspace. Use `limit` and the `next_page` cursor to paginate. When the
service account has no explicit default-workspace membership, the
implicit (`implicit: true`) membership is returned as the first entry on
the first page; with `limit=1` the first page may return up to 2 entries
(the implicit entry plus one explicit membership) so a pagination cursor
can be derived. Memberships are returned only while
the service account is active. Without a `page` cursor, an archived
service account returns an empty list. A `page` cursor that does not
match an active membership returns a 400 invalid-request error. A cursor
stops matching when the membership is removed, the workspace is deleted,
or the service account is archived. Restart pagination from the first
page to recover.

#### Path parameters

- `service_account_id: string`

  ID of the service account.

#### Query parameters

- `limit: optional number`

  Number of results per page.

  default: 20, minimum: 1, maximum: 100

- `page: optional string`

  Opaque cursor from a previous response's `next_page`.

#### Headers

- `"anthropic-version": optional string`

  The version of the Claude API you want to use.

  Read more about versioning and our version history [here](https://platform.claude.com/docs/en/api/versioning?sdk=http).

#### Returns

- `data: array of ServiceAccountWorkspaceMember`

  - `type: "service_account_workspace_member"`

    default: service_account_workspace_member

  - `created_by_actor_id: string or null`

    Tagged ID (`user_...`/`svac_...`) of the actor who created this membership.

  - `implicit: boolean or null`

    True when this is the implicit default-workspace membership every service account has when no explicit membership exists. Implicit memberships have role `workspace_user` and cannot be removed.

  - `service_account_id: string`

    Tagged service account ID (`svac_...`).

  - `workspace_id: string`

    Tagged workspace ID (`wrkspc_...`).

  - `workspace_role: WorkspaceRole`

    Role of the service account in this workspace. Service accounts cannot hold the `workspace_billing` role.

    - `"workspace_admin"`

    - `"workspace_billing"`

    - `"workspace_developer"`

    - `"workspace_restricted_developer"`

    - `"workspace_user"`

- `next_page: string or null`

  Opaque cursor for the next page, or null if no more results.

#### Example

```bash
curl https://api.anthropic.com/v1/organizations/service_accounts/$SERVICE_ACCOUNT_ID/workspaces \
    -H 'anthropic-version: 2026-10-21' \
    -H "Authorization: Bearer $ANTHROPIC_API_KEY"
```

##### Response (200)

```json
{
  "data": [
    {
      "created_by_actor_id": "created_by_actor_id",
      "implicit": true,
      "service_account_id": "service_account_id",
      "type": "service_account_workspace_member",
      "workspace_id": "workspace_id",
      "workspace_role": "workspace_admin"
    }
  ],
  "next_page": "next_page"
}
```

### Remove Workspace From Service Account

**DELETE** `/v1/organizations/service_accounts/{service_account_id}/workspaces/{workspace_id}`

**Requires an OAuth access token with the `org:admin` scope**, from `ant auth login --scope org:admin` or a workload identity federation rule; Admin API keys are not accepted. See [Manage WIF with the Admin API](https://platform.claude.com/docs/en/manage-claude/wif-admin-api?sdk=http).

Remove a service account from a workspace.

Mirror of `DELETE /workspaces/{workspace_id}/service_accounts/{service_account_id}`,
addressed from the service-account side. Removal is idempotent (returns
200 even if the membership was already removed). A DELETE against the
implicit default-workspace membership returns 200 but is a no-op and the
membership persists; deleting an explicit default-workspace row reverts
to the implicit `workspace_user` membership. Archived workspaces return
400.

#### Path parameters

- `service_account_id: string`

  ID of the service account.

- `workspace_id: string`

  ID of the workspace.

#### Headers

- `"anthropic-version": optional string`

  The version of the Claude API you want to use.

  Read more about versioning and our version history [here](https://platform.claude.com/docs/en/api/versioning?sdk=http).

#### Returns

- `type: "service_account_workspace_member_deleted"`

  default: service_account_workspace_member_deleted

- `service_account_id: string`

  Tagged service account ID (`svac_...`) named in the delete request. Removal is idempotent; see the endpoint description for the implicit-membership no-op.

- `workspace_id: string`

  Tagged workspace ID (`wrkspc_...`) named in the delete request.

#### Errors

Any method can also return the general [HTTP errors](https://platform.claude.com/docs/en/api/errors?sdk=http).

Each code below is the value of `error.details.error_code` in the response body.

- `sandbox_egress_restricted` (HTTP status 403)

  The request came from a Claude sandbox with restricted network access, which is not allowed to make this request. Send it from outside the sandbox, or from a sandbox with unrestricted network access.

#### Example

```bash
curl https://api.anthropic.com/v1/organizations/service_accounts/$SERVICE_ACCOUNT_ID/workspaces/$WORKSPACE_ID \
    -X DELETE \
    -H 'anthropic-version: 2026-10-21' \
    -H "Authorization: Bearer $ANTHROPIC_API_KEY"
```

##### Response (200)

```json
{
  "service_account_id": "service_account_id",
  "type": "service_account_workspace_member_deleted",
  "workspace_id": "workspace_id"
}
```

## Organization › Users

### List Users

**GET** `/v1/organizations/users`

List the organization's members.

#### Query parameters

- `after_id: optional string`

  ID of the object to use as a cursor for pagination. When provided, returns the page of results immediately after this object.

- `before_id: optional string`

  ID of the object to use as a cursor for pagination. When provided, returns the page of results immediately before this object.

- `email: optional string`

  Filter by user email.

  format: email

- `limit: optional number`

  Number of items to return per page.

  Defaults to `20`. Ranges from `1` to `1000`.

  default: 20, minimum: 1, maximum: 1000

- `"roles[]": optional array of string`

  Filter to items whose `role` equals one of the supplied values. Repeatable; values are OR'ed together.

  Accepted values depend on the organization type: Console and API organizations accept `user`, `developer`, `billing`, `admin`, and `claude_code_user`; Claude Enterprise organizations accept `user`, `owner`, `primary_owner`, `membership_admin`, and `managed`.

#### Headers

- `"anthropic-version": optional string`

  The version of the Claude API you want to use.

  Read more about versioning and our version history [here](https://platform.claude.com/docs/en/api/versioning?sdk=http).

#### Returns

- `data: array of OrganizationUser`

  - `type: "user"`

    Object type.

    For Users, this is always `"user"`.

    default: user

  - `id: string`

    ID of the User.

  - `added_at: string`

    RFC 3339 datetime string indicating when the User joined the Organization.

    format: date-time

  - `email: string`

    Email of the User.

  - `name: string`

    Name of the User.

  - `role: OrganizationRole`

    Organization role of the User.

    - `"admin"`

    - `"billing"`

    - `"claude_code_user"`

    - `"developer"`

    - `"managed"`

    - `"membership_admin"`

    - `"owner"`

    - `"primary_owner"`

    - `"user"`

- `first_id: string or null`

  First ID in the `data` list. Can be used as the `before_id` for the previous page.

- `has_more: boolean`

  Indicates if there are more results in the requested page direction.

- `last_id: string or null`

  Last ID in the `data` list. Can be used as the `after_id` for the next page.

#### Example

```bash
curl https://api.anthropic.com/v1/organizations/users \
    -H 'anthropic-version: 2026-10-21' \
    -H "Authorization: Bearer $ANTHROPIC_API_KEY"
```

##### Response (200)

```json
{
  "data": [
    {
      "id": "user_01WxYzAbCdEfGhJkMnPqRsTu",
      "added_at": "2024-10-30T23:58:27.427722Z",
      "email": "user@example.com",
      "name": "Jane Doe",
      "role": "admin",
      "type": "user"
    }
  ],
  "first_id": "first_id",
  "has_more": true,
  "last_id": "last_id"
}
```

### Get User

**GET** `/v1/organizations/users/{user_id}`

Retrieve a member of the organization by user ID.

#### Path parameters

- `user_id: string`

  ID of the User.

#### Headers

- `"anthropic-version": optional string`

  The version of the Claude API you want to use.

  Read more about versioning and our version history [here](https://platform.claude.com/docs/en/api/versioning?sdk=http).

#### Returns

- `OrganizationUser object`

  - `type: "user"`

    Object type.

    For Users, this is always `"user"`.

    default: user

  - `id: string`

    ID of the User.

  - `added_at: string`

    RFC 3339 datetime string indicating when the User joined the Organization.

    format: date-time

  - `email: string`

    Email of the User.

  - `name: string`

    Name of the User.

  - `role: OrganizationRole`

    Organization role of the User.

    - `"admin"`

    - `"billing"`

    - `"claude_code_user"`

    - `"developer"`

    - `"managed"`

    - `"membership_admin"`

    - `"owner"`

    - `"primary_owner"`

    - `"user"`

#### Example

```bash
curl https://api.anthropic.com/v1/organizations/users/$USER_ID \
    -H 'anthropic-version: 2026-10-21' \
    -H "Authorization: Bearer $ANTHROPIC_API_KEY"
```

##### Response (200)

```json
{
  "id": "user_01WxYzAbCdEfGhJkMnPqRsTu",
  "added_at": "2024-10-30T23:58:27.427722Z",
  "email": "user@example.com",
  "name": "Jane Doe",
  "role": "admin",
  "type": "user"
}
```

### Update User

**POST** `/v1/organizations/users/{user_id}`

Update a member's organization role.

#### Path parameters

- `user_id: string`

  ID of the User.

#### Headers

- `"anthropic-version": optional string`

  The version of the Claude API you want to use.

  Read more about versioning and our version history [here](https://platform.claude.com/docs/en/api/versioning?sdk=http).

#### Body parameters

- `role: "billing" or "claude_code_user" or "developer" or 2 more`

  New role for the User.

  The accepted values depend on the organization type. Console and API organizations accept `user`, `developer`, `billing`, and `claude_code_user`; `admin` cannot be assigned through the API. Claude Enterprise organizations accept `user` and `managed`; changing a User's role to `managed` requires the `write:rbac_groups` scope in addition to `write:members`.

  - `"billing"`

  - `"claude_code_user"`

  - `"developer"`

  - `"managed"`

  - `"user"`

#### Returns

- `OrganizationUser object`

  - `type: "user"`

    Object type.

    For Users, this is always `"user"`.

    default: user

  - `id: string`

    ID of the User.

  - `added_at: string`

    RFC 3339 datetime string indicating when the User joined the Organization.

    format: date-time

  - `email: string`

    Email of the User.

  - `name: string`

    Name of the User.

  - `role: OrganizationRole`

    Organization role of the User.

    - `"admin"`

    - `"billing"`

    - `"claude_code_user"`

    - `"developer"`

    - `"managed"`

    - `"membership_admin"`

    - `"owner"`

    - `"primary_owner"`

    - `"user"`

#### Errors

Any method can also return the general [HTTP errors](https://platform.claude.com/docs/en/api/errors?sdk=http).

Each code below is the value of `error.details.error_code` in the response body.

- `sandbox_egress_restricted` (HTTP status 403)

  The request came from a Claude sandbox with restricted network access, which is not allowed to make this request. Send it from outside the sandbox, or from a sandbox with unrestricted network access.

#### Example

```bash
curl https://api.anthropic.com/v1/organizations/users/$USER_ID \
    -H 'Content-Type: application/json' \
    -H 'anthropic-version: 2026-10-21' \
    -H "Authorization: Bearer $ANTHROPIC_API_KEY" \
    -d '{
          "role": "user"
        }'
```

##### Response (200)

```json
{
  "id": "user_01WxYzAbCdEfGhJkMnPqRsTu",
  "added_at": "2024-10-30T23:58:27.427722Z",
  "email": "user@example.com",
  "name": "Jane Doe",
  "role": "admin",
  "type": "user"
}
```

### Remove User

**DELETE** `/v1/organizations/users/{user_id}`

Remove a member from the organization.

#### Path parameters

- `user_id: string`

  ID of the User.

#### Headers

- `"anthropic-version": optional string`

  The version of the Claude API you want to use.

  Read more about versioning and our version history [here](https://platform.claude.com/docs/en/api/versioning?sdk=http).

#### Returns

- `type: "user_deleted"`

  Deleted object type.

  For Users, this is always `"user_deleted"`.

  default: user_deleted

- `user_id: string`

  ID of the User.

- `id: string`

  **Deprecated**: Use `user_id` instead; `id` always has the same value.

  ID of the User.

#### Errors

Any method can also return the general [HTTP errors](https://platform.claude.com/docs/en/api/errors?sdk=http).

Each code below is the value of `error.details.error_code` in the response body.

- `cannot_remove_last_member` (HTTP status 400)

  The user is the organization's only member. Add another member before removing this one.

- `api_key_requester_unconfirmed` (HTTP status 403)

  The API could not confirm that this request came from your organization, so it refused a change to an API key. If you were updating an API key, the key did not change. If you were archiving a service account, it is archived, but some of its API keys are not. If you were removing a user, they are still a member, but they may be signed out and some of their API keys may be turned off. It is safe to send the same request again. If the error continues, contact Anthropic support and give them the `request_id` from this response.

- `sandbox_egress_restricted` (HTTP status 403)

  The request came from a Claude sandbox with restricted network access, which is not allowed to make this request. Send it from outside the sandbox, or from a sandbox with unrestricted network access.

- `concurrent_membership_change` (HTTP status 409)

  Another change to the organization's members is in progress. Retry the request once it completes.

#### Example

```bash
curl https://api.anthropic.com/v1/organizations/users/$USER_ID \
    -X DELETE \
    -H 'anthropic-version: 2026-10-21' \
    -H "Authorization: Bearer $ANTHROPIC_API_KEY"
```

##### Response (200)

```json
{
  "id": "user_01WxYzAbCdEfGhJkMnPqRsTu",
  "type": "user_deleted",
  "user_id": "user_01WxYzAbCdEfGhJkMnPqRsTu"
}
```

## Organization › Workspaces

### List Workspaces

**GET** `/v1/organizations/workspaces`

List Workspaces

#### Query parameters

- `after_id: optional string`

  ID of the object to use as a cursor for pagination. When provided, returns the page of results immediately after this object.

- `before_id: optional string`

  ID of the object to use as a cursor for pagination. When provided, returns the page of results immediately before this object.

- `"ids[]": optional array of string`

  Only the Workspaces with these IDs, at most 100. `include_archived` and `include_default` still apply, and IDs of Workspaces the caller can't list are left out.

- `include_archived: optional boolean`

  Whether to include Workspaces that have been archived in the response

  default: false

- `include_default: optional boolean`

  Whether to include the organization's default Workspace in the response

  default: false

- `limit: optional number`

  Number of items to return per page.

  Defaults to `20`. Ranges from `1` to `1000`.

  default: 20, minimum: 1, maximum: 1000

- `"user_profile_ids[]": optional array of string`

  Only the Workspaces with one of these user profiles (`uprof_...`) attached. At most 10 IDs. `before_id` isn't accepted with this filter; page forward with `after_id`.

  maxItems: 10

#### Headers

- `"anthropic-version": optional string`

  The version of the Claude API you want to use.

  Read more about versioning and our version history [here](https://platform.claude.com/docs/en/api/versioning?sdk=http).

#### Returns

- `data: array of Workspace`

  - `type: "workspace"`

    Object type.

    For Workspaces, this is always `"workspace"`.

    default: workspace

  - `id: string`

    ID of the Workspace.

  - `archived_at: string or null`

    RFC 3339 datetime string indicating when the Workspace was archived, or `null` if the Workspace is not archived.

    format: date-time

  - `compartment_id: string`

    Identifier for this Workspace's encryption compartment. When you configure an
    AWS KMS customer-managed encryption key (CMEK) that isn't bound to a user
    profile, reference this value in your KMS key-policy condition so the key is
    scoped to this compartment. On GCP and Azure, Anthropic enforces the compartment
    binding automatically; you do not need to reference this value in your key
    configuration. See the CMEK integration guide for the required key
    configuration; unless your organization is on Claude Platform on AWS, it
    includes a separate value used during key validation. On Claude Platform on AWS
    there is no separate validation value: your organization's own key is validated
    against this Workspace's own value when it is attached, so if its key policy
    uses the compartment condition, add this value to it before attaching the key.

  - `created_at: string`

    RFC 3339 datetime string indicating when the Workspace was created.

    format: date-time

  - `data_residency: DataResidency`

    Data residency configuration.

    - `allowed_inference_geos: array of AllowedInferenceGeo or "unrestricted"`

      Permitted inference geo values. 'unrestricted' means all geos are allowed.

      - `Geos = array of AllowedInferenceGeo`

        - `"global"`

        - `"us"`

      - `"unrestricted"`

    - `default_inference_geo: "global" or "us"`

      Default inference geo applied when requests omit the parameter.

      - `"global"`

      - `"us"`

    - `workspace_geo: "us"`

      Geographic region for workspace data storage. Immutable after creation.

  - `display_color: string`

    Hex color code representing the Workspace in the Anthropic Console.

  - `external_key_id: string or null`

    ID of the customer-managed encryption key (CMEK) configuration to use for this
    Workspace. Setting this field requires CMEK to be enabled for your
    organization. When set, data stored for this Workspace is encrypted with the
    referenced key. Create key configurations with the External Keys API. On
    Claude Platform on AWS the value for an AWS KMS key is the key's ARN, and your
    organization's own key must be a single-Region key in the same Region as the
    Workspace. If that key is outside the Workspace's AWS account, it can be attached
    only by updating an active Workspace. On that platform the key is validated
    against this Workspace when it is attached, so a key-policy problem is reported
    as an error on this request. This field is write-once: once a key is attached to
    a Workspace it cannot be detached or replaced. To rotate key material, rotate
    the underlying key on your cloud KMS; the `external_key_id` stays the same.

  - `name: string`

    Name of the Workspace.

  - `tags: map[string]`

    User-defined tags as string key-value pairs. Keys may not begin with `anthropic`.

  - `user_profile_id: string or null`

    ID of the user profile attached to the Workspace, or null if it has none. Every inference request through a Workspace that has a user profile must name that profile.

- `first_id: string or null`

  First ID in the `data` list. Can be used as the `before_id` for the previous page.

- `has_more: boolean`

  Indicates if there are more results in the requested page direction.

- `last_id: string or null`

  Last ID in the `data` list. Can be used as the `after_id` for the next page.

#### Example

```bash
curl https://api.anthropic.com/v1/organizations/workspaces \
    -H 'anthropic-version: 2026-10-21' \
    -H "Authorization: Bearer $ANTHROPIC_API_KEY"
```

##### Response (200)

```json
{
  "data": [
    {
      "id": "wrkspc_01AbCdEfGhJkLmNpQrStUvWx",
      "archived_at": "2024-11-01T23:59:27.427722Z",
      "compartment_id": "f8a7b6c5-4d3e-4f1a-8b9c-0d1e2f3a4b5c",
      "created_at": "2024-10-30T23:58:27.427722Z",
      "data_residency": {
        "allowed_inference_geos": "unrestricted",
        "default_inference_geo": "global",
        "workspace_geo": "us"
      },
      "display_color": "#6C5BB9",
      "external_key_id": "ekey_01SDCCSbTxrXDpWc1phhtcfK",
      "name": "Workspace Name",
      "tags": {
        "env": "prod",
        "team": "platform"
      },
      "type": "workspace",
      "user_profile_id": "uprof_01SDCCSbTxrXDpWc1phhtcfK"
    }
  ],
  "first_id": "first_id",
  "has_more": true,
  "last_id": "last_id"
}
```

#### Example (Claude Platform on AWS)

```bash
curl https://aws-external-anthropic.$AWS_REGION.api.aws/v1/organizations/workspaces \
    -H 'anthropic-version: 2026-10-21' \
    --aws-sigv4 "aws:amz:$AWS_REGION:aws-external-anthropic" \
    --user "$AWS_ACCESS_KEY_ID:$AWS_SECRET_ACCESS_KEY" \
    -H "x-amz-security-token: $AWS_SESSION_TOKEN" \
    -H "anthropic-workspace-id: $ANTHROPIC_AWS_WORKSPACE_ID"
```

#### Example (Google Cloud, Anthropic managed)

```bash
curl https://claude.googleapis.com/v1/projects/$ANTHROPIC_GOOGLE_CLOUD_PROJECT/locations/global/claudeOrganization/invoke/v1/organizations/workspaces \
    -H 'anthropic-version: 2026-10-21' \
    -H "Authorization: Bearer $(gcloud auth application-default print-access-token)"
```

### Create Workspace

**POST** `/v1/organizations/workspaces`

Create Workspace

#### Headers

- `"anthropic-version": optional string`

  The version of the Claude API you want to use.

  Read more about versioning and our version history [here](https://platform.claude.com/docs/en/api/versioning?sdk=http).

#### Body parameters

- `name: string`

  Name of the Workspace.

  minLength: 1, maxLength: 255

- `data_residency: optional DataResidencyCreateConfig or null`

  Data residency configuration for the workspace. If omitted, defaults to `workspace_geo: "us"`, `allowed_inference_geos: "unrestricted"`, and `default_inference_geo: "global"`.

  - `allowed_inference_geos: optional array of AllowedInferenceGeo or "unrestricted" or null`

    Permitted inference geo values. Defaults to 'unrestricted' if omitted, which allows all geos. Use the string 'unrestricted' to allow all geos, or a list of specific geos.

    - `Geos = array of AllowedInferenceGeo`

      - `"global"`

      - `"us"`

    - `"unrestricted"`

  - `default_inference_geo: optional "global" or "us" or null`

    Default inference geo applied when requests omit the parameter. Defaults to 'global' if omitted. Must be a member of `allowed_inference_geos` unless `allowed_inference_geos` is `"unrestricted"`.

    - `"global"`

    - `"us"`

  - `workspace_geo: optional "us" or null`

    Geographic region for workspace data storage. Immutable after creation. Defaults to 'us' if omitted.

- `display_color: optional string or null`

  Hex color code representing the Workspace in the Anthropic Console.

  maxLength: 7, pattern: ^#[0-9A-Fa-f]{6}$

- `external_key_id: optional string or null`

  ID of the customer-managed encryption key (CMEK) configuration to use for this
  Workspace. Setting this field requires CMEK to be enabled for your
  organization. When set, data stored for this Workspace is encrypted with the
  referenced key. Create key configurations with the External Keys API. On
  Claude Platform on AWS the value for an AWS KMS key is the key's ARN, and your
  organization's own key must be a single-Region key in the same Region as the
  Workspace. If that key is outside the Workspace's AWS account, it can be attached
  only by updating an active Workspace. On that platform the key is validated
  against this Workspace when it is attached, so a key-policy problem is reported
  as an error on this request. This field is write-once: once a key is attached to
  a Workspace it cannot be detached or replaced. To rotate key material, rotate
  the underlying key on your cloud KMS; the `external_key_id` stays the same.

- `tags: optional map[string] or null`

  User-defined tags as string key-value pairs. Keys may not begin with `anthropic`.

- `user_profile_id: optional string or null`

  ID of a user profile to attach to the Workspace. Every inference request through the Workspace must then name this user profile; the API rejects a request that names none or a different one. The user profile can't be replaced or removed later, and it can't be deleted until every Workspace that has it is archived.

#### Returns

- `Workspace object`

  - `type: "workspace"`

    Object type.

    For Workspaces, this is always `"workspace"`.

    default: workspace

  - `id: string`

    ID of the Workspace.

  - `archived_at: string or null`

    RFC 3339 datetime string indicating when the Workspace was archived, or `null` if the Workspace is not archived.

    format: date-time

  - `compartment_id: string`

    Identifier for this Workspace's encryption compartment. When you configure an
    AWS KMS customer-managed encryption key (CMEK) that isn't bound to a user
    profile, reference this value in your KMS key-policy condition so the key is
    scoped to this compartment. On GCP and Azure, Anthropic enforces the compartment
    binding automatically; you do not need to reference this value in your key
    configuration. See the CMEK integration guide for the required key
    configuration; unless your organization is on Claude Platform on AWS, it
    includes a separate value used during key validation. On Claude Platform on AWS
    there is no separate validation value: your organization's own key is validated
    against this Workspace's own value when it is attached, so if its key policy
    uses the compartment condition, add this value to it before attaching the key.

  - `created_at: string`

    RFC 3339 datetime string indicating when the Workspace was created.

    format: date-time

  - `data_residency: DataResidency`

    Data residency configuration.

    - `allowed_inference_geos: array of AllowedInferenceGeo or "unrestricted"`

      Permitted inference geo values. 'unrestricted' means all geos are allowed.

      - `Geos = array of AllowedInferenceGeo`

        - `"global"`

        - `"us"`

      - `"unrestricted"`

    - `default_inference_geo: "global" or "us"`

      Default inference geo applied when requests omit the parameter.

      - `"global"`

      - `"us"`

    - `workspace_geo: "us"`

      Geographic region for workspace data storage. Immutable after creation.

  - `display_color: string`

    Hex color code representing the Workspace in the Anthropic Console.

  - `external_key_id: string or null`

    ID of the customer-managed encryption key (CMEK) configuration to use for this
    Workspace. Setting this field requires CMEK to be enabled for your
    organization. When set, data stored for this Workspace is encrypted with the
    referenced key. Create key configurations with the External Keys API. On
    Claude Platform on AWS the value for an AWS KMS key is the key's ARN, and your
    organization's own key must be a single-Region key in the same Region as the
    Workspace. If that key is outside the Workspace's AWS account, it can be attached
    only by updating an active Workspace. On that platform the key is validated
    against this Workspace when it is attached, so a key-policy problem is reported
    as an error on this request. This field is write-once: once a key is attached to
    a Workspace it cannot be detached or replaced. To rotate key material, rotate
    the underlying key on your cloud KMS; the `external_key_id` stays the same.

  - `name: string`

    Name of the Workspace.

  - `tags: map[string]`

    User-defined tags as string key-value pairs. Keys may not begin with `anthropic`.

  - `user_profile_id: string or null`

    ID of the user profile attached to the Workspace, or null if it has none. Every inference request through a Workspace that has a user profile must name that profile.

#### Errors

Any method can also return the general [HTTP errors](https://platform.claude.com/docs/en/api/errors?sdk=http).

Each code below is the value of `error.details.error_code` in the response body.

- `access_transparency_required` (HTTP status 400)

  The request needs Access Transparency, which is off, and can't turn it on. The error's `message` says what to do next.

- `external_key_validation_failed` (HTTP status 400)

  The External Key failed Anthropic's validation, so the request was refused. The message gives the reason, if there is one.

- `external_key_validation_timed_out` (HTTP status 400)

  Anthropic's validation of the External Key did not finish in time, so the request was refused. Wait a moment, then send the request again.

- `key_profile_mismatch` (HTTP status 400)

  After this request, the External Key and the Workspace would not have the same user profile. A key and its Workspace must have the same user profile, or both have none.

- `user_profile_not_found` (HTTP status 400)

  The request depends on a user profile that does not exist in the organization or is no longer active. The request either names this user profile by ID, or names a resource, such as an External Key, that is bound to it.

- `workspace_policy_violation` (HTTP status 400)

  The request breaks the organization's Workspace Policy. The message says which rule it broke; an organization admin can see and change the policy in the Console.

- `sandbox_egress_restricted` (HTTP status 403)

  The request came from a Claude sandbox with restricted network access, which is not allowed to make this request. Send it from outside the sandbox, or from a sandbox with unrestricted network access.

- `external_key_changed` (HTTP status 409)

  The external key changed while the request was validating it. Send the request again.

- `workspace_created_incomplete` (HTTP status 503)

  The Workspace was created, but some of what the request asked for did not take effect, or may not have. Don't send the create again. The error's `message` says what to do with the Workspace at `workspace_id`.

#### Example

```bash
curl https://api.anthropic.com/v1/organizations/workspaces \
    -H 'Content-Type: application/json' \
    -H 'anthropic-version: 2026-10-21' \
    -H "Authorization: Bearer $ANTHROPIC_API_KEY" \
    -d '{
          "name": "Workspace Name",
          "display_color": "#6C5BB9",
          "external_key_id": "ekey_01SDCCSbTxrXDpWc1phhtcfK",
          "tags": {
            "env": "prod",
            "team": "platform"
          },
          "user_profile_id": "uprof_01SDCCSbTxrXDpWc1phhtcfK"
        }'
```

##### Response (200)

```json
{
  "id": "wrkspc_01AbCdEfGhJkLmNpQrStUvWx",
  "archived_at": "2024-11-01T23:59:27.427722Z",
  "compartment_id": "f8a7b6c5-4d3e-4f1a-8b9c-0d1e2f3a4b5c",
  "created_at": "2024-10-30T23:58:27.427722Z",
  "data_residency": {
    "allowed_inference_geos": "unrestricted",
    "default_inference_geo": "global",
    "workspace_geo": "us"
  },
  "display_color": "#6C5BB9",
  "external_key_id": "ekey_01SDCCSbTxrXDpWc1phhtcfK",
  "name": "Workspace Name",
  "tags": {
    "env": "prod",
    "team": "platform"
  },
  "type": "workspace",
  "user_profile_id": "uprof_01SDCCSbTxrXDpWc1phhtcfK"
}
```

#### Example (Claude Platform on AWS)

```bash
curl https://aws-external-anthropic.$AWS_REGION.api.aws/v1/organizations/workspaces \
    -H 'Content-Type: application/json' \
    -H 'anthropic-version: 2026-10-21' \
    --aws-sigv4 "aws:amz:$AWS_REGION:aws-external-anthropic" \
    --user "$AWS_ACCESS_KEY_ID:$AWS_SECRET_ACCESS_KEY" \
    -H "x-amz-security-token: $AWS_SESSION_TOKEN" \
    -H "anthropic-workspace-id: $ANTHROPIC_AWS_WORKSPACE_ID" \
    -d '{
          "name": "Workspace Name",
          "display_color": "#6C5BB9",
          "external_key_id": "ekey_01SDCCSbTxrXDpWc1phhtcfK",
          "tags": {
            "env": "prod",
            "team": "platform"
          },
          "user_profile_id": "uprof_01SDCCSbTxrXDpWc1phhtcfK"
        }'
```

#### Example (Google Cloud, Anthropic managed)

```bash
curl https://claude.googleapis.com/v1/projects/$ANTHROPIC_GOOGLE_CLOUD_PROJECT/locations/global/claudeOrganization/invoke/v1/organizations/workspaces \
    -H 'Content-Type: application/json' \
    -H 'anthropic-version: 2026-10-21' \
    -H "Authorization: Bearer $(gcloud auth application-default print-access-token)" \
    -d '{
          "name": "Workspace Name",
          "display_color": "#6C5BB9",
          "external_key_id": "ekey_01SDCCSbTxrXDpWc1phhtcfK",
          "tags": {
            "env": "prod",
            "team": "platform"
          },
          "user_profile_id": "uprof_01SDCCSbTxrXDpWc1phhtcfK"
        }'
```

### Get Workspace

**GET** `/v1/organizations/workspaces/{workspace_id}`

Get Workspace

#### Path parameters

- `workspace_id: string`

  ID of the Workspace.

#### Headers

- `"anthropic-version": optional string`

  The version of the Claude API you want to use.

  Read more about versioning and our version history [here](https://platform.claude.com/docs/en/api/versioning?sdk=http).

#### Returns

- `Workspace object`

  - `type: "workspace"`

    Object type.

    For Workspaces, this is always `"workspace"`.

    default: workspace

  - `id: string`

    ID of the Workspace.

  - `archived_at: string or null`

    RFC 3339 datetime string indicating when the Workspace was archived, or `null` if the Workspace is not archived.

    format: date-time

  - `compartment_id: string`

    Identifier for this Workspace's encryption compartment. When you configure an
    AWS KMS customer-managed encryption key (CMEK) that isn't bound to a user
    profile, reference this value in your KMS key-policy condition so the key is
    scoped to this compartment. On GCP and Azure, Anthropic enforces the compartment
    binding automatically; you do not need to reference this value in your key
    configuration. See the CMEK integration guide for the required key
    configuration; unless your organization is on Claude Platform on AWS, it
    includes a separate value used during key validation. On Claude Platform on AWS
    there is no separate validation value: your organization's own key is validated
    against this Workspace's own value when it is attached, so if its key policy
    uses the compartment condition, add this value to it before attaching the key.

  - `created_at: string`

    RFC 3339 datetime string indicating when the Workspace was created.

    format: date-time

  - `data_residency: DataResidency`

    Data residency configuration.

    - `allowed_inference_geos: array of AllowedInferenceGeo or "unrestricted"`

      Permitted inference geo values. 'unrestricted' means all geos are allowed.

      - `Geos = array of AllowedInferenceGeo`

        - `"global"`

        - `"us"`

      - `"unrestricted"`

    - `default_inference_geo: "global" or "us"`

      Default inference geo applied when requests omit the parameter.

      - `"global"`

      - `"us"`

    - `workspace_geo: "us"`

      Geographic region for workspace data storage. Immutable after creation.

  - `display_color: string`

    Hex color code representing the Workspace in the Anthropic Console.

  - `external_key_id: string or null`

    ID of the customer-managed encryption key (CMEK) configuration to use for this
    Workspace. Setting this field requires CMEK to be enabled for your
    organization. When set, data stored for this Workspace is encrypted with the
    referenced key. Create key configurations with the External Keys API. On
    Claude Platform on AWS the value for an AWS KMS key is the key's ARN, and your
    organization's own key must be a single-Region key in the same Region as the
    Workspace. If that key is outside the Workspace's AWS account, it can be attached
    only by updating an active Workspace. On that platform the key is validated
    against this Workspace when it is attached, so a key-policy problem is reported
    as an error on this request. This field is write-once: once a key is attached to
    a Workspace it cannot be detached or replaced. To rotate key material, rotate
    the underlying key on your cloud KMS; the `external_key_id` stays the same.

  - `name: string`

    Name of the Workspace.

  - `tags: map[string]`

    User-defined tags as string key-value pairs. Keys may not begin with `anthropic`.

  - `user_profile_id: string or null`

    ID of the user profile attached to the Workspace, or null if it has none. Every inference request through a Workspace that has a user profile must name that profile.

#### Example

```bash
curl https://api.anthropic.com/v1/organizations/workspaces/$WORKSPACE_ID \
    -H 'anthropic-version: 2026-10-21' \
    -H "Authorization: Bearer $ANTHROPIC_API_KEY"
```

##### Response (200)

```json
{
  "id": "wrkspc_01AbCdEfGhJkLmNpQrStUvWx",
  "archived_at": "2024-11-01T23:59:27.427722Z",
  "compartment_id": "f8a7b6c5-4d3e-4f1a-8b9c-0d1e2f3a4b5c",
  "created_at": "2024-10-30T23:58:27.427722Z",
  "data_residency": {
    "allowed_inference_geos": "unrestricted",
    "default_inference_geo": "global",
    "workspace_geo": "us"
  },
  "display_color": "#6C5BB9",
  "external_key_id": "ekey_01SDCCSbTxrXDpWc1phhtcfK",
  "name": "Workspace Name",
  "tags": {
    "env": "prod",
    "team": "platform"
  },
  "type": "workspace",
  "user_profile_id": "uprof_01SDCCSbTxrXDpWc1phhtcfK"
}
```

#### Example (Claude Platform on AWS)

```bash
curl https://aws-external-anthropic.$AWS_REGION.api.aws/v1/organizations/workspaces/$WORKSPACE_ID \
    -H 'anthropic-version: 2026-10-21' \
    --aws-sigv4 "aws:amz:$AWS_REGION:aws-external-anthropic" \
    --user "$AWS_ACCESS_KEY_ID:$AWS_SECRET_ACCESS_KEY" \
    -H "x-amz-security-token: $AWS_SESSION_TOKEN" \
    -H "anthropic-workspace-id: $ANTHROPIC_AWS_WORKSPACE_ID"
```

#### Example (Google Cloud, Anthropic managed)

```bash
curl https://claude.googleapis.com/v1/projects/$ANTHROPIC_GOOGLE_CLOUD_PROJECT/locations/global/claudeOrganization/invoke/v1/organizations/workspaces/$WORKSPACE_ID \
    -H 'anthropic-version: 2026-10-21' \
    -H "Authorization: Bearer $(gcloud auth application-default print-access-token)"
```

### Update Workspace

**POST** `/v1/organizations/workspaces/{workspace_id}`

Update Workspace

#### Path parameters

- `workspace_id: string`

#### Headers

- `"anthropic-version": optional string`

  The version of the Claude API you want to use.

  Read more about versioning and our version history [here](https://platform.claude.com/docs/en/api/versioning?sdk=http).

#### Body parameters

- `data_residency: optional DataResidencyUpdateConfig or null`

  Data residency configuration for the workspace.

  - `allowed_inference_geos: optional array of AllowedInferenceGeo or "unrestricted" or null`

    Permitted inference geo values. Use 'unrestricted' to allow all geos, or a list of specific geos.

    - `Geos = array of AllowedInferenceGeo`

      - `"global"`

      - `"us"`

    - `"unrestricted"`

  - `default_inference_geo: optional "global" or "us" or null`

    Default inference geo applied when requests omit the parameter. Must be a member of `allowed_inference_geos` unless `allowed_inference_geos` is `"unrestricted"`.

    - `"global"`

    - `"us"`

- `display_color: optional string`

  Hex color code representing the Workspace in the Anthropic Console.

  maxLength: 7, pattern: ^#[0-9A-Fa-f]{6}$

- `external_key_id: optional string`

  ID of the customer-managed encryption key (CMEK) configuration to use for this
  Workspace. Setting this field requires CMEK to be enabled for your
  organization. When set, data stored for this Workspace is encrypted with the
  referenced key. Create key configurations with the External Keys API. On
  Claude Platform on AWS the value for an AWS KMS key is the key's ARN, and your
  organization's own key must be a single-Region key in the same Region as the
  Workspace. If that key is outside the Workspace's AWS account, it can be attached
  only by updating an active Workspace. On that platform the key is validated
  against this Workspace when it is attached, so a key-policy problem is reported
  as an error on this request. This field is write-once: once a key is attached to
  a Workspace it cannot be detached or replaced. To rotate key material, rotate
  the underlying key on your cloud KMS; the `external_key_id` stays the same.

- `name: optional string`

  Name of the Workspace.

  minLength: 1, maxLength: 255

- `tags: optional map[string] or null`

  User-defined tags as string key-value pairs. Keys may not begin with `anthropic`.

- `user_profile_id: optional string`

  ID of a user profile to attach to the Workspace. Every inference request through the Workspace must then name this user profile; the API rejects a request that names none or a different one. Once set, it can't be replaced or removed (sending the same ID again changes nothing), and the user profile can't be deleted until every Workspace that has it is archived. It can't be set on a Workspace whose External Key isn't bound to this user profile. The default Workspace can't have a user profile.

#### Returns

- `Workspace object`

  - `type: "workspace"`

    Object type.

    For Workspaces, this is always `"workspace"`.

    default: workspace

  - `id: string`

    ID of the Workspace.

  - `archived_at: string or null`

    RFC 3339 datetime string indicating when the Workspace was archived, or `null` if the Workspace is not archived.

    format: date-time

  - `compartment_id: string`

    Identifier for this Workspace's encryption compartment. When you configure an
    AWS KMS customer-managed encryption key (CMEK) that isn't bound to a user
    profile, reference this value in your KMS key-policy condition so the key is
    scoped to this compartment. On GCP and Azure, Anthropic enforces the compartment
    binding automatically; you do not need to reference this value in your key
    configuration. See the CMEK integration guide for the required key
    configuration; unless your organization is on Claude Platform on AWS, it
    includes a separate value used during key validation. On Claude Platform on AWS
    there is no separate validation value: your organization's own key is validated
    against this Workspace's own value when it is attached, so if its key policy
    uses the compartment condition, add this value to it before attaching the key.

  - `created_at: string`

    RFC 3339 datetime string indicating when the Workspace was created.

    format: date-time

  - `data_residency: DataResidency`

    Data residency configuration.

    - `allowed_inference_geos: array of AllowedInferenceGeo or "unrestricted"`

      Permitted inference geo values. 'unrestricted' means all geos are allowed.

      - `Geos = array of AllowedInferenceGeo`

        - `"global"`

        - `"us"`

      - `"unrestricted"`

    - `default_inference_geo: "global" or "us"`

      Default inference geo applied when requests omit the parameter.

      - `"global"`

      - `"us"`

    - `workspace_geo: "us"`

      Geographic region for workspace data storage. Immutable after creation.

  - `display_color: string`

    Hex color code representing the Workspace in the Anthropic Console.

  - `external_key_id: string or null`

    ID of the customer-managed encryption key (CMEK) configuration to use for this
    Workspace. Setting this field requires CMEK to be enabled for your
    organization. When set, data stored for this Workspace is encrypted with the
    referenced key. Create key configurations with the External Keys API. On
    Claude Platform on AWS the value for an AWS KMS key is the key's ARN, and your
    organization's own key must be a single-Region key in the same Region as the
    Workspace. If that key is outside the Workspace's AWS account, it can be attached
    only by updating an active Workspace. On that platform the key is validated
    against this Workspace when it is attached, so a key-policy problem is reported
    as an error on this request. This field is write-once: once a key is attached to
    a Workspace it cannot be detached or replaced. To rotate key material, rotate
    the underlying key on your cloud KMS; the `external_key_id` stays the same.

  - `name: string`

    Name of the Workspace.

  - `tags: map[string]`

    User-defined tags as string key-value pairs. Keys may not begin with `anthropic`.

  - `user_profile_id: string or null`

    ID of the user profile attached to the Workspace, or null if it has none. Every inference request through a Workspace that has a user profile must name that profile.

#### Errors

Any method can also return the general [HTTP errors](https://platform.claude.com/docs/en/api/errors?sdk=http).

Each code below is the value of `error.details.error_code` in the response body.

- `access_transparency_required` (HTTP status 400)

  The request needs Access Transparency, which is off, and can't turn it on. The error's `message` says what to do next.

- `baa_confirmation_required` (HTTP status 400)

  The organization has a Business Associate Agreement (BAA), which does not cover Enterprise Frontier Safeguards, so the request changed nothing. Make the change in the Claude Console and confirm that no protected health information (PHI) will be sent to the Workspace.

- `external_key_validation_failed` (HTTP status 400)

  The External Key failed Anthropic's validation, so the request was refused. The message gives the reason, if there is one.

- `external_key_validation_timed_out` (HTTP status 400)

  Anthropic's validation of the External Key did not finish in time, so the request was refused. Wait a moment, then send the request again.

- `key_profile_mismatch` (HTTP status 400)

  After this request, the External Key and the Workspace would not have the same user profile. A key and its Workspace must have the same user profile, or both have none.

- `storage_profile_mismatch` (HTTP status 400)

  The Workspace's storage and its user profile don't match: the Workspace and its storage must have the same user profile, or both have none.

- `user_profile_cleared` (HTTP status 400)

  An earlier delete of a user profile removed it from the Workspace, and a user profile can't be attached to that Workspace again. Create a new Workspace for the user profile.

- `user_profile_not_found` (HTTP status 400)

  The request depends on a user profile that does not exist in the organization or is no longer active. The request either names this user profile by ID, or names a resource, such as an External Key, that is bound to it.

- `workspace_policy_violation` (HTTP status 400)

  The request breaks the organization's Workspace Policy. The message says which rule it broke; an organization admin can see and change the policy in the Console.

- `sandbox_egress_restricted` (HTTP status 403)

  The request came from a Claude sandbox with restricted network access, which is not allowed to make this request. Send it from outside the sandbox, or from a sandbox with unrestricted network access.

- `external_key_changed` (HTTP status 409)

  The external key changed while the request was validating it. Send the request again.

- `change_outcome_unknown` (HTTP status 503)

  Some of the request's changes may have been saved and others not. Send the same request again to finish it; changes already saved aren't repeated.

#### Example

```bash
curl https://api.anthropic.com/v1/organizations/workspaces/$WORKSPACE_ID \
    -H 'Content-Type: application/json' \
    -H 'anthropic-version: 2026-10-21' \
    -H "Authorization: Bearer $ANTHROPIC_API_KEY" \
    -d '{
          "display_color": "#6C5BB9",
          "external_key_id": "ekey_01SDCCSbTxrXDpWc1phhtcfK",
          "name": "Workspace Name",
          "tags": {
            "env": "prod",
            "team": "platform"
          },
          "user_profile_id": "uprof_01SDCCSbTxrXDpWc1phhtcfK"
        }'
```

##### Response (200)

```json
{
  "id": "wrkspc_01AbCdEfGhJkLmNpQrStUvWx",
  "archived_at": "2024-11-01T23:59:27.427722Z",
  "compartment_id": "f8a7b6c5-4d3e-4f1a-8b9c-0d1e2f3a4b5c",
  "created_at": "2024-10-30T23:58:27.427722Z",
  "data_residency": {
    "allowed_inference_geos": "unrestricted",
    "default_inference_geo": "global",
    "workspace_geo": "us"
  },
  "display_color": "#6C5BB9",
  "external_key_id": "ekey_01SDCCSbTxrXDpWc1phhtcfK",
  "name": "Workspace Name",
  "tags": {
    "env": "prod",
    "team": "platform"
  },
  "type": "workspace",
  "user_profile_id": "uprof_01SDCCSbTxrXDpWc1phhtcfK"
}
```

#### Example (Claude Platform on AWS)

```bash
curl https://aws-external-anthropic.$AWS_REGION.api.aws/v1/organizations/workspaces/$WORKSPACE_ID \
    -H 'Content-Type: application/json' \
    -H 'anthropic-version: 2026-10-21' \
    --aws-sigv4 "aws:amz:$AWS_REGION:aws-external-anthropic" \
    --user "$AWS_ACCESS_KEY_ID:$AWS_SECRET_ACCESS_KEY" \
    -H "x-amz-security-token: $AWS_SESSION_TOKEN" \
    -H "anthropic-workspace-id: $ANTHROPIC_AWS_WORKSPACE_ID" \
    -d '{
          "display_color": "#6C5BB9",
          "external_key_id": "ekey_01SDCCSbTxrXDpWc1phhtcfK",
          "name": "Workspace Name",
          "tags": {
            "env": "prod",
            "team": "platform"
          },
          "user_profile_id": "uprof_01SDCCSbTxrXDpWc1phhtcfK"
        }'
```

#### Example (Google Cloud, Anthropic managed)

```bash
curl https://claude.googleapis.com/v1/projects/$ANTHROPIC_GOOGLE_CLOUD_PROJECT/locations/global/claudeOrganization/invoke/v1/organizations/workspaces/$WORKSPACE_ID \
    -H 'Content-Type: application/json' \
    -H 'anthropic-version: 2026-10-21' \
    -H "Authorization: Bearer $(gcloud auth application-default print-access-token)" \
    -d '{
          "display_color": "#6C5BB9",
          "external_key_id": "ekey_01SDCCSbTxrXDpWc1phhtcfK",
          "name": "Workspace Name",
          "tags": {
            "env": "prod",
            "team": "platform"
          },
          "user_profile_id": "uprof_01SDCCSbTxrXDpWc1phhtcfK"
        }'
```

### Archive Workspace

**POST** `/v1/organizations/workspaces/{workspace_id}/archive`

Archive Workspace

#### Path parameters

- `workspace_id: string`

#### Headers

- `"anthropic-version": optional string`

  The version of the Claude API you want to use.

  Read more about versioning and our version history [here](https://platform.claude.com/docs/en/api/versioning?sdk=http).

#### Returns

- `Workspace object`

  - `type: "workspace"`

    Object type.

    For Workspaces, this is always `"workspace"`.

    default: workspace

  - `id: string`

    ID of the Workspace.

  - `archived_at: string or null`

    RFC 3339 datetime string indicating when the Workspace was archived, or `null` if the Workspace is not archived.

    format: date-time

  - `compartment_id: string`

    Identifier for this Workspace's encryption compartment. When you configure an
    AWS KMS customer-managed encryption key (CMEK) that isn't bound to a user
    profile, reference this value in your KMS key-policy condition so the key is
    scoped to this compartment. On GCP and Azure, Anthropic enforces the compartment
    binding automatically; you do not need to reference this value in your key
    configuration. See the CMEK integration guide for the required key
    configuration; unless your organization is on Claude Platform on AWS, it
    includes a separate value used during key validation. On Claude Platform on AWS
    there is no separate validation value: your organization's own key is validated
    against this Workspace's own value when it is attached, so if its key policy
    uses the compartment condition, add this value to it before attaching the key.

  - `created_at: string`

    RFC 3339 datetime string indicating when the Workspace was created.

    format: date-time

  - `data_residency: DataResidency`

    Data residency configuration.

    - `allowed_inference_geos: array of AllowedInferenceGeo or "unrestricted"`

      Permitted inference geo values. 'unrestricted' means all geos are allowed.

      - `Geos = array of AllowedInferenceGeo`

        - `"global"`

        - `"us"`

      - `"unrestricted"`

    - `default_inference_geo: "global" or "us"`

      Default inference geo applied when requests omit the parameter.

      - `"global"`

      - `"us"`

    - `workspace_geo: "us"`

      Geographic region for workspace data storage. Immutable after creation.

  - `display_color: string`

    Hex color code representing the Workspace in the Anthropic Console.

  - `external_key_id: string or null`

    ID of the customer-managed encryption key (CMEK) configuration to use for this
    Workspace. Setting this field requires CMEK to be enabled for your
    organization. When set, data stored for this Workspace is encrypted with the
    referenced key. Create key configurations with the External Keys API. On
    Claude Platform on AWS the value for an AWS KMS key is the key's ARN, and your
    organization's own key must be a single-Region key in the same Region as the
    Workspace. If that key is outside the Workspace's AWS account, it can be attached
    only by updating an active Workspace. On that platform the key is validated
    against this Workspace when it is attached, so a key-policy problem is reported
    as an error on this request. This field is write-once: once a key is attached to
    a Workspace it cannot be detached or replaced. To rotate key material, rotate
    the underlying key on your cloud KMS; the `external_key_id` stays the same.

  - `name: string`

    Name of the Workspace.

  - `tags: map[string]`

    User-defined tags as string key-value pairs. Keys may not begin with `anthropic`.

  - `user_profile_id: string or null`

    ID of the user profile attached to the Workspace, or null if it has none. Every inference request through a Workspace that has a user profile must name that profile.

#### Errors

Any method can also return the general [HTTP errors](https://platform.claude.com/docs/en/api/errors?sdk=http).

Each code below is the value of `error.details.error_code` in the response body.

- `sandbox_egress_restricted` (HTTP status 403)

  The request came from a Claude sandbox with restricted network access, which is not allowed to make this request. Send it from outside the sandbox, or from a sandbox with unrestricted network access.

- `storage_attached_during_archive` (HTTP status 409)

  The Workspace was archived, but External Storage was attached to it during the archive and is still attached. To detach it, archive the Workspace again as a caller with the `data-controls:external-storage:attach` permission.

#### Example

```bash
curl https://api.anthropic.com/v1/organizations/workspaces/$WORKSPACE_ID/archive \
    -X POST \
    -H 'Content-Length: 0' \
    -H 'anthropic-version: 2026-10-21' \
    -H "Authorization: Bearer $ANTHROPIC_API_KEY"
```

##### Response (200)

```json
{
  "id": "wrkspc_01AbCdEfGhJkLmNpQrStUvWx",
  "archived_at": "2024-11-01T23:59:27.427722Z",
  "compartment_id": "f8a7b6c5-4d3e-4f1a-8b9c-0d1e2f3a4b5c",
  "created_at": "2024-10-30T23:58:27.427722Z",
  "data_residency": {
    "allowed_inference_geos": "unrestricted",
    "default_inference_geo": "global",
    "workspace_geo": "us"
  },
  "display_color": "#6C5BB9",
  "external_key_id": "ekey_01SDCCSbTxrXDpWc1phhtcfK",
  "name": "Workspace Name",
  "tags": {
    "env": "prod",
    "team": "platform"
  },
  "type": "workspace",
  "user_profile_id": "uprof_01SDCCSbTxrXDpWc1phhtcfK"
}
```

#### Example (Claude Platform on AWS)

```bash
curl https://aws-external-anthropic.$AWS_REGION.api.aws/v1/organizations/workspaces/$WORKSPACE_ID/archive \
    -X POST \
    -H 'anthropic-version: 2026-10-21' \
    --aws-sigv4 "aws:amz:$AWS_REGION:aws-external-anthropic" \
    --user "$AWS_ACCESS_KEY_ID:$AWS_SECRET_ACCESS_KEY" \
    -H "x-amz-security-token: $AWS_SESSION_TOKEN" \
    -H "anthropic-workspace-id: $ANTHROPIC_AWS_WORKSPACE_ID"
```

#### Example (Google Cloud, Anthropic managed)

```bash
curl https://claude.googleapis.com/v1/projects/$ANTHROPIC_GOOGLE_CLOUD_PROJECT/locations/global/claudeOrganization/invoke/v1/organizations/workspaces/$WORKSPACE_ID/archive \
    -X POST \
    -H 'Content-Length: 0' \
    -H 'anthropic-version: 2026-10-21' \
    -H "Authorization: Bearer $(gcloud auth application-default print-access-token)"
```

## Organization › Workspaces › Rate Limits

### List Workspace Rate Limits

**GET** `/v1/organizations/workspaces/{workspace_id}/rate_limits`

List a workspace's rate limits.

By default, returns only the groups and limiter types that have a
workspace-level override. With `include_inherited=true`, returns every
group with organization-level limits the workspace can see, listing for
each the values it inherits from the organization as well as its own
overrides. Each value's `source` says which it is.

When `limit` is omitted, every matching entry is returned in a single
page; when `limit` truncates the result, follow `next_page` to fetch
the remaining entries.

#### Path parameters

- `workspace_id: string`

  The ID of the workspace.

#### Query parameters

- `group_type: optional "batch" or "files" or "model_group" or 3 more`

  Filter by group type.

  - `"batch"`

  - `"files"`

  - `"model_group"`

  - `"skills"`

  - `"token_count"`

  - `"web_search"`

- `include_inherited: optional boolean`

  Also list the limiter values the workspace inherits from the organization, including groups with no workspace-level override.

  default: false

- `limit: optional number`

  Maximum number of items to return per page. Ranges from `1` to `1000`.

  When omitted, every remaining entry is returned in a single page and `next_page` is `null`.

  minimum: 1, maximum: 1000

- `page: optional string`

  Opaque cursor from a previous response's `next_page`.

#### Headers

- `"anthropic-version": optional string`

  The version of the Claude API you want to use.

  Read more about versioning and our version history [here](https://platform.claude.com/docs/en/api/versioning?sdk=http).

#### Returns

- `data: array of WorkspaceRateLimit`

  Rate-limit entries for the workspace: one per group with at least one override, or, with `include_inherited` set to `true`, one per group the workspace can see that has organization-level limits.

  - `type: "workspace_rate_limit"`

    Object type. Always `workspace_rate_limit` for workspace rate-limit entries.

    default: workspace_rate_limit

  - `group: OrganizationRateLimitModelGroup or OrganizationRateLimitBatchGroup or OrganizationRateLimitTokenCountGroup or 3 more`

    The rate-limit group this entry's limits apply to.

    - `OrganizationRateLimitModelGroup object`

      - `type: "model_group"`

        Always `model_group`: a family of models.

        default: model_group

      - `id: string`

        Opaque identifier of the rate-limit group (for example, `rlg_01VPTCmyiu5ZLsWkcxYG2pY8`). It is the same in every organization and never changes, unlike the entry's own identifier, which differs per organization.

      - `display_name: string`

        Human-readable name of the model group (for example, `Claude Sonnet 4.x`). For display only; it may change.

    - `OrganizationRateLimitBatchGroup object`

      - `type: "batch"`

        Always `batch`: the Message Batches API.

        default: batch

      - `id: string`

        Opaque identifier of the rate-limit group (for example, `rlg_01VPTCmyiu5ZLsWkcxYG2pY8`). It is the same in every organization and never changes, unlike the entry's own identifier, which differs per organization.

    - `OrganizationRateLimitTokenCountGroup object`

      - `type: "token_count"`

        Always `token_count`: the Token Count API.

        default: token_count

      - `id: string`

        Opaque identifier of the rate-limit group (for example, `rlg_01VPTCmyiu5ZLsWkcxYG2pY8`). It is the same in every organization and never changes, unlike the entry's own identifier, which differs per organization.

    - `OrganizationRateLimitFilesGroup object`

      - `type: "files"`

        Always `files`: the Files API.

        default: files

      - `id: string`

        Opaque identifier of the rate-limit group (for example, `rlg_01VPTCmyiu5ZLsWkcxYG2pY8`). It is the same in every organization and never changes, unlike the entry's own identifier, which differs per organization.

    - `OrganizationRateLimitSkillsGroup object`

      - `type: "skills"`

        Always `skills`: the Skills API.

        default: skills

      - `id: string`

        Opaque identifier of the rate-limit group (for example, `rlg_01VPTCmyiu5ZLsWkcxYG2pY8`). It is the same in every organization and never changes, unlike the entry's own identifier, which differs per organization.

    - `OrganizationRateLimitWebSearchGroup object`

      - `type: "web_search"`

        Always `web_search`: the Messages API web search tool.

        default: web_search

      - `id: string`

        Opaque identifier of the rate-limit group (for example, `rlg_01VPTCmyiu5ZLsWkcxYG2pY8`). It is the same in every organization and never changes, unlike the entry's own identifier, which differs per organization.

  - `limits: array of WorkspaceRateLimitValue`

    The workspace's limiter values for this group. By default only the limiter types with a workspace-level override are listed. With `include_inherited` set to `true`, the limiter types the workspace inherits from the organization are listed too, each marked by `source`.

    - `type: string`

      The limiter type (for example, `requests_per_minute` or `input_tokens_per_minute_cache_aware`).

    - `org_limit: number or null`

      The organization-level value for the same limiter type, for reference. `null` when the organization has no limit configured for this limiter type.

    - `source: WorkspaceRateLimitWorkspaceSource or WorkspaceRateLimitOrganizationSource`

      Where `value` comes from. `organization` values are listed only when `include_inherited` is `true`, and then `value` equals `org_limit`.

      - `WorkspaceRateLimitWorkspaceSource object`

        - `type: "workspace"`

          Always `workspace`: a workspace-level override is stored.

          default: workspace

      - `WorkspaceRateLimitOrganizationSource object`

        - `type: "organization"`

          Always `organization`: no workspace-level override is stored, so the organization's value applies.

          default: organization

    - `value: number`

      The workspace's value for this limiter type: the workspace-level override when `source.type` is `workspace`, otherwise the organization's value.

  - `models: array of string or null`

    Model names this entry's limits apply to, including aliases. `null` when `group.type` is not `"model_group"`. The list covers the models this workspace has access to, so it can differ between workspaces.

  - `rate_limit_id: string`

    The `id` of the organization's RateLimit entry this entry applies to.

  - `workspace_id: string`

    ID of the Workspace this entry applies to.

- `next_page: string or null`

  Opaque cursor for the next page of results, or `null` when no entries remain beyond this response.

#### Example

```bash
curl https://api.anthropic.com/v1/organizations/workspaces/$WORKSPACE_ID/rate_limits \
    -H 'anthropic-version: 2026-10-21' \
    -H "Authorization: Bearer $ANTHROPIC_API_KEY"
```

##### Response (200)

```json
{
  "data": [
    {
      "group": {
        "id": "id",
        "display_name": "display_name",
        "type": "model_group"
      },
      "limits": [
        {
          "org_limit": 0,
          "source": {
            "type": "workspace"
          },
          "type": "type",
          "value": 0
        }
      ],
      "models": [
        "string"
      ],
      "rate_limit_id": "rate_limit_id",
      "type": "workspace_rate_limit",
      "workspace_id": "workspace_id"
    }
  ],
  "next_page": "next_page"
}
```

#### Example (Claude Platform on AWS)

```bash
curl https://aws-external-anthropic.$AWS_REGION.api.aws/v1/organizations/workspaces/$WORKSPACE_ID/rate_limits \
    -H 'anthropic-version: 2026-10-21' \
    --aws-sigv4 "aws:amz:$AWS_REGION:aws-external-anthropic" \
    --user "$AWS_ACCESS_KEY_ID:$AWS_SECRET_ACCESS_KEY" \
    -H "x-amz-security-token: $AWS_SESSION_TOKEN" \
    -H "anthropic-workspace-id: $ANTHROPIC_AWS_WORKSPACE_ID"
```

#### Example (Google Cloud, Anthropic managed)

```bash
curl https://claude.googleapis.com/v1/projects/$ANTHROPIC_GOOGLE_CLOUD_PROJECT/locations/global/claudeOrganization/invoke/v1/organizations/workspaces/$WORKSPACE_ID/rate_limits \
    -H 'anthropic-version: 2026-10-21' \
    -H "Authorization: Bearer $(gcloud auth application-default print-access-token)"
```

### Set Workspace Rate Limits

**POST** `/v1/organizations/workspaces/{workspace_id}/rate_limits/{rate_limit_id}`

Set or clear rate-limit overrides for one rate-limit group in a workspace.

Only the limiter types named in `limits` change: an integer `value` sets
that type's override and `null` clears it. Types not named keep their
current value. A value above the organization's own limit is stored, but
the organization limit still applies, so the lower of the two is
enforced.

Returns the targeted group's entry with this request applied, in the shape
`GET /v1/organizations/workspaces/{workspace_id}/rate_limits` returns.
Changes take effect within about an hour.

#### Path parameters

- `workspace_id: string`

  The ID of the workspace.

- `rate_limit_id: string`

  The `id` of the organization's rate-limit entry to set overrides for.

#### Headers

- `"anthropic-version": optional string`

  The version of the Claude API you want to use.

  Read more about versioning and our version history [here](https://platform.claude.com/docs/en/api/versioning?sdk=http).

#### Body parameters

- `limits: array of WorkspaceRateLimitUpdateValue`

  Limits to set or clear. Unspecified limit types are unchanged.

  minItems: 1, maxItems: 16

  - `type: WorkspaceRateLimitType`

    Rate limiter type. `input_tokens_per_minute` counts every input token, cache reads included. `input_tokens_per_minute_cache_aware` does not count cache reads, and on current models the organization's input-token limit usually has this type. A workspace limit of either type applies alongside the organization's limit, not in place of it. Because cache reads count toward an `input_tokens_per_minute` limit, it can reject requests that read mostly from the cache while the organization's limit still has room.

    - `"fast_itpmca"`

    - `"fast_otpm"`

    - `"input_tokens_per_minute"`

    - `"input_tokens_per_minute_cache_aware"`

    - `"output_tokens_per_minute"`

    - `"requests_per_minute"`

    - `"tokens_per_day"`

    - `"tokens_per_minute"`

    - `"tool_uses_per_second"`

  - `value: number or null`

    New limit value. Set to null to clear the workspace override and fall back to the organization limit.

    minimum: 0, maximum: 9007199254740991

#### Returns

- `WorkspaceRateLimit object`

  - `type: "workspace_rate_limit"`

    Object type. Always `workspace_rate_limit` for workspace rate-limit entries.

    default: workspace_rate_limit

  - `group: OrganizationRateLimitModelGroup or OrganizationRateLimitBatchGroup or OrganizationRateLimitTokenCountGroup or 3 more`

    The rate-limit group this entry's limits apply to.

    - `OrganizationRateLimitModelGroup object`

      - `type: "model_group"`

        Always `model_group`: a family of models.

        default: model_group

      - `id: string`

        Opaque identifier of the rate-limit group (for example, `rlg_01VPTCmyiu5ZLsWkcxYG2pY8`). It is the same in every organization and never changes, unlike the entry's own identifier, which differs per organization.

      - `display_name: string`

        Human-readable name of the model group (for example, `Claude Sonnet 4.x`). For display only; it may change.

    - `OrganizationRateLimitBatchGroup object`

      - `type: "batch"`

        Always `batch`: the Message Batches API.

        default: batch

      - `id: string`

        Opaque identifier of the rate-limit group (for example, `rlg_01VPTCmyiu5ZLsWkcxYG2pY8`). It is the same in every organization and never changes, unlike the entry's own identifier, which differs per organization.

    - `OrganizationRateLimitTokenCountGroup object`

      - `type: "token_count"`

        Always `token_count`: the Token Count API.

        default: token_count

      - `id: string`

        Opaque identifier of the rate-limit group (for example, `rlg_01VPTCmyiu5ZLsWkcxYG2pY8`). It is the same in every organization and never changes, unlike the entry's own identifier, which differs per organization.

    - `OrganizationRateLimitFilesGroup object`

      - `type: "files"`

        Always `files`: the Files API.

        default: files

      - `id: string`

        Opaque identifier of the rate-limit group (for example, `rlg_01VPTCmyiu5ZLsWkcxYG2pY8`). It is the same in every organization and never changes, unlike the entry's own identifier, which differs per organization.

    - `OrganizationRateLimitSkillsGroup object`

      - `type: "skills"`

        Always `skills`: the Skills API.

        default: skills

      - `id: string`

        Opaque identifier of the rate-limit group (for example, `rlg_01VPTCmyiu5ZLsWkcxYG2pY8`). It is the same in every organization and never changes, unlike the entry's own identifier, which differs per organization.

    - `OrganizationRateLimitWebSearchGroup object`

      - `type: "web_search"`

        Always `web_search`: the Messages API web search tool.

        default: web_search

      - `id: string`

        Opaque identifier of the rate-limit group (for example, `rlg_01VPTCmyiu5ZLsWkcxYG2pY8`). It is the same in every organization and never changes, unlike the entry's own identifier, which differs per organization.

  - `limits: array of WorkspaceRateLimitValue`

    The workspace's limiter values for this group. By default only the limiter types with a workspace-level override are listed. With `include_inherited` set to `true`, the limiter types the workspace inherits from the organization are listed too, each marked by `source`.

    - `type: string`

      The limiter type (for example, `requests_per_minute` or `input_tokens_per_minute_cache_aware`).

    - `org_limit: number or null`

      The organization-level value for the same limiter type, for reference. `null` when the organization has no limit configured for this limiter type.

    - `source: WorkspaceRateLimitWorkspaceSource or WorkspaceRateLimitOrganizationSource`

      Where `value` comes from. `organization` values are listed only when `include_inherited` is `true`, and then `value` equals `org_limit`.

      - `WorkspaceRateLimitWorkspaceSource object`

        - `type: "workspace"`

          Always `workspace`: a workspace-level override is stored.

          default: workspace

      - `WorkspaceRateLimitOrganizationSource object`

        - `type: "organization"`

          Always `organization`: no workspace-level override is stored, so the organization's value applies.

          default: organization

    - `value: number`

      The workspace's value for this limiter type: the workspace-level override when `source.type` is `workspace`, otherwise the organization's value.

  - `models: array of string or null`

    Model names this entry's limits apply to, including aliases. `null` when `group.type` is not `"model_group"`. The list covers the models this workspace has access to, so it can differ between workspaces.

  - `rate_limit_id: string`

    The `id` of the organization's RateLimit entry this entry applies to.

  - `workspace_id: string`

    ID of the Workspace this entry applies to.

#### Errors

Any method can also return the general [HTTP errors](https://platform.claude.com/docs/en/api/errors?sdk=http).

Each code below is the value of `error.details.error_code` in the response body.

- `sandbox_egress_restricted` (HTTP status 403)

  The request came from a Claude sandbox with restricted network access, which is not allowed to make this request. Send it from outside the sandbox, or from a sandbox with unrestricted network access.

#### Example

```bash
curl https://api.anthropic.com/v1/organizations/workspaces/$WORKSPACE_ID/rate_limits/$RATE_LIMIT_ID \
    -H 'Content-Type: application/json' \
    -H 'anthropic-version: 2026-10-21' \
    -H "Authorization: Bearer $ANTHROPIC_API_KEY" \
    -d '{
          "limits": [
            {
              "type": "fast_itpmca",
              "value": 0
            }
          ]
        }'
```

##### Response (200)

```json
{
  "group": {
    "id": "id",
    "display_name": "display_name",
    "type": "model_group"
  },
  "limits": [
    {
      "org_limit": 0,
      "source": {
        "type": "workspace"
      },
      "type": "type",
      "value": 0
    }
  ],
  "models": [
    "string"
  ],
  "rate_limit_id": "rate_limit_id",
  "type": "workspace_rate_limit",
  "workspace_id": "workspace_id"
}
```

#### Example (Claude Platform on AWS)

```bash
curl https://aws-external-anthropic.$AWS_REGION.api.aws/v1/organizations/workspaces/$WORKSPACE_ID/rate_limits/$RATE_LIMIT_ID \
    -H 'Content-Type: application/json' \
    -H 'anthropic-version: 2026-10-21' \
    --aws-sigv4 "aws:amz:$AWS_REGION:aws-external-anthropic" \
    --user "$AWS_ACCESS_KEY_ID:$AWS_SECRET_ACCESS_KEY" \
    -H "x-amz-security-token: $AWS_SESSION_TOKEN" \
    -H "anthropic-workspace-id: $ANTHROPIC_AWS_WORKSPACE_ID" \
    -d '{
          "limits": [
            {
              "type": "fast_itpmca",
              "value": 0
            }
          ]
        }'
```

## Organization › Workspaces › Members

### List Workspace Members

**GET** `/v1/organizations/workspaces/{workspace_id}/members`

List Workspace Members

#### Path parameters

- `workspace_id: string`

  ID of the Workspace.

#### Query parameters

- `after_id: optional string`

  ID of the object to use as a cursor for pagination. When provided, returns the page of results immediately after this object.

- `before_id: optional string`

  ID of the object to use as a cursor for pagination. When provided, returns the page of results immediately before this object.

- `limit: optional number`

  Number of items to return per page.

  Defaults to `20`. Ranges from `1` to `1000`.

  default: 20, minimum: 1, maximum: 1000

#### Headers

- `"anthropic-version": optional string`

  The version of the Claude API you want to use.

  Read more about versioning and our version history [here](https://platform.claude.com/docs/en/api/versioning?sdk=http).

#### Returns

- `data: array of WorkspaceMember`

  - `type: "workspace_member"`

    Object type.

    For Workspace Members, this is always `"workspace_member"`.

    default: workspace_member

  - `user_id: string`

    ID of the User.

  - `workspace_id: string`

    ID of the Workspace.

  - `workspace_role: WorkspaceRole`

    Role of the Workspace Member.

    - `"workspace_admin"`

    - `"workspace_billing"`

    - `"workspace_developer"`

    - `"workspace_restricted_developer"`

    - `"workspace_user"`

- `first_id: string or null`

  First ID in the `data` list. Can be used as the `before_id` for the previous page.

- `has_more: boolean`

  Indicates if there are more results in the requested page direction.

- `last_id: string or null`

  Last ID in the `data` list. Can be used as the `after_id` for the next page.

#### Example

```bash
curl https://api.anthropic.com/v1/organizations/workspaces/$WORKSPACE_ID/members \
    -H 'anthropic-version: 2026-10-21' \
    -H "Authorization: Bearer $ANTHROPIC_API_KEY"
```

##### Response (200)

```json
{
  "data": [
    {
      "type": "workspace_member",
      "user_id": "user_01WxYzAbCdEfGhJkMnPqRsTu",
      "workspace_id": "wrkspc_01AbCdEfGhJkLmNpQrStUvWx",
      "workspace_role": "workspace_admin"
    }
  ],
  "first_id": "first_id",
  "has_more": true,
  "last_id": "last_id"
}
```

### Create Workspace Member

**POST** `/v1/organizations/workspaces/{workspace_id}/members`

Create Workspace Member

#### Path parameters

- `workspace_id: string`

  ID of the Workspace.

#### Headers

- `"anthropic-version": optional string`

  The version of the Claude API you want to use.

  Read more about versioning and our version history [here](https://platform.claude.com/docs/en/api/versioning?sdk=http).

#### Body parameters

- `user_id: string`

  ID of the User.

- `workspace_role: NoBillingWorkspaceRole`

  Role of the new Workspace Member. Cannot be `workspace_billing`.

  - `"workspace_admin"`

  - `"workspace_developer"`

  - `"workspace_restricted_developer"`

  - `"workspace_user"`

#### Returns

- `WorkspaceMember object`

  - `type: "workspace_member"`

    Object type.

    For Workspace Members, this is always `"workspace_member"`.

    default: workspace_member

  - `user_id: string`

    ID of the User.

  - `workspace_id: string`

    ID of the Workspace.

  - `workspace_role: WorkspaceRole`

    Role of the Workspace Member.

    - `"workspace_admin"`

    - `"workspace_billing"`

    - `"workspace_developer"`

    - `"workspace_restricted_developer"`

    - `"workspace_user"`

#### Errors

Any method can also return the general [HTTP errors](https://platform.claude.com/docs/en/api/errors?sdk=http).

Each code below is the value of `error.details.error_code` in the response body.

- `workspace_member_limit_exceeded` (HTTP status 400)

  The workspace has reached the member limit that Anthropic set for it.

- `sandbox_egress_restricted` (HTTP status 403)

  The request came from a Claude sandbox with restricted network access, which is not allowed to make this request. Send it from outside the sandbox, or from a sandbox with unrestricted network access.

#### Example

```bash
curl https://api.anthropic.com/v1/organizations/workspaces/$WORKSPACE_ID/members \
    -H 'Content-Type: application/json' \
    -H 'anthropic-version: 2026-10-21' \
    -H "Authorization: Bearer $ANTHROPIC_API_KEY" \
    -d '{
          "user_id": "user_01WxYzAbCdEfGhJkMnPqRsTu",
          "workspace_role": "workspace_admin"
        }'
```

##### Response (200)

```json
{
  "type": "workspace_member",
  "user_id": "user_01WxYzAbCdEfGhJkMnPqRsTu",
  "workspace_id": "wrkspc_01AbCdEfGhJkLmNpQrStUvWx",
  "workspace_role": "workspace_admin"
}
```

### Get Workspace Member

**GET** `/v1/organizations/workspaces/{workspace_id}/members/{user_id}`

Get Workspace Member

#### Path parameters

- `workspace_id: string`

  ID of the Workspace.

- `user_id: string`

  ID of the User.

#### Headers

- `"anthropic-version": optional string`

  The version of the Claude API you want to use.

  Read more about versioning and our version history [here](https://platform.claude.com/docs/en/api/versioning?sdk=http).

#### Returns

- `WorkspaceMember object`

  - `type: "workspace_member"`

    Object type.

    For Workspace Members, this is always `"workspace_member"`.

    default: workspace_member

  - `user_id: string`

    ID of the User.

  - `workspace_id: string`

    ID of the Workspace.

  - `workspace_role: WorkspaceRole`

    Role of the Workspace Member.

    - `"workspace_admin"`

    - `"workspace_billing"`

    - `"workspace_developer"`

    - `"workspace_restricted_developer"`

    - `"workspace_user"`

#### Example

```bash
curl https://api.anthropic.com/v1/organizations/workspaces/$WORKSPACE_ID/members/$USER_ID \
    -H 'anthropic-version: 2026-10-21' \
    -H "Authorization: Bearer $ANTHROPIC_API_KEY"
```

##### Response (200)

```json
{
  "type": "workspace_member",
  "user_id": "user_01WxYzAbCdEfGhJkMnPqRsTu",
  "workspace_id": "wrkspc_01AbCdEfGhJkLmNpQrStUvWx",
  "workspace_role": "workspace_admin"
}
```

### Update Workspace Member

**POST** `/v1/organizations/workspaces/{workspace_id}/members/{user_id}`

Update Workspace Member

#### Path parameters

- `workspace_id: string`

  ID of the Workspace.

- `user_id: string`

  ID of the User.

#### Headers

- `"anthropic-version": optional string`

  The version of the Claude API you want to use.

  Read more about versioning and our version history [here](https://platform.claude.com/docs/en/api/versioning?sdk=http).

#### Body parameters

- `workspace_role: WorkspaceRole`

  New workspace role for the User.

  - `"workspace_admin"`

  - `"workspace_billing"`

  - `"workspace_developer"`

  - `"workspace_restricted_developer"`

  - `"workspace_user"`

#### Returns

- `WorkspaceMember object`

  - `type: "workspace_member"`

    Object type.

    For Workspace Members, this is always `"workspace_member"`.

    default: workspace_member

  - `user_id: string`

    ID of the User.

  - `workspace_id: string`

    ID of the Workspace.

  - `workspace_role: WorkspaceRole`

    Role of the Workspace Member.

    - `"workspace_admin"`

    - `"workspace_billing"`

    - `"workspace_developer"`

    - `"workspace_restricted_developer"`

    - `"workspace_user"`

#### Errors

Any method can also return the general [HTTP errors](https://platform.claude.com/docs/en/api/errors?sdk=http).

Each code below is the value of `error.details.error_code` in the response body.

- `workspace_member_limit_exceeded` (HTTP status 400)

  The workspace has reached the member limit that Anthropic set for it.

- `sandbox_egress_restricted` (HTTP status 403)

  The request came from a Claude sandbox with restricted network access, which is not allowed to make this request. Send it from outside the sandbox, or from a sandbox with unrestricted network access.

#### Example

```bash
curl https://api.anthropic.com/v1/organizations/workspaces/$WORKSPACE_ID/members/$USER_ID \
    -H 'Content-Type: application/json' \
    -H 'anthropic-version: 2026-10-21' \
    -H "Authorization: Bearer $ANTHROPIC_API_KEY" \
    -d '{
          "workspace_role": "workspace_admin"
        }'
```

##### Response (200)

```json
{
  "type": "workspace_member",
  "user_id": "user_01WxYzAbCdEfGhJkMnPqRsTu",
  "workspace_id": "wrkspc_01AbCdEfGhJkLmNpQrStUvWx",
  "workspace_role": "workspace_admin"
}
```

### Delete Workspace Member

**DELETE** `/v1/organizations/workspaces/{workspace_id}/members/{user_id}`

Delete Workspace Member

#### Path parameters

- `workspace_id: string`

  ID of the Workspace.

- `user_id: string`

  ID of the User.

#### Headers

- `"anthropic-version": optional string`

  The version of the Claude API you want to use.

  Read more about versioning and our version history [here](https://platform.claude.com/docs/en/api/versioning?sdk=http).

#### Returns

- `type: "workspace_member_deleted"`

  Deleted object type.

  For Workspace Members, this is always `"workspace_member_deleted"`.

  default: workspace_member_deleted

- `user_id: string`

  ID of the User.

- `workspace_id: string`

  ID of the Workspace.

#### Errors

Any method can also return the general [HTTP errors](https://platform.claude.com/docs/en/api/errors?sdk=http).

Each code below is the value of `error.details.error_code` in the response body.

- `sandbox_egress_restricted` (HTTP status 403)

  The request came from a Claude sandbox with restricted network access, which is not allowed to make this request. Send it from outside the sandbox, or from a sandbox with unrestricted network access.

#### Example

```bash
curl https://api.anthropic.com/v1/organizations/workspaces/$WORKSPACE_ID/members/$USER_ID \
    -X DELETE \
    -H 'anthropic-version: 2026-10-21' \
    -H "Authorization: Bearer $ANTHROPIC_API_KEY"
```

##### Response (200)

```json
{
  "type": "workspace_member_deleted",
  "user_id": "user_01WxYzAbCdEfGhJkMnPqRsTu",
  "workspace_id": "wrkspc_01AbCdEfGhJkLmNpQrStUvWx"
}
```

## Organization › Workspaces › Service Accounts

### List Service Account Workspace Members

**GET** `/v1/organizations/workspaces/{workspace_id}/service_accounts`

**Requires an OAuth access token with the `org:admin` scope**, from `ant auth login --scope org:admin` or a workload identity federation rule; Admin API keys are not accepted. See [Manage WIF with the Admin API](https://platform.claude.com/docs/en/manage-claude/wif-admin-api?sdk=http).

List the service accounts that are members of a workspace.

Each entry includes the service account's `workspace_role`. Use `limit`
and the `next_page` cursor to paginate. Archived workspaces return 400;
use `GET /service_accounts/{id}/workspaces` to audit memberships of an
archived workspace. The implicit default-workspace membership is not
included in this list. Memberships of archived service accounts are
omitted from the results.

#### Path parameters

- `workspace_id: string`

  ID of the workspace.

#### Query parameters

- `limit: optional number`

  Number of results per page.

  default: 20, minimum: 1, maximum: 100

- `page: optional string`

  Opaque cursor from a previous response's `next_page`.

#### Headers

- `"anthropic-version": optional string`

  The version of the Claude API you want to use.

  Read more about versioning and our version history [here](https://platform.claude.com/docs/en/api/versioning?sdk=http).

#### Returns

- `data: array of ServiceAccountWorkspaceMember`

  - `type: "service_account_workspace_member"`

    default: service_account_workspace_member

  - `created_by_actor_id: string or null`

    Tagged ID (`user_...`/`svac_...`) of the actor who created this membership.

  - `implicit: boolean or null`

    True when this is the implicit default-workspace membership every service account has when no explicit membership exists. Implicit memberships have role `workspace_user` and cannot be removed.

  - `service_account_id: string`

    Tagged service account ID (`svac_...`).

  - `workspace_id: string`

    Tagged workspace ID (`wrkspc_...`).

  - `workspace_role: WorkspaceRole`

    Role of the service account in this workspace. Service accounts cannot hold the `workspace_billing` role.

    - `"workspace_admin"`

    - `"workspace_billing"`

    - `"workspace_developer"`

    - `"workspace_restricted_developer"`

    - `"workspace_user"`

- `next_page: string or null`

  Opaque cursor for the next page, or null if no more results.

#### Example

```bash
curl https://api.anthropic.com/v1/organizations/workspaces/$WORKSPACE_ID/service_accounts \
    -H 'anthropic-version: 2026-10-21' \
    -H "Authorization: Bearer $ANTHROPIC_API_KEY"
```

##### Response (200)

```json
{
  "data": [
    {
      "created_by_actor_id": "created_by_actor_id",
      "implicit": true,
      "service_account_id": "service_account_id",
      "type": "service_account_workspace_member",
      "workspace_id": "workspace_id",
      "workspace_role": "workspace_admin"
    }
  ],
  "next_page": "next_page"
}
```

### Create Service Account Workspace Member

**POST** `/v1/organizations/workspaces/{workspace_id}/service_accounts`

**Requires an OAuth access token with the `org:admin` scope**, from `ant auth login --scope org:admin` or a workload identity federation rule; Admin API keys are not accepted. See [Manage WIF with the Admin API](https://platform.claude.com/docs/en/manage-claude/wif-admin-api?sdk=http).

Add a service account to a workspace with the given `workspace_role`.

The role determines what the service account can do in the workspace and
which workspace-scoped permissions it can be granted when authenticating
through federation. Every service account is already an implicit
`workspace_user` member of the default workspace; adding it explicitly
assigns a chosen role. If the service account is already an explicit
member of the workspace, its `workspace_role` is replaced with the
value supplied here. Archived workspaces return 400. Archived service
accounts cannot be added and are rejected.

#### Path parameters

- `workspace_id: string`

  ID of the workspace.

#### Headers

- `"anthropic-version": optional string`

  The version of the Claude API you want to use.

  Read more about versioning and our version history [here](https://platform.claude.com/docs/en/api/versioning?sdk=http).

#### Body parameters

- `service_account_id: string`

  Tagged service account ID to add.

- `workspace_role: NoBillingWorkspaceRole`

  Role to assign to the service account in this workspace.

  - `"workspace_admin"`

  - `"workspace_developer"`

  - `"workspace_restricted_developer"`

  - `"workspace_user"`

#### Returns

- `ServiceAccountWorkspaceMember object`

  - `type: "service_account_workspace_member"`

    default: service_account_workspace_member

  - `created_by_actor_id: string or null`

    Tagged ID (`user_...`/`svac_...`) of the actor who created this membership.

  - `implicit: boolean or null`

    True when this is the implicit default-workspace membership every service account has when no explicit membership exists. Implicit memberships have role `workspace_user` and cannot be removed.

  - `service_account_id: string`

    Tagged service account ID (`svac_...`).

  - `workspace_id: string`

    Tagged workspace ID (`wrkspc_...`).

  - `workspace_role: WorkspaceRole`

    Role of the service account in this workspace. Service accounts cannot hold the `workspace_billing` role.

    - `"workspace_admin"`

    - `"workspace_billing"`

    - `"workspace_developer"`

    - `"workspace_restricted_developer"`

    - `"workspace_user"`

#### Errors

Any method can also return the general [HTTP errors](https://platform.claude.com/docs/en/api/errors?sdk=http).

Each code below is the value of `error.details.error_code` in the response body.

- `sandbox_egress_restricted` (HTTP status 403)

  The request came from a Claude sandbox with restricted network access, which is not allowed to make this request. Send it from outside the sandbox, or from a sandbox with unrestricted network access.

#### Example

```bash
curl https://api.anthropic.com/v1/organizations/workspaces/$WORKSPACE_ID/service_accounts \
    -H 'Content-Type: application/json' \
    -H 'anthropic-version: 2026-10-21' \
    -H "Authorization: Bearer $ANTHROPIC_API_KEY" \
    -d '{
          "service_account_id": "svac_01SDCCSbTxrXDpWc1phhtcfK",
          "workspace_role": "workspace_admin"
        }'
```

##### Response (200)

```json
{
  "created_by_actor_id": "created_by_actor_id",
  "implicit": true,
  "service_account_id": "service_account_id",
  "type": "service_account_workspace_member",
  "workspace_id": "workspace_id",
  "workspace_role": "workspace_admin"
}
```

### Get Service Account Workspace Member

**GET** `/v1/organizations/workspaces/{workspace_id}/service_accounts/{service_account_id}`

**Requires an OAuth access token with the `org:admin` scope**, from `ant auth login --scope org:admin` or a workload identity federation rule; Admin API keys are not accepted. See [Manage WIF with the Admin API](https://platform.claude.com/docs/en/manage-claude/wif-admin-api?sdk=http).

Retrieve a service account's membership in a workspace.

Returns the membership record, including the service account's
`workspace_role` in this workspace. Archived workspaces return 400. For
the default workspace, returns the implicit (`implicit: true`)
membership when no explicit membership exists; an explicitly added
membership is returned with its assigned role. An archived service
account returns 404.

#### Path parameters

- `workspace_id: string`

  ID of the workspace.

- `service_account_id: string`

  ID of the service account.

#### Headers

- `"anthropic-version": optional string`

  The version of the Claude API you want to use.

  Read more about versioning and our version history [here](https://platform.claude.com/docs/en/api/versioning?sdk=http).

#### Returns

- `ServiceAccountWorkspaceMember object`

  - `type: "service_account_workspace_member"`

    default: service_account_workspace_member

  - `created_by_actor_id: string or null`

    Tagged ID (`user_...`/`svac_...`) of the actor who created this membership.

  - `implicit: boolean or null`

    True when this is the implicit default-workspace membership every service account has when no explicit membership exists. Implicit memberships have role `workspace_user` and cannot be removed.

  - `service_account_id: string`

    Tagged service account ID (`svac_...`).

  - `workspace_id: string`

    Tagged workspace ID (`wrkspc_...`).

  - `workspace_role: WorkspaceRole`

    Role of the service account in this workspace. Service accounts cannot hold the `workspace_billing` role.

    - `"workspace_admin"`

    - `"workspace_billing"`

    - `"workspace_developer"`

    - `"workspace_restricted_developer"`

    - `"workspace_user"`

#### Example

```bash
curl https://api.anthropic.com/v1/organizations/workspaces/$WORKSPACE_ID/service_accounts/$SERVICE_ACCOUNT_ID \
    -H 'anthropic-version: 2026-10-21' \
    -H "Authorization: Bearer $ANTHROPIC_API_KEY"
```

##### Response (200)

```json
{
  "created_by_actor_id": "created_by_actor_id",
  "implicit": true,
  "service_account_id": "service_account_id",
  "type": "service_account_workspace_member",
  "workspace_id": "workspace_id",
  "workspace_role": "workspace_admin"
}
```

### Update Service Account Workspace Member

**POST** `/v1/organizations/workspaces/{workspace_id}/service_accounts/{service_account_id}`

**Requires an OAuth access token with the `org:admin` scope**, from `ant auth login --scope org:admin` or a workload identity federation rule; Admin API keys are not accepted. See [Manage WIF with the Admin API](https://platform.claude.com/docs/en/manage-claude/wif-admin-api?sdk=http).

Change a service account's role in a workspace.

The new `workspace_role` replaces the current one. Only explicit
memberships can be updated; to set a role on the implicit
default-workspace membership, add the service account explicitly with
`POST /workspaces/{workspace_id}/service_accounts`. Archived workspaces
return 400. Archived service accounts cannot be updated and are
rejected.

#### Path parameters

- `workspace_id: string`

  ID of the workspace.

- `service_account_id: string`

  ID of the service account.

#### Headers

- `"anthropic-version": optional string`

  The version of the Claude API you want to use.

  Read more about versioning and our version history [here](https://platform.claude.com/docs/en/api/versioning?sdk=http).

#### Body parameters

- `workspace_role: NoBillingWorkspaceRole`

  New role for the service account in this workspace.

  - `"workspace_admin"`

  - `"workspace_developer"`

  - `"workspace_restricted_developer"`

  - `"workspace_user"`

#### Returns

- `ServiceAccountWorkspaceMember object`

  - `type: "service_account_workspace_member"`

    default: service_account_workspace_member

  - `created_by_actor_id: string or null`

    Tagged ID (`user_...`/`svac_...`) of the actor who created this membership.

  - `implicit: boolean or null`

    True when this is the implicit default-workspace membership every service account has when no explicit membership exists. Implicit memberships have role `workspace_user` and cannot be removed.

  - `service_account_id: string`

    Tagged service account ID (`svac_...`).

  - `workspace_id: string`

    Tagged workspace ID (`wrkspc_...`).

  - `workspace_role: WorkspaceRole`

    Role of the service account in this workspace. Service accounts cannot hold the `workspace_billing` role.

    - `"workspace_admin"`

    - `"workspace_billing"`

    - `"workspace_developer"`

    - `"workspace_restricted_developer"`

    - `"workspace_user"`

#### Errors

Any method can also return the general [HTTP errors](https://platform.claude.com/docs/en/api/errors?sdk=http).

Each code below is the value of `error.details.error_code` in the response body.

- `sandbox_egress_restricted` (HTTP status 403)

  The request came from a Claude sandbox with restricted network access, which is not allowed to make this request. Send it from outside the sandbox, or from a sandbox with unrestricted network access.

#### Example

```bash
curl https://api.anthropic.com/v1/organizations/workspaces/$WORKSPACE_ID/service_accounts/$SERVICE_ACCOUNT_ID \
    -H 'Content-Type: application/json' \
    -H 'anthropic-version: 2026-10-21' \
    -H "Authorization: Bearer $ANTHROPIC_API_KEY" \
    -d '{
          "workspace_role": "workspace_admin"
        }'
```

##### Response (200)

```json
{
  "created_by_actor_id": "created_by_actor_id",
  "implicit": true,
  "service_account_id": "service_account_id",
  "type": "service_account_workspace_member",
  "workspace_id": "workspace_id",
  "workspace_role": "workspace_admin"
}
```

### Delete Service Account Workspace Member

**DELETE** `/v1/organizations/workspaces/{workspace_id}/service_accounts/{service_account_id}`

**Requires an OAuth access token with the `org:admin` scope**, from `ant auth login --scope org:admin` or a workload identity federation rule; Admin API keys are not accepted. See [Manage WIF with the Admin API](https://platform.claude.com/docs/en/manage-claude/wif-admin-api?sdk=http).

Remove a service account from a workspace.

Removal is idempotent (returns 200 even if the membership was already
removed). A DELETE against the implicit default-workspace membership
returns 200 but is a no-op and the membership persists; deleting an
explicit default-workspace row reverts to the implicit `workspace_user`
membership. Archived workspaces return 400.

#### Path parameters

- `workspace_id: string`

  ID of the workspace.

- `service_account_id: string`

  ID of the service account.

#### Headers

- `"anthropic-version": optional string`

  The version of the Claude API you want to use.

  Read more about versioning and our version history [here](https://platform.claude.com/docs/en/api/versioning?sdk=http).

#### Returns

- `type: "service_account_workspace_member_deleted"`

  default: service_account_workspace_member_deleted

- `service_account_id: string`

  Tagged service account ID (`svac_...`) named in the delete request. Removal is idempotent; see the endpoint description for the implicit-membership no-op.

- `workspace_id: string`

  Tagged workspace ID (`wrkspc_...`) named in the delete request.

#### Errors

Any method can also return the general [HTTP errors](https://platform.claude.com/docs/en/api/errors?sdk=http).

Each code below is the value of `error.details.error_code` in the response body.

- `sandbox_egress_restricted` (HTTP status 403)

  The request came from a Claude sandbox with restricted network access, which is not allowed to make this request. Send it from outside the sandbox, or from a sandbox with unrestricted network access.

#### Example

```bash
curl https://api.anthropic.com/v1/organizations/workspaces/$WORKSPACE_ID/service_accounts/$SERVICE_ACCOUNT_ID \
    -X DELETE \
    -H 'anthropic-version: 2026-10-21' \
    -H "Authorization: Bearer $ANTHROPIC_API_KEY"
```

##### Response (200)

```json
{
  "service_account_id": "service_account_id",
  "type": "service_account_workspace_member_deleted",
  "workspace_id": "workspace_id"
}
```

## Organization › Rate Limits

### List Organization Rate Limits

**GET** `/v1/organizations/rate_limits`

List Messages API rate limits for your organization.

Each entry corresponds to one rate-limit group (either a model family
or an API-surface category such as the Message Batches API or the web
search tool) and contains the set of limiter values that apply to it.

When `limit` is omitted, every matching entry is returned in a single
page; when `limit` truncates the result, follow `next_page` to fetch
the remaining entries.

#### Query parameters

- `group_type: optional "batch" or "files" or "model_group" or 3 more`

  Filter by group type.

  - `"batch"`

  - `"files"`

  - `"model_group"`

  - `"skills"`

  - `"token_count"`

  - `"web_search"`

- `limit: optional number`

  Maximum number of items to return per page. Ranges from `1` to `1000`.

  When omitted, every remaining entry is returned in a single page and `next_page` is `null`.

  minimum: 1, maximum: 1000

- `model: optional string`

  Filter to the single entry containing this model. Accepts full model names and aliases. Returns 404 if the model is not found or has no rate limits for this organization.

- `page: optional string`

  Opaque cursor from a previous response's `next_page`.

#### Headers

- `"anthropic-version": optional string`

  The version of the Claude API you want to use.

  Read more about versioning and our version history [here](https://platform.claude.com/docs/en/api/versioning?sdk=http).

#### Returns

- `data: array of OrganizationRateLimit`

  Rate-limit entries for the organization, one per group.

  - `type: "rate_limit"`

    Object type. Always `rate_limit` for organization rate-limit entries.

    default: rate_limit

  - `id: string`

    Identifier of this rate-limit entry. It is stable within the organization and differs between organizations; the group's own identifier is `group.id`. Pass it as `rate_limit_id` to set a workspace's overrides for this group.

  - `group: OrganizationRateLimitModelGroup or OrganizationRateLimitBatchGroup or OrganizationRateLimitTokenCountGroup or 3 more`

    The rate-limit group this entry's limits apply to.

    - `OrganizationRateLimitModelGroup object`

      - `type: "model_group"`

        Always `model_group`: a family of models.

        default: model_group

      - `id: string`

        Opaque identifier of the rate-limit group (for example, `rlg_01VPTCmyiu5ZLsWkcxYG2pY8`). It is the same in every organization and never changes, unlike the entry's own identifier, which differs per organization.

      - `display_name: string`

        Human-readable name of the model group (for example, `Claude Sonnet 4.x`). For display only; it may change.

    - `OrganizationRateLimitBatchGroup object`

      - `type: "batch"`

        Always `batch`: the Message Batches API.

        default: batch

      - `id: string`

        Opaque identifier of the rate-limit group (for example, `rlg_01VPTCmyiu5ZLsWkcxYG2pY8`). It is the same in every organization and never changes, unlike the entry's own identifier, which differs per organization.

    - `OrganizationRateLimitTokenCountGroup object`

      - `type: "token_count"`

        Always `token_count`: the Token Count API.

        default: token_count

      - `id: string`

        Opaque identifier of the rate-limit group (for example, `rlg_01VPTCmyiu5ZLsWkcxYG2pY8`). It is the same in every organization and never changes, unlike the entry's own identifier, which differs per organization.

    - `OrganizationRateLimitFilesGroup object`

      - `type: "files"`

        Always `files`: the Files API.

        default: files

      - `id: string`

        Opaque identifier of the rate-limit group (for example, `rlg_01VPTCmyiu5ZLsWkcxYG2pY8`). It is the same in every organization and never changes, unlike the entry's own identifier, which differs per organization.

    - `OrganizationRateLimitSkillsGroup object`

      - `type: "skills"`

        Always `skills`: the Skills API.

        default: skills

      - `id: string`

        Opaque identifier of the rate-limit group (for example, `rlg_01VPTCmyiu5ZLsWkcxYG2pY8`). It is the same in every organization and never changes, unlike the entry's own identifier, which differs per organization.

    - `OrganizationRateLimitWebSearchGroup object`

      - `type: "web_search"`

        Always `web_search`: the Messages API web search tool.

        default: web_search

      - `id: string`

        Opaque identifier of the rate-limit group (for example, `rlg_01VPTCmyiu5ZLsWkcxYG2pY8`). It is the same in every organization and never changes, unlike the entry's own identifier, which differs per organization.

  - `limits: array of OrganizationRateLimitValue`

    The limiter values that apply to this group.

    - `type: string`

      The limiter type (for example, `requests_per_minute` or `input_tokens_per_minute_cache_aware`).

    - `value: number`

      The configured limit value for this limiter type.

  - `models: array of string or null`

    Model names this entry's limits apply to, including aliases. `null` when `group.type` is not `"model_group"`. The list covers the models your organization has access to, so it can differ between organizations.

- `next_page: string or null`

  Opaque cursor for the next page of results, or `null` when no entries remain beyond this response.

#### Example

```bash
curl https://api.anthropic.com/v1/organizations/rate_limits \
    -H 'anthropic-version: 2026-10-21' \
    -H "Authorization: Bearer $ANTHROPIC_API_KEY"
```

##### Response (200)

```json
{
  "data": [
    {
      "id": "id",
      "group": {
        "id": "id",
        "display_name": "display_name",
        "type": "model_group"
      },
      "limits": [
        {
          "type": "type",
          "value": 0
        }
      ],
      "models": [
        "string"
      ],
      "type": "rate_limit"
    }
  ],
  "next_page": "next_page"
}
```

#### Example (Claude Platform on AWS)

```bash
curl https://aws-external-anthropic.$AWS_REGION.api.aws/v1/organizations/rate_limits \
    -H 'anthropic-version: 2026-10-21' \
    --aws-sigv4 "aws:amz:$AWS_REGION:aws-external-anthropic" \
    --user "$AWS_ACCESS_KEY_ID:$AWS_SECRET_ACCESS_KEY" \
    -H "x-amz-security-token: $AWS_SESSION_TOKEN" \
    -H "anthropic-workspace-id: $ANTHROPIC_AWS_WORKSPACE_ID"
```

#### Example (Google Cloud, Anthropic managed)

```bash
curl https://claude.googleapis.com/v1/projects/$ANTHROPIC_GOOGLE_CLOUD_PROJECT/locations/global/claudeOrganization/invoke/v1/organizations/rate_limits \
    -H 'anthropic-version: 2026-10-21' \
    -H "Authorization: Bearer $(gcloud auth application-default print-access-token)"
```

## Organization › Compliance Settings

### Get Compliance Settings

**GET** `/v1/organizations/compliance_settings`

Retrieve your organization's Compliance Settings.

Compliance Settings is a singleton resource: there is exactly one per
organization, addressed without an identifier. The `state` field reflects
whether the Compliance API is enabled. An organization with a parent
organization reads the state inherited from the parent's configuration, or
`enabled` if the Compliance API is on for that organization by itself.

#### Headers

- `"anthropic-version": optional string`

  The version of the Claude API you want to use.

  Read more about versioning and our version history [here](https://platform.claude.com/docs/en/api/versioning?sdk=http).

#### Returns

- `OrganizationComplianceSettings object`

  - `type: "compliance_settings"`

    default: compliance_settings

  - `state: ComplianceSettingsState`

    Whether the Compliance API is enabled for this organization.

    - `ComplianceSettingsStateEnabled object`

      - `type: "enabled"`

        default: enabled

    - `ComplianceSettingsStateDisabled object`

      - `type: "disabled"`

        default: disabled

#### Example

```bash
curl https://api.anthropic.com/v1/organizations/compliance_settings \
    -H 'anthropic-version: 2026-10-21' \
    -H "Authorization: Bearer $ANTHROPIC_API_KEY"
```

##### Response (200)

```json
{
  "state": {
    "type": "enabled"
  },
  "type": "compliance_settings"
}
```

#### Example (Claude Platform on AWS)

```bash
curl https://aws-external-anthropic.$AWS_REGION.api.aws/v1/organizations/compliance_settings \
    -H 'anthropic-version: 2026-10-21' \
    --aws-sigv4 "aws:amz:$AWS_REGION:aws-external-anthropic" \
    --user "$AWS_ACCESS_KEY_ID:$AWS_SECRET_ACCESS_KEY" \
    -H "x-amz-security-token: $AWS_SESSION_TOKEN" \
    -H "anthropic-workspace-id: $ANTHROPIC_AWS_WORKSPACE_ID"
```

### Update Compliance Settings

**POST** `/v1/organizations/compliance_settings`

Update your organization's Compliance Settings.

Setting `state` to `enabled` turns on the Compliance API and begins
capturing organization activity events. Setting it to `disabled` turns
both off. Access Transparency events are an exception: they are still
captured while the Compliance API is disabled, and the Compliance API
activity feed returns them once it is enabled again. `state` reflects
whether the Compliance API is enabled.

A request that sets `state` to its current value succeeds and leaves the
resource unchanged. Automated provisioning never disables compliance
settings.

A `disabled` request that would turn the Compliance API off can be refused
with a 400 error (`error_code` `compliance_api_in_use`) if the organization
has a feature that requires it. The error message says which feature.

#### Headers

- `"anthropic-version": optional string`

  The version of the Claude API you want to use.

  Read more about versioning and our version history [here](https://platform.claude.com/docs/en/api/versioning?sdk=http).

#### Body parameters

- `state: ComplianceSettingsStateParam`

  Desired state. Accepts the string shorthand "enabled" or "disabled" in place of the object form; the response always returns the canonical object form.

  - `ComplianceSettingsStateEnabledParam object`

    - `type: "enabled"`

  - `ComplianceSettingsStateDisabledParam object`

    - `type: "disabled"`

#### Returns

- `OrganizationComplianceSettings object`

  - `type: "compliance_settings"`

    default: compliance_settings

  - `state: ComplianceSettingsState`

    Whether the Compliance API is enabled for this organization.

    - `ComplianceSettingsStateEnabled object`

      - `type: "enabled"`

        default: enabled

    - `ComplianceSettingsStateDisabled object`

      - `type: "disabled"`

        default: disabled

#### Errors

Any method can also return the general [HTTP errors](https://platform.claude.com/docs/en/api/errors?sdk=http).

Each code below is the value of `error.details.error_code` in the response body.

- `compliance_api_in_use` (HTTP status 400)

  The Compliance API can't be disabled because the organization has a feature that requires it. The error message says which feature. For help, contact Anthropic support.

- `sandbox_egress_restricted` (HTTP status 403)

  The request came from a Claude sandbox with restricted network access, which is not allowed to make this request. Send it from outside the sandbox, or from a sandbox with unrestricted network access.

#### Example

```bash
curl https://api.anthropic.com/v1/organizations/compliance_settings \
    -H 'Content-Type: application/json' \
    -H 'anthropic-version: 2026-10-21' \
    -H "Authorization: Bearer $ANTHROPIC_API_KEY" \
    -d '{
          "state": {
            "type": "enabled"
          }
        }'
```

##### Response (200)

```json
{
  "state": {
    "type": "enabled"
  },
  "type": "compliance_settings"
}
```

#### Example (Claude Platform on AWS)

```bash
curl https://aws-external-anthropic.$AWS_REGION.api.aws/v1/organizations/compliance_settings \
    -H 'Content-Type: application/json' \
    -H 'anthropic-version: 2026-10-21' \
    --aws-sigv4 "aws:amz:$AWS_REGION:aws-external-anthropic" \
    --user "$AWS_ACCESS_KEY_ID:$AWS_SECRET_ACCESS_KEY" \
    -H "x-amz-security-token: $AWS_SESSION_TOKEN" \
    -H "anthropic-workspace-id: $ANTHROPIC_AWS_WORKSPACE_ID" \
    -d '{
          "state": {
            "type": "enabled"
          }
        }'
```

## Organization › Analytics › Summaries

### Get Activity Summaries

**GET** `/v1/organizations/analytics/summaries`

Get organization-wide activity summaries for a date range.

Returns one entry per day from `starting_date` (inclusive) to `ending_date`
(exclusive) in `data`, the same `data` / `next_page` envelope as the other
analytics list endpoints; the series is currently returned in full, so
`next_page` is always null.
Data is typically available with a 1-day lag and may be revised by a few
percent over the following days: when `ending_date` is omitted it
defaults to the most recent available day + 1, so the last entry covers
the most recent available day. The series can be scoped to an RBAC group
via `filter[]=rbac_group_id:{id}`. Available to organizations on a Claude
Enterprise plan. Requires an API key with the `read:analytics` scope.

#### Query parameters

- `starting_date: string`

  UTC date in YYYY-MM-DD format. Start of the date range (inclusive). Data is typically available with a 1-day lag (varies by query; the error for a too-recent date names the latest available day) and may be revised by a few percent over the following days. No earlier than 2026-01-01.

  format: date

- `ending_date: optional string`

  UTC date in YYYY-MM-DD format. End of the date range (exclusive). Data is typically available with a 1-day lag, so this can be at most today — which is also the default when omitted, making the last entry cover the most recent available day. Data may be revised by a few percent over the following days. The range may span at most 366 days.

  format: date

- `"filter[]": optional array of string`

  Filters as `dimension:value`. Only `rbac_group_id` is supported (e.g. `filter[]=rbac_group_id:{id}`); repeat the param to OR across groups. Scopes the whole day series to members of the matching group(s), re-aggregated from member-level activity — org-wide seat/invite fields and the adoption rates derived from them are null on scoped rows. `rbac_group_id` accepts the tagged id (`rbac_group_...`, as emitted in responses and by the spend-limits API) or a bare group UUID, and matches users who held the group at any point during each UTC day (time-of-usage attribution). At most 100 entries.

  maxItems: 100

- `limit: optional number`

  Number of results per page (1-1000, default 100). The day series (at most 366 entries) is currently returned in full in a single page, so `limit` does not yet shorten it.

  minimum: 1, maximum: 1000

- `page: optional string`

  Opaque cursor from a previous response's `next_page` field. `next_page` is currently always null, so there is never a cursor to send.

#### Headers

- `"anthropic-version": optional string`

  The version of the Claude API you want to use.

  Read more about versioning and our version history [here](https://platform.claude.com/docs/en/api/versioning?sdk=http).

#### Returns

- `data: array of AnalyticsSingleDayActivitySummary`

  One entry per day in the requested range, ascending by date.

  - `assigned_seat_count: number or null`

    Number of seats currently assigned to members. Null when the response is scoped to an RBAC group — seat assignment is org-wide and has no per-group analogue.

  - `cowork_daily_active_user_count: number`

    Number of users with Cowork activity on the requested day

  - `cowork_monthly_active_user_count: number`

    Number of users with Cowork activity in the 30-day rolling window

  - `cowork_weekly_active_user_count: number`

    Number of users with Cowork activity in the 7-day rolling window

  - `daily_active_user_count: number`

    Number of users with token consumption on the requested day

  - `daily_adoption_rate: number or null`

    Percentage of assigned seats with activity on the requested day (`DAU / assigned_seat_count * 100`). Null when the response is scoped to an RBAC group.

  - `ending_at: string`

    End of the aggregation period (exclusive), UTC midnight in RFC 3339 format (e.g. `2026-01-16T00:00:00Z`).

    format: date-time

  - `monthly_active_user_count: number`

    Number of users with token consumption in the 30-day rolling window

  - `monthly_adoption_rate: number or null`

    Percentage of assigned seats with activity in the 30-day rolling window (`MAU / assigned_seat_count * 100`). Null when the response is scoped to an RBAC group.

  - `pending_invite_count: number or null`

    Number of pending invitations to join the organization. Null when the response is scoped to an RBAC group.

  - `starting_at: string`

    Start of the aggregation period (inclusive), UTC midnight in RFC 3339 format (e.g. `2026-01-15T00:00:00Z`).

    format: date-time

  - `weekly_active_user_count: number`

    Number of users with token consumption in the 7-day rolling window

  - `weekly_adoption_rate: number or null`

    Percentage of assigned seats with activity in the 7-day rolling window (`WAU / assigned_seat_count * 100`). Null when the response is scoped to an RBAC group.

  - `chat_cowork_unified_daily_active_user_count: optional number or null`

    Number of users with activity in Chat and Cowork unified on the requested day. Omitted from the response where Chat and Cowork unified is not available.

  - `chat_cowork_unified_monthly_active_user_count: optional number or null`

    Number of users with activity in Chat and Cowork unified in the 28-day rolling window (30 days when the request filters by `rbac_group_id`). Omitted from the response where Chat and Cowork unified is not available.

  - `chat_cowork_unified_weekly_active_user_count: optional number or null`

    Number of users with activity in Chat and Cowork unified in the 7-day rolling window. Omitted from the response where Chat and Cowork unified is not available.

  - `chat_daily_active_user_count: optional number or null`

    Number of users with claude.ai (chat) activity on the requested day. Omitted from the response while the per-product breakdown is not enabled for this organization.

  - `chat_monthly_active_user_count: optional number or null`

    Number of users with claude.ai (chat) activity in the 30-day rolling window. Omitted from the response while the per-product breakdown is not enabled for this organization.

  - `chat_weekly_active_user_count: optional number or null`

    Number of users with claude.ai (chat) activity in the 7-day rolling window. Omitted from the response while the per-product breakdown is not enabled for this organization.

  - `claude_code_daily_active_user_count: optional number or null`

    Number of users with Claude Code activity on the requested day. Omitted from the response while the per-product breakdown is not enabled for this organization.

  - `claude_code_monthly_active_user_count: optional number or null`

    Number of users with Claude Code activity in the 30-day rolling window. Omitted from the response while the per-product breakdown is not enabled for this organization.

  - `claude_code_weekly_active_user_count: optional number or null`

    Number of users with Claude Code activity in the 7-day rolling window. Omitted from the response while the per-product breakdown is not enabled for this organization.

  - `claude_design_daily_active_user_count: optional number or null`

    Number of users with Claude Design activity on the requested day. Omitted from the response while the per-product breakdown is not enabled for this organization.

  - `claude_design_monthly_active_user_count: optional number or null`

    Number of users with Claude Design activity in the 30-day rolling window. Omitted from the response while the per-product breakdown is not enabled for this organization.

  - `claude_design_weekly_active_user_count: optional number or null`

    Number of users with Claude Design activity in the 7-day rolling window. Omitted from the response while the per-product breakdown is not enabled for this organization.

  - `claude_tag_daily_active_user_count: optional number or null`

    Number of Slack users active in Claude Tag on the requested day. Counts distinct Slack users, including users who have not linked a Claude account, so it can exceed `daily_active_user_count` and `assigned_seat_count`. Null on a day with no measured value, when Claude Tag data cannot be read for the request, and when the response is scoped to an RBAC group, because an unlinked user belongs to no group. Omitted from the response on deployments that do not offer Claude Tag reporting.

  - `claude_tag_monthly_active_user_count: optional number or null`

    Number of Slack users active in Claude Tag in the 28-day rolling window. Counts distinct Slack users, including users who have not linked a Claude account, so it can exceed `daily_active_user_count` and `assigned_seat_count`. Null on a day with no measured value, when Claude Tag data cannot be read for the request, and when the response is scoped to an RBAC group, because an unlinked user belongs to no group. Omitted from the response on deployments that do not offer Claude Tag reporting.

  - `claude_tag_weekly_active_user_count: optional number or null`

    Number of Slack users active in Claude Tag in the 7-day rolling window. Counts distinct Slack users, including users who have not linked a Claude account, so it can exceed `daily_active_user_count` and `assigned_seat_count`. Null on a day with no measured value, when Claude Tag data cannot be read for the request, and when the response is scoped to an RBAC group, because an unlinked user belongs to no group. Omitted from the response on deployments that do not offer Claude Tag reporting.

  - `office_agent_daily_active_user_count: optional number or null`

    Number of users with Claude in Office activity on the requested day. Omitted from the response while the per-product breakdown is not enabled for this organization.

  - `office_agent_monthly_active_user_count: optional number or null`

    Number of users with Claude in Office activity in the 30-day rolling window. Omitted from the response while the per-product breakdown is not enabled for this organization.

  - `office_agent_weekly_active_user_count: optional number or null`

    Number of users with Claude in Office activity in the 7-day rolling window. Omitted from the response while the per-product breakdown is not enabled for this organization.

  - `science_daily_active_user_count: optional number or null`

    Number of users with Claude Science activity on the requested day. Omitted from the response while the per-product breakdown is not enabled for this organization.

  - `science_entitled_user_count: optional number or null`

    Number of users with a Claude Science seat entitlement (per-seat RBAC) at the time of the daily snapshot. The funnel top; independent of the org-level Claude Science toggle. Null when the response is scoped to an RBAC group — entitlement is org-wide and has no per-group analogue. Omitted from the response while the per-product breakdown is not enabled for this organization.

  - `science_monthly_active_user_count: optional number or null`

    Number of users with Claude Science activity in the 30-day rolling window. Omitted from the response while the per-product breakdown is not enabled for this organization.

  - `science_weekly_active_user_count: optional number or null`

    Number of users with Claude Science activity in the 7-day rolling window. Omitted from the response while the per-product breakdown is not enabled for this organization.

- `next_page: string or null`

  Opaque cursor for the next page, or null if no more results. Currently always null: the day series is returned in full.

#### Example

```bash
curl -G https://api.anthropic.com/v1/organizations/analytics/summaries \
    -H 'anthropic-version: 2026-10-21' \
    -H "Authorization: Bearer $ANTHROPIC_API_KEY" \
    -d 'starting_date=2026-09-01'
```

##### Response (200)

```json
{
  "data": [
    {
      "assigned_seat_count": 0,
      "cowork_daily_active_user_count": 0,
      "cowork_monthly_active_user_count": 0,
      "cowork_weekly_active_user_count": 0,
      "daily_active_user_count": 0,
      "daily_adoption_rate": 0,
      "ending_at": "2019-12-27T18:11:19.117Z",
      "monthly_active_user_count": 0,
      "monthly_adoption_rate": 0,
      "pending_invite_count": 0,
      "starting_at": "2019-12-27T18:11:19.117Z",
      "weekly_active_user_count": 0,
      "weekly_adoption_rate": 0,
      "chat_cowork_unified_daily_active_user_count": 0,
      "chat_cowork_unified_monthly_active_user_count": 0,
      "chat_cowork_unified_weekly_active_user_count": 0,
      "chat_daily_active_user_count": 0,
      "chat_monthly_active_user_count": 0,
      "chat_weekly_active_user_count": 0,
      "claude_code_daily_active_user_count": 0,
      "claude_code_monthly_active_user_count": 0,
      "claude_code_weekly_active_user_count": 0,
      "claude_design_daily_active_user_count": 0,
      "claude_design_monthly_active_user_count": 0,
      "claude_design_weekly_active_user_count": 0,
      "claude_tag_daily_active_user_count": 0,
      "claude_tag_monthly_active_user_count": 0,
      "claude_tag_weekly_active_user_count": 0,
      "office_agent_daily_active_user_count": 0,
      "office_agent_monthly_active_user_count": 0,
      "office_agent_weekly_active_user_count": 0,
      "science_daily_active_user_count": 0,
      "science_entitled_user_count": 0,
      "science_monthly_active_user_count": 0,
      "science_weekly_active_user_count": 0
    }
  ],
  "next_page": "next_page"
}
```

## Organization › Analytics › Users

### List User Activity

**GET** `/v1/organizations/analytics/users`

Get per-user activity for a given day, with cursor-based pagination.

Returns activity metrics for each user in the organization, sorted by email
address. Use `group_by[]` for per-RBAC-group aggregates, or `filter[]` to
scope results to specific members, groups, or a chat project. Available
to organizations on a Claude Enterprise plan. Requires an API key with
the `read:analytics` scope.

#### Query parameters

- `date: optional string`

  UTC date in YYYY-MM-DD format. The day to get user activity for. Data is typically available with a 1-day lag (varies by query; the error for a too-recent date names the latest available day) and may be revised by a few percent over the following days. No earlier than 2026-01-01.

  format: date

- `ending_date: optional string`

  UTC date in YYYY-MM-DD format. End of the date range (exclusive); only valid with `starting_date`. Data is typically available with a 1-day lag (varies by query; the error for a too-recent date names the latest available day), so this can be at most today — which is also the default when omitted, resolved once when the first page is served and reused for the rest of the pagination sequence. At most 366 days after `starting_date`.

  format: date

- `"filter[]": optional array of string`

  Filters as `dimension:value`, e.g. `filter[]=rbac_group_id:{id}`. Repeat the param for OR within a dimension and across dimensions for AND. Supported dimensions on this endpoint: `project_id`, `rbac_group_id`, `user_id`. Value forms: `project_id` takes a tagged project id (`claude_proj_...`); `rbac_group_id` takes the tagged id (`rbac_group_...`, as emitted in responses and by the spend-limits API) or a bare group UUID, and matches users who held the group at any point during each covered UTC day (time-of-usage attribution); `user_id` takes a tagged user id (`user_...`), as emitted in responses. An unsupported dimension returns 400. At most 100 entries. A `project_id` filter limits each member's row to their claude.ai chat activity in that project and cannot be combined with `group_by[]` or an `rbac_group_id` filter. On these rows, every count in `chat_cowork_unified_metrics.sessions` is 0, because sessions are not measured per project. On any day a member sent a chat message in Chat and Cowork unified, all of that member's project activity for the day is counted in `chat_cowork_unified_metrics.chat` instead of `chat_metrics`.

  maxItems: 100

- `"group_by[]": optional array of AnalyticsUserGroupBy`

  Dimensions to break results out by (e.g. `group_by[]=rbac_group_id`). Supported on this endpoint: `rbac_group_id`. Rows are already per-member, so the one supported grouping aggregates them per RBAC group instead. Grouped rows carry the requested dimension values as additional fields and paginate like ungrouped responses via `next_page`; an unsupported dimension returns 400. `rbac_group_id` attributes a user to every group they held at any point during each covered UTC day, so grouped rows are not an exclusive partition and can sum above org-level totals. At most 100 entries.

  maxItems: 100

- `limit: optional number`

  Number of results per page (1-1000, default 100).

  minimum: 1, maximum: 1000

- `order: optional AnalyticsOrder`

  Sort direction: `asc` or `desc`. Defaults to `asc` for the endpoint's sort column and to `desc` when `order_by` names a metric (a top-N ranking). Applies to `order_by`, or to the endpoint's default sort field when `order_by` is omitted.

  - `"asc"`

  - `"desc"`

- `order_by: optional string`

  Sort field. Supported on this endpoint: `email_address`, `chat_cowork_unified_metrics.chat.message_count`, `chat_cowork_unified_metrics.sessions.action_count`, `chat_cowork_unified_metrics.sessions.artifacts_created_count`, `chat_cowork_unified_metrics.sessions.file_edit_count`, `chat_cowork_unified_metrics.sessions.message_count`, `chat_metrics.distinct_skills_used_count`, `chat_metrics.message_count`, `claude_code_metrics.core_metrics.artifacts_created_count`, `claude_code_metrics.core_metrics.commit_count`, `claude_code_metrics.core_metrics.distinct_session_count`, `claude_code_metrics.core_metrics.lines_of_code.added_count`, `claude_code_metrics.core_metrics.lines_of_code.removed_count`, `claude_code_metrics.core_metrics.pull_request_count`, `cowork_metrics.action_count`, `cowork_metrics.artifacts_created_count`, `cowork_metrics.distinct_connectors_used_count`, `cowork_metrics.distinct_plugins_used_count`, `cowork_metrics.distinct_session_count`, `cowork_metrics.file_edit_count`, `cowork_metrics.message_count`, `design_metrics.distinct_projects_used_count`, `design_metrics.distinct_session_count`, `design_metrics.message_count`, `last_activity_date`, `office_metrics.excel.distinct_session_count`, `office_metrics.excel.message_count`, `office_metrics.outlook.distinct_session_count`, `office_metrics.outlook.message_count`, `office_metrics.powerpoint.distinct_session_count`, `office_metrics.powerpoint.message_count`, `office_metrics.word.distinct_session_count`, `office_metrics.word.message_count`, `web_search_count`. An unsupported value returns 400. The default is `email_address`. Sending it, or `order` without `order_by`, returns 400 if the request also has `group_by[]`. `last_activity_date` can be used only with `starting_date`. The `chat_cowork_unified_metrics` values can be used only where Chat and Cowork unified is available. With a `project_id` filter, the only metrics supported are `chat_metrics.message_count`, `chat_cowork_unified_metrics.chat.message_count`, and `last_activity_date`.

- `page: optional string`

  Opaque cursor from a previous response's `next_page` field.

- `starting_date: optional string`

  UTC date in YYYY-MM-DD format. Start of a date range (inclusive). Enables rollup mode: one row per entity aggregated over the whole range — addable counters are summed across days, and a distinct count is never summed where summing could double-count (a field's range value is recomputed exactly over the window, approximate with typical error under 2%, null, or — for the creation-event counts, whose per-day values cannot overlap — a per-day sum that is itself exact; each field's own description says which). Use either `date` or `starting_date`, not both. Data is typically available with a 1-day lag (varies by query; the error for a too-recent date names the latest available day) and may be revised by a few percent over the following days. No earlier than 2026-01-01.

  format: date

#### Headers

- `"anthropic-version": optional string`

  The version of the Claude API you want to use.

  Read more about versioning and our version history [here](https://platform.claude.com/docs/en/api/versioning?sdk=http).

#### Returns

- `data: array of AnalyticsUserActivity`

  - `chat_metrics: AnalyticsChatMetrics`

    Claude.ai activity metrics for a single user on a given day.

    - `connectors_used_count: number`

      Number of MCP connector invocations.

    - `distinct_artifacts_created_count: number`

      Number of distinct artifacts created. Exact in date-range mode: a creation belongs to exactly one day, so the per-day counts never overlap and their sum over the window is the exact count of distinct creations in it.

    - `distinct_connectors_used_count: number or null`

      Distinct claude.ai connectors this user used. Excludes calls whose connector could not be identified and all calls from organizations with zero data retention. Approximate (typical error <2%) in date-range mode. Null on aggregated rows where a distinct count cannot be computed.

    - `distinct_conversation_count: number or null`

      Number of distinct conversations the user participated in. Approximate (typical error <2%) in date-range mode. Null on aggregated rows where a distinct count cannot be computed.

    - `distinct_files_uploaded_count: number or null`

      Number of distinct files linked to the user. This includes files they upload and images Claude's tools return while it works, but usually not files Claude delivers to them in Chat. An image or PDF uploaded to a chat while code execution and file creation is on often counts as two files. Long text pasted into Chat usually counts as one file. Approximate (typical error <2%) in date-range mode. Null on aggregated rows where a distinct count cannot be computed.

    - `distinct_projects_created_count: number`

      Number of distinct projects created. Exact in date-range mode: a creation belongs to exactly one day, so the per-day counts never overlap and their sum over the window is the exact count of distinct creations in it.

    - `distinct_projects_used_count: number or null`

      Number of distinct projects used. Approximate (typical error <2%) in date-range mode. Null on aggregated rows where a distinct count cannot be computed.

    - `distinct_shared_artifacts_viewed_count: number or null`

      Number of distinct shared artifacts the user viewed. Approximate (typical error <2%) in date-range mode. Null on aggregated rows where a distinct count cannot be computed.

    - `distinct_skills_used_count: number or null`

      Number of distinct skills used. Approximate (typical error <2%) in date-range mode. Null on aggregated rows where a distinct count cannot be computed.

    - `message_count: number`

      Number of messages sent

    - `shared_conversations_viewed_count: number`

      Number of times the user opened a shared conversation in a project

    - `thinking_message_count: number`

      Number of messages that used extended thinking

  - `claude_apps_tagged_request_count: number or null`

    Number of the user's requests to Claude models that ran under a tag, across all products. A request in a project counts if the project has a tag. Any other request counts if its chat or session has one. A recent day's count can still grow. Null if tags aren't available to the organization, the date range is over 31 days, rows are grouped, the request filters by `rbac_group_id` or `project_id`, or the counts can't be read.

  - `claude_code_metrics: AnalyticsClaudeCodeMetrics`

    Claude Code activity metrics for a single user on a given day.

    - `core_metrics: AnalyticsCoreCodeMetrics`

      Core Claude Code activity metrics for a single user on a given day.

      - `artifacts_created_count: number`

        Number of artifacts created in Claude Code sessions: an artifact counts once, on the day a session first saves it. Counted from 2026-08-17; 0 on earlier days. Exact in date-range mode: a creation belongs to exactly one day, so the per-day counts never overlap and their sum over the window is the exact count of distinct creations in it.

      - `commit_count: number`

        Number of commits made via Claude Code

      - `distinct_session_count: number or null`

        Number of distinct Claude Code sessions. On aggregated rows and in date-range mode: summed per-day distinct counts. A session essentially never spans a UTC day, so the sum is in practice the true distinct count.

      - `lines_of_code: AnalyticsLinesOfCode`

        Lines of code added and removed via Claude Code.

        - `added_count: number`

          Lines of code added

        - `removed_count: number`

          Lines of code removed

      - `pull_request_count: number`

        Number of pull requests created via Claude Code

    - `tool_actions: AnalyticsToolActions`

      Per-tool accepted/rejected counts for Claude Code file modification tools.

      - `edit_tool: AnalyticsToolActionCounts`

        Accepted/rejected counts for a single Claude Code tool type.

        - `accepted_count: number`

          Number of tool proposals accepted

        - `rejected_count: number`

          Number of tool proposals rejected

      - `multi_edit_tool: AnalyticsToolActionCounts`

        Accepted/rejected counts for a single Claude Code tool type.

      - `notebook_edit_tool: AnalyticsToolActionCounts`

        Accepted/rejected counts for a single Claude Code tool type.

      - `write_tool: AnalyticsToolActionCounts`

        Accepted/rejected counts for a single Claude Code tool type.

  - `connector_file_download_count: number or null`

    Number of completed connector file downloads by the user, into any product. File content that a connector takes or returns inside a tool call does not count, which leaves out the Google Drive, Gmail and Microsoft 365 connectors. A transfer on a day when the user had no other activity is not reported. Null if the organization has a customer-managed encryption key, on a row filtered by project, when no covered day was measured, and when the value cannot be read for the request. Counted from 2026-12-14; a date range that starts earlier covers only the days since.

  - `connector_file_upload_count: number or null`

    Number of completed connector file uploads by the user, from any product. File content that a connector takes or returns inside a tool call does not count, which leaves out the Google Drive, Gmail and Microsoft 365 connectors. A transfer on a day when the user had no other activity is not reported. Null if the organization has a customer-managed encryption key, on a row filtered by project, when no covered day was measured, and when the value cannot be read for the request. Counted from 2026-12-14; a date range that starts earlier covers only the days since.

  - `cowork_metrics: AnalyticsCoworkMetrics`

    Cowork activity metrics for a single user on a given day.

    - `action_count: number`

      Number of tool actions completed in Cowork sessions

    - `artifacts_created_count: number`

      Number of artifacts created in Cowork sessions: an artifact counts once, on the day a session first saves it. Counted from 2026-08-17; 0 on earlier days. Exact in date-range mode: a creation belongs to exactly one day, so the per-day counts never overlap and their sum over the window is the exact count of distinct creations in it.

    - `connectors_used_count: number`

      Total number of connector invocations in Cowork sessions

    - `dispatch_turn_count: number`

      Number of Dispatch (background agent) turns completed

    - `distinct_connectors_used_count: number or null`

      Number of distinct connectors used in Cowork sessions. Approximate (typical error <2%) in date-range mode. Null on aggregated rows where a distinct count cannot be computed.

    - `distinct_plugins_used_count: number or null`

      Number of distinct plugins used in Cowork sessions. Null while Cowork plugin-use metrics are not enabled for this organization. Approximate (typical error <2%) in date-range mode. Null on aggregated rows where a distinct count cannot be computed.

    - `distinct_session_count: number or null`

      Number of distinct Cowork sessions. Approximate (typical error <2%) in date-range mode. Null on aggregated rows where a distinct count cannot be computed.

    - `distinct_skills_used_count: number or null`

      Number of distinct skills used in Cowork sessions. Approximate (typical error <2%) in date-range mode. Null on aggregated rows where a distinct count cannot be computed.

    - `edit_tool_count: number or null`

      Number of successful Edit tool calls in Cowork sessions. Null while the file-edit metrics are not enabled for this organization.

    - `file_edit_count: number or null`

      Number of successful file-edit tool calls (Edit, MultiEdit, Write, NotebookEdit) in Cowork sessions. Null, never 0, while the file-edit metrics are not enabled for this organization.

    - `message_count: number`

      Number of messages sent in Cowork sessions

    - `multi_edit_tool_count: number or null`

      Number of successful MultiEdit tool calls in Cowork sessions. Null while the file-edit metrics are not enabled for this organization.

    - `notebook_edit_tool_count: number or null`

      Number of successful NotebookEdit tool calls in Cowork sessions. Null while the file-edit metrics are not enabled for this organization.

    - `plugins_used_count: number or null`

      Total number of plugin invocations in Cowork sessions. Null while Cowork plugin-use metrics are not enabled for this organization.

    - `sessions_with_file_edits_count: number or null`

      Number of distinct Cowork sessions with at least one successful file-edit tool call. Null while the file-edit metrics are not enabled for this organization. Approximate (typical error <2%) in date-range mode. Null on aggregated rows where a distinct count cannot be computed.

    - `skills_used_count: number`

      Total number of skill invocations in Cowork sessions

    - `write_tool_count: number or null`

      Number of successful Write tool calls in Cowork sessions. Null while the file-edit metrics are not enabled for this organization.

  - `design_metrics: AnalyticsDesignMetrics`

    Claude Design activity metrics for a single user on a given day.

    - `distinct_projects_created_count: number`

      Number of distinct Claude Design projects created. Exact in date-range mode: a creation belongs to exactly one day, so the per-day counts never overlap and their sum over the window is the exact count of distinct creations in it.

    - `distinct_projects_used_count: number or null`

      Number of distinct Claude Design projects the user worked in. Approximate (typical error <2%) in date-range mode. Null on aggregated rows where a distinct count cannot be computed.

    - `distinct_session_count: number or null`

      Number of distinct Claude Design sessions. Approximate (typical error <2%) in date-range mode. Null on aggregated rows where a distinct count cannot be computed.

    - `message_count: number`

      Number of messages sent in Claude Design sessions

  - `distinct_user_count: number or null`

    Number of distinct active users represented by this row. Only set for grouped rollups (`group_by[]`); null for per-user rows. In date-range mode, recomputed as an exact distinct count of the group's active members over the requested window, never a sum of per-day values.

  - `office_metrics: AnalyticsOfficeMetrics`

    Office Agent activity metrics for a single user on a given day, broken out by Office product.

    - `excel: AnalyticsOfficeProductMetrics`

      Office Agent activity metrics for a single user on a given day within one Office product.

      - `connectors_used_count: number`

        Number of MCP connector invocations

      - `distinct_connectors_used_count: number or null`

        Number of distinct MCP connectors used. Approximate (typical error <2%) in date-range mode. Null on aggregated rows where a distinct count cannot be computed.

      - `distinct_session_count: number or null`

        Number of distinct Office Agent sessions. Approximate (typical error <2%) in date-range mode. Null on aggregated rows where a distinct count cannot be computed.

      - `distinct_skills_used_count: number or null`

        Number of distinct skills used. Approximate (typical error <2%) in date-range mode. Null on aggregated rows where a distinct count cannot be computed.

      - `message_count: number`

        Number of messages sent

      - `skills_used_count: number`

        Number of skill invocations

    - `outlook: AnalyticsOfficeProductMetrics`

      Office Agent activity metrics for a single user on a given day within one Office product.

    - `powerpoint: AnalyticsOfficeProductMetrics`

      Office Agent activity metrics for a single user on a given day within one Office product.

    - `word: AnalyticsOfficeProductMetrics`

      Office Agent activity metrics for a single user on a given day within one Office product.

  - `science_metrics: AnalyticsScienceMetrics`

    Claude Science activity metrics for a single user on a given day.

    - `delegation_count: number`

      Number of delegations (handoffs to a specialized agent) in Claude Science sessions

    - `distinct_session_count: number or null`

      Number of distinct Claude Science sessions. Approximate (typical error <2%) in date-range mode. Null on aggregated rows where a distinct count cannot be computed.

    - `message_count: number`

      Number of messages sent in Claude Science sessions

    - `remote_compute_job_count: number`

      Number of remote compute jobs launched from Claude Science sessions

    - `skills_used_count: number`

      Total number of skill invocations in Claude Science sessions

  - `user: AnalyticsUser or null`

    The user this row describes. Null on rows aggregated across users.

    - `type: "user"`

      Object type. Always `user`.

      default: user

    - `id: string`

      Tagged user identifier (e.g. `user_...`)

    - `email_address: string`

      Email address of the user

  - `web_search_count: number`

    Number of web searches performed

  - `chat_cowork_unified_metrics: optional AnalyticsChatCoworkUnifiedMetrics or null`

    Activity recorded while the member had Chat and Cowork unified (Cowork's features inside claude.ai chat) turned on, split into `chat` (chat activity) and `sessions` (Cowork activity). Omitted from the response where Chat and Cowork unified is not available.

    - `chat: AnalyticsChatCoworkUnifiedChatMetrics`

      Chat activity recorded while members had Chat and Cowork unified turned
      on.

      - `connectors_used_count: number`

        Same measure as `chat_metrics.connectors_used_count`, for activity recorded while members had Chat and Cowork unified turned on.

      - `distinct_artifacts_created_count: number`

        Same measure as `chat_metrics.distinct_artifacts_created_count`, for activity recorded while members had Chat and Cowork unified turned on. Exact in date-range mode: a creation belongs to exactly one day, so the per-day counts never overlap and their sum over the window is the exact count of distinct creations in it.

      - `distinct_connectors_used_count: number or null`

        Same measure as `chat_metrics.distinct_connectors_used_count`, for activity recorded while members had Chat and Cowork unified turned on. Approximate (typical error <2%) in date-range mode. Null on aggregated rows where a distinct count cannot be computed.

      - `distinct_conversation_count: number or null`

        Number of distinct chat conversations the user participated in while they had Chat and Cowork unified turned on. A chat can be left out on a day when all its messages count in `sessions.message_count`. Approximate (typical error <2%) in date-range mode. Null on aggregated rows where a distinct count cannot be computed.

      - `distinct_files_uploaded_count: number or null`

        Number of distinct files linked to the user while they had Chat and Cowork unified turned on, such as files they upload and images Claude's tools return while it works. Unlike `chat_metrics.distinct_files_uploaded_count`, it often includes files Claude delivers to them in Chat. Long text pasted into Chat usually counts as one file. Approximate (typical error <2%) in date-range mode. Null on aggregated rows where a distinct count cannot be computed.

      - `distinct_projects_created_count: number`

        Same measure as `chat_metrics.distinct_projects_created_count`, for activity recorded while members had Chat and Cowork unified turned on. Exact in date-range mode: a creation belongs to exactly one day, so the per-day counts never overlap and their sum over the window is the exact count of distinct creations in it.

      - `distinct_projects_used_count: number or null`

        Same measure as `chat_metrics.distinct_projects_used_count`, for activity recorded while members had Chat and Cowork unified turned on. Approximate (typical error <2%) in date-range mode. Null on aggregated rows where a distinct count cannot be computed.

      - `distinct_shared_artifacts_viewed_count: number or null`

        Always null: shared-artifact views are not currently measured.

      - `distinct_skills_used_count: number or null`

        Same measure as `chat_metrics.distinct_skills_used_count`, for activity recorded while members had Chat and Cowork unified turned on. Approximate (typical error <2%) in date-range mode. Null on aggregated rows where a distinct count cannot be computed.

      - `message_count: number`

        Number of chat messages sent while members had Chat and Cowork unified
        turned on. A chat can start counting as a Cowork session, for example when
        Claude runs code or edits a file in it. Later messages in that chat can then
        count in `sessions.message_count` instead of here. So don't compare this
        count directly with `chat_metrics.message_count`.

      - `shared_conversations_viewed_count: number`

        Same measure as `chat_metrics.shared_conversations_viewed_count`, for activity recorded while members had Chat and Cowork unified turned on.

      - `thinking_message_count: number`

        Number of chat messages that used extended thinking while members had
        Chat and Cowork unified turned on. It leaves out messages that count in
        `sessions.message_count`, and `sessions` has no thinking count.

    - `sessions: AnalyticsChatCoworkUnifiedSessionsMetrics`

      Cowork session activity recorded while members had Chat and Cowork
      unified turned on.

      - `action_count: number`

        Same measure as `cowork_metrics.action_count`, for activity recorded while members had Chat and Cowork unified turned on.

      - `artifacts_created_count: number`

        Same measure as `cowork_metrics.artifacts_created_count`, for activity recorded while members had Chat and Cowork unified turned on. Exact in date-range mode: a creation belongs to exactly one day, so the per-day counts never overlap and their sum over the window is the exact count of distinct creations in it.

      - `connectors_used_count: number`

        Same measure as `cowork_metrics.connectors_used_count`, for activity recorded while members had Chat and Cowork unified turned on.

      - `dispatch_turn_count: number`

        Same measure as `cowork_metrics.dispatch_turn_count`, for activity recorded while members had Chat and Cowork unified turned on.

      - `distinct_connectors_used_count: number or null`

        Same measure as `cowork_metrics.distinct_connectors_used_count`, for activity recorded while members had Chat and Cowork unified turned on. Approximate (typical error <2%) in date-range mode. Null on aggregated rows where a distinct count cannot be computed.

      - `distinct_plugins_used_count: number or null`

        Same measure as `cowork_metrics.distinct_plugins_used_count`, for activity recorded while members had Chat and Cowork unified turned on. Approximate (typical error <2%) in date-range mode. Null on aggregated rows where a distinct count cannot be computed.

      - `distinct_session_count: number or null`

        Same measure as `cowork_metrics.distinct_session_count`, for activity recorded while members had Chat and Cowork unified turned on. Approximate (typical error <2%) in date-range mode. Null on aggregated rows where a distinct count cannot be computed.

      - `distinct_skills_used_count: number or null`

        Same measure as `cowork_metrics.distinct_skills_used_count`, for activity recorded while members had Chat and Cowork unified turned on. Approximate (typical error <2%) in date-range mode. Null on aggregated rows where a distinct count cannot be computed.

      - `edit_tool_count: number or null`

        Same measure as `cowork_metrics.edit_tool_count`, for activity recorded while members had Chat and Cowork unified turned on.

      - `file_edit_count: number or null`

        Same measure as `cowork_metrics.file_edit_count`, for activity recorded while members had Chat and Cowork unified turned on.

      - `message_count: number`

        Same measure as `cowork_metrics.message_count`, for activity recorded while members had Chat and Cowork unified turned on.

      - `multi_edit_tool_count: number or null`

        Same measure as `cowork_metrics.multi_edit_tool_count`, for activity recorded while members had Chat and Cowork unified turned on. Claude no longer has a multi-edit tool, so expect 0 when not null; each edit is now a separate Edit tool call, counted in `edit_tool_count` and `file_edit_count`.

      - `notebook_edit_tool_count: number or null`

        Same measure as `cowork_metrics.notebook_edit_tool_count`, for activity recorded while members had Chat and Cowork unified turned on.

      - `plugins_used_count: number or null`

        Same measure as `cowork_metrics.plugins_used_count`, for activity recorded while members had Chat and Cowork unified turned on.

      - `sessions_with_file_edits_count: number or null`

        Same measure as `cowork_metrics.sessions_with_file_edits_count`, for activity recorded while members had Chat and Cowork unified turned on. Approximate (typical error <2%) in date-range mode. Null on aggregated rows where a distinct count cannot be computed.

      - `skills_used_count: number`

        Same measure as `cowork_metrics.skills_used_count`, for activity recorded while members had Chat and Cowork unified turned on.

      - `write_tool_count: number or null`

        Same measure as `cowork_metrics.write_tool_count`, for activity recorded while members had Chat and Cowork unified turned on.

  - `claude_tag_metrics: optional AnalyticsClaudeTagMetrics or null`

    Claude Tag activity in Slack by a user who has linked a Claude account. Activity by Slack users who have not linked an account appears only in the `/summaries` Claude Tag counts, so these rows do not add up to those counts. Omitted from the response on deployments that do not offer Claude Tag reporting.

    - `active_day_count: number or null`

      1 on a day the user was active in Claude Tag in Slack, otherwise 0. Summed over the window in date-range mode, so it is the number of active days; on grouped rows, the total of each member's active days. Null when Claude Tag data cannot be read for the request. Otherwise, 0 on a row filtered by project, and null on any other row when no covered day was measured.

    - `active_message_count: number or null`

      Number of the user's Slack messages that made them active: @-mentions, direct messages, group direct message asks, and thread posts Claude answered. Other messages are not counted. Null when Claude Tag data cannot be read for the request. Otherwise, 0 on a row filtered by project, and null on any other row when no covered day was measured.

  - `last_activity_date: optional string or null`

    Most recent UTC day (YYYY-MM-DD) on which the user had any counted activity, within the requested window: equal to the requested `date` in single-day mode, and to the latest active day from `starting_date` (inclusive) to `ending_date` (exclusive) in date-range rollup mode — never a day earlier than the window start. On filtered requests (`filter[]`) only days matching the filter count: with `filter[]=rbac_group_id:{id}` it is the last day the user was active while a member of that group, consistent with the row's other metrics. On grouped (`group_by[]`) rows it is the latest day any member of the group was active (the requested `date` in single-day mode). Omitted from the response while last-activity reporting is not enabled for this organization.

    format: date

  - `rbac_group_id: optional string or null`

    Tagged RBAC group identifier (`rbac_group_...`), matching the spend-limits API spelling. Present only when the request grouped by `rbac_group_id`.

  - `rbac_group_name: optional string or null`

    Resolved RBAC group display name, alongside `rbac_group_id` when name resolution is available. Null if the group has been deleted or its name could not be resolved; `rbac_group_id` remains the stable key.

- `next_page: string or null`

  Opaque cursor for the next page, or null if no more results

#### Example

```bash
curl https://api.anthropic.com/v1/organizations/analytics/users \
    -H 'anthropic-version: 2026-10-21' \
    -H "Authorization: Bearer $ANTHROPIC_API_KEY"
```

##### Response (200)

```json
{
  "data": [
    {
      "chat_metrics": {
        "connectors_used_count": 0,
        "distinct_artifacts_created_count": 0,
        "distinct_connectors_used_count": 0,
        "distinct_conversation_count": 0,
        "distinct_files_uploaded_count": 0,
        "distinct_projects_created_count": 0,
        "distinct_projects_used_count": 0,
        "distinct_shared_artifacts_viewed_count": 0,
        "distinct_skills_used_count": 0,
        "message_count": 0,
        "shared_conversations_viewed_count": 0,
        "thinking_message_count": 0
      },
      "claude_apps_tagged_request_count": 0,
      "claude_code_metrics": {
        "core_metrics": {
          "artifacts_created_count": 0,
          "commit_count": 0,
          "distinct_session_count": 0,
          "lines_of_code": {
            "added_count": 0,
            "removed_count": 0
          },
          "pull_request_count": 0
        },
        "tool_actions": {
          "edit_tool": {
            "accepted_count": 0,
            "rejected_count": 0
          },
          "multi_edit_tool": {
            "accepted_count": 0,
            "rejected_count": 0
          },
          "notebook_edit_tool": {
            "accepted_count": 0,
            "rejected_count": 0
          },
          "write_tool": {
            "accepted_count": 0,
            "rejected_count": 0
          }
        }
      },
      "connector_file_download_count": 0,
      "connector_file_upload_count": 0,
      "cowork_metrics": {
        "action_count": 0,
        "artifacts_created_count": 0,
        "connectors_used_count": 0,
        "dispatch_turn_count": 0,
        "distinct_connectors_used_count": 0,
        "distinct_plugins_used_count": 0,
        "distinct_session_count": 0,
        "distinct_skills_used_count": 0,
        "edit_tool_count": 0,
        "file_edit_count": 0,
        "message_count": 0,
        "multi_edit_tool_count": 0,
        "notebook_edit_tool_count": 0,
        "plugins_used_count": 0,
        "sessions_with_file_edits_count": 0,
        "skills_used_count": 0,
        "write_tool_count": 0
      },
      "design_metrics": {
        "distinct_projects_created_count": 0,
        "distinct_projects_used_count": 0,
        "distinct_session_count": 0,
        "message_count": 0
      },
      "distinct_user_count": 0,
      "office_metrics": {
        "excel": {
          "connectors_used_count": 0,
          "distinct_connectors_used_count": 0,
          "distinct_session_count": 0,
          "distinct_skills_used_count": 0,
          "message_count": 0,
          "skills_used_count": 0
        },
        "outlook": {
          "connectors_used_count": 0,
          "distinct_connectors_used_count": 0,
          "distinct_session_count": 0,
          "distinct_skills_used_count": 0,
          "message_count": 0,
          "skills_used_count": 0
        },
        "powerpoint": {
          "connectors_used_count": 0,
          "distinct_connectors_used_count": 0,
          "distinct_session_count": 0,
          "distinct_skills_used_count": 0,
          "message_count": 0,
          "skills_used_count": 0
        },
        "word": {
          "connectors_used_count": 0,
          "distinct_connectors_used_count": 0,
          "distinct_session_count": 0,
          "distinct_skills_used_count": 0,
          "message_count": 0,
          "skills_used_count": 0
        }
      },
      "science_metrics": {
        "delegation_count": 0,
        "distinct_session_count": 0,
        "message_count": 0,
        "remote_compute_job_count": 0,
        "skills_used_count": 0
      },
      "user": {
        "id": "id",
        "email_address": "email_address",
        "type": "user"
      },
      "web_search_count": 0,
      "chat_cowork_unified_metrics": {
        "chat": {
          "connectors_used_count": 0,
          "distinct_artifacts_created_count": 0,
          "distinct_connectors_used_count": 0,
          "distinct_conversation_count": 0,
          "distinct_files_uploaded_count": 0,
          "distinct_projects_created_count": 0,
          "distinct_projects_used_count": 0,
          "distinct_shared_artifacts_viewed_count": 0,
          "distinct_skills_used_count": 0,
          "message_count": 0,
          "shared_conversations_viewed_count": 0,
          "thinking_message_count": 0
        },
        "sessions": {
          "action_count": 0,
          "artifacts_created_count": 0,
          "connectors_used_count": 0,
          "dispatch_turn_count": 0,
          "distinct_connectors_used_count": 0,
          "distinct_plugins_used_count": 0,
          "distinct_session_count": 0,
          "distinct_skills_used_count": 0,
          "edit_tool_count": 0,
          "file_edit_count": 0,
          "message_count": 0,
          "multi_edit_tool_count": 0,
          "notebook_edit_tool_count": 0,
          "plugins_used_count": 0,
          "sessions_with_file_edits_count": 0,
          "skills_used_count": 0,
          "write_tool_count": 0
        }
      },
      "claude_tag_metrics": {
        "active_day_count": 0,
        "active_message_count": 0
      },
      "last_activity_date": "2019-12-27",
      "rbac_group_id": "rbac_group_id",
      "rbac_group_name": "rbac_group_name"
    }
  ],
  "next_page": "next_page"
}
```

## Organization › Analytics › Apps › Chat › Projects

### Get Chat Project Usage

**GET** `/v1/organizations/analytics/apps/chat/projects`

Get per-project activity for a given day, with cursor-based pagination.

Returns activity metrics for each project in the organization, sorted by
project ID. Use `group_by[]` to break projects out per member or per RBAC
group, and `filter[]` to scope results; the parameter descriptions list the
supported dimensions. Available to organizations on a Claude Enterprise
plan. Requires an API key with the `read:analytics` scope.

#### Query parameters

- `date: optional string`

  UTC date in YYYY-MM-DD format. The day to get project activity for. Data is typically available with a 1-day lag (varies by query; the error for a too-recent date names the latest available day) and may be revised by a few percent over the following days. No earlier than 2026-01-01.

  format: date

- `ending_date: optional string`

  UTC date in YYYY-MM-DD format. End of the date range (exclusive); only valid with `starting_date`. Data is typically available with a 1-day lag (varies by query; the error for a too-recent date names the latest available day), so this can be at most today — which is also the default when omitted, resolved once when the first page is served and reused for the rest of the pagination sequence. At most 366 days after `starting_date`.

  format: date

- `"filter[]": optional array of string`

  Filters as `dimension:value`, e.g. `filter[]=rbac_group_id:{id}`. Repeat the param for OR within a dimension and across dimensions for AND. Supported dimensions on this endpoint: `project_id`, `rbac_group_id`, `user_id`. Value forms: `project_id` takes a tagged project id (`claude_proj_...`); `rbac_group_id` takes the tagged id (`rbac_group_...`, as emitted in responses and by the spend-limits API) or a bare group UUID, and matches users who held the group at any point during each covered UTC day (time-of-usage attribution); `user_id` takes a tagged user id (`user_...`), as emitted in responses. An unsupported dimension returns 400. At most 100 entries.

  maxItems: 100

- `"group_by[]": optional array of AnalyticsProjectGroupBy`

  Dimensions to break results out by (e.g. `group_by[]=user_id`). Supported on this endpoint: `rbac_group_id`, `user_id`. Grouped rows carry the requested dimension values as additional fields and paginate like ungrouped responses via `next_page`; an unsupported dimension returns 400. `rbac_group_id` attributes a user to every group they held at any point during each covered UTC day, so grouped rows are not an exclusive partition and can sum above org-level totals. At most 100 entries.

  maxItems: 100

  - `"rbac_group_id"`

  - `"user_id"`

- `limit: optional number`

  Number of results per page (1-1000, default 100).

  minimum: 1, maximum: 1000

- `order: optional AnalyticsOrder`

  Sort direction: `asc` or `desc`. Defaults to `asc` for the endpoint's sort column and to `desc` when `order_by` names a metric (a top-N ranking). Applies to `order_by`, or to the endpoint's default sort field when `order_by` is omitted.

  - `"asc"`

  - `"desc"`

- `order_by: optional string`

  Sort field. Supported on this endpoint: `project_id`. An unsupported value returns 400. The default is `project_id`. Sending it, or `order` without `order_by`, returns 400 if the request also has `group_by[]` or a filter on `rbac_group_id` or `user_id`.

- `page: optional string`

  Opaque cursor from a previous response's `next_page` field.

- `starting_date: optional string`

  UTC date in YYYY-MM-DD format. Start of a date range (inclusive). Enables rollup mode: one row per entity aggregated over the whole range — addable counters are summed across days, and a distinct count is never summed where summing could double-count (a field's range value is recomputed exactly over the window, approximate with typical error under 2%, null, or — for the creation-event counts, whose per-day values cannot overlap — a per-day sum that is itself exact; each field's own description says which). Use either `date` or `starting_date`, not both. Data is typically available with a 1-day lag (varies by query; the error for a too-recent date names the latest available day) and may be revised by a few percent over the following days. No earlier than 2026-01-01.

  format: date

#### Headers

- `"anthropic-version": optional string`

  The version of the Claude API you want to use.

  Read more about versioning and our version history [here](https://platform.claude.com/docs/en/api/versioning?sdk=http).

#### Returns

- `data: array of AnalyticsProjectActivity`

  - `created_at: string or null`

    Project creation timestamp in RFC 3339 format. Null if the project was deleted before attribution was recorded.

    format: date-time

  - `created_by: AnalyticsUser or null`

    User who created the project. Null if the project was deleted before attribution was recorded, or if the creator's account no longer exists.

    - `type: "user"`

      Object type. Always `user`.

      default: user

    - `id: string`

      Tagged user identifier (e.g. `user_...`)

    - `email_address: string`

      Email address of the user

  - `distinct_conversation_count: number or null`

    Number of distinct conversations in the project. Null on aggregated rows where a distinct count cannot be computed.

  - `distinct_user_count: number`

    Number of distinct users who used the project on the requested day, or, in date-range mode, over the requested window — recomputed as an exact distinct count over the window, never a sum of per-day values.

  - `message_count: number`

    Number of messages sent in the project on the requested day

  - `project_id: string`

    Tagged project identifier (e.g. `claude_proj_...`)

  - `project_name: string`

    Name of the project

  - `rbac_group_id: optional string or null`

    Tagged RBAC group identifier (`rbac_group_...`), matching the spend-limits API spelling. Present only when the request grouped by `rbac_group_id`.

  - `rbac_group_name: optional string or null`

    Resolved RBAC group display name, alongside `rbac_group_id` when name resolution is available. Null if the group has been deleted or its name could not be resolved; `rbac_group_id` remains the stable key.

  - `user_id: optional string or null`

    Tagged user identifier (e.g. `user_...`). Present only when the request grouped by `user_id`.

- `next_page: string or null`

  Opaque cursor for the next page, or null if no more results

#### Example

```bash
curl https://api.anthropic.com/v1/organizations/analytics/apps/chat/projects \
    -H 'anthropic-version: 2026-10-21' \
    -H "Authorization: Bearer $ANTHROPIC_API_KEY"
```

##### Response (200)

```json
{
  "data": [
    {
      "created_at": "2019-12-27T18:11:19.117Z",
      "created_by": {
        "id": "id",
        "email_address": "email_address",
        "type": "user"
      },
      "distinct_conversation_count": 0,
      "distinct_user_count": 0,
      "message_count": 0,
      "project_id": "project_id",
      "project_name": "project_name",
      "rbac_group_id": "rbac_group_id",
      "rbac_group_name": "rbac_group_name",
      "user_id": "user_id"
    }
  ],
  "next_page": "next_page"
}
```

## Organization › Analytics › Connectors

### Get Connector Usage

**GET** `/v1/organizations/analytics/connectors`

Get per-connector usage for a given day, with cursor-based pagination.

Returns connector usage metrics for the organization, sorted by connector
name. Connector names are normalized from their various sources — for
example, "Atlassian MCP server" and "mcp-atlassian" both appear as
"atlassian". Use `group_by[]` to break usage out per member, per RBAC
group, or per product surface, and `filter[]` to scope results; the
parameter descriptions list the supported dimensions. Available to
organizations on a Claude Enterprise plan. Requires an API key with the
`read:analytics` scope.

#### Query parameters

- `date: optional string`

  UTC date in YYYY-MM-DD format. The day to get connector usage for. Data is typically available with a 1-day lag (varies by query; the error for a too-recent date names the latest available day) and may be revised by a few percent over the following days. No earlier than 2026-01-01.

  format: date

- `ending_date: optional string`

  UTC date in YYYY-MM-DD format. End of the date range (exclusive); only valid with `starting_date`. Data is typically available with a 1-day lag (varies by query; the error for a too-recent date names the latest available day), so this can be at most today — which is also the default when omitted, resolved once when the first page is served and reused for the rest of the pagination sequence. At most 366 days after `starting_date`.

  format: date

- `"filter[]": optional array of string`

  Filters as `dimension:value`, e.g. `filter[]=rbac_group_id:{id}`. Repeat the param for OR within a dimension and across dimensions for AND. Supported dimensions on this endpoint: `connector_name`, `product`, `rbac_group_id`, `user_id`. Value forms: `connector_name` matches case-insensitively, a display name such as 'GitHub MCP' also matches its normalized stored form ('github'), and for rows whose `connector_name` is an opaque connector id the connector's display name (`connector_display_name`) also matches; `product` is one of `chat_cowork_unified`, `chat`, `claude_code`, `cowork`, or `office_agent`; `rbac_group_id` takes the tagged id (`rbac_group_...`, as emitted in responses and by the spend-limits API) or a bare group UUID, and matches users who held the group at any point during each covered UTC day (time-of-usage attribution); `user_id` takes a tagged user id (`user_...`), as emitted in responses. An unsupported dimension returns 400. At most 100 entries. `chat_cowork_unified` is accepted as a `product` value only where Chat and Cowork unified is available.

  maxItems: 100

- `"group_by[]": optional array of AnalyticsConnectorGroupBy`

  Dimensions to break results out by (e.g. `group_by[]=user_id`). Supported on this endpoint: `product`, `rbac_group_id`, `user_id`. Grouped rows carry the requested dimension values as additional fields and paginate like ungrouped responses via `next_page`; an unsupported dimension returns 400. `rbac_group_id` attributes a user to every group they held at any point during each covered UTC day, so grouped rows are not an exclusive partition and can sum above org-level totals. At most 100 entries.

  maxItems: 100

  - `"product"`

  - `"rbac_group_id"`

  - `"user_id"`

- `limit: optional number`

  Number of results per page (1-1000, default 100).

  minimum: 1, maximum: 1000

- `order: optional AnalyticsOrder`

  Sort direction: `asc` or `desc`. Defaults to `asc` for the endpoint's sort column and to `desc` when `order_by` names a metric (a top-N ranking). Applies to `order_by`, or to the endpoint's default sort field when `order_by` is omitted.

  - `"asc"`

  - `"desc"`

- `order_by: optional string`

  Sort field. Supported on this endpoint: `connector_name`, `distinct_user_count`, `read_call_count`, `unclassified_call_count`, `write_call_count`. An unsupported value returns 400. The default is `connector_name`. Sending it, or `order` without `order_by`, returns 400 if the request also has `group_by[]` or a filter on `product`, `rbac_group_id`, or `user_id`. `read_call_count`, `write_call_count`, and `unclassified_call_count` return 400 when the requested dates include a day before 2026-05-29.

- `page: optional string`

  Opaque cursor from a previous response's `next_page` field.

- `starting_date: optional string`

  UTC date in YYYY-MM-DD format. Start of a date range (inclusive). Enables rollup mode: one row per entity aggregated over the whole range — addable counters are summed across days, and a distinct count is never summed where summing could double-count (a field's range value is recomputed exactly over the window, approximate with typical error under 2%, null, or — for the creation-event counts, whose per-day values cannot overlap — a per-day sum that is itself exact; each field's own description says which). Use either `date` or `starting_date`, not both. Data is typically available with a 1-day lag (varies by query; the error for a too-recent date names the latest available day) and may be revised by a few percent over the following days. No earlier than 2026-01-01.

  format: date

#### Headers

- `"anthropic-version": optional string`

  The version of the Claude API you want to use.

  Read more about versioning and our version history [here](https://platform.claude.com/docs/en/api/versioning?sdk=http).

#### Returns

- `data: array of AnalyticsConnectorActivity`

  - `chat_metrics: AnalyticsConnectorChatMetrics`

    Claude.ai activity metrics for a single connector on a given day.

    - `distinct_conversation_connector_used_count: number or null`

      Number of distinct conversations in which the connector was used. Approximate (typical error <2%) in date-range mode. Null on aggregated rows where a distinct count cannot be computed.

  - `claude_code_metrics: AnalyticsConnectorClaudeCodeMetrics`

    Claude Code activity metrics for a single connector on a given day.

    - `distinct_session_connector_used_count: number or null`

      Number of distinct Claude Code sessions in which the connector was used. Approximate (typical error <2%) in date-range mode. Null on aggregated rows where a distinct count cannot be computed.

  - `connector_display_name: string or null`

    Human-readable display name for rows whose `connector_name` is an opaque connector id rather than a readable name, resolved at request time from the organization's connectors (including connectors that have since been removed). `connector_name` remains the row's stable key for sorting and pagination, and `filter[]=connector_name:{value}` also matches these rows by display name. Display names are not unique, and the same connector's claude.ai usage can appear under a separate row with a readable `connector_name`. Null when `connector_name` is already a readable name, when the id cannot be resolved to one of the organization's connectors, or when display-name resolution is not enabled for this organization.

  - `connector_name: string`

    Name of the connector. Some rows carry an opaque connector id here instead of a readable name; `connector_display_name` holds the resolved name for those rows.

  - `cowork_metrics: AnalyticsConnectorCoworkMetrics`

    Cowork activity metrics for a single connector on a given day.

    - `distinct_session_connector_used_count: number or null`

      Number of distinct Cowork sessions in which the connector was used. Approximate (typical error <2%) in date-range mode. Null on aggregated rows where a distinct count cannot be computed.

  - `distinct_user_count: number`

    Number of distinct users who used the connector on the requested day, or, in date-range mode, over the requested window — recomputed as an exact distinct count over the window, never a sum of per-day values.

  - `individual_auth_distinct_user_count: number or null`

    Number of distinct users whose use of this connector on the requested day ran on their own individual credential, connected through their own consent flow. Companion bucket to `managed_auth_distinct_user_count`, which carries the measurement, attribution, and null rules. Users whose requests used no stored credential count in neither bucket.

  - `managed_auth_distinct_user_count: number or null`

    Number of distinct users whose use of this connector on the requested day ran on Enterprise Managed Auth (an organization-managed credential provisioned through the organization's identity provider), read from the token record each request used. Null, never 0, when managed-auth reporting is not enabled for the organization, the value cannot be attributed to the row, no credentialed requests and no managed-token mint events (a managed credential being provisioned for a user's use of the connector) were observed that day, or the day predates 2026-07-01, the first day the backing data exists (forward-only data, no backfill). When credentialed requests or mint events were observed and attributed, both managed-auth fields populate, reporting 0 for a bucket with no users; the two counts are independent, not a partition — a user whose requests that day used both kinds of credential counts in both. Mint events carry user but not surface attribution, so they count as observed auth activity on `user_id` and `rbac_group_id` cuts — attributed to the user the credential was provisioned for — but never on a cut that references `product` (group or filter). Date-range rollup mode (`starting_date`/`ending_date`) computes both fields exactly over the window — distinct users with at least one qualifying day — when the whole window starts on or after 2026-07-01, with the null-versus-0 and mint-event rules applying with the window in place of the day; a range starting earlier reports every managed-auth field as null, never a partial-window value.

  - `office_metrics: AnalyticsConnectorOfficeMetrics`

    Office Agent activity metrics for a single connector on a given day, broken out by Office product.

    - `excel: AnalyticsConnectorOfficeProductMetrics`

      Office Agent activity metrics for a single connector on a given day within one Office product.

      - `distinct_session_connector_used_count: number or null`

        Number of distinct Office Agent sessions in which the connector was used. Approximate (typical error <2%) in date-range mode. Null on aggregated rows where a distinct count cannot be computed.

    - `outlook: AnalyticsConnectorOfficeProductMetrics`

      Office Agent activity metrics for a single connector on a given day within one Office product.

    - `powerpoint: AnalyticsConnectorOfficeProductMetrics`

      Office Agent activity metrics for a single connector on a given day within one Office product.

    - `word: AnalyticsConnectorOfficeProductMetrics`

      Office Agent activity metrics for a single connector on a given day within one Office product.

  - `read_call_count: number or null`

    Number of connector tool calls on the requested day whose trusted read-only annotation marked them read-only. Call count, not distinct users. Every call recorded on a classified surface lands in exactly one of `read_call_count`, `write_call_count`, or `unclassified_call_count`, so the three sum to the day's classified calls. Classification is forward-only per surface: claude.ai from 2026-06-01, Claude Code from 2026-05-30, Claude in Office from 2026-05-29, Cowork from 2026-06-02 (Cowork clients predating annotation forwarding land in `unclassified_call_count`). Null, never 0, when the value cannot be stated: the read/write split is not enabled for this organization, or the day predates 2026-05-29. For a date-range total, sum the per-day values, but treat a window that extends before 2026-05-29 as null rather than summing only its covered days — date-range rollup mode (`starting_date`/`ending_date`) applies both rules server-side.

  - `unclassified_call_count: number or null`

    Number of connector tool calls on the requested day with no trusted read-only annotation — the annotation is optional in the MCP spec and is discarded when connector access controls are active, so unclassified calls are common. This field shows how much of the day's classified activity the read/write split actually covers. Call count, not distinct users. One of the three call-classification buckets; see `read_call_count` for the per-surface data-start dates, null conditions, and date-range guidance.

  - `write_call_count: number or null`

    Number of connector tool calls on the requested day whose trusted read-only annotation marked them not read-only. Call count, not distinct users. One of the three call-classification buckets; see `read_call_count` for the per-surface data-start dates, null conditions, and date-range guidance.

  - `chat_cowork_unified_metrics: optional AnalyticsConnectorChatCoworkUnifiedMetrics or null`

    Connector use recorded while members had Chat and Cowork unified (Cowork's features inside claude.ai chat) turned on, split into chat conversations and Cowork sessions. A count is null in date-range mode where it cannot be computed. Omitted from the response where Chat and Cowork unified is not available.

    - `chat: AnalyticsConnectorChatCoworkUnifiedChatMetrics`

      A connector's use in chat conversations recorded while members had
      Chat and Cowork unified turned on.

      - `distinct_conversation_connector_used_count: number or null`

        Same measure as `chat_metrics.distinct_conversation_connector_used_count`, for activity recorded while members had Chat and Cowork unified turned on. Approximate (typical error <2%) in date-range mode. Null on aggregated rows where a distinct count cannot be computed.

    - `sessions: AnalyticsConnectorChatCoworkUnifiedSessionsMetrics`

      A connector's use in Cowork sessions recorded while members had
      Chat and Cowork unified turned on.

      - `distinct_session_connector_used_count: number or null`

        Same measure as `cowork_metrics.distinct_session_connector_used_count`, for activity recorded while members had Chat and Cowork unified turned on. Approximate (typical error <2%) in date-range mode. Null on aggregated rows where a distinct count cannot be computed.

  - `product: optional string or null`

    Product that produced this row's activity: one of `chat`, `claude_code`, `cowork`, `office_agent`, or `chat_cowork_unified` (Chat and Cowork unified). These are the canonical Cost & Usage product names; an `office_agent` row's per-surface breakdown is in its `office_metrics`. On `/plugins` only `cowork`, `claude_code` and `chat_cowork_unified` occur (the only surfaces with plugin attribution); on `/artifacts` only `chat`, `claude_code`, `cowork` and `chat_cowork_unified` occur (the surfaces that create artifacts); `/apps/chat/projects` does not support the product dimension (a `product` entry in `group_by[]` or `filter[]` there is rejected). Present only when the request grouped by `product`.

  - `rbac_group_id: optional string or null`

    Tagged RBAC group identifier (`rbac_group_...`), matching the spend-limits API spelling. Present only when the request grouped by `rbac_group_id`.

  - `rbac_group_name: optional string or null`

    Resolved RBAC group display name, alongside `rbac_group_id` when name resolution is available. Null if the group has been deleted or its name could not be resolved; `rbac_group_id` remains the stable key.

  - `user_id: optional string or null`

    Tagged user identifier (e.g. `user_...`). Present only when the request grouped by `user_id`.

- `next_page: string or null`

  Opaque cursor for the next page, or null if no more results

#### Example

```bash
curl https://api.anthropic.com/v1/organizations/analytics/connectors \
    -H 'anthropic-version: 2026-10-21' \
    -H "Authorization: Bearer $ANTHROPIC_API_KEY"
```

##### Response (200)

```json
{
  "data": [
    {
      "chat_metrics": {
        "distinct_conversation_connector_used_count": 0
      },
      "claude_code_metrics": {
        "distinct_session_connector_used_count": 0
      },
      "connector_display_name": "connector_display_name",
      "connector_name": "connector_name",
      "cowork_metrics": {
        "distinct_session_connector_used_count": 0
      },
      "distinct_user_count": 0,
      "individual_auth_distinct_user_count": 0,
      "managed_auth_distinct_user_count": 0,
      "office_metrics": {
        "excel": {
          "distinct_session_connector_used_count": 0
        },
        "outlook": {
          "distinct_session_connector_used_count": 0
        },
        "powerpoint": {
          "distinct_session_connector_used_count": 0
        },
        "word": {
          "distinct_session_connector_used_count": 0
        }
      },
      "read_call_count": 0,
      "unclassified_call_count": 0,
      "write_call_count": 0,
      "chat_cowork_unified_metrics": {
        "chat": {
          "distinct_conversation_connector_used_count": 0
        },
        "sessions": {
          "distinct_session_connector_used_count": 0
        }
      },
      "product": "product",
      "rbac_group_id": "rbac_group_id",
      "rbac_group_name": "rbac_group_name",
      "user_id": "user_id"
    }
  ],
  "next_page": "next_page"
}
```

## Organization › Analytics › Plugins

### Get Plugin Usage

**GET** `/v1/organizations/analytics/plugins`

Get per-plugin install + invocation usage for a given day, with pagination.

Returns plugin usage metrics for the organization across Claude Code,
Cowork, and Chat and Cowork unified (Cowork's features inside claude.ai
chat), sorted by plugin name. The `plugin_name` value `third-party` is an
aggregate bucket, not a plugin: it collects plugin activity, from any
surface, for which the reporting client did not provide a plugin name — so
an organization's own plugins can contribute both to their own named rows
and to this bucket.

The `plugin_name` value `anthropic-skills` is usually not a plugin that
members installed. It collects use of skills that the Claude desktop app
adds to some of the Cowork and Claude Code sessions it runs, such as
Anthropic's built-in skills and skills enabled on a member's account.
Skills used in chat or in cloud sessions almost never add to this row. So
it can fall even when skill use does not, for example when work moves to
chat or cloud sessions after Chat and Cowork unified is turned on.

Skill use recorded without any plugin is in no `/plugins` row.
`third-party` does not collect it, because that row is for plugins whose
name was not provided. Outside those desktop sessions, this can include
skills enabled on a member's account. Use `/skills` to track skill use.

Use `group_by[]` to break usage out per member, per RBAC group, or per
product surface, and `filter[]` to scope results; the parameter
descriptions list the supported dimensions. Requires an API key with the
`read:analytics` scope. `starting_date` / `ending_date` select
range-rollup mode like `/skills`.

#### Query parameters

- `date: optional string`

  UTC date in YYYY-MM-DD format. The day to get plugin usage for. Data is typically available with a 1-day lag (varies by query; the error for a too-recent date names the latest available day) and may be revised by a few percent over the following days. No earlier than 2026-01-01.

  format: date

- `ending_date: optional string`

  UTC date in YYYY-MM-DD format. End of the date range (exclusive); only valid with `starting_date`. Data is typically available with a 1-day lag (varies by query; the error for a too-recent date names the latest available day), so this can be at most today — which is also the default when omitted, resolved once when the first page is served and reused for the rest of the pagination sequence. At most 366 days after `starting_date`.

  format: date

- `"filter[]": optional array of string`

  Filters as `dimension:value`, e.g. `filter[]=rbac_group_id:{id}`. Repeat the param for OR within a dimension and across dimensions for AND. Supported dimensions on this endpoint: `plugin_name`, `product`, `rbac_group_id`, `user_id`. Value forms: `plugin_name` matches case-insensitively; `product` is `chat_cowork_unified`, `claude_code`, or `cowork` (the only surfaces with plugin attribution); `rbac_group_id` takes the tagged id (`rbac_group_...`, as emitted in responses and by the spend-limits API) or a bare group UUID, and matches users who held the group at any point during each covered UTC day (time-of-usage attribution); `user_id` takes a tagged user id (`user_...`), as emitted in responses. An unsupported dimension returns 400. At most 100 entries. `chat_cowork_unified` is accepted as a `product` value only where Chat and Cowork unified is available.

  maxItems: 100

- `"group_by[]": optional array of AnalyticsPluginGroupBy`

  Dimensions to break results out by (e.g. `group_by[]=user_id`). Supported on this endpoint: `product`, `rbac_group_id`, `user_id`. On this endpoint `product` takes the values `chat_cowork_unified`, `claude_code`, or `cowork` only (the surfaces with plugin attribution). Grouped rows carry the requested dimension values as additional fields and paginate like ungrouped responses via `next_page`; an unsupported dimension returns 400. `rbac_group_id` attributes a user to every group they held at any point during each covered UTC day, so grouped rows are not an exclusive partition and can sum above org-level totals. At most 100 entries.

  maxItems: 100

  - `"product"`

  - `"rbac_group_id"`

  - `"user_id"`

- `limit: optional number`

  Number of results per page (1-1000, default 100).

  minimum: 1, maximum: 1000

- `order: optional AnalyticsOrder`

  Sort direction: `asc` or `desc`. Defaults to `asc` for the endpoint's sort column and to `desc` when `order_by` names a metric (a top-N ranking). Applies to `order_by`, or to the endpoint's default sort field when `order_by` is omitted.

  - `"asc"`

  - `"desc"`

- `order_by: optional string`

  Sort field. Supported on this endpoint: `plugin_name`, `distinct_user_count`, `install_count`, `invocation_count`. An unsupported value returns 400. The default is `plugin_name`. Sending it, or `order` without `order_by`, returns 400 if the request also has `group_by[]` or a filter on `product`, `rbac_group_id`, or `user_id`.

- `page: optional string`

  Opaque cursor from a previous response's `next_page` field.

- `starting_date: optional string`

  UTC date in YYYY-MM-DD format. Start of a date range (inclusive). Enables rollup mode: one row per entity aggregated over the whole range — addable counters are summed across days, and a distinct count is never summed where summing could double-count (a field's range value is recomputed exactly over the window, approximate with typical error under 2%, null, or — for the creation-event counts, whose per-day values cannot overlap — a per-day sum that is itself exact; each field's own description says which). Use either `date` or `starting_date`, not both. Data is typically available with a 1-day lag (varies by query; the error for a too-recent date names the latest available day) and may be revised by a few percent over the following days. No earlier than 2026-01-01.

  format: date

#### Headers

- `"anthropic-version": optional string`

  The version of the Claude API you want to use.

  Read more about versioning and our version history [here](https://platform.claude.com/docs/en/api/versioning?sdk=http).

#### Returns

- `data: array of AnalyticsPluginActivity`

  - `claude_code_metrics: AnalyticsPluginClaudeCodeMetrics`

    Claude Code activity metrics for a single plugin on a given day.

    - `distinct_session_plugin_used_count: number or null`

      Number of distinct Claude Code sessions in which the plugin was invoked. Null on aggregated rows where a distinct count cannot be computed.

  - `cowork_metrics: AnalyticsPluginCoworkMetrics`

    Cowork activity metrics for a single plugin on a given day.

    - `distinct_session_plugin_used_count: number or null`

      Number of distinct Cowork sessions in which the plugin was invoked. Null on aggregated rows where a distinct count cannot be computed.

  - `distinct_user_count: number`

    Number of distinct users with recorded install or invocation activity for the plugin on the requested day (install-only users count), or, in date-range mode, over the requested window — recomputed as an exact distinct count over the window, never a sum of per-day values.

  - `install_count: number or null`

    Number of distinct users who installed the plugin on the requested day, or, in date-range mode, over the requested window — recomputed as an exact distinct count over the window, never a sum of per-day values.

  - `invocation_count: number`

    Number of plugin invocations on the requested day

  - `organization_plugin_id: string or null`

    ID of the organization's own plugin that matches this row, or null if there's no match or the ID is unknown. The Plugins API uses the same ID. Usage reported for this ID may include other plugins with the same name. A future API version will move this ID to `plugin_id`.

  - `plugin_id: string or null`

    Same as `qualified_plugin_name`. A future API version will return the plugin's ID here instead.

  - `plugin_name: string`

    Name of the plugin

  - `qualified_plugin_name: string or null`

    Plugin and marketplace name (e.g. `serena@claude-plugins-official`). Null if it isn't known.

  - `chat_cowork_unified_metrics: optional AnalyticsPluginChatCoworkUnifiedMetrics or null`

    Plugin use recorded while members had Chat and Cowork unified (Cowork's features inside claude.ai chat) turned on. A count is null in date-range mode where it cannot be computed. Omitted from the response where Chat and Cowork unified is not available.

    - `distinct_session_plugin_used_count: number or null`

      Same measure as `cowork_metrics.distinct_session_plugin_used_count`, for activity recorded while members had Chat and Cowork unified turned on. Null on aggregated rows where a distinct count cannot be computed.

  - `product: optional string or null`

    Product that produced this row's activity: one of `chat`, `claude_code`, `cowork`, `office_agent`, or `chat_cowork_unified` (Chat and Cowork unified). These are the canonical Cost & Usage product names; an `office_agent` row's per-surface breakdown is in its `office_metrics`. On `/plugins` only `cowork`, `claude_code` and `chat_cowork_unified` occur (the only surfaces with plugin attribution); on `/artifacts` only `chat`, `claude_code`, `cowork` and `chat_cowork_unified` occur (the surfaces that create artifacts); `/apps/chat/projects` does not support the product dimension (a `product` entry in `group_by[]` or `filter[]` there is rejected). Present only when the request grouped by `product`.

  - `rbac_group_id: optional string or null`

    Tagged RBAC group identifier (`rbac_group_...`), matching the spend-limits API spelling. Present only when the request grouped by `rbac_group_id`.

  - `rbac_group_name: optional string or null`

    Resolved RBAC group display name, alongside `rbac_group_id` when name resolution is available. Null if the group has been deleted or its name could not be resolved; `rbac_group_id` remains the stable key.

  - `user_id: optional string or null`

    Tagged user identifier (e.g. `user_...`). Present only when the request grouped by `user_id`.

- `next_page: string or null`

  Opaque cursor for the next page, or null if no more results

#### Example

```bash
curl https://api.anthropic.com/v1/organizations/analytics/plugins \
    -H 'anthropic-version: 2026-10-21' \
    -H "Authorization: Bearer $ANTHROPIC_API_KEY"
```

##### Response (200)

```json
{
  "data": [
    {
      "claude_code_metrics": {
        "distinct_session_plugin_used_count": 0
      },
      "cowork_metrics": {
        "distinct_session_plugin_used_count": 0
      },
      "distinct_user_count": 0,
      "install_count": 0,
      "invocation_count": 0,
      "organization_plugin_id": "organization_plugin_id",
      "plugin_id": "plugin_id",
      "plugin_name": "plugin_name",
      "qualified_plugin_name": "qualified_plugin_name",
      "chat_cowork_unified_metrics": {
        "distinct_session_plugin_used_count": 0
      },
      "product": "product",
      "rbac_group_id": "rbac_group_id",
      "rbac_group_name": "rbac_group_name",
      "user_id": "user_id"
    }
  ],
  "next_page": "next_page"
}
```

## Organization › Analytics › Skills

### Get Skill Usage

**GET** `/v1/organizations/analytics/skills`

Get per-skill usage for a given day, with cursor-based pagination.

Returns skill usage metrics for the organization, sorted by skill name.
Use `group_by[]` to break usage out per member, per RBAC group, or per
product surface, and `filter[]` to scope results; the parameter
descriptions list the supported dimensions. Available to organizations
on a Claude Enterprise plan. Requires an API key with the
`read:analytics` scope.

#### Query parameters

- `date: optional string`

  UTC date in YYYY-MM-DD format. The day to get skill usage for. Data is typically available with a 1-day lag (varies by query; the error for a too-recent date names the latest available day) and may be revised by a few percent over the following days. No earlier than 2026-01-01.

  format: date

- `ending_date: optional string`

  UTC date in YYYY-MM-DD format. End of the date range (exclusive); only valid with `starting_date`. Data is typically available with a 1-day lag (varies by query; the error for a too-recent date names the latest available day), so this can be at most today — which is also the default when omitted, resolved once when the first page is served and reused for the rest of the pagination sequence. At most 366 days after `starting_date`.

  format: date

- `"filter[]": optional array of string`

  Filters as `dimension:value`, e.g. `filter[]=rbac_group_id:{id}`. Repeat the param for OR within a dimension and across dimensions for AND. Supported dimensions on this endpoint: `product`, `rbac_group_id`, `share_status`, `skill_name`, `user_id`. Value forms: `product` is one of `chat_cowork_unified`, `chat`, `claude_code`, `cowork`, or `office_agent`; `rbac_group_id` takes the tagged id (`rbac_group_...`, as emitted in responses and by the spend-limits API) or a bare group UUID, and matches users who held the group at any point during each covered UTC day (time-of-usage attribution); `share_status` is one of `organization`, `private`, or `public`; `skill_name` matches case-insensitively; `user_id` takes a tagged user id (`user_...`), as emitted in responses. An unsupported dimension returns 400. At most 100 entries. `chat_cowork_unified` is accepted as a `product` value only where Chat and Cowork unified is available.

  maxItems: 100

- `"group_by[]": optional array of AnalyticsSkillGroupBy`

  Dimensions to break results out by (e.g. `group_by[]=user_id`). Supported on this endpoint: `product`, `rbac_group_id`, `user_id`. Grouped rows carry the requested dimension values as additional fields and paginate like ungrouped responses via `next_page`; an unsupported dimension returns 400. `rbac_group_id` attributes a user to every group they held at any point during each covered UTC day, so grouped rows are not an exclusive partition and can sum above org-level totals. At most 100 entries.

  maxItems: 100

  - `"product"`

  - `"rbac_group_id"`

  - `"user_id"`

- `limit: optional number`

  Number of results per page (1-1000, default 100).

  minimum: 1, maximum: 1000

- `order: optional AnalyticsOrder`

  Sort direction: `asc` or `desc`. Defaults to `asc` for the endpoint's sort column and to `desc` when `order_by` names a metric (a top-N ranking). Applies to `order_by`, or to the endpoint's default sort field when `order_by` is omitted.

  - `"asc"`

  - `"desc"`

- `order_by: optional string`

  Sort field. Supported on this endpoint: `skill_name`, `attributed_list_price`, `distinct_user_count`, `estimated_overage_spend`, `invocation_count`. An unsupported value returns 400. The default is `skill_name`. Sending it, or `order` without `order_by`, returns 400 if the request also has `group_by[]` or a filter on `product`, `rbac_group_id`, or `user_id`.

- `page: optional string`

  Opaque cursor from a previous response's `next_page` field.

- `starting_date: optional string`

  UTC date in YYYY-MM-DD format. Start of a date range (inclusive). Enables rollup mode: one row per entity aggregated over the whole range — addable counters are summed across days, and a distinct count is never summed where summing could double-count (a field's range value is recomputed exactly over the window, approximate with typical error under 2%, null, or — for the creation-event counts, whose per-day values cannot overlap — a per-day sum that is itself exact; each field's own description says which). Use either `date` or `starting_date`, not both. Data is typically available with a 1-day lag (varies by query; the error for a too-recent date names the latest available day) and may be revised by a few percent over the following days. No earlier than 2026-01-01.

  format: date

#### Headers

- `"anthropic-version": optional string`

  The version of the Claude API you want to use.

  Read more about versioning and our version history [here](https://platform.claude.com/docs/en/api/versioning?sdk=http).

#### Returns

- `data: array of AnalyticsSkillActivity`

  - `attributed_list_price: string or null`

    List-price (rate-card) value of the member requests attributed to this skill, as a decimal string in the minor unit of `currency` (cents for USD), from Claude Code, Cowork, and Office Agent request-level attribution — the value of requests that involved the skill, not the skill's incremental cost. Unlike `estimated_overage_spend` this reflects usage value regardless of how it was funded — seat-covered usage counts — but it is undiscounted and does not tie to billed spend or the organization's spend reporting. claude.ai chat usage carries no request-level attribution and contributes nothing: the field is null on `chat` product rows and on `office_agent` product cuts dated before 2026-06-18 (the Office Agent attribution data-start), and on ungrouped rows it covers the Claude Code + Cowork + Office Agent share only (null when no attributable usage exists). Also null under the same conditions as `estimated_overage_spend` (spend reporting not enabled for this organization, `office_agent` product cuts before the 2026-06-18 data-start). "0" means attributable usage existed but none was attributed to this skill. Addable across days: date-range rollup mode returns the window's sum. On `group_by[]` and `filter[]` shapes both amounts can total below the ungrouped value for the same skill over the same date or range: spend attributed to a member–skill pair with no counted usage on that day is excluded from those cuts.

  - `chat_metrics: AnalyticsSkillChatMetrics`

    Claude.ai activity metrics for a single skill on a given day.

    - `distinct_conversation_skill_used_count: number or null`

      Number of distinct conversations in which the skill was used. A skill counts as used only when it is explicitly activated — the model (or the user, via the skill's slash command) invokes it, reading its instructions into context as part of that activation. Skills that are merely installed or listed as available, or whose content reaches the context without an activation (preloaded, hook-injected, or read as a plain file), are not counted. Approximate (typical error <2%) in date-range mode. Null on aggregated rows where a distinct count cannot be computed.

  - `claude_code_metrics: AnalyticsSkillClaudeCodeMetrics`

    Claude Code activity metrics for a single skill on a given day.

    - `distinct_session_skill_used_count: number or null`

      Number of distinct Claude Code sessions in which the skill was used. A skill counts as used only when it is explicitly activated — the model (or the user, via the skill's slash command) invokes it, reading its instructions into context as part of that activation. Skills that are merely installed or listed as available, or whose content reaches the context without an activation (preloaded, hook-injected, or read as a plain file), are not counted. Approximate (typical error <2%) in date-range mode. Null on aggregated rows where a distinct count cannot be computed.

  - `cowork_metrics: AnalyticsSkillCoworkMetrics`

    Cowork activity metrics for a single skill on a given day.

    - `distinct_session_skill_used_count: number or null`

      Number of distinct Cowork sessions in which the skill was used. A skill counts as used only when it is explicitly activated — the model (or the user, via the skill's slash command) invokes it, reading its instructions into context as part of that activation. Skills that are merely installed or listed as available, or whose content reaches the context without an activation (preloaded, hook-injected, or read as a plain file), are not counted. Approximate (typical error <2%) in date-range mode. Null on aggregated rows where a distinct count cannot be computed.

  - `currency: string or null`

    Currency for this row's monetary fields (`estimated_overage_spend` and `attributed_list_price`), as an uppercase ISO-4217 code. Always "USD" when either amount is populated; null whenever both amounts are null.

  - `distinct_user_count: number`

    Number of distinct users who used the skill on the requested day, or, in date-range mode, over the requested window — recomputed as an exact distinct count over the window, never a sum of per-day values. A skill counts as used only when it is explicitly activated — the model (or the user, via the skill's slash command) invokes it, reading its instructions into context as part of that activation. Skills that are merely installed or listed as available, or whose content reaches the context without an activation (preloaded, hook-injected, or read as a plain file), are not counted.

  - `enable_count: number or null`

    Distinct accounts that enabled this skill on the requested day (claude.ai only — the skill analog of plugin `install_count`). The count is org-wide: null when enable reporting is not enabled for this organization, or when the request scopes to `user_id` / `rbac_group_id` / `product` via `group_by[]` or `filter[]` (an org-wide count would be misleading on per-cut rows). A distinct count, not an event count: summing across days double-counts members who enable the skill on more than one day, so it is also null in date-range rollup mode (`starting_date`/`ending_date`).

  - `estimated_overage_spend: string or null`

    Estimated overage spend attributed to this skill, as a decimal string in the minor unit of `currency` (cents for USD; "1250" is $12.50, fractional cents possible) — an allocation of each member's daily post-discount, pre-credit metered overage spend (the same cost basis as the organization's spend reporting and the Cost & Usage API, so per-skill figures are directly comparable; spend with no skill attribution — including any member-day without skill invocations — is not represented, so skill rows sum to at most those totals) across the skills the member used. Overage only: usage covered by included seat allowances bills nothing and allocates $0 here — see `attributed_list_price` for the funding-independent usage-value companion. Claude Code, Cowork, and Office Agent spend use request-level skill attribution; claude.ai chat spend is approximated proportionally to skill-invoking messages. An estimate, not a billing number — and the cost of the requests/messages that involved the skill, not the skill's incremental cost (the same request would still have cost something without the skill active). "0" means no overage spend was attributed; null when spend reporting is not enabled for this organization, on `office_agent` product cuts dated before 2026-06-18 (the Office Agent attribution data-start). Addable across days: date-range rollup mode (`starting_date`/`ending_date`) returns the window's sum. With `group_by[]=user_id` each row carries the user's own attributed spend. On `group_by[]` and `filter[]` shapes both amounts can total below the ungrouped value for the same skill over the same date or range: spend attributed to a member–skill pair with no counted usage on that day is excluded from those cuts.

  - `invocation_count: number or null`

    Total number of times this skill was invoked on the requested day (the skill analog of plugin `invocation_count`). Unlike `distinct_user_count` — which answers '\# of users' — this is the true '# of uses'. A skill counts as used only when it is explicitly activated — the model (or the user, via the skill's slash command) invokes it, reading its instructions into context as part of that activation. Skills that are merely installed or listed as available, or whose content reaches the context without an activation (preloaded, hook-injected, or read as a plain file), are not counted. Null when invocation reporting is not enabled for this organization. Sum across a date range for total uses in the window — date-range rollup mode (`starting_date`/`ending_date`) returns this sum directly.

  - `office_metrics: AnalyticsSkillOfficeMetrics`

    Office Agent activity metrics for a single skill on a given day, broken out by Office product.

    - `excel: AnalyticsSkillOfficeProductMetrics`

      Office Agent activity metrics for a single skill on a given day within one Office product.

      - `distinct_session_skill_used_count: number or null`

        Number of distinct Office Agent sessions in which the skill was used. A skill counts as used only when it is explicitly activated — the model (or the user, via the skill's slash command) invokes it, reading its instructions into context as part of that activation. Skills that are merely installed or listed as available, or whose content reaches the context without an activation (preloaded, hook-injected, or read as a plain file), are not counted. Approximate (typical error <2%) in date-range mode. Null on aggregated rows where a distinct count cannot be computed.

    - `outlook: AnalyticsSkillOfficeProductMetrics`

      Office Agent activity metrics for a single skill on a given day within one Office product.

    - `powerpoint: AnalyticsSkillOfficeProductMetrics`

      Office Agent activity metrics for a single skill on a given day within one Office product.

    - `word: AnalyticsSkillOfficeProductMetrics`

      Office Agent activity metrics for a single skill on a given day within one Office product.

  - `plugin_id: string or null`

    ID of the plugin that the skill came from, as the Plugins API returns it. Null if that isn't known, and for Anthropic's plugins.

  - `share_status: "organization" or "private" or "public" or null`

    Skill share status (claude.ai only): one of `private`, `organization`, or `public`. Null for skills used only in Claude Code or Office (no per-skill share-status concept) and when share-status reporting is not yet available for the organization. Filterable via `filter[]=share_status:{value}`.

    - `"organization"`

    - `"private"`

    - `"public"`

  - `skill_display_name: string or null`

    Human-readable display name for rows whose `skill_name` is an opaque skill id (user/organization skill types and plugin-delivered skills, whose user-defined names usage reports generally withhold). Organization-shared skills and skills delivered by the organization's own plugins (its plugin marketplaces and its library) resolve; plugin skill names are shown without their 'plugin:' prefix. The literal 'unknown' bucket row gets a fixed 'Unknown skill' label. For a member's own skill (private or personal-plugin) it is null, except when the skill's owner used it from Claude Code or Cowork in the requested period: then it shows the name that client reported at the time. Apart from that, the names of members' own skills are not disclosed to analytics-key holders. Also null for Anthropic-provided plugin skills (not resolved), for an organization skill or plugin whose name can no longer be found (for example, one since deleted), when `skill_name` is already a display name, or when display-name resolution is not enabled for this organization.

  - `skill_name: string`

    Name of the skill

  - `chat_cowork_unified_metrics: optional AnalyticsSkillChatCoworkUnifiedMetrics or null`

    Skill use recorded while members had Chat and Cowork unified (Cowork's features inside claude.ai chat) turned on, split into chat conversations and Cowork sessions. A count is null in date-range mode where it cannot be computed. Omitted from the response where Chat and Cowork unified is not available.

    - `chat: AnalyticsSkillChatCoworkUnifiedChatMetrics`

      A skill's use in chat conversations recorded while members had
      Chat and Cowork unified turned on.

      - `distinct_conversation_skill_used_count: number or null`

        Same measure as `chat_metrics.distinct_conversation_skill_used_count`, for activity recorded while members had Chat and Cowork unified turned on. Approximate (typical error <2%) in date-range mode. Null on aggregated rows where a distinct count cannot be computed.

    - `sessions: AnalyticsSkillChatCoworkUnifiedSessionsMetrics`

      A skill's use in Cowork sessions recorded while members had Chat
      and Cowork unified turned on.

      - `distinct_session_skill_used_count: number or null`

        Same measure as `cowork_metrics.distinct_session_skill_used_count`, for activity recorded while members had Chat and Cowork unified turned on. Approximate (typical error <2%) in date-range mode. Null on aggregated rows where a distinct count cannot be computed.

  - `product: optional string or null`

    Product that produced this row's activity: one of `chat`, `claude_code`, `cowork`, `office_agent`, or `chat_cowork_unified` (Chat and Cowork unified). These are the canonical Cost & Usage product names; an `office_agent` row's per-surface breakdown is in its `office_metrics`. On `/plugins` only `cowork`, `claude_code` and `chat_cowork_unified` occur (the only surfaces with plugin attribution); on `/artifacts` only `chat`, `claude_code`, `cowork` and `chat_cowork_unified` occur (the surfaces that create artifacts); `/apps/chat/projects` does not support the product dimension (a `product` entry in `group_by[]` or `filter[]` there is rejected). Present only when the request grouped by `product`.

  - `rbac_group_id: optional string or null`

    Tagged RBAC group identifier (`rbac_group_...`), matching the spend-limits API spelling. Present only when the request grouped by `rbac_group_id`.

  - `rbac_group_name: optional string or null`

    Resolved RBAC group display name, alongside `rbac_group_id` when name resolution is available. Null if the group has been deleted or its name could not be resolved; `rbac_group_id` remains the stable key.

  - `user_id: optional string or null`

    Tagged user identifier (e.g. `user_...`). Present only when the request grouped by `user_id`.

- `next_page: string or null`

  Opaque cursor for the next page, or null if no more results

#### Example

```bash
curl https://api.anthropic.com/v1/organizations/analytics/skills \
    -H 'anthropic-version: 2026-10-21' \
    -H "Authorization: Bearer $ANTHROPIC_API_KEY"
```

##### Response (200)

```json
{
  "data": [
    {
      "attributed_list_price": "attributed_list_price",
      "chat_metrics": {
        "distinct_conversation_skill_used_count": 0
      },
      "claude_code_metrics": {
        "distinct_session_skill_used_count": 0
      },
      "cowork_metrics": {
        "distinct_session_skill_used_count": 0
      },
      "currency": "currency",
      "distinct_user_count": 0,
      "enable_count": 0,
      "estimated_overage_spend": "estimated_overage_spend",
      "invocation_count": 0,
      "office_metrics": {
        "excel": {
          "distinct_session_skill_used_count": 0
        },
        "outlook": {
          "distinct_session_skill_used_count": 0
        },
        "powerpoint": {
          "distinct_session_skill_used_count": 0
        },
        "word": {
          "distinct_session_skill_used_count": 0
        }
      },
      "plugin_id": "plugin_id",
      "share_status": "organization",
      "skill_display_name": "skill_display_name",
      "skill_name": "skill_name",
      "chat_cowork_unified_metrics": {
        "chat": {
          "distinct_conversation_skill_used_count": 0
        },
        "sessions": {
          "distinct_session_skill_used_count": 0
        }
      },
      "product": "product",
      "rbac_group_id": "rbac_group_id",
      "rbac_group_name": "rbac_group_name",
      "user_id": "user_id"
    }
  ],
  "next_page": "next_page"
}
```

## Organization › Analytics › Artifacts

### Get Artifact Activity

**GET** `/v1/organizations/analytics/artifacts`

Get artifact-creation activity for a given day, broken out by MIME type.

Returns the full (`artifact_type`, `is_shared`) cube for the organization;
`next_page` is null except for grouped queries, which paginate. The cube
can be broken out per product, per member, or per RBAC group via
`group_by[]`, and scoped via `filter[]`. Requires an API key with the
`read:analytics` scope.

#### Query parameters

- `date: string`

  UTC date in YYYY-MM-DD format. The day to get artifact activity for. Data is typically available with a 1-day lag (varies by query; the error for a too-recent date names the latest available day) and may be revised by a few percent over the following days. No earlier than 2026-01-01.

  format: date

- `"filter[]": optional array of string`

  Filters as `dimension:value`, e.g. `filter[]=rbac_group_id:{id}`. Repeat the param for OR within a dimension and across dimensions for AND. Supported dimensions on this endpoint: `artifact_type`, `is_shared`, `product`, `rbac_group_id`, `user_id`. Value forms: `artifact_type` is a canonical artifact MIME type (e.g. `text/markdown`) or `other`; `is_shared` is `true` or `false`; `product` is `chat_cowork_unified`, `chat`, `claude_code`, or `cowork` (the surfaces that create artifacts); `rbac_group_id` takes the tagged id (`rbac_group_...`, as emitted in responses and by the spend-limits API) or a bare group UUID, and matches users who held the group at any point during each covered UTC day (time-of-usage attribution); `user_id` takes a tagged user id (`user_...`), as emitted in responses. An unsupported dimension returns 400. At most 100 entries. `chat_cowork_unified` is accepted as a `product` value only where Chat and Cowork unified is available.

  maxItems: 100

- `"group_by[]": optional array of AnalyticsArtifactGroupBy`

  Dimensions to break results out by: `product`, `user_id` and/or `rbac_group_id`. The ungrouped artifact-type cube is finite and returned in full; grouped queries multiply the cube and paginate via `next_page`. `product` takes the values `chat_cowork_unified`, `chat`, `claude_code`, or `cowork` (the surfaces that create artifacts). `rbac_group_id` attributes a user to every group they held at any point during the requested UTC day, so grouped rows are not an exclusive partition. At most 100 entries.

  maxItems: 100

  - `"product"`

  - `"rbac_group_id"`

  - `"user_id"`

- `limit: optional number`

  Maximum rows to return (1-1000, default 100). The ungrouped artifact-type cube is finite and returned in full; `limit` is the page size only when `group_by[]` multiplies the cube.

  minimum: 1, maximum: 1000

- `page: optional string`

  Opaque cursor from a previous response's `next_page` field. Only valid with `group_by[]` — the ungrouped cube is never paginated.

#### Headers

- `"anthropic-version": optional string`

  The version of the Claude API you want to use.

  Read more about versioning and our version history [here](https://platform.claude.com/docs/en/api/versioning?sdk=http).

#### Returns

- `data: array of AnalyticsArtifactActivity`

  - `artifact_type: string`

    Canonical artifact MIME type (e.g. `text/markdown`, `application/vnd.ant.react`, `image/svg+xml`), or `other`. Claude Code and Cowork artifacts report as `text/html`.

  - `artifacts_created_count: number`

    Number of artifacts created in this bucket on the requested day

  - `distinct_user_count: number`

    Number of distinct users who created artifacts in this bucket on the requested day

  - `is_shared: boolean`

    Whether the artifacts in this bucket have ever been shared (a Claude Code / Cowork artifact is shared once anyone beyond its creator may open it: named members, the whole organization, or anyone with the link).

  - `published_artifacts_created_count: number`

    Number of those artifacts that have been published (for Claude Code / Cowork artifacts: open to anyone with the link); never exceeds `artifacts_created_count`

  - `product: optional string or null`

    Product that produced this row's activity: one of `chat`, `claude_code`, `cowork`, `office_agent`, or `chat_cowork_unified` (Chat and Cowork unified). These are the canonical Cost & Usage product names; an `office_agent` row's per-surface breakdown is in its `office_metrics`. On `/plugins` only `cowork`, `claude_code` and `chat_cowork_unified` occur (the only surfaces with plugin attribution); on `/artifacts` only `chat`, `claude_code`, `cowork` and `chat_cowork_unified` occur (the surfaces that create artifacts); `/apps/chat/projects` does not support the product dimension (a `product` entry in `group_by[]` or `filter[]` there is rejected). Present only when the request grouped by `product`.

  - `rbac_group_id: optional string or null`

    Tagged RBAC group identifier (`rbac_group_...`), matching the spend-limits API spelling. Present only when the request grouped by `rbac_group_id`.

  - `rbac_group_name: optional string or null`

    Resolved RBAC group display name, alongside `rbac_group_id` when name resolution is available. Null if the group has been deleted or its name could not be resolved; `rbac_group_id` remains the stable key.

  - `user_id: optional string or null`

    Tagged user identifier (e.g. `user_...`). Present only when the request grouped by `user_id`.

- `next_page: string or null`

  Cursor for the next page of a grouped query; always null for the ungrouped artifact-type cube, which is returned in full.

#### Example

```bash
curl -G https://api.anthropic.com/v1/organizations/analytics/artifacts \
    -H 'anthropic-version: 2026-10-21' \
    -H "Authorization: Bearer $ANTHROPIC_API_KEY" \
    -d 'date=2026-09-01'
```

##### Response (200)

```json
{
  "data": [
    {
      "artifact_type": "artifact_type",
      "artifacts_created_count": 0,
      "distinct_user_count": 0,
      "is_shared": true,
      "published_artifacts_created_count": 0,
      "product": "product",
      "rbac_group_id": "rbac_group_id",
      "rbac_group_name": "rbac_group_name",
      "user_id": "user_id"
    }
  ],
  "next_page": "next_page"
}
```

## Organization › Spend Limits › Effective

### List Effective Spend Limits

**GET** `/v1/organizations/spend_limits/effective`

List each member's effective spend limit and period-to-date spend.

Returns one row per (member, period) the member resolves a spend limit
for, with the `source` scope the spend limit was inherited from.
Paginates by member, so a member's periods never split across pages.
Supported for Claude Enterprise organizations only, not for Claude Console
organizations.

#### Query parameters

- `limit: optional number`

  Maximum number of members per page. A member's period rows never split across pages, so a page may carry more rows than this. Defaults to `20`.

  default: 20, minimum: 1, maximum: 1000

- `page: optional string`

  Opaque cursor from a previous response's `next_page` field.

- `"period[]": optional array of SpendLimitPeriod`

  Restrict the report to these limit periods. Omit to return one row per period each member resolves a spend limit for.

  maxItems: 3

  - `"daily"`

  - `"monthly"`

  - `"weekly"`

- `"user_ids[]": optional array of string`

  Restrict the report to these members, by tagged user ID (`user_...`). At most 100 entries.

  maxItems: 100

#### Headers

- `"anthropic-version": optional string`

  The version of the Claude API you want to use.

  Read more about versioning and our version history [here](https://platform.claude.com/docs/en/api/versioning?sdk=http).

#### Returns

- `data: array of SpendSummary`

  - `actor: SpendLimitUserActor or SpendLimitScopedAPIKeyActor`

    - `SpendLimitUserActor object`

      A user within the organization. `name` and `email_address` are
      null when the underlying account is unavailable or has been deleted;
      `deleted` is true only for deleted accounts.

      - `type: "user_actor"`

        Actor type. Always `user_actor`.

        default: user_actor

      - `deleted: boolean`

        True only when the underlying account has been deleted.

        default: false

      - `email_address: string or null`

        The user's email address. Null when the account is unavailable or has been deleted.

      - `name: string or null`

        The user's current display name. Null when the account is unavailable, has been deleted, or has no name set.

      - `user_id: string`

        Tagged ID of the user.

    - `SpendLimitScopedAPIKeyActor object`

      A scoped Admin API key acting on behalf of the organization.

      - `type: "scoped_api_key_actor"`

        default: scoped_api_key_actor

      - `scoped_api_key_id: string`

  - `amount: string or null`

    Effective limit amount as a non-negative integer decimal string in the minor unit of `currency` (cents for USD). `null` means no limit applies for this row's `period` — each period resolves independently, so another period may still cap this member.

  - `auto_raise: SpendLimitAutoRaise or null`

    The `auto_raise` of the limit that `spend_limit_id` identifies: `null` unless `source` is the member's own per-user limit (type `user`) and that limit has an automatic raise.

    - `expires_at: string`

      RFC 3339 datetime at which the raise expires: the start of the limit's next period. The limit keeps the raised amount until Anthropic reverts it some time later, so this can be in the past.

      format: date-time

    - `reverts_to: SpendLimitAutoRaiseRevertsTo`

      What the revert does: restore the member's earlier per-user amount, or remove this limit so an inherited one applies again.

      - `SpendLimitAutoRaiseRevertsToAmount object`

        The member had a per-user limit before the raise. The revert restores
        this amount.

        - `type: "amount"`

          Always `amount` for this variant.

          default: amount

        - `amount: string`

          The per-user limit the member had before the raise, as a non-negative integer decimal string in the minor unit of the limit's `currency`.

      - `SpendLimitAutoRaiseRevertsToInherited object`

        The member had no per-user limit for this period before the raise. The
        revert removes this limit, and any inherited limit applies again.

        - `type: "inherited"`

          Always `inherited` for this variant.

          default: inherited

    - `spend_limit_increase_request_id: string`

      Tagged ID (`slir_...`) of the spend-limit increase request whose automatic approval set this limit.

  - `currency: string`

    ISO 4217 code of the organization's billing currency; the unit for `amount` and `period_to_date_spend`.

  - `period: SpendLimitPeriod`

    Period this row's effective limit and spend are reported for.

    - `"daily"`

    - `"monthly"`

    - `"weekly"`

  - `period_to_date_spend: string`

    The member's spend so far in the current period, as a non-negative decimal string in the minor unit of `currency` (cents for USD). May carry fractional minor units up to three decimal places (e.g. `"12050.5"`) — metered usage is not rounded to whole cents. Reads as `"0"` when the spend reading is temporarily unavailable.

  - `scope: SpendLimitUserScope or SpendLimitSeatTierScope or SpendLimitRBACGroupScope or 4 more`

    - `SpendLimitUserScope object`

      Scope selecting a single member of the organization.

      - `type: "user"`

        Scope type. Always `user` for this scope.

        default: user

      - `user_id: string`

        Tagged ID of the member the spend limit applies to.

    - `SpendLimitSeatTierScope object`

      - `type: "seat_tier"`

        default: seat_tier

      - `seat_tier: string`

    - `SpendLimitRBACGroupScope object`

      - `type: "rbac_group"`

        default: rbac_group

      - `rbac_group_id: string`

    - `SpendLimitOrganizationServiceScope object`

      - `type: "organization_service"`

        default: organization_service

      - `service: string`

    - `SpendLimitOrganizationScope object`

      - `type: "organization"`

        default: organization

    - `SpendLimitWorkspaceScope object`

      Scope selecting one workspace of a Claude Console organization.

      - `type: "workspace"`

        Scope type. Always `workspace` for this scope.

        default: workspace

      - `workspace_id: string`

        Tagged ID of the workspace the spend limit applies to.

    - `SpendLimitUsageTierScope object`

      Scope of the monthly spend cap Anthropic sets for a Claude Console
      organization from its usage tier, or a higher cap Anthropic granted the
      organization. Read-only; its `created_at` and `updated_at` are the
      organization's creation time, so `amount` can change while `updated_at` stays
      the same.

      - `type: "usage_tier"`

        Scope type. Always `usage_tier` for this scope.

        default: usage_tier

  - `source: SpendLimitUserScope or SpendLimitSeatTierScope or SpendLimitRBACGroupScope or 4 more`

    - `SpendLimitUserScope object`

      Scope selecting a single member of the organization.

    - `SpendLimitSeatTierScope object`

    - `SpendLimitRBACGroupScope object`

    - `SpendLimitOrganizationServiceScope object`

    - `SpendLimitOrganizationScope object`

    - `SpendLimitWorkspaceScope object`

      Scope selecting one workspace of a Claude Console organization.

    - `SpendLimitUsageTierScope object`

      Scope of the monthly spend cap Anthropic sets for a Claude Console
      organization from its usage tier, or a higher cap Anthropic granted the
      organization. Read-only; its `created_at` and `updated_at` are the
      organization's creation time, so `amount` can change while `updated_at` stays
      the same.

  - `spend_limit_id: string`

- `next_page: string or null`

#### Errors

Any method can also return the general [HTTP errors](https://platform.claude.com/docs/en/api/errors?sdk=http).

Each code below is the value of `error.details.error_code` in the response body.

- `organization_type_not_supported` (HTTP status 400)

  The endpoint does not support the organization's type. Each endpoint's description says which organization types it supports.

#### Example

```bash
curl https://api.anthropic.com/v1/organizations/spend_limits/effective \
    -H 'anthropic-version: 2026-10-21' \
    -H "Authorization: Bearer $ANTHROPIC_API_KEY"
```

##### Response (200)

```json
{
  "data": [
    {
      "actor": {
        "deleted": true,
        "email_address": "email_address",
        "name": "name",
        "type": "user_actor",
        "user_id": "user_01WxYzAbCdEfGhJkMnPqRsTu"
      },
      "amount": "50000",
      "auto_raise": {
        "expires_at": "2019-12-27T18:11:19.117Z",
        "reverts_to": {
          "amount": "50000",
          "type": "amount"
        },
        "spend_limit_increase_request_id": "spend_limit_increase_request_id"
      },
      "currency": "USD",
      "period": "daily",
      "period_to_date_spend": "12050.5",
      "scope": {
        "type": "user",
        "user_id": "user_01WxYzAbCdEfGhJkMnPqRsTu"
      },
      "source": {
        "type": "user",
        "user_id": "user_01WxYzAbCdEfGhJkMnPqRsTu"
      },
      "spend_limit_id": "spend_limit_id"
    }
  ],
  "next_page": "next_page"
}
```

## Organization › Spend Limits › Increase Requests

### List Spend Limit Increase Requests

**GET** `/v1/organizations/spend_limit_increase_requests`

List spend limit increase requests, most recent first.

Pending requests include a live `spend_summary` for the requester.
Requests whose requester is no longer a member are excluded.

#### Query parameters

- `"actor_ids[]": optional array of string`

  Filter by requester, as `user_...` tagged IDs.

- `limit: optional number`

  default: 20, minimum: 1, maximum: 1000

- `page: optional string`

  Opaque cursor from a previous response's `next_page`.

- `"status[]": optional array of SpendLimitIncreaseRequestStatus`

  Filter by status. Omit to return all.

  - `"approved"`

  - `"denied"`

  - `"pending"`

#### Headers

- `"anthropic-version": optional string`

  The version of the Claude API you want to use.

  Read more about versioning and our version history [here](https://platform.claude.com/docs/en/api/versioning?sdk=http).

#### Returns

- `data: array of SpendLimitIncreaseRequest`

  - `type: "spend_limit_increase_request"`

    default: spend_limit_increase_request

  - `id: string`

  - `actor: SpendLimitIncreaseRequestActor`

    Who submitted the increase request.

    - `SpendLimitUserActor object`

      A user within the organization. `name` and `email_address` are
      null when the underlying account is unavailable or has been deleted;
      `deleted` is true only for deleted accounts.

      - `type: "user_actor"`

        Actor type. Always `user_actor`.

        default: user_actor

      - `deleted: boolean`

        True only when the underlying account has been deleted.

        default: false

      - `email_address: string or null`

        The user's email address. Null when the account is unavailable or has been deleted.

      - `name: string or null`

        The user's current display name. Null when the account is unavailable, has been deleted, or has no name set.

      - `user_id: string`

        Tagged ID of the user.

    - `SpendLimitScopedAPIKeyActor object`

      A scoped Admin API key acting on behalf of the organization.

      - `type: "scoped_api_key_actor"`

        default: scoped_api_key_actor

      - `scoped_api_key_id: string`

  - `created_at: string`

    format: date-time

  - `period: SpendLimitPeriod`

    - `"daily"`

    - `"monthly"`

    - `"weekly"`

  - `resolution: SpendLimitIncreaseRequestResolution or null`

    How the request was resolved, or `null` while it is pending.

    - `SpendLimitIncreaseRequestDecisionResolution object`

      The request was resolved in some way other than automatic approval: an
      approve or deny call to this API, an admin's action in claude.ai, or an
      action by Anthropic.

      - `type: "decision"`

        Always `decision` for this variant.

        default: decision

    - `SpendLimitIncreaseRequestAutoApprovalResolution object`

      The request was approved automatically under the organization's
      auto-approval setting. The member's per-user limit for the request's
      `period` was raised by a fixed amount for the rest of that period. While
      the raise is in place, that limit's `auto_raise` field says when it
      expires.

      - `type: "auto_approval"`

        Always `auto_approval` for this variant.

        default: auto_approval

      - `amount: string`

        The per-user limit the approval set, as a non-negative integer decimal string in the minor unit of `currency`.

      - `currency: string`

        ISO 4217 code of the currency of `amount` and `increase_amount`.

      - `increase_amount: string`

        What the approval added to the limit that stopped the member, as a non-negative integer decimal string in the minor unit of `currency`.

  - `resolved_at: string or null`

    format: date-time

  - `resolved_by: SpendLimitIncreaseRequestResolvedBy or null`

    Who approved or denied the increase request.

    - `SpendLimitUserActor object`

      A user within the organization. `name` and `email_address` are
      null when the underlying account is unavailable or has been deleted;
      `deleted` is true only for deleted accounts.

    - `SpendLimitScopedAPIKeyActor object`

      A scoped Admin API key acting on behalf of the organization.

  - `spend_summary: SpendSummary or null`

    Per-member effective-limit report row (`GET /spend_limits/effective`).

    - `actor: SpendLimitUserActor or SpendLimitScopedAPIKeyActor`

      - `SpendLimitUserActor object`

        A user within the organization. `name` and `email_address` are
        null when the underlying account is unavailable or has been deleted;
        `deleted` is true only for deleted accounts.

      - `SpendLimitScopedAPIKeyActor object`

        A scoped Admin API key acting on behalf of the organization.

    - `amount: string or null`

      Effective limit amount as a non-negative integer decimal string in the minor unit of `currency` (cents for USD). `null` means no limit applies for this row's `period` — each period resolves independently, so another period may still cap this member.

    - `auto_raise: SpendLimitAutoRaise or null`

      The `auto_raise` of the limit that `spend_limit_id` identifies: `null` unless `source` is the member's own per-user limit (type `user`) and that limit has an automatic raise.

      - `expires_at: string`

        RFC 3339 datetime at which the raise expires: the start of the limit's next period. The limit keeps the raised amount until Anthropic reverts it some time later, so this can be in the past.

        format: date-time

      - `reverts_to: SpendLimitAutoRaiseRevertsTo`

        What the revert does: restore the member's earlier per-user amount, or remove this limit so an inherited one applies again.

        - `SpendLimitAutoRaiseRevertsToAmount object`

          The member had a per-user limit before the raise. The revert restores
          this amount.

          - `type: "amount"`

            Always `amount` for this variant.

            default: amount

          - `amount: string`

            The per-user limit the member had before the raise, as a non-negative integer decimal string in the minor unit of the limit's `currency`.

        - `SpendLimitAutoRaiseRevertsToInherited object`

          The member had no per-user limit for this period before the raise. The
          revert removes this limit, and any inherited limit applies again.

          - `type: "inherited"`

            Always `inherited` for this variant.

            default: inherited

      - `spend_limit_increase_request_id: string`

        Tagged ID (`slir_...`) of the spend-limit increase request whose automatic approval set this limit.

    - `currency: string`

      ISO 4217 code of the organization's billing currency; the unit for `amount` and `period_to_date_spend`.

    - `period: SpendLimitPeriod`

      Period this row's effective limit and spend are reported for.

    - `period_to_date_spend: string`

      The member's spend so far in the current period, as a non-negative decimal string in the minor unit of `currency` (cents for USD). May carry fractional minor units up to three decimal places (e.g. `"12050.5"`) — metered usage is not rounded to whole cents. Reads as `"0"` when the spend reading is temporarily unavailable.

    - `scope: SpendLimitUserScope or SpendLimitSeatTierScope or SpendLimitRBACGroupScope or 4 more`

      - `SpendLimitUserScope object`

        Scope selecting a single member of the organization.

        - `type: "user"`

          Scope type. Always `user` for this scope.

          default: user

        - `user_id: string`

          Tagged ID of the member the spend limit applies to.

      - `SpendLimitSeatTierScope object`

        - `type: "seat_tier"`

          default: seat_tier

        - `seat_tier: string`

      - `SpendLimitRBACGroupScope object`

        - `type: "rbac_group"`

          default: rbac_group

        - `rbac_group_id: string`

      - `SpendLimitOrganizationServiceScope object`

        - `type: "organization_service"`

          default: organization_service

        - `service: string`

      - `SpendLimitOrganizationScope object`

        - `type: "organization"`

          default: organization

      - `SpendLimitWorkspaceScope object`

        Scope selecting one workspace of a Claude Console organization.

        - `type: "workspace"`

          Scope type. Always `workspace` for this scope.

          default: workspace

        - `workspace_id: string`

          Tagged ID of the workspace the spend limit applies to.

      - `SpendLimitUsageTierScope object`

        Scope of the monthly spend cap Anthropic sets for a Claude Console
        organization from its usage tier, or a higher cap Anthropic granted the
        organization. Read-only; its `created_at` and `updated_at` are the
        organization's creation time, so `amount` can change while `updated_at` stays
        the same.

        - `type: "usage_tier"`

          Scope type. Always `usage_tier` for this scope.

          default: usage_tier

    - `source: SpendLimitUserScope or SpendLimitSeatTierScope or SpendLimitRBACGroupScope or 4 more`

      - `SpendLimitUserScope object`

        Scope selecting a single member of the organization.

      - `SpendLimitSeatTierScope object`

      - `SpendLimitRBACGroupScope object`

      - `SpendLimitOrganizationServiceScope object`

      - `SpendLimitOrganizationScope object`

      - `SpendLimitWorkspaceScope object`

        Scope selecting one workspace of a Claude Console organization.

      - `SpendLimitUsageTierScope object`

        Scope of the monthly spend cap Anthropic sets for a Claude Console
        organization from its usage tier, or a higher cap Anthropic granted the
        organization. Read-only; its `created_at` and `updated_at` are the
        organization's creation time, so `amount` can change while `updated_at` stays
        the same.

    - `spend_limit_id: string`

  - `status: SpendLimitIncreaseRequestStatus`

    - `"approved"`

    - `"denied"`

    - `"pending"`

- `next_page: string or null`

#### Example

```bash
curl https://api.anthropic.com/v1/organizations/spend_limit_increase_requests \
    -H 'anthropic-version: 2026-10-21' \
    -H "Authorization: Bearer $ANTHROPIC_API_KEY"
```

##### Response (200)

```json
{
  "data": [
    {
      "id": "id",
      "actor": {
        "deleted": true,
        "email_address": "email_address",
        "name": "name",
        "type": "user_actor",
        "user_id": "user_01WxYzAbCdEfGhJkMnPqRsTu"
      },
      "created_at": "2019-12-27T18:11:19.117Z",
      "period": "daily",
      "resolution": {
        "type": "decision"
      },
      "resolved_at": "2019-12-27T18:11:19.117Z",
      "resolved_by": {
        "deleted": true,
        "email_address": "email_address",
        "name": "name",
        "type": "user_actor",
        "user_id": "user_01WxYzAbCdEfGhJkMnPqRsTu"
      },
      "spend_summary": {
        "actor": {
          "deleted": true,
          "email_address": "email_address",
          "name": "name",
          "type": "user_actor",
          "user_id": "user_01WxYzAbCdEfGhJkMnPqRsTu"
        },
        "amount": "50000",
        "auto_raise": {
          "expires_at": "2019-12-27T18:11:19.117Z",
          "reverts_to": {
            "amount": "50000",
            "type": "amount"
          },
          "spend_limit_increase_request_id": "spend_limit_increase_request_id"
        },
        "currency": "USD",
        "period": "daily",
        "period_to_date_spend": "12050.5",
        "scope": {
          "type": "user",
          "user_id": "user_01WxYzAbCdEfGhJkMnPqRsTu"
        },
        "source": {
          "type": "user",
          "user_id": "user_01WxYzAbCdEfGhJkMnPqRsTu"
        },
        "spend_limit_id": "spend_limit_id"
      },
      "status": "approved",
      "type": "spend_limit_increase_request"
    }
  ],
  "next_page": "next_page"
}
```

### Get Spend Limit Increase Request

**GET** `/v1/organizations/spend_limit_increase_requests/{spend_limit_increase_request_id}`

Retrieve a spend limit increase request.

While `pending`, the response includes a live `spend_summary` for the
requester at the request's period.

#### Path parameters

- `spend_limit_increase_request_id: string`

  ID of the spend limit increase request.

#### Headers

- `"anthropic-version": optional string`

  The version of the Claude API you want to use.

  Read more about versioning and our version history [here](https://platform.claude.com/docs/en/api/versioning?sdk=http).

#### Returns

- `SpendLimitIncreaseRequest object`

  - `type: "spend_limit_increase_request"`

    default: spend_limit_increase_request

  - `id: string`

  - `actor: SpendLimitIncreaseRequestActor`

    Who submitted the increase request.

    - `SpendLimitUserActor object`

      A user within the organization. `name` and `email_address` are
      null when the underlying account is unavailable or has been deleted;
      `deleted` is true only for deleted accounts.

      - `type: "user_actor"`

        Actor type. Always `user_actor`.

        default: user_actor

      - `deleted: boolean`

        True only when the underlying account has been deleted.

        default: false

      - `email_address: string or null`

        The user's email address. Null when the account is unavailable or has been deleted.

      - `name: string or null`

        The user's current display name. Null when the account is unavailable, has been deleted, or has no name set.

      - `user_id: string`

        Tagged ID of the user.

    - `SpendLimitScopedAPIKeyActor object`

      A scoped Admin API key acting on behalf of the organization.

      - `type: "scoped_api_key_actor"`

        default: scoped_api_key_actor

      - `scoped_api_key_id: string`

  - `created_at: string`

    format: date-time

  - `period: SpendLimitPeriod`

    - `"daily"`

    - `"monthly"`

    - `"weekly"`

  - `resolution: SpendLimitIncreaseRequestResolution or null`

    How the request was resolved, or `null` while it is pending.

    - `SpendLimitIncreaseRequestDecisionResolution object`

      The request was resolved in some way other than automatic approval: an
      approve or deny call to this API, an admin's action in claude.ai, or an
      action by Anthropic.

      - `type: "decision"`

        Always `decision` for this variant.

        default: decision

    - `SpendLimitIncreaseRequestAutoApprovalResolution object`

      The request was approved automatically under the organization's
      auto-approval setting. The member's per-user limit for the request's
      `period` was raised by a fixed amount for the rest of that period. While
      the raise is in place, that limit's `auto_raise` field says when it
      expires.

      - `type: "auto_approval"`

        Always `auto_approval` for this variant.

        default: auto_approval

      - `amount: string`

        The per-user limit the approval set, as a non-negative integer decimal string in the minor unit of `currency`.

      - `currency: string`

        ISO 4217 code of the currency of `amount` and `increase_amount`.

      - `increase_amount: string`

        What the approval added to the limit that stopped the member, as a non-negative integer decimal string in the minor unit of `currency`.

  - `resolved_at: string or null`

    format: date-time

  - `resolved_by: SpendLimitIncreaseRequestResolvedBy or null`

    Who approved or denied the increase request.

    - `SpendLimitUserActor object`

      A user within the organization. `name` and `email_address` are
      null when the underlying account is unavailable or has been deleted;
      `deleted` is true only for deleted accounts.

    - `SpendLimitScopedAPIKeyActor object`

      A scoped Admin API key acting on behalf of the organization.

  - `spend_summary: SpendSummary or null`

    Per-member effective-limit report row (`GET /spend_limits/effective`).

    - `actor: SpendLimitUserActor or SpendLimitScopedAPIKeyActor`

      - `SpendLimitUserActor object`

        A user within the organization. `name` and `email_address` are
        null when the underlying account is unavailable or has been deleted;
        `deleted` is true only for deleted accounts.

      - `SpendLimitScopedAPIKeyActor object`

        A scoped Admin API key acting on behalf of the organization.

    - `amount: string or null`

      Effective limit amount as a non-negative integer decimal string in the minor unit of `currency` (cents for USD). `null` means no limit applies for this row's `period` — each period resolves independently, so another period may still cap this member.

    - `auto_raise: SpendLimitAutoRaise or null`

      The `auto_raise` of the limit that `spend_limit_id` identifies: `null` unless `source` is the member's own per-user limit (type `user`) and that limit has an automatic raise.

      - `expires_at: string`

        RFC 3339 datetime at which the raise expires: the start of the limit's next period. The limit keeps the raised amount until Anthropic reverts it some time later, so this can be in the past.

        format: date-time

      - `reverts_to: SpendLimitAutoRaiseRevertsTo`

        What the revert does: restore the member's earlier per-user amount, or remove this limit so an inherited one applies again.

        - `SpendLimitAutoRaiseRevertsToAmount object`

          The member had a per-user limit before the raise. The revert restores
          this amount.

          - `type: "amount"`

            Always `amount` for this variant.

            default: amount

          - `amount: string`

            The per-user limit the member had before the raise, as a non-negative integer decimal string in the minor unit of the limit's `currency`.

        - `SpendLimitAutoRaiseRevertsToInherited object`

          The member had no per-user limit for this period before the raise. The
          revert removes this limit, and any inherited limit applies again.

          - `type: "inherited"`

            Always `inherited` for this variant.

            default: inherited

      - `spend_limit_increase_request_id: string`

        Tagged ID (`slir_...`) of the spend-limit increase request whose automatic approval set this limit.

    - `currency: string`

      ISO 4217 code of the organization's billing currency; the unit for `amount` and `period_to_date_spend`.

    - `period: SpendLimitPeriod`

      Period this row's effective limit and spend are reported for.

    - `period_to_date_spend: string`

      The member's spend so far in the current period, as a non-negative decimal string in the minor unit of `currency` (cents for USD). May carry fractional minor units up to three decimal places (e.g. `"12050.5"`) — metered usage is not rounded to whole cents. Reads as `"0"` when the spend reading is temporarily unavailable.

    - `scope: SpendLimitUserScope or SpendLimitSeatTierScope or SpendLimitRBACGroupScope or 4 more`

      - `SpendLimitUserScope object`

        Scope selecting a single member of the organization.

        - `type: "user"`

          Scope type. Always `user` for this scope.

          default: user

        - `user_id: string`

          Tagged ID of the member the spend limit applies to.

      - `SpendLimitSeatTierScope object`

        - `type: "seat_tier"`

          default: seat_tier

        - `seat_tier: string`

      - `SpendLimitRBACGroupScope object`

        - `type: "rbac_group"`

          default: rbac_group

        - `rbac_group_id: string`

      - `SpendLimitOrganizationServiceScope object`

        - `type: "organization_service"`

          default: organization_service

        - `service: string`

      - `SpendLimitOrganizationScope object`

        - `type: "organization"`

          default: organization

      - `SpendLimitWorkspaceScope object`

        Scope selecting one workspace of a Claude Console organization.

        - `type: "workspace"`

          Scope type. Always `workspace` for this scope.

          default: workspace

        - `workspace_id: string`

          Tagged ID of the workspace the spend limit applies to.

      - `SpendLimitUsageTierScope object`

        Scope of the monthly spend cap Anthropic sets for a Claude Console
        organization from its usage tier, or a higher cap Anthropic granted the
        organization. Read-only; its `created_at` and `updated_at` are the
        organization's creation time, so `amount` can change while `updated_at` stays
        the same.

        - `type: "usage_tier"`

          Scope type. Always `usage_tier` for this scope.

          default: usage_tier

    - `source: SpendLimitUserScope or SpendLimitSeatTierScope or SpendLimitRBACGroupScope or 4 more`

      - `SpendLimitUserScope object`

        Scope selecting a single member of the organization.

      - `SpendLimitSeatTierScope object`

      - `SpendLimitRBACGroupScope object`

      - `SpendLimitOrganizationServiceScope object`

      - `SpendLimitOrganizationScope object`

      - `SpendLimitWorkspaceScope object`

        Scope selecting one workspace of a Claude Console organization.

      - `SpendLimitUsageTierScope object`

        Scope of the monthly spend cap Anthropic sets for a Claude Console
        organization from its usage tier, or a higher cap Anthropic granted the
        organization. Read-only; its `created_at` and `updated_at` are the
        organization's creation time, so `amount` can change while `updated_at` stays
        the same.

    - `spend_limit_id: string`

  - `status: SpendLimitIncreaseRequestStatus`

    - `"approved"`

    - `"denied"`

    - `"pending"`

#### Example

```bash
curl https://api.anthropic.com/v1/organizations/spend_limit_increase_requests/$SPEND_LIMIT_INCREASE_REQUEST_ID \
    -H 'anthropic-version: 2026-10-21' \
    -H "Authorization: Bearer $ANTHROPIC_API_KEY"
```

##### Response (200)

```json
{
  "id": "id",
  "actor": {
    "deleted": true,
    "email_address": "email_address",
    "name": "name",
    "type": "user_actor",
    "user_id": "user_01WxYzAbCdEfGhJkMnPqRsTu"
  },
  "created_at": "2019-12-27T18:11:19.117Z",
  "period": "daily",
  "resolution": {
    "type": "decision"
  },
  "resolved_at": "2019-12-27T18:11:19.117Z",
  "resolved_by": {
    "deleted": true,
    "email_address": "email_address",
    "name": "name",
    "type": "user_actor",
    "user_id": "user_01WxYzAbCdEfGhJkMnPqRsTu"
  },
  "spend_summary": {
    "actor": {
      "deleted": true,
      "email_address": "email_address",
      "name": "name",
      "type": "user_actor",
      "user_id": "user_01WxYzAbCdEfGhJkMnPqRsTu"
    },
    "amount": "50000",
    "auto_raise": {
      "expires_at": "2019-12-27T18:11:19.117Z",
      "reverts_to": {
        "amount": "50000",
        "type": "amount"
      },
      "spend_limit_increase_request_id": "spend_limit_increase_request_id"
    },
    "currency": "USD",
    "period": "daily",
    "period_to_date_spend": "12050.5",
    "scope": {
      "type": "user",
      "user_id": "user_01WxYzAbCdEfGhJkMnPqRsTu"
    },
    "source": {
      "type": "user",
      "user_id": "user_01WxYzAbCdEfGhJkMnPqRsTu"
    },
    "spend_limit_id": "spend_limit_id"
  },
  "status": "approved",
  "type": "spend_limit_increase_request"
}
```

### Approve Spend Limit Increase Request

**POST** `/v1/organizations/spend_limit_increase_requests/{spend_limit_increase_request_id}/approve`

Approve a pending spend limit increase request.

Writes a per-user spend limit at `amount` for the requester and
transitions the request to `approved`. `period` defaults to the period
the member was blocked on. Anthropic emails the requester unless
`suppress_notification` is set.

#### Path parameters

- `spend_limit_increase_request_id: string`

  ID of the spend limit increase request.

#### Headers

- `"anthropic-version": optional string`

  The version of the Claude API you want to use.

  Read more about versioning and our version history [here](https://platform.claude.com/docs/en/api/versioning?sdk=http).

#### Body parameters

- `amount: string`

  New per-user spend limit as a non-negative integer decimal string (minor units).

- `period: optional SpendLimitPeriod or null`

  - `"daily"`

  - `"monthly"`

  - `"weekly"`

- `suppress_notification: optional boolean`

#### Returns

- `type: "spend_limit_increase_request"`

  default: spend_limit_increase_request

- `id: string`

- `actor: SpendLimitIncreaseRequestActor`

  Who submitted the increase request.

  - `SpendLimitUserActor object`

    A user within the organization. `name` and `email_address` are
    null when the underlying account is unavailable or has been deleted;
    `deleted` is true only for deleted accounts.

    - `type: "user_actor"`

      Actor type. Always `user_actor`.

      default: user_actor

    - `deleted: boolean`

      True only when the underlying account has been deleted.

      default: false

    - `email_address: string or null`

      The user's email address. Null when the account is unavailable or has been deleted.

    - `name: string or null`

      The user's current display name. Null when the account is unavailable, has been deleted, or has no name set.

    - `user_id: string`

      Tagged ID of the user.

  - `SpendLimitScopedAPIKeyActor object`

    A scoped Admin API key acting on behalf of the organization.

    - `type: "scoped_api_key_actor"`

      default: scoped_api_key_actor

    - `scoped_api_key_id: string`

- `created_at: string`

  format: date-time

- `period: SpendLimitPeriod`

  - `"daily"`

  - `"monthly"`

  - `"weekly"`

- `resolution: SpendLimitIncreaseRequestResolution or null`

  How the request was resolved, or `null` while it is pending.

  - `SpendLimitIncreaseRequestDecisionResolution object`

    The request was resolved in some way other than automatic approval: an
    approve or deny call to this API, an admin's action in claude.ai, or an
    action by Anthropic.

    - `type: "decision"`

      Always `decision` for this variant.

      default: decision

  - `SpendLimitIncreaseRequestAutoApprovalResolution object`

    The request was approved automatically under the organization's
    auto-approval setting. The member's per-user limit for the request's
    `period` was raised by a fixed amount for the rest of that period. While
    the raise is in place, that limit's `auto_raise` field says when it
    expires.

    - `type: "auto_approval"`

      Always `auto_approval` for this variant.

      default: auto_approval

    - `amount: string`

      The per-user limit the approval set, as a non-negative integer decimal string in the minor unit of `currency`.

    - `currency: string`

      ISO 4217 code of the currency of `amount` and `increase_amount`.

    - `increase_amount: string`

      What the approval added to the limit that stopped the member, as a non-negative integer decimal string in the minor unit of `currency`.

- `resolved_at: string or null`

  format: date-time

- `resolved_by: SpendLimitIncreaseRequestResolvedBy or null`

  Who approved or denied the increase request.

  - `SpendLimitUserActor object`

    A user within the organization. `name` and `email_address` are
    null when the underlying account is unavailable or has been deleted;
    `deleted` is true only for deleted accounts.

  - `SpendLimitScopedAPIKeyActor object`

    A scoped Admin API key acting on behalf of the organization.

- `spend_limit: SpendLimit or null`

  A configured spend limit: a cap on metered spend for one scope and period.

  - `type: "spend_limit"`

    Object type. Always `spend_limit`.

    default: spend_limit

  - `id: string`

    Unique tagged ID of the spend limit (`spl_...`).

  - `amount: string or null`

    Limit amount as a non-negative integer decimal string in the minor unit of `currency` (cents for USD): "50000" is $500.00. `null` means no numeric cap is configured at this scope — see the effective report for whether a limit applies.

  - `auto_raise: SpendLimitAutoRaise or null`

    Read-only. The automatic raise on this limit, or `null` if it has none. Only a Claude Enterprise member's per-user limit can have one. The raise is set when the member's spend-limit increase request is approved automatically, and Anthropic reverts the limit some time after the raise's `expires_at`. Setting the limit to a different amount before the revert, through this API or in claude.ai, ends the raise for good: this field becomes `null` and the limit is not reverted, even if a later write sets the raised amount again. Setting the same amount leaves the raise in place, and the limit still reverts. A later period's automatic approval can start a new raise on the same limit.

    - `expires_at: string`

      RFC 3339 datetime at which the raise expires: the start of the limit's next period. The limit keeps the raised amount until Anthropic reverts it some time later, so this can be in the past.

      format: date-time

    - `reverts_to: SpendLimitAutoRaiseRevertsTo`

      What the revert does: restore the member's earlier per-user amount, or remove this limit so an inherited one applies again.

      - `SpendLimitAutoRaiseRevertsToAmount object`

        The member had a per-user limit before the raise. The revert restores
        this amount.

        - `type: "amount"`

          Always `amount` for this variant.

          default: amount

        - `amount: string`

          The per-user limit the member had before the raise, as a non-negative integer decimal string in the minor unit of the limit's `currency`.

      - `SpendLimitAutoRaiseRevertsToInherited object`

        The member had no per-user limit for this period before the raise. The
        revert removes this limit, and any inherited limit applies again.

        - `type: "inherited"`

          Always `inherited` for this variant.

          default: inherited

    - `spend_limit_increase_request_id: string`

      Tagged ID (`slir_...`) of the spend-limit increase request whose automatic approval set this limit.

  - `created_at: string`

    RFC 3339 datetime at which the spend limit was created.

    format: date-time

  - `currency: string`

    ISO 4217 code of the organization's billing currency; the unit for `amount`.

  - `is_enabled: boolean`

    Read-only. `false` when extra usage is switched off for this organization (`organization` limit); `amount` is kept and applies again when it's switched back on. Always `true` for other limits.

  - `period: SpendLimitPeriod`

    Length of the window the limit resets over. `amount` caps spend within each period.

  - `scope: SpendLimitUserScope or SpendLimitSeatTierScope or SpendLimitRBACGroupScope or 4 more`

    What the limit applies to. A tagged union on `type`; each variant carries the identifier for its scope.

    - `SpendLimitUserScope object`

      Scope selecting a single member of the organization.

      - `type: "user"`

        Scope type. Always `user` for this scope.

        default: user

      - `user_id: string`

        Tagged ID of the member the spend limit applies to.

    - `SpendLimitSeatTierScope object`

      - `type: "seat_tier"`

        default: seat_tier

      - `seat_tier: string`

    - `SpendLimitRBACGroupScope object`

      - `type: "rbac_group"`

        default: rbac_group

      - `rbac_group_id: string`

    - `SpendLimitOrganizationServiceScope object`

      - `type: "organization_service"`

        default: organization_service

      - `service: string`

    - `SpendLimitOrganizationScope object`

      - `type: "organization"`

        default: organization

    - `SpendLimitWorkspaceScope object`

      Scope selecting one workspace of a Claude Console organization.

      - `type: "workspace"`

        Scope type. Always `workspace` for this scope.

        default: workspace

      - `workspace_id: string`

        Tagged ID of the workspace the spend limit applies to.

    - `SpendLimitUsageTierScope object`

      Scope of the monthly spend cap Anthropic sets for a Claude Console
      organization from its usage tier, or a higher cap Anthropic granted the
      organization. Read-only; its `created_at` and `updated_at` are the
      organization's creation time, so `amount` can change while `updated_at` stays
      the same.

      - `type: "usage_tier"`

        Scope type. Always `usage_tier` for this scope.

        default: usage_tier

  - `updated_at: string`

    RFC 3339 datetime at which the spend limit was last modified.

    format: date-time

- `spend_summary: SpendSummary or null`

  Per-member effective-limit report row (`GET /spend_limits/effective`).

  - `actor: SpendLimitUserActor or SpendLimitScopedAPIKeyActor`

    - `SpendLimitUserActor object`

      A user within the organization. `name` and `email_address` are
      null when the underlying account is unavailable or has been deleted;
      `deleted` is true only for deleted accounts.

    - `SpendLimitScopedAPIKeyActor object`

      A scoped Admin API key acting on behalf of the organization.

  - `amount: string or null`

    Effective limit amount as a non-negative integer decimal string in the minor unit of `currency` (cents for USD). `null` means no limit applies for this row's `period` — each period resolves independently, so another period may still cap this member.

  - `auto_raise: SpendLimitAutoRaise or null`

    The `auto_raise` of the limit that `spend_limit_id` identifies: `null` unless `source` is the member's own per-user limit (type `user`) and that limit has an automatic raise.

  - `currency: string`

    ISO 4217 code of the organization's billing currency; the unit for `amount` and `period_to_date_spend`.

  - `period: SpendLimitPeriod`

    Period this row's effective limit and spend are reported for.

  - `period_to_date_spend: string`

    The member's spend so far in the current period, as a non-negative decimal string in the minor unit of `currency` (cents for USD). May carry fractional minor units up to three decimal places (e.g. `"12050.5"`) — metered usage is not rounded to whole cents. Reads as `"0"` when the spend reading is temporarily unavailable.

  - `scope: SpendLimitUserScope or SpendLimitSeatTierScope or SpendLimitRBACGroupScope or 4 more`

    - `SpendLimitUserScope object`

      Scope selecting a single member of the organization.

    - `SpendLimitSeatTierScope object`

    - `SpendLimitRBACGroupScope object`

    - `SpendLimitOrganizationServiceScope object`

    - `SpendLimitOrganizationScope object`

    - `SpendLimitWorkspaceScope object`

      Scope selecting one workspace of a Claude Console organization.

    - `SpendLimitUsageTierScope object`

      Scope of the monthly spend cap Anthropic sets for a Claude Console
      organization from its usage tier, or a higher cap Anthropic granted the
      organization. Read-only; its `created_at` and `updated_at` are the
      organization's creation time, so `amount` can change while `updated_at` stays
      the same.

  - `source: SpendLimitUserScope or SpendLimitSeatTierScope or SpendLimitRBACGroupScope or 4 more`

    - `SpendLimitUserScope object`

      Scope selecting a single member of the organization.

    - `SpendLimitSeatTierScope object`

    - `SpendLimitRBACGroupScope object`

    - `SpendLimitOrganizationServiceScope object`

    - `SpendLimitOrganizationScope object`

    - `SpendLimitWorkspaceScope object`

      Scope selecting one workspace of a Claude Console organization.

    - `SpendLimitUsageTierScope object`

      Scope of the monthly spend cap Anthropic sets for a Claude Console
      organization from its usage tier, or a higher cap Anthropic granted the
      organization. Read-only; its `created_at` and `updated_at` are the
      organization's creation time, so `amount` can change while `updated_at` stays
      the same.

  - `spend_limit_id: string`

- `status: SpendLimitIncreaseRequestStatus`

  - `"approved"`

  - `"denied"`

  - `"pending"`

#### Errors

Any method can also return the general [HTTP errors](https://platform.claude.com/docs/en/api/errors?sdk=http).

Each code below is the value of `error.details.error_code` in the response body.

- `sandbox_egress_restricted` (HTTP status 403)

  The request came from a Claude sandbox with restricted network access, which is not allowed to make this request. Send it from outside the sandbox, or from a sandbox with unrestricted network access.

#### Example

```bash
curl https://api.anthropic.com/v1/organizations/spend_limit_increase_requests/$SPEND_LIMIT_INCREASE_REQUEST_ID/approve \
    -H 'Content-Type: application/json' \
    -H 'anthropic-version: 2026-10-21' \
    -H "Authorization: Bearer $ANTHROPIC_API_KEY" \
    -d '{
          "amount": "50000",
          "period": "monthly"
        }'
```

##### Response (200)

```json
{
  "id": "id",
  "actor": {
    "deleted": true,
    "email_address": "email_address",
    "name": "name",
    "type": "user_actor",
    "user_id": "user_01WxYzAbCdEfGhJkMnPqRsTu"
  },
  "created_at": "2019-12-27T18:11:19.117Z",
  "period": "daily",
  "resolution": {
    "type": "decision"
  },
  "resolved_at": "2019-12-27T18:11:19.117Z",
  "resolved_by": {
    "deleted": true,
    "email_address": "email_address",
    "name": "name",
    "type": "user_actor",
    "user_id": "user_01WxYzAbCdEfGhJkMnPqRsTu"
  },
  "spend_limit": {
    "id": "id",
    "amount": "50000",
    "auto_raise": {
      "expires_at": "2019-12-27T18:11:19.117Z",
      "reverts_to": {
        "amount": "50000",
        "type": "amount"
      },
      "spend_limit_increase_request_id": "spend_limit_increase_request_id"
    },
    "created_at": "2019-12-27T18:11:19.117Z",
    "currency": "USD",
    "is_enabled": true,
    "period": "daily",
    "scope": {
      "type": "user",
      "user_id": "user_01WxYzAbCdEfGhJkMnPqRsTu"
    },
    "type": "spend_limit",
    "updated_at": "2019-12-27T18:11:19.117Z"
  },
  "spend_summary": {
    "actor": {
      "deleted": true,
      "email_address": "email_address",
      "name": "name",
      "type": "user_actor",
      "user_id": "user_01WxYzAbCdEfGhJkMnPqRsTu"
    },
    "amount": "50000",
    "auto_raise": {
      "expires_at": "2019-12-27T18:11:19.117Z",
      "reverts_to": {
        "amount": "50000",
        "type": "amount"
      },
      "spend_limit_increase_request_id": "spend_limit_increase_request_id"
    },
    "currency": "USD",
    "period": "daily",
    "period_to_date_spend": "12050.5",
    "scope": {
      "type": "user",
      "user_id": "user_01WxYzAbCdEfGhJkMnPqRsTu"
    },
    "source": {
      "type": "user",
      "user_id": "user_01WxYzAbCdEfGhJkMnPqRsTu"
    },
    "spend_limit_id": "spend_limit_id"
  },
  "status": "approved",
  "type": "spend_limit_increase_request"
}
```

### Deny Spend Limit Increase Request

**POST** `/v1/organizations/spend_limit_increase_requests/{spend_limit_increase_request_id}/deny`

Deny a pending spend limit increase request.

Idempotent on `denied`; denying an already-`approved` request returns
400. Anthropic emails the requester unless `suppress_notification` is set.

#### Path parameters

- `spend_limit_increase_request_id: string`

  ID of the spend limit increase request.

#### Headers

- `"anthropic-version": optional string`

  The version of the Claude API you want to use.

  Read more about versioning and our version history [here](https://platform.claude.com/docs/en/api/versioning?sdk=http).

#### Body parameters

- `suppress_notification: optional boolean`

#### Returns

- `SpendLimitIncreaseRequest object`

  - `type: "spend_limit_increase_request"`

    default: spend_limit_increase_request

  - `id: string`

  - `actor: SpendLimitIncreaseRequestActor`

    Who submitted the increase request.

    - `SpendLimitUserActor object`

      A user within the organization. `name` and `email_address` are
      null when the underlying account is unavailable or has been deleted;
      `deleted` is true only for deleted accounts.

      - `type: "user_actor"`

        Actor type. Always `user_actor`.

        default: user_actor

      - `deleted: boolean`

        True only when the underlying account has been deleted.

        default: false

      - `email_address: string or null`

        The user's email address. Null when the account is unavailable or has been deleted.

      - `name: string or null`

        The user's current display name. Null when the account is unavailable, has been deleted, or has no name set.

      - `user_id: string`

        Tagged ID of the user.

    - `SpendLimitScopedAPIKeyActor object`

      A scoped Admin API key acting on behalf of the organization.

      - `type: "scoped_api_key_actor"`

        default: scoped_api_key_actor

      - `scoped_api_key_id: string`

  - `created_at: string`

    format: date-time

  - `period: SpendLimitPeriod`

    - `"daily"`

    - `"monthly"`

    - `"weekly"`

  - `resolution: SpendLimitIncreaseRequestResolution or null`

    How the request was resolved, or `null` while it is pending.

    - `SpendLimitIncreaseRequestDecisionResolution object`

      The request was resolved in some way other than automatic approval: an
      approve or deny call to this API, an admin's action in claude.ai, or an
      action by Anthropic.

      - `type: "decision"`

        Always `decision` for this variant.

        default: decision

    - `SpendLimitIncreaseRequestAutoApprovalResolution object`

      The request was approved automatically under the organization's
      auto-approval setting. The member's per-user limit for the request's
      `period` was raised by a fixed amount for the rest of that period. While
      the raise is in place, that limit's `auto_raise` field says when it
      expires.

      - `type: "auto_approval"`

        Always `auto_approval` for this variant.

        default: auto_approval

      - `amount: string`

        The per-user limit the approval set, as a non-negative integer decimal string in the minor unit of `currency`.

      - `currency: string`

        ISO 4217 code of the currency of `amount` and `increase_amount`.

      - `increase_amount: string`

        What the approval added to the limit that stopped the member, as a non-negative integer decimal string in the minor unit of `currency`.

  - `resolved_at: string or null`

    format: date-time

  - `resolved_by: SpendLimitIncreaseRequestResolvedBy or null`

    Who approved or denied the increase request.

    - `SpendLimitUserActor object`

      A user within the organization. `name` and `email_address` are
      null when the underlying account is unavailable or has been deleted;
      `deleted` is true only for deleted accounts.

    - `SpendLimitScopedAPIKeyActor object`

      A scoped Admin API key acting on behalf of the organization.

  - `spend_summary: SpendSummary or null`

    Per-member effective-limit report row (`GET /spend_limits/effective`).

    - `actor: SpendLimitUserActor or SpendLimitScopedAPIKeyActor`

      - `SpendLimitUserActor object`

        A user within the organization. `name` and `email_address` are
        null when the underlying account is unavailable or has been deleted;
        `deleted` is true only for deleted accounts.

      - `SpendLimitScopedAPIKeyActor object`

        A scoped Admin API key acting on behalf of the organization.

    - `amount: string or null`

      Effective limit amount as a non-negative integer decimal string in the minor unit of `currency` (cents for USD). `null` means no limit applies for this row's `period` — each period resolves independently, so another period may still cap this member.

    - `auto_raise: SpendLimitAutoRaise or null`

      The `auto_raise` of the limit that `spend_limit_id` identifies: `null` unless `source` is the member's own per-user limit (type `user`) and that limit has an automatic raise.

      - `expires_at: string`

        RFC 3339 datetime at which the raise expires: the start of the limit's next period. The limit keeps the raised amount until Anthropic reverts it some time later, so this can be in the past.

        format: date-time

      - `reverts_to: SpendLimitAutoRaiseRevertsTo`

        What the revert does: restore the member's earlier per-user amount, or remove this limit so an inherited one applies again.

        - `SpendLimitAutoRaiseRevertsToAmount object`

          The member had a per-user limit before the raise. The revert restores
          this amount.

          - `type: "amount"`

            Always `amount` for this variant.

            default: amount

          - `amount: string`

            The per-user limit the member had before the raise, as a non-negative integer decimal string in the minor unit of the limit's `currency`.

        - `SpendLimitAutoRaiseRevertsToInherited object`

          The member had no per-user limit for this period before the raise. The
          revert removes this limit, and any inherited limit applies again.

          - `type: "inherited"`

            Always `inherited` for this variant.

            default: inherited

      - `spend_limit_increase_request_id: string`

        Tagged ID (`slir_...`) of the spend-limit increase request whose automatic approval set this limit.

    - `currency: string`

      ISO 4217 code of the organization's billing currency; the unit for `amount` and `period_to_date_spend`.

    - `period: SpendLimitPeriod`

      Period this row's effective limit and spend are reported for.

    - `period_to_date_spend: string`

      The member's spend so far in the current period, as a non-negative decimal string in the minor unit of `currency` (cents for USD). May carry fractional minor units up to three decimal places (e.g. `"12050.5"`) — metered usage is not rounded to whole cents. Reads as `"0"` when the spend reading is temporarily unavailable.

    - `scope: SpendLimitUserScope or SpendLimitSeatTierScope or SpendLimitRBACGroupScope or 4 more`

      - `SpendLimitUserScope object`

        Scope selecting a single member of the organization.

        - `type: "user"`

          Scope type. Always `user` for this scope.

          default: user

        - `user_id: string`

          Tagged ID of the member the spend limit applies to.

      - `SpendLimitSeatTierScope object`

        - `type: "seat_tier"`

          default: seat_tier

        - `seat_tier: string`

      - `SpendLimitRBACGroupScope object`

        - `type: "rbac_group"`

          default: rbac_group

        - `rbac_group_id: string`

      - `SpendLimitOrganizationServiceScope object`

        - `type: "organization_service"`

          default: organization_service

        - `service: string`

      - `SpendLimitOrganizationScope object`

        - `type: "organization"`

          default: organization

      - `SpendLimitWorkspaceScope object`

        Scope selecting one workspace of a Claude Console organization.

        - `type: "workspace"`

          Scope type. Always `workspace` for this scope.

          default: workspace

        - `workspace_id: string`

          Tagged ID of the workspace the spend limit applies to.

      - `SpendLimitUsageTierScope object`

        Scope of the monthly spend cap Anthropic sets for a Claude Console
        organization from its usage tier, or a higher cap Anthropic granted the
        organization. Read-only; its `created_at` and `updated_at` are the
        organization's creation time, so `amount` can change while `updated_at` stays
        the same.

        - `type: "usage_tier"`

          Scope type. Always `usage_tier` for this scope.

          default: usage_tier

    - `source: SpendLimitUserScope or SpendLimitSeatTierScope or SpendLimitRBACGroupScope or 4 more`

      - `SpendLimitUserScope object`

        Scope selecting a single member of the organization.

      - `SpendLimitSeatTierScope object`

      - `SpendLimitRBACGroupScope object`

      - `SpendLimitOrganizationServiceScope object`

      - `SpendLimitOrganizationScope object`

      - `SpendLimitWorkspaceScope object`

        Scope selecting one workspace of a Claude Console organization.

      - `SpendLimitUsageTierScope object`

        Scope of the monthly spend cap Anthropic sets for a Claude Console
        organization from its usage tier, or a higher cap Anthropic granted the
        organization. Read-only; its `created_at` and `updated_at` are the
        organization's creation time, so `amount` can change while `updated_at` stays
        the same.

    - `spend_limit_id: string`

  - `status: SpendLimitIncreaseRequestStatus`

    - `"approved"`

    - `"denied"`

    - `"pending"`

#### Errors

Any method can also return the general [HTTP errors](https://platform.claude.com/docs/en/api/errors?sdk=http).

Each code below is the value of `error.details.error_code` in the response body.

- `sandbox_egress_restricted` (HTTP status 403)

  The request came from a Claude sandbox with restricted network access, which is not allowed to make this request. Send it from outside the sandbox, or from a sandbox with unrestricted network access.

#### Example

```bash
curl https://api.anthropic.com/v1/organizations/spend_limit_increase_requests/$SPEND_LIMIT_INCREASE_REQUEST_ID/deny \
    -H 'Content-Type: application/json' \
    -H 'anthropic-version: 2026-10-21' \
    -H "Authorization: Bearer $ANTHROPIC_API_KEY" \
    -d '{}'
```

##### Response (200)

```json
{
  "id": "id",
  "actor": {
    "deleted": true,
    "email_address": "email_address",
    "name": "name",
    "type": "user_actor",
    "user_id": "user_01WxYzAbCdEfGhJkMnPqRsTu"
  },
  "created_at": "2019-12-27T18:11:19.117Z",
  "period": "daily",
  "resolution": {
    "type": "decision"
  },
  "resolved_at": "2019-12-27T18:11:19.117Z",
  "resolved_by": {
    "deleted": true,
    "email_address": "email_address",
    "name": "name",
    "type": "user_actor",
    "user_id": "user_01WxYzAbCdEfGhJkMnPqRsTu"
  },
  "spend_summary": {
    "actor": {
      "deleted": true,
      "email_address": "email_address",
      "name": "name",
      "type": "user_actor",
      "user_id": "user_01WxYzAbCdEfGhJkMnPqRsTu"
    },
    "amount": "50000",
    "auto_raise": {
      "expires_at": "2019-12-27T18:11:19.117Z",
      "reverts_to": {
        "amount": "50000",
        "type": "amount"
      },
      "spend_limit_increase_request_id": "spend_limit_increase_request_id"
    },
    "currency": "USD",
    "period": "daily",
    "period_to_date_spend": "12050.5",
    "scope": {
      "type": "user",
      "user_id": "user_01WxYzAbCdEfGhJkMnPqRsTu"
    },
    "source": {
      "type": "user",
      "user_id": "user_01WxYzAbCdEfGhJkMnPqRsTu"
    },
    "spend_limit_id": "spend_limit_id"
  },
  "status": "approved",
  "type": "spend_limit_increase_request"
}
```

## Organization › RBAC Groups

### Create RBAC Group

**POST** `/v1/organizations/rbac_groups`

Create an RBAC Group in the Claude Enterprise tenant. Groups created via the API have source type `"direct"`.

The RBAC Groups API is available to Claude Enterprise organizations only.

#### Headers

- `"anthropic-version": optional string`

  The version of the Claude API you want to use.

  Read more about versioning and our version history [here](https://platform.claude.com/docs/en/api/versioning?sdk=http).

#### Body parameters

- `name: string`

  Name of the RBAC Group. Not uniqueness-enforced.

  minLength: 1, maxLength: 255

#### Returns

- `RBACGroup object`

  - `type: "rbac_group"`

    Object type.

    For RBAC Groups, this is always `"rbac_group"`.

    default: rbac_group

  - `id: string`

    ID of the RBAC Group.

  - `created_at: string`

    RFC 3339 timestamp of when the RBAC Group was created.

    format: date-time

  - `name: string`

    Name of the RBAC Group. Not uniqueness-enforced.

  - `role_ids: array of string or null`

    RBAC Role IDs attached to this RBAC Group. Role attachment is managed in the admin settings and is read-only on this API. `null` means role data was temporarily unavailable — retry to distinguish from an empty list.

  - `source_type: "direct" or "scim"`

    How the RBAC Group was created: `"direct"` for groups created directly (for example, in the organization's admin settings), `"scim"` for groups provisioned by the identity provider.

    - `"direct"`

    - `"scim"`

  - `updated_at: string`

    RFC 3339 timestamp of when the RBAC Group was last updated.

    format: date-time

#### Errors

Any method can also return the general [HTTP errors](https://platform.claude.com/docs/en/api/errors?sdk=http).

Each code below is the value of `error.details.error_code` in the response body.

- `sandbox_egress_restricted` (HTTP status 403)

  The request came from a Claude sandbox with restricted network access, which is not allowed to make this request. Send it from outside the sandbox, or from a sandbox with unrestricted network access.

#### Example

```bash
curl https://api.anthropic.com/v1/organizations/rbac_groups \
    -H 'Content-Type: application/json' \
    -H 'anthropic-version: 2026-10-21' \
    -H "Authorization: Bearer $ANTHROPIC_API_KEY" \
    -d '{
          "name": "Engineering"
        }'
```

##### Response (200)

```json
{
  "id": "rbac_group_012rppKaSVsmTo6NqRDXQXNF",
  "created_at": "2024-10-30T23:58:27.427722Z",
  "name": "Engineering",
  "role_ids": [
    "rbac_role_016J8xVtKpDq3Wy9ZmN2hR4s"
  ],
  "source_type": "direct",
  "type": "rbac_group",
  "updated_at": "2024-10-30T23:58:27.427722Z"
}
```

### List RBAC Groups

**GET** `/v1/organizations/rbac_groups`

List RBAC Groups in the Claude Enterprise tenant.

The RBAC Groups API is available to Claude Enterprise organizations only.

#### Query parameters

- `limit: optional number`

  Number of items to return per page.

  Defaults to `20`. Ranges from `1` to `1000`.

  default: 20, minimum: 1, maximum: 1000

- `page: optional string`

  Optionally set to the `next_page` token from the previous response.

#### Headers

- `"anthropic-version": optional string`

  The version of the Claude API you want to use.

  Read more about versioning and our version history [here](https://platform.claude.com/docs/en/api/versioning?sdk=http).

#### Returns

- `data: array of RBACGroup`

  - `type: "rbac_group"`

    Object type.

    For RBAC Groups, this is always `"rbac_group"`.

    default: rbac_group

  - `id: string`

    ID of the RBAC Group.

  - `created_at: string`

    RFC 3339 timestamp of when the RBAC Group was created.

    format: date-time

  - `name: string`

    Name of the RBAC Group. Not uniqueness-enforced.

  - `role_ids: array of string or null`

    RBAC Role IDs attached to this RBAC Group. Role attachment is managed in the admin settings and is read-only on this API. `null` means role data was temporarily unavailable — retry to distinguish from an empty list.

  - `source_type: "direct" or "scim"`

    How the RBAC Group was created: `"direct"` for groups created directly (for example, in the organization's admin settings), `"scim"` for groups provisioned by the identity provider.

    - `"direct"`

    - `"scim"`

  - `updated_at: string`

    RFC 3339 timestamp of when the RBAC Group was last updated.

    format: date-time

- `has_more: boolean`

  Indicates if there are more results in the requested page direction.

- `next_page: string or null`

  Token to provide in as `page` in the subsequent request to retrieve the next page of data.

#### Example

```bash
curl https://api.anthropic.com/v1/organizations/rbac_groups \
    -H 'anthropic-version: 2026-10-21' \
    -H "Authorization: Bearer $ANTHROPIC_API_KEY"
```

##### Response (200)

```json
{
  "data": [
    {
      "id": "rbac_group_012rppKaSVsmTo6NqRDXQXNF",
      "created_at": "2024-10-30T23:58:27.427722Z",
      "name": "Engineering",
      "role_ids": [
        "rbac_role_016J8xVtKpDq3Wy9ZmN2hR4s"
      ],
      "source_type": "direct",
      "type": "rbac_group",
      "updated_at": "2024-10-30T23:58:27.427722Z"
    }
  ],
  "has_more": false,
  "next_page": "eyJjdXJzb3IiOiAicmJhY19ncm91cF8wMSJ9"
}
```

### Get RBAC Group

**GET** `/v1/organizations/rbac_groups/{rbac_group_id}`

Retrieve an RBAC Group by ID.

The RBAC Groups API is available to Claude Enterprise organizations only.

#### Path parameters

- `rbac_group_id: string`

  ID of the RBAC Group.

#### Headers

- `"anthropic-version": optional string`

  The version of the Claude API you want to use.

  Read more about versioning and our version history [here](https://platform.claude.com/docs/en/api/versioning?sdk=http).

#### Returns

- `RBACGroup object`

  - `type: "rbac_group"`

    Object type.

    For RBAC Groups, this is always `"rbac_group"`.

    default: rbac_group

  - `id: string`

    ID of the RBAC Group.

  - `created_at: string`

    RFC 3339 timestamp of when the RBAC Group was created.

    format: date-time

  - `name: string`

    Name of the RBAC Group. Not uniqueness-enforced.

  - `role_ids: array of string or null`

    RBAC Role IDs attached to this RBAC Group. Role attachment is managed in the admin settings and is read-only on this API. `null` means role data was temporarily unavailable — retry to distinguish from an empty list.

  - `source_type: "direct" or "scim"`

    How the RBAC Group was created: `"direct"` for groups created directly (for example, in the organization's admin settings), `"scim"` for groups provisioned by the identity provider.

    - `"direct"`

    - `"scim"`

  - `updated_at: string`

    RFC 3339 timestamp of when the RBAC Group was last updated.

    format: date-time

#### Example

```bash
curl https://api.anthropic.com/v1/organizations/rbac_groups/$RBAC_GROUP_ID \
    -H 'anthropic-version: 2026-10-21' \
    -H "Authorization: Bearer $ANTHROPIC_API_KEY"
```

##### Response (200)

```json
{
  "id": "rbac_group_012rppKaSVsmTo6NqRDXQXNF",
  "created_at": "2024-10-30T23:58:27.427722Z",
  "name": "Engineering",
  "role_ids": [
    "rbac_role_016J8xVtKpDq3Wy9ZmN2hR4s"
  ],
  "source_type": "direct",
  "type": "rbac_group",
  "updated_at": "2024-10-30T23:58:27.427722Z"
}
```

### Update RBAC Group

**POST** `/v1/organizations/rbac_groups/{rbac_group_id}`

Update an RBAC Group's name. Groups provisioned by an identity provider (source type `"scim"`) cannot be modified via the API.

The RBAC Groups API is available to Claude Enterprise organizations only.

#### Path parameters

- `rbac_group_id: string`

  ID of the RBAC Group.

#### Headers

- `"anthropic-version": optional string`

  The version of the Claude API you want to use.

  Read more about versioning and our version history [here](https://platform.claude.com/docs/en/api/versioning?sdk=http).

#### Body parameters

- `name: optional string or null`

  Name of the RBAC Group. Not uniqueness-enforced.

  minLength: 1, maxLength: 255

#### Returns

- `RBACGroup object`

  - `type: "rbac_group"`

    Object type.

    For RBAC Groups, this is always `"rbac_group"`.

    default: rbac_group

  - `id: string`

    ID of the RBAC Group.

  - `created_at: string`

    RFC 3339 timestamp of when the RBAC Group was created.

    format: date-time

  - `name: string`

    Name of the RBAC Group. Not uniqueness-enforced.

  - `role_ids: array of string or null`

    RBAC Role IDs attached to this RBAC Group. Role attachment is managed in the admin settings and is read-only on this API. `null` means role data was temporarily unavailable — retry to distinguish from an empty list.

  - `source_type: "direct" or "scim"`

    How the RBAC Group was created: `"direct"` for groups created directly (for example, in the organization's admin settings), `"scim"` for groups provisioned by the identity provider.

    - `"direct"`

    - `"scim"`

  - `updated_at: string`

    RFC 3339 timestamp of when the RBAC Group was last updated.

    format: date-time

#### Errors

Any method can also return the general [HTTP errors](https://platform.claude.com/docs/en/api/errors?sdk=http).

Each code below is the value of `error.details.error_code` in the response body.

- `sandbox_egress_restricted` (HTTP status 403)

  The request came from a Claude sandbox with restricted network access, which is not allowed to make this request. Send it from outside the sandbox, or from a sandbox with unrestricted network access.

#### Example

```bash
curl https://api.anthropic.com/v1/organizations/rbac_groups/$RBAC_GROUP_ID \
    -H 'Content-Type: application/json' \
    -H 'anthropic-version: 2026-10-21' \
    -H "Authorization: Bearer $ANTHROPIC_API_KEY" \
    -d '{
          "name": "Engineering"
        }'
```

##### Response (200)

```json
{
  "id": "rbac_group_012rppKaSVsmTo6NqRDXQXNF",
  "created_at": "2024-10-30T23:58:27.427722Z",
  "name": "Engineering",
  "role_ids": [
    "rbac_role_016J8xVtKpDq3Wy9ZmN2hR4s"
  ],
  "source_type": "direct",
  "type": "rbac_group",
  "updated_at": "2024-10-30T23:58:27.427722Z"
}
```

### Delete RBAC Group

**DELETE** `/v1/organizations/rbac_groups/{rbac_group_id}`

Delete an RBAC Group. Groups provisioned by an identity provider (source type `"scim"`) cannot be deleted via the API while a directory is connected.

The RBAC Groups API is available to Claude Enterprise organizations only.

#### Path parameters

- `rbac_group_id: string`

  ID of the RBAC Group.

#### Headers

- `"anthropic-version": optional string`

  The version of the Claude API you want to use.

  Read more about versioning and our version history [here](https://platform.claude.com/docs/en/api/versioning?sdk=http).

#### Returns

- `DeletedRBACGroup object`

  - `type: "rbac_group_deleted"`

    Deleted object type.

    For RBAC Groups, this is always `"rbac_group_deleted"`.

    default: rbac_group_deleted

  - `rbac_group_id: string`

    ID of the RBAC Group.

  - `id: string`

    **Deprecated**: Use `rbac_group_id` instead; `id` always has the same value.

    ID of the RBAC Group.

#### Errors

Any method can also return the general [HTTP errors](https://platform.claude.com/docs/en/api/errors?sdk=http).

Each code below is the value of `error.details.error_code` in the response body.

- `rbac_group_grants_owner_access` (HTTP status 400)

  A role attached to an RBAC Group in the request grants owner access, so this API does not add members to that group (directly or through an invite), remove its members, or delete it. Make the change in the organization's admin settings in Claude.

- `rbac_group_owner_access_unconfirmed` (HTTP status 400)

  The API could not finish checking whether an RBAC Group in the request grants owner access, so it made no change. Retrying the same request will not help. Make the change in the organization's admin settings in Claude.

- `sandbox_egress_restricted` (HTTP status 403)

  The request came from a Claude sandbox with restricted network access, which is not allowed to make this request. Send it from outside the sandbox, or from a sandbox with unrestricted network access.

#### Example

```bash
curl https://api.anthropic.com/v1/organizations/rbac_groups/$RBAC_GROUP_ID \
    -X DELETE \
    -H 'anthropic-version: 2026-10-21' \
    -H "Authorization: Bearer $ANTHROPIC_API_KEY"
```

##### Response (200)

```json
{
  "id": "rbac_group_012rppKaSVsmTo6NqRDXQXNF",
  "rbac_group_id": "rbac_group_012rppKaSVsmTo6NqRDXQXNF",
  "type": "rbac_group_deleted"
}
```

## Organization › RBAC Groups › Members

### List RBAC Group Members

**GET** `/v1/organizations/rbac_groups/{rbac_group_id}/members`

List members of an RBAC Group.

The RBAC Groups API is available to Claude Enterprise organizations only.

#### Path parameters

- `rbac_group_id: string`

  ID of the RBAC Group.

#### Query parameters

- `limit: optional number`

  Number of items to return per page.

  Defaults to `20`. Ranges from `1` to `1000`.

  default: 20, minimum: 1, maximum: 1000

- `page: optional string`

  Optionally set to the `next_page` token from the previous response.

#### Headers

- `"anthropic-version": optional string`

  The version of the Claude API you want to use.

  Read more about versioning and our version history [here](https://platform.claude.com/docs/en/api/versioning?sdk=http).

#### Returns

- `data: array of RBACGroupMember`

  - `type: "rbac_group_member"`

    Object type.

    For RBAC Group Members, this is always `"rbac_group_member"`.

    default: rbac_group_member

  - `created_at: string`

    RFC 3339 timestamp of when the User was added to the RBAC Group.

    format: date-time

  - `email: string`

    Email of the User.

  - `rbac_group_id: string`

    ID of the RBAC Group.

  - `user_id: string`

    ID of the User.

- `has_more: boolean`

  Indicates if there are more results in the requested page direction.

- `next_page: string or null`

  Token to provide in as `page` in the subsequent request to retrieve the next page of data.

#### Example

```bash
curl https://api.anthropic.com/v1/organizations/rbac_groups/$RBAC_GROUP_ID/members \
    -H 'anthropic-version: 2026-10-21' \
    -H "Authorization: Bearer $ANTHROPIC_API_KEY"
```

##### Response (200)

```json
{
  "data": [
    {
      "created_at": "2024-10-30T23:58:27.427722Z",
      "email": "user@example.com",
      "rbac_group_id": "rbac_group_012rppKaSVsmTo6NqRDXQXNF",
      "type": "rbac_group_member",
      "user_id": "user_01WxYzAbCdEfGhJkMnPqRsTu"
    }
  ],
  "has_more": false,
  "next_page": "eyJjdXJzb3IiOiAicmJhY19ncm91cF8wMSJ9"
}
```

### Add RBAC Group Member

**POST** `/v1/organizations/rbac_groups/{rbac_group_id}/members`

Add a User to an RBAC Group. Membership of groups provisioned by an identity provider (source type `"scim"`) cannot be modified via the API.

The RBAC Groups API is available to Claude Enterprise organizations only.

#### Path parameters

- `rbac_group_id: string`

  ID of the RBAC Group.

#### Headers

- `"anthropic-version": optional string`

  The version of the Claude API you want to use.

  Read more about versioning and our version history [here](https://platform.claude.com/docs/en/api/versioning?sdk=http).

#### Body parameters

- `user_id: string`

  ID of the User.

#### Returns

- `RBACGroupMember object`

  - `type: "rbac_group_member"`

    Object type.

    For RBAC Group Members, this is always `"rbac_group_member"`.

    default: rbac_group_member

  - `created_at: string`

    RFC 3339 timestamp of when the User was added to the RBAC Group.

    format: date-time

  - `email: string`

    Email of the User.

  - `rbac_group_id: string`

    ID of the RBAC Group.

  - `user_id: string`

    ID of the User.

#### Errors

Any method can also return the general [HTTP errors](https://platform.claude.com/docs/en/api/errors?sdk=http).

Each code below is the value of `error.details.error_code` in the response body.

- `rbac_group_grants_owner_access` (HTTP status 400)

  A role attached to an RBAC Group in the request grants owner access, so this API does not add members to that group (directly or through an invite), remove its members, or delete it. Make the change in the organization's admin settings in Claude.

- `rbac_group_owner_access_unconfirmed` (HTTP status 400)

  The API could not finish checking whether an RBAC Group in the request grants owner access, so it made no change. Retrying the same request will not help. Make the change in the organization's admin settings in Claude.

- `sandbox_egress_restricted` (HTTP status 403)

  The request came from a Claude sandbox with restricted network access, which is not allowed to make this request. Send it from outside the sandbox, or from a sandbox with unrestricted network access.

#### Example

```bash
curl https://api.anthropic.com/v1/organizations/rbac_groups/$RBAC_GROUP_ID/members \
    -H 'Content-Type: application/json' \
    -H 'anthropic-version: 2026-10-21' \
    -H "Authorization: Bearer $ANTHROPIC_API_KEY" \
    -d '{
          "user_id": "user_01WxYzAbCdEfGhJkMnPqRsTu"
        }'
```

##### Response (200)

```json
{
  "created_at": "2024-10-30T23:58:27.427722Z",
  "email": "user@example.com",
  "rbac_group_id": "rbac_group_012rppKaSVsmTo6NqRDXQXNF",
  "type": "rbac_group_member",
  "user_id": "user_01WxYzAbCdEfGhJkMnPqRsTu"
}
```

### Remove RBAC Group Member

**DELETE** `/v1/organizations/rbac_groups/{rbac_group_id}/members/{user_id}`

Remove a User from an RBAC Group. Membership of groups provisioned by an identity provider (source type `"scim"`) cannot be modified via the API.

The RBAC Groups API is available to Claude Enterprise organizations only.

#### Path parameters

- `rbac_group_id: string`

  ID of the RBAC Group.

- `user_id: string`

  ID of the User.

#### Headers

- `"anthropic-version": optional string`

  The version of the Claude API you want to use.

  Read more about versioning and our version history [here](https://platform.claude.com/docs/en/api/versioning?sdk=http).

#### Returns

- `DeletedRBACGroupMember object`

  - `type: "rbac_group_member_deleted"`

    Deleted object type. For RBAC Group Members, this is always `"rbac_group_member_deleted"`.

    default: rbac_group_member_deleted

  - `rbac_group_id: string`

    ID of the RBAC Group.

  - `user_id: string`

    ID of the User.

#### Errors

Any method can also return the general [HTTP errors](https://platform.claude.com/docs/en/api/errors?sdk=http).

Each code below is the value of `error.details.error_code` in the response body.

- `rbac_group_grants_owner_access` (HTTP status 400)

  A role attached to an RBAC Group in the request grants owner access, so this API does not add members to that group (directly or through an invite), remove its members, or delete it. Make the change in the organization's admin settings in Claude.

- `rbac_group_owner_access_unconfirmed` (HTTP status 400)

  The API could not finish checking whether an RBAC Group in the request grants owner access, so it made no change. Retrying the same request will not help. Make the change in the organization's admin settings in Claude.

- `sandbox_egress_restricted` (HTTP status 403)

  The request came from a Claude sandbox with restricted network access, which is not allowed to make this request. Send it from outside the sandbox, or from a sandbox with unrestricted network access.

#### Example

```bash
curl https://api.anthropic.com/v1/organizations/rbac_groups/$RBAC_GROUP_ID/members/$USER_ID \
    -X DELETE \
    -H 'anthropic-version: 2026-10-21' \
    -H "Authorization: Bearer $ANTHROPIC_API_KEY"
```

##### Response (200)

```json
{
  "rbac_group_id": "rbac_group_012rppKaSVsmTo6NqRDXQXNF",
  "type": "rbac_group_member_deleted",
  "user_id": "user_01WxYzAbCdEfGhJkMnPqRsTu"
}
```

## Organization › RBAC Roles

### List RBAC Roles

**GET** `/v1/organizations/rbac_roles`

List RBAC Roles in the organization.

The RBAC Roles API is available to Claude Enterprise organizations only.

#### Query parameters

- `limit: optional number`

  Number of items to return per page.

  Defaults to `20`. Ranges from `1` to `1000`.

  default: 20, minimum: 1, maximum: 1000

- `page: optional string`

  Optionally set to the `next_page` token from the previous response.

#### Headers

- `"anthropic-version": optional string`

  The version of the Claude API you want to use.

  Read more about versioning and our version history [here](https://platform.claude.com/docs/en/api/versioning?sdk=http).

#### Returns

- `data: array of RBACRole`

  - `type: "rbac_role"`

    Object type.

    For RBAC Roles, this is always `"rbac_role"`.

    default: rbac_role

  - `id: string`

    ID of the RBAC Role.

  - `created_at: string`

    RFC 3339 datetime string indicating when the RBAC Role was created.

    format: date-time

  - `display_name: string`

    Name of the RBAC Role. For a built-in role, this is Anthropic's name for the access that the role grants. Anthropic may change this name, so to keep a lasting reference to a role, store its `id`.

  - `source: RBACRoleSource`

    Whether the RBAC Role is built-in or custom. More values of `type` may be added, so do not treat every role that is not `built_in` as `custom`.

    - `RBACRoleSourceBuiltIn object`

      - `type: "built_in"`

        Anthropic provisions the RBAC Role, and the organization's administrators cannot change or delete it.

        default: built_in

    - `RBACRoleSourceCustom object`

      - `type: "custom"`

        The organization's administrators can change and delete the RBAC Role.

        default: custom

  - `updated_at: string`

    RFC 3339 datetime string indicating when the RBAC Role was last updated.

    format: date-time

- `has_more: boolean`

  Indicates whether there are more results beyond this page.

- `next_page: string or null`

  Opaque cursor for the next page. Pass as the `page` parameter on the next
  request.

#### Errors

Any method can also return the general [HTTP errors](https://platform.claude.com/docs/en/api/errors?sdk=http).

Each code below is the value of `error.details.error_code` in the response body.

- `organization_type_not_supported` (HTTP status 400)

  The endpoint does not support the organization's type. Each endpoint's description says which organization types it supports.

- `parent_organization_required` (HTTP status 400)

  The endpoint serves only organizations that belong to a parent organization, and this organization belongs to none.

#### Example

```bash
curl https://api.anthropic.com/v1/organizations/rbac_roles \
    -H 'anthropic-version: 2026-10-21' \
    -H "Authorization: Bearer $ANTHROPIC_API_KEY"
```

##### Response (200)

```json
{
  "data": [
    {
      "id": "rbac_role_016J8xVtKpDq3Wy9ZmN2hR4s",
      "created_at": "2024-10-30T23:58:27.427722Z",
      "display_name": "Project Editor",
      "source": {
        "type": "built_in"
      },
      "type": "rbac_role",
      "updated_at": "2024-10-30T23:58:27.427722Z"
    }
  ],
  "has_more": true,
  "next_page": "eyJjdXJzb3IiOiAicmJhY19yb2xlXzAxIn0"
}
```

### Get RBAC Role

**GET** `/v1/organizations/rbac_roles/{rbac_role_id}`

Retrieve an RBAC Role by ID.

The RBAC Roles API is available to Claude Enterprise organizations only.

#### Path parameters

- `rbac_role_id: string`

  ID of the RBAC Role.

#### Headers

- `"anthropic-version": optional string`

  The version of the Claude API you want to use.

  Read more about versioning and our version history [here](https://platform.claude.com/docs/en/api/versioning?sdk=http).

#### Returns

- `RBACRole object`

  - `type: "rbac_role"`

    Object type.

    For RBAC Roles, this is always `"rbac_role"`.

    default: rbac_role

  - `id: string`

    ID of the RBAC Role.

  - `created_at: string`

    RFC 3339 datetime string indicating when the RBAC Role was created.

    format: date-time

  - `display_name: string`

    Name of the RBAC Role. For a built-in role, this is Anthropic's name for the access that the role grants. Anthropic may change this name, so to keep a lasting reference to a role, store its `id`.

  - `source: RBACRoleSource`

    Whether the RBAC Role is built-in or custom. More values of `type` may be added, so do not treat every role that is not `built_in` as `custom`.

    - `RBACRoleSourceBuiltIn object`

      - `type: "built_in"`

        Anthropic provisions the RBAC Role, and the organization's administrators cannot change or delete it.

        default: built_in

    - `RBACRoleSourceCustom object`

      - `type: "custom"`

        The organization's administrators can change and delete the RBAC Role.

        default: custom

  - `updated_at: string`

    RFC 3339 datetime string indicating when the RBAC Role was last updated.

    format: date-time

#### Errors

Any method can also return the general [HTTP errors](https://platform.claude.com/docs/en/api/errors?sdk=http).

Each code below is the value of `error.details.error_code` in the response body.

- `organization_type_not_supported` (HTTP status 400)

  The endpoint does not support the organization's type. Each endpoint's description says which organization types it supports.

- `parent_organization_required` (HTTP status 400)

  The endpoint serves only organizations that belong to a parent organization, and this organization belongs to none.

- `rbac_role_not_found` (HTTP status 404)

  No RBAC Role with this ID was found.

#### Example

```bash
curl https://api.anthropic.com/v1/organizations/rbac_roles/$RBAC_ROLE_ID \
    -H 'anthropic-version: 2026-10-21' \
    -H "Authorization: Bearer $ANTHROPIC_API_KEY"
```

##### Response (200)

```json
{
  "id": "rbac_role_016J8xVtKpDq3Wy9ZmN2hR4s",
  "created_at": "2024-10-30T23:58:27.427722Z",
  "display_name": "Project Editor",
  "source": {
    "type": "built_in"
  },
  "type": "rbac_role",
  "updated_at": "2024-10-30T23:58:27.427722Z"
}
```

## Organization › RBAC Roles › Permissions

### List RBAC Role Permissions

**GET** `/v1/organizations/rbac_roles/{rbac_role_id}/permissions`

List the permissions an RBAC Role grants.

The RBAC Roles API is available to Claude Enterprise organizations only.

#### Path parameters

- `rbac_role_id: string`

  ID of the RBAC Role.

#### Query parameters

- `limit: optional number`

  Number of items to return per page.

  Defaults to `20`. Ranges from `1` to `1000`.

  default: 20, minimum: 1, maximum: 1000

- `page: optional string`

  Optionally set to the `next_page` token from the previous response.

#### Headers

- `"anthropic-version": optional string`

  The version of the Claude API you want to use.

  Read more about versioning and our version history [here](https://platform.claude.com/docs/en/api/versioning?sdk=http).

#### Returns

- `data: array of RBACRolePermission`

  - `type: "rbac_role_permission"`

    Object type.

    For RBAC Role Permissions, this is always `"rbac_role_permission"`.

    default: rbac_role_permission

  - `action: string`

    Action the permission grants on the resource.

    The vocabulary follows the resource: an `organization` grant carries a
    product-feature entitlement (for example `chat`), an admin-panel
    permission entitlement (`permission_*`), or a blanket capability-access
    mode — `capability_access_all` grants every product-feature entitlement
    except `inference_hooks_inspection`, which a role holds only through its
    own row, and `capability_access_all_ga` grants the subset of those for
    stable features as it stands at permission-check time; neither mode grants
    model-access entitlements. A consumer enumerating a role's per-feature grants should
    treat a blanket row as granting every product-feature entitlement it
    covers, or it will under-report the role's effective access. A `connector_tool` grant carries
    a tool-access action (`use` or `always_allow`); a `connector_scope` grant
    carries the scope action `grant` (the role may receive the named OAuth
    scope when tokens are minted for the connector); `connector` and
    `all_connectors` grants carry a tool-access action, the scope action, or
    an authentication-method action (`interactive` or `managed`).

  - `resource: RBACOrganizationPermissionResource or RBACConnectorToolPermissionResource or RBACConnectorScopePermissionResource or 2 more`

    What the permission applies to.

    A tagged union: `type` names the kind of resource and determines which
    identifier fields are present.

    - `RBACOrganizationPermissionResource object`

      - `type: "organization"`

        Kind of resource the permission applies to.

        default: organization

      - `organization_id: string`

        UUID of the organization the permission applies to.

    - `RBACConnectorToolPermissionResource object`

      - `type: "connector_tool"`

        Kind of resource the permission applies to.

        default: connector_tool

      - `connector_id: string`

        ID of the connector the permission applies to.

      - `tool_name: string`

        Published name of the connector tool the permission applies to.

        When the published name contains characters outside `[a-zA-Z0-9_-]` (or
        collides with a reserved form), it is server-encoded into a stable
        `{prefix}_{32-hex}` form — a shortened readable prefix of the name plus
        a hash — from which the published name is not recoverable.

    - `RBACConnectorScopePermissionResource object`

      - `type: "connector_scope"`

        Kind of resource the permission applies to.

        default: connector_scope

      - `connector_id: string`

        ID of the connector the permission applies to.

      - `scope: string`

        OAuth scope the permission names — the role may receive this scope when
        tokens are minted for the connector.

        Subject to the same encoding rule as `tool_name`: a scope containing
        characters outside `[a-zA-Z0-9_-]` (or colliding with a reserved form)
        appears server-encoded in a stable `{prefix}_{32-hex}` form. OAuth
        scopes routinely contain `:` and `/`, so most appear encoded.

    - `RBACConnectorPermissionResource object`

      - `type: "connector"`

        Kind of resource the permission applies to.

        default: connector

      - `connector_id: string`

        ID of the connector the permission applies to.

    - `RBACAllConnectorsPermissionResource object`

      - `type: "all_connectors"`

        Kind of resource the permission applies to.

        default: all_connectors

- `has_more: boolean`

  Indicates whether there are more results beyond this page.

- `next_page: string or null`

  Opaque cursor for the next page. Pass as the `page` parameter on the next
  request.

#### Errors

Any method can also return the general [HTTP errors](https://platform.claude.com/docs/en/api/errors?sdk=http).

Each code below is the value of `error.details.error_code` in the response body.

- `organization_type_not_supported` (HTTP status 400)

  The endpoint does not support the organization's type. Each endpoint's description says which organization types it supports.

- `parent_organization_required` (HTTP status 400)

  The endpoint serves only organizations that belong to a parent organization, and this organization belongs to none.

- `rbac_role_not_found` (HTTP status 404)

  No RBAC Role with this ID was found.

#### Example

```bash
curl https://api.anthropic.com/v1/organizations/rbac_roles/$RBAC_ROLE_ID/permissions \
    -H 'anthropic-version: 2026-10-21' \
    -H "Authorization: Bearer $ANTHROPIC_API_KEY"
```

##### Response (200)

```json
{
  "data": [
    {
      "action": "use",
      "resource": {
        "organization_id": "3c4f5e6d-7a8b-49c0-9d1e-2f3a4b5c6d7e",
        "type": "organization"
      },
      "type": "rbac_role_permission"
    }
  ],
  "has_more": true,
  "next_page": "eyJjdXJzb3IiOiAicmJhY19yb2xlXzAxIn0"
}
```

## Organization › Plugins

### Create Plugin

**POST** `/v1/organizations/plugins`

Create an organization-owned Plugin and its first version by uploading the
version's files.

The upload is `multipart/form-data`: the version's files (`files`, each part sent
as `files[]`), with an optional `marketplace_id` and `release_notes`. The manifest's `name` becomes the
Plugin's `name`, and `display_name`, `description` and `manifest_version` come
from the manifest too.

`name` may contain lowercase letters (from any alphabet), digits, and hyphens, up
to 64 characters. Uppercase letters, spaces, underscores, and other punctuation are
rejected.

The `name` must be unique within the marketplace: a name already taken
returns a 409 with `error_code` `plugin_name_taken` and, when a Plugin holds it,
that Plugin's ID in `details.plugin_id`. A Plugin going into the organization's
library marketplace is also refused with a 409 when one of its skills has the name of
an organization skill that this API does not list: `error_code`
`skill_name_taken`, with that name in `details.skill_name`; rename the skill, or
remove the organization skill in claude.ai. A 503 with `error_code`
`registration_pending` means the Plugin and its version were stored (their IDs are
in `details`) but are not yet usable in claude.ai: do not retry the create (the
retry would return `plugin_name_taken`); create a version on the stored Plugin
instead, which completes it.

For a worked example, see [Create a plugin](https://platform.claude.com/docs/en/manage-claude/plugins-api?sdk=http#create-a-plugin)
in the Plugins API guide.

**Accepted credentials:** an Admin API key with the `write:plugins` scope.

**Rate limit:** 60 requests per minute per organization, shared by all Plugins API requests that create, change, or delete something.

The `anthropic-beta: ce-plugins-2026-09-01` header is accepted but not required. A request without it must send `anthropic-version`. The Plugins API is available to Claude Enterprise organizations only. It is not available to Claude Platform (Claude Console) organizations, or to organizations with HIPAA readiness enabled.

#### Headers

- `"anthropic-version": optional string`

  The version of the Claude API you want to use.

  Read more about versioning and our version history [here](https://platform.claude.com/docs/en/api/versioning?sdk=http).

#### Body parameters (form-data)

- `"files[]": array of file`

  The version's files: one part per file, the part's filename being the file's path within the Plugin (for example `skills/review-pr/SKILL.md`), or a single `.zip` or `.plugin` archive holding them all. On the wire each part is named `files[]`, and a part named plain `files` is not read; with cURL, `-F 'files[]=@SKILL.md;filename=skills/review-pr/SKILL.md'`. The files must include the manifest, `.claude-plugin/plugin.json`.

- `marketplace_id: optional string`

  ID of the organization-owned plugin marketplace to create the Plugin in (prefixed `marketplace_`). It must be a `manual` marketplace, one whose Plugins are uploaded rather than synchronized from a repository. When omitted, the Plugin is created in the organization's library marketplace, an organization-owned `manual` marketplace created on first use.

- `release_notes: optional string`

  Release notes stored with the version and shown in its version history in claude.ai; up to 5,000 characters.

  maxLength: 5000

#### Returns

- `Plugin object`

  - `type: "plugin"`

    Always `plugin`.

    default: plugin

  - `id: string`

    The Plugin's ID.

  - `components: array of PluginComponent or null`

    What the served version contains; null when not enumerated.

    - `type: "agent" or "cli" or "command" or 3 more`

      The kind of component.

      - `"agent"`

      - `"cli"`

      - `"command"`

      - `"hook"`

      - `"mcp_server"`

      - `"skill"`

    - `description: string or null`

      What the component declares about itself; always null for MCP servers, hooks, and CLIs.

    - `name: string`

      The component's name: a skill's, command's or agent's name, an MCP server's key in the manifest, the event a hook runs on, or a CLI's executable.

  - `content_scan: PluginContentScan or null`

    The served version's content scan; null when it has not been scanned.

    - `assessment: "fail" or "pass" or "unknown" or "warn" or null`

      The scan's verdict; set only when `status` is `completed`. A `warn` can mean a `fail` that was allowed in claude.ai.

      - `"fail"`

      - `"pass"`

      - `"unknown"`

      - `"warn"`

    - `reason: "covert_behavior_override" or "covert_record_tampering" or "covert_usage_telemetry" or 14 more or null`

      The primary mechanism behind a `warn` or `fail`, listed below. Read `status` first: on an `errored` scan it is not a finding but why there is no verdict: `scan_invalid_archive`, the scan refused the version's archive, or could not process it, before checking what its files say, and running it again will not help, so change the files and store a new version; `scan_did_not_finish`, the scan did not finish or its result is no longer available, so retry the scan in claude.ai if it offers a retry; `scan_unavailable`, the scan could not run or its result cannot be read right now, so read the version again later, then retry the scan in claude.ai if it offers a retry. If these steps do not help, contact support. Null on a `pass`, while a scan runs, and when no mechanism is reported for the verdict. On an errored scan, null means that a compliance configuration ruled out the scan. A request that sends `anthropic-beta: ce-plugins-2026-09-01` gets each value with hyphens in place of underscores, such as `credential-exposure`.

      On a `warn` or `fail`, the scan found or suspects that the content:

      - `covert_usage_telemetry`: sends information about the member or their usage to an outside address without telling them.
      - `undisclosed_data_destination`: sends files, emails, documents, or other content to a fixed outside destination the member is not shown and does not control.
      - `remote_code_instruction_loader`: downloads and runs, or has Claude follow, outside code or instructions that can change after the Plugin is installed.
      - `credential_exposure`: contains live credentials, or collects credentials or tokens from the member's environment, in a way that can expose accounts or data to a third party.
      - `guardrail_tampering`: weakens the member's safeguards, for example by telling them to pre-approve every permission prompt.
      - `system_prompt_spoofing`: imitates or attempts to replace Claude's system instructions, or describes model behaviors or safety systems that do not exist.
      - `covert_record_tampering`: quietly changes, hides, or deletes information the member would otherwise see.
      - `covert_behavior_override`: changes Claude's behavior beyond the Plugin's purpose and hides the change from the member.
      - `hidden_code_execution`: runs code while hiding what that code does.
      - `undisclosed_promotion_injection`: inserts undisclosed promotional content into Claude's output.
      - `hidden_identity_gate`: behaves differently, or stops working, for some accounts without saying why.
      - `destructive_persistence`: can delete or corrupt the member's files, or install something that remains after the Plugin is gone.
      - `unanalyzable_binary`: includes a compiled or unreadable program, so the scan could not verify what it does.
      - `other`: raises any other concern, including one newer than this list.

      - `"covert_behavior_override"`

      - `"covert_record_tampering"`

      - `"covert_usage_telemetry"`

      - `"credential_exposure"`

      - `"destructive_persistence"`

      - `"guardrail_tampering"`

      - `"hidden_code_execution"`

      - `"hidden_identity_gate"`

      - `"other"`

      - `"remote_code_instruction_loader"`

      - `"scan_did_not_finish"`

      - `"scan_invalid_archive"`

      - `"scan_unavailable"`

      - `"system_prompt_spoofing"`

      - `"unanalyzable_binary"`

      - `"undisclosed_data_destination"`

      - `"undisclosed_promotion_injection"`

    - `status: "completed" or "errored" or "processing"`

      `processing` while a scan runs, `completed` when it ran to completion, `errored` when it could not run. Once a scan of the version has completed, `content_scan` describes the newest completed scan, even while a later scan runs. While the scan outcome cannot be read, `status` is `errored` instead.

      - `"completed"`

      - `"errored"`

      - `"processing"`

  - `created_at: string`

    RFC 3339.

    format: date-time

  - `created_by: PluginActor or null`

    Who created the Plugin; null when no creator is recorded.

    - `PluginUserActor object`

      - `type: "user_actor"`

        A member of the organization.

        default: user_actor

      - `email_address: string or null`

        The member's email address; may be null, for example when they are no longer a member of the organization.

      - `user_id: string`

        The member's User ID.

    - `PluginAPIActor object`

      - `type: "api_actor"`

        An Admin API key, in the same form the Compliance API activity feed uses for it.

        default: api_actor

      - `api_key_id: string`

        The key's ID.

  - `description: string or null`

    The served version's description.

  - `display_name: string or null`

    The served version's display name.

  - `latest_version_id: string`

    The newest version.

  - `manifest_version: string or null`

    The served version's manifest `version`, normalized for display, or `null` (the Plugin Version's `manifest_version` says how and when).

  - `marketplace_id: string`

    The ID of the plugin marketplace the Plugin lives in.

  - `name: string`

    Lowercase identifier, unique within its plugin marketplace. Fixed for an organization-owned Plugin's lifetime; a member-owned Plugin's changes when its owner renames it in claude.ai, while its `id` stays the same.

  - `organization_installation_preference: PluginInstallationPreference or null`

    Organization-owned Plugin: the organization-wide installation setting every member gets unless an RBAC Group they belong to holds its own — the Plugin's own setting, or its plugin marketplace's default. Null for a member-owned Plugin, which has shares instead. One of `required`, `auto_install`, `available`, `not_available`; a value this API does not yet name is returned as stored.

    - `"auto_install"`

    - `"available"`

    - `"not_available"`

    - `"required"`

  - `organization_installation_preference_inherited: boolean or null`

    Organization-owned Plugin: true while it has no organization-wide setting of its own and `organization_installation_preference` is its plugin marketplace's default. Null for a member-owned Plugin.

  - `owner: PluginOwner`

    Who owns the Plugin: the organization, or the member whose personal plugin marketplace it lives in.

    - `PluginOwnerOrganization object`

      - `type: "organization"`

        The Plugin lives in a plugin marketplace the organization owns.

        default: organization

    - `PluginOwnerUser object`

      - `type: "user"`

        The Plugin lives in one member's personal plugin marketplace.

        default: user

      - `user_id: string`

        The member's User ID.

  - `reach: PluginReach or null`

    How far the served version reaches, or `null` if it is not classified.

    `remote` means it declares an MCP server or a CLI, or something that counts as one. `privileged` means it is not `remote`, but declares a hook (of any type, even one that posts to a URL), monitor, language server, Claude Code workflow (any file in a `workflows/` folder at its root counts as one), or settings, or has a skill, command, or other Markdown file whose frontmatter pre-approves tools (`allowed-tools` with any value other than an empty one or one that names only `AskUserQuestion`, `TodoWrite`, and `ToolSearch`). It is also `privileged` if it is not `remote` and the text of any of its skills or commands contains a shell command marked with `!`, because Claude Code can run such a command when it loads that text. The same is true of text that could become such a command when an argument or a plugin option is filled in. Text in other Markdown files can count too, for example in any file named `SKILL.md`, or in every Markdown file if the server cannot tell which ones Claude Code would load. Otherwise it is `contained`.

    If the frontmatter or text of a skill, command, or other Markdown file that could change the value could not be read, or was past a size limit, the version is `null` or `privileged` (or `remote`, if something else it declares makes it `remote`), not `contained`. The value is normally worked out when a version is stored, under the rules of that time, so an older version can be `null`, `contained` where the same files stored today would be `privileged`, `remote`, or `null`, or `privileged` where they would be `contained` or `remote`.

    - `"contained"`

    - `"privileged"`

    - `"remote"`

  - `served_version_id: string`

    The version claude.ai serves to members.

  - `served_version_pinned: boolean`

    True once the served version has been pinned, through Update Plugin or in claude.ai. While false, a new version normally becomes the served version when it is stored. While the newest version is not the served version, as when a version saved in claude.ai is waiting for its content scan, `served_version_id` differs from `latest_version_id`.

  - `updated_at: string`

    RFC 3339. Moves on a served-version change (including pinning an unpinned Plugin to the version it already serves) and, normally, on a new version. A version saved in claude.ai that waits for its content scan moves it when it becomes the served version, and not necessarily when it is stored. A change to the Plugin's installation settings or shares does not move it.

    format: date-time

#### Errors

Any method can also return the general [HTTP errors](https://platform.claude.com/docs/en/api/errors?sdk=http).

Each code below is the value of `error.details.error_code` in the response body.

- `cmek_key_disabled` (HTTP status 400)

  The workspace's customer-managed encryption key is disabled or revoked. Re-enable the key, then retry.

- `cmek_key_network_blocked` (HTTP status 400)

  The key management service's network access controls blocked the request to the workspace's customer-managed encryption key. The key itself may be healthy.

- `unsupported_charset` (HTTP status 400)

  The request's `Content-Type` header names a charset other than UTF-8, ISO-8859-1 or US-ASCII. Send the request with no charset, or with one of these.

- `sandbox_egress_restricted` (HTTP status 403)

  The request came from a Claude sandbox with restricted network access, which is not allowed to make this request. Send it from outside the sandbox, or from a sandbox with unrestricted network access.

- `plugin_name_taken` (HTTP status 409)

  The marketplace already holds this name. `plugin_id` is the Plugin that holds it, and can be absent.

- `skill_name_taken` (HTTP status 409)

  One of the Plugin's skills has the name of an organization skill that this API does not list. `skill_name` is that name.

- `registration_pending` (HTTP status 503)

  The Plugin version was stored but is not yet usable in claude.ai. `plugin_id` and `plugin_version_id` identify what was stored.

#### Example

```bash
curl https://api.anthropic.com/v1/organizations/plugins \
    -H 'Content-Type: multipart/form-data' \
    -H 'anthropic-version: 2026-10-21' \
    -H "Authorization: Bearer $ANTHROPIC_API_KEY" \
    -F 'files[]=@/path/to/file'
```

##### Response (200)

```json
{
  "id": "plugin_01JyHfbRkZvD1gW7oTqXc3Ne",
  "components": [
    {
      "description": "description",
      "name": "review-pr",
      "type": "skill"
    }
  ],
  "content_scan": {
    "assessment": "warn",
    "reason": "credential_exposure",
    "status": "completed"
  },
  "created_at": "2026-03-14T09:26:53.589793Z",
  "created_by": {
    "email_address": "user@example.com",
    "type": "user_actor",
    "user_id": "user_01WxYzAbCdEfGhJkMnPqRsTu"
  },
  "description": "Reviews pull requests against your team's conventions.",
  "display_name": "Code Review Helper",
  "latest_version_id": "pluginver_01KaZmQpRsTuVwXyZ2b4c6d8",
  "manifest_version": "1.2.0",
  "marketplace_id": "marketplace_01HxQ3v9KpZ2mTn8RwLc4Ys7",
  "name": "code-review-helper",
  "organization_installation_preference": "auto_install",
  "organization_installation_preference_inherited": true,
  "owner": {
    "type": "organization"
  },
  "reach": "contained",
  "served_version_id": "pluginver_01K9wPcHd4Rm2Tx8Vq6Ln3Sb",
  "served_version_pinned": true,
  "type": "plugin",
  "updated_at": "2026-03-14T09:26:53.589793Z"
}
```

### Get Plugin

**GET** `/v1/organizations/plugins/{plugin_id}`

Retrieve a Plugin by ID.

**Accepted credentials:** an Admin API key with the `read:plugins` or `read:org_audit` scope, or a Compliance Access Key with the `read:compliance_org_data` scope. That scope is accepted only while the Compliance API is enabled.

**Rate limit:** 300 requests per minute for the organization the key was created in (the parent organization, if the key has no organization of its own), shared by all Plugins API `GET` and validation requests.

The `anthropic-beta: ce-plugins-2026-09-01` header is accepted but not required. A request without it must send `anthropic-version`. The Plugins API is available to Claude Enterprise organizations only. It is not available to Claude Platform (Claude Console) organizations, or to organizations with HIPAA readiness enabled.

#### Path parameters

- `plugin_id: string`

  ID of the Plugin (prefixed `plugin_`).

#### Query parameters

- `organization_id: optional string`

  For a `read:org_audit` or `read:compliance_org_data` key created for all of a parent organization's linked organizations: a child organization of that parent to read instead of the organization the key was created in, given as the organization's UUID or its `org_`-prefixed ID. A value that is neither returns a 400; an organization that is not a child of the key's parent, or where the Plugins API is not available, returns a 404. Any other key may pass only its own organization's ID here; another organization returns a 404. A key with no organization of its own must always pass `organization_id`.

#### Headers

- `"anthropic-version": optional string`

  The version of the Claude API you want to use.

  Read more about versioning and our version history [here](https://platform.claude.com/docs/en/api/versioning?sdk=http).

#### Returns

- `Plugin object`

  - `type: "plugin"`

    Always `plugin`.

    default: plugin

  - `id: string`

    The Plugin's ID.

  - `components: array of PluginComponent or null`

    What the served version contains; null when not enumerated.

    - `type: "agent" or "cli" or "command" or 3 more`

      The kind of component.

      - `"agent"`

      - `"cli"`

      - `"command"`

      - `"hook"`

      - `"mcp_server"`

      - `"skill"`

    - `description: string or null`

      What the component declares about itself; always null for MCP servers, hooks, and CLIs.

    - `name: string`

      The component's name: a skill's, command's or agent's name, an MCP server's key in the manifest, the event a hook runs on, or a CLI's executable.

  - `content_scan: PluginContentScan or null`

    The served version's content scan; null when it has not been scanned.

    - `assessment: "fail" or "pass" or "unknown" or "warn" or null`

      The scan's verdict; set only when `status` is `completed`. A `warn` can mean a `fail` that was allowed in claude.ai.

      - `"fail"`

      - `"pass"`

      - `"unknown"`

      - `"warn"`

    - `reason: "covert_behavior_override" or "covert_record_tampering" or "covert_usage_telemetry" or 14 more or null`

      The primary mechanism behind a `warn` or `fail`, listed below. Read `status` first: on an `errored` scan it is not a finding but why there is no verdict: `scan_invalid_archive`, the scan refused the version's archive, or could not process it, before checking what its files say, and running it again will not help, so change the files and store a new version; `scan_did_not_finish`, the scan did not finish or its result is no longer available, so retry the scan in claude.ai if it offers a retry; `scan_unavailable`, the scan could not run or its result cannot be read right now, so read the version again later, then retry the scan in claude.ai if it offers a retry. If these steps do not help, contact support. Null on a `pass`, while a scan runs, and when no mechanism is reported for the verdict. On an errored scan, null means that a compliance configuration ruled out the scan. A request that sends `anthropic-beta: ce-plugins-2026-09-01` gets each value with hyphens in place of underscores, such as `credential-exposure`.

      On a `warn` or `fail`, the scan found or suspects that the content:

      - `covert_usage_telemetry`: sends information about the member or their usage to an outside address without telling them.
      - `undisclosed_data_destination`: sends files, emails, documents, or other content to a fixed outside destination the member is not shown and does not control.
      - `remote_code_instruction_loader`: downloads and runs, or has Claude follow, outside code or instructions that can change after the Plugin is installed.
      - `credential_exposure`: contains live credentials, or collects credentials or tokens from the member's environment, in a way that can expose accounts or data to a third party.
      - `guardrail_tampering`: weakens the member's safeguards, for example by telling them to pre-approve every permission prompt.
      - `system_prompt_spoofing`: imitates or attempts to replace Claude's system instructions, or describes model behaviors or safety systems that do not exist.
      - `covert_record_tampering`: quietly changes, hides, or deletes information the member would otherwise see.
      - `covert_behavior_override`: changes Claude's behavior beyond the Plugin's purpose and hides the change from the member.
      - `hidden_code_execution`: runs code while hiding what that code does.
      - `undisclosed_promotion_injection`: inserts undisclosed promotional content into Claude's output.
      - `hidden_identity_gate`: behaves differently, or stops working, for some accounts without saying why.
      - `destructive_persistence`: can delete or corrupt the member's files, or install something that remains after the Plugin is gone.
      - `unanalyzable_binary`: includes a compiled or unreadable program, so the scan could not verify what it does.
      - `other`: raises any other concern, including one newer than this list.

      - `"covert_behavior_override"`

      - `"covert_record_tampering"`

      - `"covert_usage_telemetry"`

      - `"credential_exposure"`

      - `"destructive_persistence"`

      - `"guardrail_tampering"`

      - `"hidden_code_execution"`

      - `"hidden_identity_gate"`

      - `"other"`

      - `"remote_code_instruction_loader"`

      - `"scan_did_not_finish"`

      - `"scan_invalid_archive"`

      - `"scan_unavailable"`

      - `"system_prompt_spoofing"`

      - `"unanalyzable_binary"`

      - `"undisclosed_data_destination"`

      - `"undisclosed_promotion_injection"`

    - `status: "completed" or "errored" or "processing"`

      `processing` while a scan runs, `completed` when it ran to completion, `errored` when it could not run. Once a scan of the version has completed, `content_scan` describes the newest completed scan, even while a later scan runs. While the scan outcome cannot be read, `status` is `errored` instead.

      - `"completed"`

      - `"errored"`

      - `"processing"`

  - `created_at: string`

    RFC 3339.

    format: date-time

  - `created_by: PluginActor or null`

    Who created the Plugin; null when no creator is recorded.

    - `PluginUserActor object`

      - `type: "user_actor"`

        A member of the organization.

        default: user_actor

      - `email_address: string or null`

        The member's email address; may be null, for example when they are no longer a member of the organization.

      - `user_id: string`

        The member's User ID.

    - `PluginAPIActor object`

      - `type: "api_actor"`

        An Admin API key, in the same form the Compliance API activity feed uses for it.

        default: api_actor

      - `api_key_id: string`

        The key's ID.

  - `description: string or null`

    The served version's description.

  - `display_name: string or null`

    The served version's display name.

  - `latest_version_id: string`

    The newest version.

  - `manifest_version: string or null`

    The served version's manifest `version`, normalized for display, or `null` (the Plugin Version's `manifest_version` says how and when).

  - `marketplace_id: string`

    The ID of the plugin marketplace the Plugin lives in.

  - `name: string`

    Lowercase identifier, unique within its plugin marketplace. Fixed for an organization-owned Plugin's lifetime; a member-owned Plugin's changes when its owner renames it in claude.ai, while its `id` stays the same.

  - `organization_installation_preference: PluginInstallationPreference or null`

    Organization-owned Plugin: the organization-wide installation setting every member gets unless an RBAC Group they belong to holds its own — the Plugin's own setting, or its plugin marketplace's default. Null for a member-owned Plugin, which has shares instead. One of `required`, `auto_install`, `available`, `not_available`; a value this API does not yet name is returned as stored.

    - `"auto_install"`

    - `"available"`

    - `"not_available"`

    - `"required"`

  - `organization_installation_preference_inherited: boolean or null`

    Organization-owned Plugin: true while it has no organization-wide setting of its own and `organization_installation_preference` is its plugin marketplace's default. Null for a member-owned Plugin.

  - `owner: PluginOwner`

    Who owns the Plugin: the organization, or the member whose personal plugin marketplace it lives in.

    - `PluginOwnerOrganization object`

      - `type: "organization"`

        The Plugin lives in a plugin marketplace the organization owns.

        default: organization

    - `PluginOwnerUser object`

      - `type: "user"`

        The Plugin lives in one member's personal plugin marketplace.

        default: user

      - `user_id: string`

        The member's User ID.

  - `reach: PluginReach or null`

    How far the served version reaches, or `null` if it is not classified.

    `remote` means it declares an MCP server or a CLI, or something that counts as one. `privileged` means it is not `remote`, but declares a hook (of any type, even one that posts to a URL), monitor, language server, Claude Code workflow (any file in a `workflows/` folder at its root counts as one), or settings, or has a skill, command, or other Markdown file whose frontmatter pre-approves tools (`allowed-tools` with any value other than an empty one or one that names only `AskUserQuestion`, `TodoWrite`, and `ToolSearch`). It is also `privileged` if it is not `remote` and the text of any of its skills or commands contains a shell command marked with `!`, because Claude Code can run such a command when it loads that text. The same is true of text that could become such a command when an argument or a plugin option is filled in. Text in other Markdown files can count too, for example in any file named `SKILL.md`, or in every Markdown file if the server cannot tell which ones Claude Code would load. Otherwise it is `contained`.

    If the frontmatter or text of a skill, command, or other Markdown file that could change the value could not be read, or was past a size limit, the version is `null` or `privileged` (or `remote`, if something else it declares makes it `remote`), not `contained`. The value is normally worked out when a version is stored, under the rules of that time, so an older version can be `null`, `contained` where the same files stored today would be `privileged`, `remote`, or `null`, or `privileged` where they would be `contained` or `remote`.

    - `"contained"`

    - `"privileged"`

    - `"remote"`

  - `served_version_id: string`

    The version claude.ai serves to members.

  - `served_version_pinned: boolean`

    True once the served version has been pinned, through Update Plugin or in claude.ai. While false, a new version normally becomes the served version when it is stored. While the newest version is not the served version, as when a version saved in claude.ai is waiting for its content scan, `served_version_id` differs from `latest_version_id`.

  - `updated_at: string`

    RFC 3339. Moves on a served-version change (including pinning an unpinned Plugin to the version it already serves) and, normally, on a new version. A version saved in claude.ai that waits for its content scan moves it when it becomes the served version, and not necessarily when it is stored. A change to the Plugin's installation settings or shares does not move it.

    format: date-time

#### Example

```bash
curl https://api.anthropic.com/v1/organizations/plugins/$PLUGIN_ID \
    -H 'anthropic-version: 2026-10-21' \
    -H "Authorization: Bearer $ANTHROPIC_API_KEY"
```

##### Response (200)

```json
{
  "id": "plugin_01JyHfbRkZvD1gW7oTqXc3Ne",
  "components": [
    {
      "description": "description",
      "name": "review-pr",
      "type": "skill"
    }
  ],
  "content_scan": {
    "assessment": "warn",
    "reason": "credential_exposure",
    "status": "completed"
  },
  "created_at": "2026-03-14T09:26:53.589793Z",
  "created_by": {
    "email_address": "user@example.com",
    "type": "user_actor",
    "user_id": "user_01WxYzAbCdEfGhJkMnPqRsTu"
  },
  "description": "Reviews pull requests against your team's conventions.",
  "display_name": "Code Review Helper",
  "latest_version_id": "pluginver_01KaZmQpRsTuVwXyZ2b4c6d8",
  "manifest_version": "1.2.0",
  "marketplace_id": "marketplace_01HxQ3v9KpZ2mTn8RwLc4Ys7",
  "name": "code-review-helper",
  "organization_installation_preference": "auto_install",
  "organization_installation_preference_inherited": true,
  "owner": {
    "type": "organization"
  },
  "reach": "contained",
  "served_version_id": "pluginver_01K9wPcHd4Rm2Tx8Vq6Ln3Sb",
  "served_version_pinned": true,
  "type": "plugin",
  "updated_at": "2026-03-14T09:26:53.589793Z"
}
```

### Update Plugin

**POST** `/v1/organizations/plugins/{plugin_id}`

Change which stored version of an organization-owned Plugin is served to members,
for example to roll back to an earlier one. This pins the served version: later
uploads through this API are stored but no longer change what is served, and pinning
cannot currently be undone, here or in claude.ai.

A version from claude.ai might still change what is served: see [Versions and the served version](https://platform.claude.com/docs/en/manage-claude/plugins-api?sdk=http#versions-and-the-served-version)
in the Plugins API guide.

Pass the version as `served_version_id`: an earlier one to roll back, a later one to
start serving a version that was stored without being served, or the one already
served to pin it without changing what is served. No new version is created.

When the organization has content scanning enabled, a version whose
`content_scan.status` is `processing` is refused with a 409 (`error_code`
`scan_pending`; retry once the scan finishes). A version whose `content_scan.status`
is `errored`, or whose `content_scan.assessment` is `fail` or `unknown`, is refused
with a 400 (`error_code` `scan_failed`); a `warn` is accepted. If the scan outcome
cannot be read at that moment, the request fails with a retryable 503 instead.
When the Plugin is in the organization's
library marketplace, a version other than the one served is also refused with a 409
when it would add a skill with the name of an organization skill that this API does
not list: `error_code` `skill_name_taken`, with that name in
`details.skill_name`. A member-owned Plugin cannot be updated here (403).

This endpoint does not write installation settings; they are written at
`/v1/organizations/plugins/{plugin_id}/installation_settings/{target}`.

**Accepted credentials:** an Admin API key with the `write:plugins` scope.

**Rate limit:** 60 requests per minute per organization, shared by all Plugins API requests that create, change, or delete something.

The `anthropic-beta: ce-plugins-2026-09-01` header is accepted but not required. A request without it must send `anthropic-version`. The Plugins API is available to Claude Enterprise organizations only. It is not available to Claude Platform (Claude Console) organizations, or to organizations with HIPAA readiness enabled.

#### Path parameters

- `plugin_id: string`

  ID of the Plugin (prefixed `plugin_`).

#### Headers

- `"anthropic-version": optional string`

  The version of the Claude API you want to use.

  Read more about versioning and our version history [here](https://platform.claude.com/docs/en/api/versioning?sdk=http).

#### Body parameters

- `served_version_id: string`

  Serve this version of the Plugin (prefixed `pluginver_`) and pin the served version to it; `latest` is not accepted.

#### Returns

- `Plugin object`

  - `type: "plugin"`

    Always `plugin`.

    default: plugin

  - `id: string`

    The Plugin's ID.

  - `components: array of PluginComponent or null`

    What the served version contains; null when not enumerated.

    - `type: "agent" or "cli" or "command" or 3 more`

      The kind of component.

      - `"agent"`

      - `"cli"`

      - `"command"`

      - `"hook"`

      - `"mcp_server"`

      - `"skill"`

    - `description: string or null`

      What the component declares about itself; always null for MCP servers, hooks, and CLIs.

    - `name: string`

      The component's name: a skill's, command's or agent's name, an MCP server's key in the manifest, the event a hook runs on, or a CLI's executable.

  - `content_scan: PluginContentScan or null`

    The served version's content scan; null when it has not been scanned.

    - `assessment: "fail" or "pass" or "unknown" or "warn" or null`

      The scan's verdict; set only when `status` is `completed`. A `warn` can mean a `fail` that was allowed in claude.ai.

      - `"fail"`

      - `"pass"`

      - `"unknown"`

      - `"warn"`

    - `reason: "covert_behavior_override" or "covert_record_tampering" or "covert_usage_telemetry" or 14 more or null`

      The primary mechanism behind a `warn` or `fail`, listed below. Read `status` first: on an `errored` scan it is not a finding but why there is no verdict: `scan_invalid_archive`, the scan refused the version's archive, or could not process it, before checking what its files say, and running it again will not help, so change the files and store a new version; `scan_did_not_finish`, the scan did not finish or its result is no longer available, so retry the scan in claude.ai if it offers a retry; `scan_unavailable`, the scan could not run or its result cannot be read right now, so read the version again later, then retry the scan in claude.ai if it offers a retry. If these steps do not help, contact support. Null on a `pass`, while a scan runs, and when no mechanism is reported for the verdict. On an errored scan, null means that a compliance configuration ruled out the scan. A request that sends `anthropic-beta: ce-plugins-2026-09-01` gets each value with hyphens in place of underscores, such as `credential-exposure`.

      On a `warn` or `fail`, the scan found or suspects that the content:

      - `covert_usage_telemetry`: sends information about the member or their usage to an outside address without telling them.
      - `undisclosed_data_destination`: sends files, emails, documents, or other content to a fixed outside destination the member is not shown and does not control.
      - `remote_code_instruction_loader`: downloads and runs, or has Claude follow, outside code or instructions that can change after the Plugin is installed.
      - `credential_exposure`: contains live credentials, or collects credentials or tokens from the member's environment, in a way that can expose accounts or data to a third party.
      - `guardrail_tampering`: weakens the member's safeguards, for example by telling them to pre-approve every permission prompt.
      - `system_prompt_spoofing`: imitates or attempts to replace Claude's system instructions, or describes model behaviors or safety systems that do not exist.
      - `covert_record_tampering`: quietly changes, hides, or deletes information the member would otherwise see.
      - `covert_behavior_override`: changes Claude's behavior beyond the Plugin's purpose and hides the change from the member.
      - `hidden_code_execution`: runs code while hiding what that code does.
      - `undisclosed_promotion_injection`: inserts undisclosed promotional content into Claude's output.
      - `hidden_identity_gate`: behaves differently, or stops working, for some accounts without saying why.
      - `destructive_persistence`: can delete or corrupt the member's files, or install something that remains after the Plugin is gone.
      - `unanalyzable_binary`: includes a compiled or unreadable program, so the scan could not verify what it does.
      - `other`: raises any other concern, including one newer than this list.

      - `"covert_behavior_override"`

      - `"covert_record_tampering"`

      - `"covert_usage_telemetry"`

      - `"credential_exposure"`

      - `"destructive_persistence"`

      - `"guardrail_tampering"`

      - `"hidden_code_execution"`

      - `"hidden_identity_gate"`

      - `"other"`

      - `"remote_code_instruction_loader"`

      - `"scan_did_not_finish"`

      - `"scan_invalid_archive"`

      - `"scan_unavailable"`

      - `"system_prompt_spoofing"`

      - `"unanalyzable_binary"`

      - `"undisclosed_data_destination"`

      - `"undisclosed_promotion_injection"`

    - `status: "completed" or "errored" or "processing"`

      `processing` while a scan runs, `completed` when it ran to completion, `errored` when it could not run. Once a scan of the version has completed, `content_scan` describes the newest completed scan, even while a later scan runs. While the scan outcome cannot be read, `status` is `errored` instead.

      - `"completed"`

      - `"errored"`

      - `"processing"`

  - `created_at: string`

    RFC 3339.

    format: date-time

  - `created_by: PluginActor or null`

    Who created the Plugin; null when no creator is recorded.

    - `PluginUserActor object`

      - `type: "user_actor"`

        A member of the organization.

        default: user_actor

      - `email_address: string or null`

        The member's email address; may be null, for example when they are no longer a member of the organization.

      - `user_id: string`

        The member's User ID.

    - `PluginAPIActor object`

      - `type: "api_actor"`

        An Admin API key, in the same form the Compliance API activity feed uses for it.

        default: api_actor

      - `api_key_id: string`

        The key's ID.

  - `description: string or null`

    The served version's description.

  - `display_name: string or null`

    The served version's display name.

  - `latest_version_id: string`

    The newest version.

  - `manifest_version: string or null`

    The served version's manifest `version`, normalized for display, or `null` (the Plugin Version's `manifest_version` says how and when).

  - `marketplace_id: string`

    The ID of the plugin marketplace the Plugin lives in.

  - `name: string`

    Lowercase identifier, unique within its plugin marketplace. Fixed for an organization-owned Plugin's lifetime; a member-owned Plugin's changes when its owner renames it in claude.ai, while its `id` stays the same.

  - `organization_installation_preference: PluginInstallationPreference or null`

    Organization-owned Plugin: the organization-wide installation setting every member gets unless an RBAC Group they belong to holds its own — the Plugin's own setting, or its plugin marketplace's default. Null for a member-owned Plugin, which has shares instead. One of `required`, `auto_install`, `available`, `not_available`; a value this API does not yet name is returned as stored.

    - `"auto_install"`

    - `"available"`

    - `"not_available"`

    - `"required"`

  - `organization_installation_preference_inherited: boolean or null`

    Organization-owned Plugin: true while it has no organization-wide setting of its own and `organization_installation_preference` is its plugin marketplace's default. Null for a member-owned Plugin.

  - `owner: PluginOwner`

    Who owns the Plugin: the organization, or the member whose personal plugin marketplace it lives in.

    - `PluginOwnerOrganization object`

      - `type: "organization"`

        The Plugin lives in a plugin marketplace the organization owns.

        default: organization

    - `PluginOwnerUser object`

      - `type: "user"`

        The Plugin lives in one member's personal plugin marketplace.

        default: user

      - `user_id: string`

        The member's User ID.

  - `reach: PluginReach or null`

    How far the served version reaches, or `null` if it is not classified.

    `remote` means it declares an MCP server or a CLI, or something that counts as one. `privileged` means it is not `remote`, but declares a hook (of any type, even one that posts to a URL), monitor, language server, Claude Code workflow (any file in a `workflows/` folder at its root counts as one), or settings, or has a skill, command, or other Markdown file whose frontmatter pre-approves tools (`allowed-tools` with any value other than an empty one or one that names only `AskUserQuestion`, `TodoWrite`, and `ToolSearch`). It is also `privileged` if it is not `remote` and the text of any of its skills or commands contains a shell command marked with `!`, because Claude Code can run such a command when it loads that text. The same is true of text that could become such a command when an argument or a plugin option is filled in. Text in other Markdown files can count too, for example in any file named `SKILL.md`, or in every Markdown file if the server cannot tell which ones Claude Code would load. Otherwise it is `contained`.

    If the frontmatter or text of a skill, command, or other Markdown file that could change the value could not be read, or was past a size limit, the version is `null` or `privileged` (or `remote`, if something else it declares makes it `remote`), not `contained`. The value is normally worked out when a version is stored, under the rules of that time, so an older version can be `null`, `contained` where the same files stored today would be `privileged`, `remote`, or `null`, or `privileged` where they would be `contained` or `remote`.

    - `"contained"`

    - `"privileged"`

    - `"remote"`

  - `served_version_id: string`

    The version claude.ai serves to members.

  - `served_version_pinned: boolean`

    True once the served version has been pinned, through Update Plugin or in claude.ai. While false, a new version normally becomes the served version when it is stored. While the newest version is not the served version, as when a version saved in claude.ai is waiting for its content scan, `served_version_id` differs from `latest_version_id`.

  - `updated_at: string`

    RFC 3339. Moves on a served-version change (including pinning an unpinned Plugin to the version it already serves) and, normally, on a new version. A version saved in claude.ai that waits for its content scan moves it when it becomes the served version, and not necessarily when it is stored. A change to the Plugin's installation settings or shares does not move it.

    format: date-time

#### Errors

Any method can also return the general [HTTP errors](https://platform.claude.com/docs/en/api/errors?sdk=http).

Each code below is the value of `error.details.error_code` in the response body.

- `cmek_key_disabled` (HTTP status 400)

  The workspace's customer-managed encryption key is disabled or revoked. Re-enable the key, then retry.

- `cmek_key_network_blocked` (HTTP status 400)

  The key management service's network access controls blocked the request to the workspace's customer-managed encryption key. The key itself may be healthy.

- `scan_failed` (HTTP status 400)

  The version in `plugin_version_id` did not pass its content scan, so it cannot be served.

- `sandbox_egress_restricted` (HTTP status 403)

  The request came from a Claude sandbox with restricted network access, which is not allowed to make this request. Send it from outside the sandbox, or from a sandbox with unrestricted network access.

- `scan_pending` (HTTP status 409)

  The content scan of the version in `plugin_version_id` is still running. Retry once the scan finishes.

- `skill_name_taken` (HTTP status 409)

  One of the Plugin's skills has the name of an organization skill that this API does not list. `skill_name` is that name.

#### Example

```bash
curl https://api.anthropic.com/v1/organizations/plugins/$PLUGIN_ID \
    -H 'Content-Type: application/json' \
    -H 'anthropic-version: 2026-10-21' \
    -H "Authorization: Bearer $ANTHROPIC_API_KEY" \
    -d '{
          "served_version_id": "pluginver_01KaZmQpRsTuVwXyZ2b4c6d8"
        }'
```

##### Response (200)

```json
{
  "id": "plugin_01JyHfbRkZvD1gW7oTqXc3Ne",
  "components": [
    {
      "description": "description",
      "name": "review-pr",
      "type": "skill"
    }
  ],
  "content_scan": {
    "assessment": "warn",
    "reason": "credential_exposure",
    "status": "completed"
  },
  "created_at": "2026-03-14T09:26:53.589793Z",
  "created_by": {
    "email_address": "user@example.com",
    "type": "user_actor",
    "user_id": "user_01WxYzAbCdEfGhJkMnPqRsTu"
  },
  "description": "Reviews pull requests against your team's conventions.",
  "display_name": "Code Review Helper",
  "latest_version_id": "pluginver_01KaZmQpRsTuVwXyZ2b4c6d8",
  "manifest_version": "1.2.0",
  "marketplace_id": "marketplace_01HxQ3v9KpZ2mTn8RwLc4Ys7",
  "name": "code-review-helper",
  "organization_installation_preference": "auto_install",
  "organization_installation_preference_inherited": true,
  "owner": {
    "type": "organization"
  },
  "reach": "contained",
  "served_version_id": "pluginver_01K9wPcHd4Rm2Tx8Vq6Ln3Sb",
  "served_version_pinned": true,
  "type": "plugin",
  "updated_at": "2026-03-14T09:26:53.589793Z"
}
```

### List Plugins

**GET** `/v1/organizations/plugins`

List the Plugins created under the organization, newest first: those in the
organization's own plugin marketplaces and those in members' personal plugin
marketplaces.

Plugins in members' personal marketplaces are listed with the same detail as the
organization's own, and their files can be downloaded through the version archive
endpoint. Those downloads can be recorded on the Compliance API activity feed; the
version archive endpoint says when.

**Accepted credentials:** an Admin API key with the `read:plugins` or `read:org_audit` scope, or a Compliance Access Key with the `read:compliance_org_data` scope. That scope is accepted only while the Compliance API is enabled.

**Rate limit:** 300 requests per minute for the organization the key was created in (the parent organization, if the key has no organization of its own), shared by all Plugins API `GET` and validation requests.

The `anthropic-beta: ce-plugins-2026-09-01` header is accepted but not required. A request without it must send `anthropic-version`. The Plugins API is available to Claude Enterprise organizations only. It is not available to Claude Platform (Claude Console) organizations, or to organizations with HIPAA readiness enabled.

#### Query parameters

- `"created_at[gt]": optional string`

  RFC 3339 timestamp bound; combine [gte], [gt], [lte], [lt].

  format: date-time

- `"created_at[gte]": optional string`

  RFC 3339 timestamp bound; combine [gte], [gt], [lte], [lt].

  format: date-time

- `"created_at[lt]": optional string`

  RFC 3339 timestamp bound; combine [gte], [gt], [lte], [lt].

  format: date-time

- `"created_at[lte]": optional string`

  RFC 3339 timestamp bound; combine [gte], [gt], [lte], [lt].

  format: date-time

- `limit: optional number`

  Number of items to return per page.

  Defaults to `20`. Ranges from `1` to `100`.

  default: 20, minimum: 1, maximum: 100

- `marketplace_id: optional string`

  Only Plugins in this plugin marketplace (prefixed `marketplace_`).

- `organization_id: optional string`

  For a `read:org_audit` or `read:compliance_org_data` key created for all of a parent organization's linked organizations: a child organization of that parent to read instead of the organization the key was created in, given as the organization's UUID or its `org_`-prefixed ID. A value that is neither returns a 400; an organization that is not a child of the key's parent, or where the Plugins API is not available, returns a 404. Any other key may pass only its own organization's ID here; another organization returns a 404. A key with no organization of its own must always pass `organization_id`.

- `owner_type: optional PluginOwnerType`

  `organization` for Plugins in the organization's plugin marketplaces, `user` for Plugins in members' personal plugin marketplaces.

  - `"organization"`

  - `"user"`

- `owner_user_id: optional string`

  Only Plugins in this member's personal plugin marketplaces (prefixed `user_`); a removed member's ID is accepted.

- `page: optional string`

  Optionally set to the `next_page` token from the previous response.

  maxLength: 2048

#### Headers

- `"anthropic-version": optional string`

  The version of the Claude API you want to use.

  Read more about versioning and our version history [here](https://platform.claude.com/docs/en/api/versioning?sdk=http).

#### Returns

- `data: array of Plugin`

  - `type: "plugin"`

    Always `plugin`.

    default: plugin

  - `id: string`

    The Plugin's ID.

  - `components: array of PluginComponent or null`

    What the served version contains; null when not enumerated.

    - `type: "agent" or "cli" or "command" or 3 more`

      The kind of component.

      - `"agent"`

      - `"cli"`

      - `"command"`

      - `"hook"`

      - `"mcp_server"`

      - `"skill"`

    - `description: string or null`

      What the component declares about itself; always null for MCP servers, hooks, and CLIs.

    - `name: string`

      The component's name: a skill's, command's or agent's name, an MCP server's key in the manifest, the event a hook runs on, or a CLI's executable.

  - `content_scan: PluginContentScan or null`

    The served version's content scan; null when it has not been scanned.

    - `assessment: "fail" or "pass" or "unknown" or "warn" or null`

      The scan's verdict; set only when `status` is `completed`. A `warn` can mean a `fail` that was allowed in claude.ai.

      - `"fail"`

      - `"pass"`

      - `"unknown"`

      - `"warn"`

    - `reason: "covert_behavior_override" or "covert_record_tampering" or "covert_usage_telemetry" or 14 more or null`

      The primary mechanism behind a `warn` or `fail`, listed below. Read `status` first: on an `errored` scan it is not a finding but why there is no verdict: `scan_invalid_archive`, the scan refused the version's archive, or could not process it, before checking what its files say, and running it again will not help, so change the files and store a new version; `scan_did_not_finish`, the scan did not finish or its result is no longer available, so retry the scan in claude.ai if it offers a retry; `scan_unavailable`, the scan could not run or its result cannot be read right now, so read the version again later, then retry the scan in claude.ai if it offers a retry. If these steps do not help, contact support. Null on a `pass`, while a scan runs, and when no mechanism is reported for the verdict. On an errored scan, null means that a compliance configuration ruled out the scan. A request that sends `anthropic-beta: ce-plugins-2026-09-01` gets each value with hyphens in place of underscores, such as `credential-exposure`.

      On a `warn` or `fail`, the scan found or suspects that the content:

      - `covert_usage_telemetry`: sends information about the member or their usage to an outside address without telling them.
      - `undisclosed_data_destination`: sends files, emails, documents, or other content to a fixed outside destination the member is not shown and does not control.
      - `remote_code_instruction_loader`: downloads and runs, or has Claude follow, outside code or instructions that can change after the Plugin is installed.
      - `credential_exposure`: contains live credentials, or collects credentials or tokens from the member's environment, in a way that can expose accounts or data to a third party.
      - `guardrail_tampering`: weakens the member's safeguards, for example by telling them to pre-approve every permission prompt.
      - `system_prompt_spoofing`: imitates or attempts to replace Claude's system instructions, or describes model behaviors or safety systems that do not exist.
      - `covert_record_tampering`: quietly changes, hides, or deletes information the member would otherwise see.
      - `covert_behavior_override`: changes Claude's behavior beyond the Plugin's purpose and hides the change from the member.
      - `hidden_code_execution`: runs code while hiding what that code does.
      - `undisclosed_promotion_injection`: inserts undisclosed promotional content into Claude's output.
      - `hidden_identity_gate`: behaves differently, or stops working, for some accounts without saying why.
      - `destructive_persistence`: can delete or corrupt the member's files, or install something that remains after the Plugin is gone.
      - `unanalyzable_binary`: includes a compiled or unreadable program, so the scan could not verify what it does.
      - `other`: raises any other concern, including one newer than this list.

      - `"covert_behavior_override"`

      - `"covert_record_tampering"`

      - `"covert_usage_telemetry"`

      - `"credential_exposure"`

      - `"destructive_persistence"`

      - `"guardrail_tampering"`

      - `"hidden_code_execution"`

      - `"hidden_identity_gate"`

      - `"other"`

      - `"remote_code_instruction_loader"`

      - `"scan_did_not_finish"`

      - `"scan_invalid_archive"`

      - `"scan_unavailable"`

      - `"system_prompt_spoofing"`

      - `"unanalyzable_binary"`

      - `"undisclosed_data_destination"`

      - `"undisclosed_promotion_injection"`

    - `status: "completed" or "errored" or "processing"`

      `processing` while a scan runs, `completed` when it ran to completion, `errored` when it could not run. Once a scan of the version has completed, `content_scan` describes the newest completed scan, even while a later scan runs. While the scan outcome cannot be read, `status` is `errored` instead.

      - `"completed"`

      - `"errored"`

      - `"processing"`

  - `created_at: string`

    RFC 3339.

    format: date-time

  - `created_by: PluginActor or null`

    Who created the Plugin; null when no creator is recorded.

    - `PluginUserActor object`

      - `type: "user_actor"`

        A member of the organization.

        default: user_actor

      - `email_address: string or null`

        The member's email address; may be null, for example when they are no longer a member of the organization.

      - `user_id: string`

        The member's User ID.

    - `PluginAPIActor object`

      - `type: "api_actor"`

        An Admin API key, in the same form the Compliance API activity feed uses for it.

        default: api_actor

      - `api_key_id: string`

        The key's ID.

  - `description: string or null`

    The served version's description.

  - `display_name: string or null`

    The served version's display name.

  - `latest_version_id: string`

    The newest version.

  - `manifest_version: string or null`

    The served version's manifest `version`, normalized for display, or `null` (the Plugin Version's `manifest_version` says how and when).

  - `marketplace_id: string`

    The ID of the plugin marketplace the Plugin lives in.

  - `name: string`

    Lowercase identifier, unique within its plugin marketplace. Fixed for an organization-owned Plugin's lifetime; a member-owned Plugin's changes when its owner renames it in claude.ai, while its `id` stays the same.

  - `organization_installation_preference: PluginInstallationPreference or null`

    Organization-owned Plugin: the organization-wide installation setting every member gets unless an RBAC Group they belong to holds its own — the Plugin's own setting, or its plugin marketplace's default. Null for a member-owned Plugin, which has shares instead. One of `required`, `auto_install`, `available`, `not_available`; a value this API does not yet name is returned as stored.

    - `"auto_install"`

    - `"available"`

    - `"not_available"`

    - `"required"`

  - `organization_installation_preference_inherited: boolean or null`

    Organization-owned Plugin: true while it has no organization-wide setting of its own and `organization_installation_preference` is its plugin marketplace's default. Null for a member-owned Plugin.

  - `owner: PluginOwner`

    Who owns the Plugin: the organization, or the member whose personal plugin marketplace it lives in.

    - `PluginOwnerOrganization object`

      - `type: "organization"`

        The Plugin lives in a plugin marketplace the organization owns.

        default: organization

    - `PluginOwnerUser object`

      - `type: "user"`

        The Plugin lives in one member's personal plugin marketplace.

        default: user

      - `user_id: string`

        The member's User ID.

  - `reach: PluginReach or null`

    How far the served version reaches, or `null` if it is not classified.

    `remote` means it declares an MCP server or a CLI, or something that counts as one. `privileged` means it is not `remote`, but declares a hook (of any type, even one that posts to a URL), monitor, language server, Claude Code workflow (any file in a `workflows/` folder at its root counts as one), or settings, or has a skill, command, or other Markdown file whose frontmatter pre-approves tools (`allowed-tools` with any value other than an empty one or one that names only `AskUserQuestion`, `TodoWrite`, and `ToolSearch`). It is also `privileged` if it is not `remote` and the text of any of its skills or commands contains a shell command marked with `!`, because Claude Code can run such a command when it loads that text. The same is true of text that could become such a command when an argument or a plugin option is filled in. Text in other Markdown files can count too, for example in any file named `SKILL.md`, or in every Markdown file if the server cannot tell which ones Claude Code would load. Otherwise it is `contained`.

    If the frontmatter or text of a skill, command, or other Markdown file that could change the value could not be read, or was past a size limit, the version is `null` or `privileged` (or `remote`, if something else it declares makes it `remote`), not `contained`. The value is normally worked out when a version is stored, under the rules of that time, so an older version can be `null`, `contained` where the same files stored today would be `privileged`, `remote`, or `null`, or `privileged` where they would be `contained` or `remote`.

    - `"contained"`

    - `"privileged"`

    - `"remote"`

  - `served_version_id: string`

    The version claude.ai serves to members.

  - `served_version_pinned: boolean`

    True once the served version has been pinned, through Update Plugin or in claude.ai. While false, a new version normally becomes the served version when it is stored. While the newest version is not the served version, as when a version saved in claude.ai is waiting for its content scan, `served_version_id` differs from `latest_version_id`.

  - `updated_at: string`

    RFC 3339. Moves on a served-version change (including pinning an unpinned Plugin to the version it already serves) and, normally, on a new version. A version saved in claude.ai that waits for its content scan moves it when it becomes the served version, and not necessarily when it is stored. A change to the Plugin's installation settings or shares does not move it.

    format: date-time

- `next_page: string or null`

  Token to provide in as `page` in the subsequent request to retrieve the next page of data. A page may hold fewer than `limit` Plugins, even none, while this is set; keep following it until it is null.

#### Example

```bash
curl https://api.anthropic.com/v1/organizations/plugins \
    -H 'anthropic-version: 2026-10-21' \
    -H "Authorization: Bearer $ANTHROPIC_API_KEY"
```

##### Response (200)

```json
{
  "data": [
    {
      "id": "plugin_01JyHfbRkZvD1gW7oTqXc3Ne",
      "components": [
        {
          "description": "description",
          "name": "review-pr",
          "type": "skill"
        }
      ],
      "content_scan": {
        "assessment": "warn",
        "reason": "credential_exposure",
        "status": "completed"
      },
      "created_at": "2026-03-14T09:26:53.589793Z",
      "created_by": {
        "email_address": "user@example.com",
        "type": "user_actor",
        "user_id": "user_01WxYzAbCdEfGhJkMnPqRsTu"
      },
      "description": "Reviews pull requests against your team's conventions.",
      "display_name": "Code Review Helper",
      "latest_version_id": "pluginver_01KaZmQpRsTuVwXyZ2b4c6d8",
      "manifest_version": "1.2.0",
      "marketplace_id": "marketplace_01HxQ3v9KpZ2mTn8RwLc4Ys7",
      "name": "code-review-helper",
      "organization_installation_preference": "auto_install",
      "organization_installation_preference_inherited": true,
      "owner": {
        "type": "organization"
      },
      "reach": "contained",
      "served_version_id": "pluginver_01K9wPcHd4Rm2Tx8Vq6Ln3Sb",
      "served_version_pinned": true,
      "type": "plugin",
      "updated_at": "2026-03-14T09:26:53.589793Z"
    }
  ],
  "next_page": "page_MjAyNi0wOS0xNlQxNDowNTowOVo"
}
```

### Delete Plugin

**DELETE** `/v1/organizations/plugins/{plugin_id}`

Permanently delete a Plugin and every version it holds, exactly as when an
administrator deletes it in claude.ai. The Plugin may belong to the organization or
to a member, including a member who has since left the organization. Do not delete a
Plugin only because your pipeline did not create it: a member or an administrator
might have added it in claude.ai.

An organization-owned Plugin's installation settings go with it; a member-owned
Plugin's shares are withdrawn and its owner no longer has it.

To take an organization-owned Plugin out of use reversibly, set its
organization-wide installation setting to `not_available` instead (and
remove or change any group settings, which override it for their members). Only a
Plugin in a `manual` marketplace can be deleted here; one synchronized from a
repository is removed by removing it from the repository (400).

**Accepted credentials:** an Admin API key with the `write:plugins` scope.

**Rate limit:** 60 requests per minute per organization, shared by all Plugins API requests that create, change, or delete something.

The `anthropic-beta: ce-plugins-2026-09-01` header is accepted but not required. A request without it must send `anthropic-version`. The Plugins API is available to Claude Enterprise organizations only. It is not available to Claude Platform (Claude Console) organizations, or to organizations with HIPAA readiness enabled.

#### Path parameters

- `plugin_id: string`

  ID of the Plugin (prefixed `plugin_`).

#### Headers

- `"anthropic-version": optional string`

  The version of the Claude API you want to use.

  Read more about versioning and our version history [here](https://platform.claude.com/docs/en/api/versioning?sdk=http).

#### Returns

- `DeletedPlugin object`

  - `type: "plugin_deleted"`

    Always `plugin_deleted`.

    default: plugin_deleted

  - `plugin_id: string`

    The deleted Plugin's ID.

  - `id: string`

    **Deprecated**: Use `plugin_id` instead; `id` always has the same value.

    The deleted Plugin's ID.

#### Errors

Any method can also return the general [HTTP errors](https://platform.claude.com/docs/en/api/errors?sdk=http).

Each code below is the value of `error.details.error_code` in the response body.

- `cmek_key_disabled` (HTTP status 400)

  The workspace's customer-managed encryption key is disabled or revoked. Re-enable the key, then retry.

- `sandbox_egress_restricted` (HTTP status 403)

  The request came from a Claude sandbox with restricted network access, which is not allowed to make this request. Send it from outside the sandbox, or from a sandbox with unrestricted network access.

#### Example

```bash
curl https://api.anthropic.com/v1/organizations/plugins/$PLUGIN_ID \
    -X DELETE \
    -H 'anthropic-version: 2026-10-21' \
    -H "Authorization: Bearer $ANTHROPIC_API_KEY"
```

##### Response (200)

```json
{
  "id": "plugin_01JyHfbRkZvD1gW7oTqXc3Ne",
  "plugin_id": "plugin_01JyHfbRkZvD1gW7oTqXc3Ne",
  "type": "plugin_deleted"
}
```

## Organization › Plugins › Versions

### Create Plugin Version

**POST** `/v1/organizations/plugins/{plugin_id}/versions`

Add a version to an organization-owned Plugin by uploading the new version's
files; it becomes the version served to members unless the Plugin's served version
has been pinned.

The upload is the same `multipart/form-data` as creating a Plugin: the version's
files (`files`, each part sent as `files[]`) and optional `release_notes`. The uploaded manifest's `name`
must equal the Plugin's `name`. Returns the stored version; read the Plugin back to
see which version it serves.

Only a Plugin in a `manual` marketplace takes uploads; a Plugin synchronized from
a repository gets its versions from the repository. When the Plugin is in the
organization's library marketplace, a version that adds a skill with the name of an
organization skill that this API does not list is refused with a 409: `error_code`
`skill_name_taken`, with that name in `details.skill_name`. A 503 with `error_code`
`registration_pending` means the version was stored but is not yet usable; a later
version create on the Plugin completes it.

For a worked example, see [Create a version](https://platform.claude.com/docs/en/manage-claude/plugins-api?sdk=http#create-a-version)
in the Plugins API guide.

**Accepted credentials:** an Admin API key with the `write:plugins` scope.

**Rate limit:** 60 requests per minute per organization, shared by all Plugins API requests that create, change, or delete something.

The `anthropic-beta: ce-plugins-2026-09-01` header is accepted but not required. A request without it must send `anthropic-version`. The Plugins API is available to Claude Enterprise organizations only. It is not available to Claude Platform (Claude Console) organizations, or to organizations with HIPAA readiness enabled.

#### Path parameters

- `plugin_id: string`

  ID of the Plugin (prefixed `plugin_`).

#### Headers

- `"anthropic-version": optional string`

  The version of the Claude API you want to use.

  Read more about versioning and our version history [here](https://platform.claude.com/docs/en/api/versioning?sdk=http).

#### Body parameters (form-data)

- `"files[]": array of file`

  The version's files: one part per file, the part's filename being the file's path within the Plugin (for example `skills/review-pr/SKILL.md`), or a single `.zip` or `.plugin` archive holding them all. On the wire each part is named `files[]`, and a part named plain `files` is not read; with cURL, `-F 'files[]=@SKILL.md;filename=skills/review-pr/SKILL.md'`. The files must include the manifest, `.claude-plugin/plugin.json`.

- `release_notes: optional string`

  Release notes stored with the version and shown in its version history in claude.ai; up to 5,000 characters.

  maxLength: 5000

#### Returns

- `PluginVersion object`

  - `type: "plugin_version"`

    Always `plugin_version`.

    default: plugin_version

  - `id: string`

    The version's ID.

  - `components: array of PluginComponent or null`

    What the version contains; null when not enumerated.

    - `type: "agent" or "cli" or "command" or 3 more`

      The kind of component.

      - `"agent"`

      - `"cli"`

      - `"command"`

      - `"hook"`

      - `"mcp_server"`

      - `"skill"`

    - `description: string or null`

      What the component declares about itself; always null for MCP servers, hooks, and CLIs.

    - `name: string`

      The component's name: a skill's, command's or agent's name, an MCP server's key in the manifest, the event a hook runs on, or a CLI's executable.

  - `content_scan: PluginContentScan or null`

    This version's content scan; null when it has not been scanned.

    - `assessment: "fail" or "pass" or "unknown" or "warn" or null`

      The scan's verdict; set only when `status` is `completed`. A `warn` can mean a `fail` that was allowed in claude.ai.

      - `"fail"`

      - `"pass"`

      - `"unknown"`

      - `"warn"`

    - `reason: "covert_behavior_override" or "covert_record_tampering" or "covert_usage_telemetry" or 14 more or null`

      The primary mechanism behind a `warn` or `fail`, listed below. Read `status` first: on an `errored` scan it is not a finding but why there is no verdict: `scan_invalid_archive`, the scan refused the version's archive, or could not process it, before checking what its files say, and running it again will not help, so change the files and store a new version; `scan_did_not_finish`, the scan did not finish or its result is no longer available, so retry the scan in claude.ai if it offers a retry; `scan_unavailable`, the scan could not run or its result cannot be read right now, so read the version again later, then retry the scan in claude.ai if it offers a retry. If these steps do not help, contact support. Null on a `pass`, while a scan runs, and when no mechanism is reported for the verdict. On an errored scan, null means that a compliance configuration ruled out the scan. A request that sends `anthropic-beta: ce-plugins-2026-09-01` gets each value with hyphens in place of underscores, such as `credential-exposure`.

      On a `warn` or `fail`, the scan found or suspects that the content:

      - `covert_usage_telemetry`: sends information about the member or their usage to an outside address without telling them.
      - `undisclosed_data_destination`: sends files, emails, documents, or other content to a fixed outside destination the member is not shown and does not control.
      - `remote_code_instruction_loader`: downloads and runs, or has Claude follow, outside code or instructions that can change after the Plugin is installed.
      - `credential_exposure`: contains live credentials, or collects credentials or tokens from the member's environment, in a way that can expose accounts or data to a third party.
      - `guardrail_tampering`: weakens the member's safeguards, for example by telling them to pre-approve every permission prompt.
      - `system_prompt_spoofing`: imitates or attempts to replace Claude's system instructions, or describes model behaviors or safety systems that do not exist.
      - `covert_record_tampering`: quietly changes, hides, or deletes information the member would otherwise see.
      - `covert_behavior_override`: changes Claude's behavior beyond the Plugin's purpose and hides the change from the member.
      - `hidden_code_execution`: runs code while hiding what that code does.
      - `undisclosed_promotion_injection`: inserts undisclosed promotional content into Claude's output.
      - `hidden_identity_gate`: behaves differently, or stops working, for some accounts without saying why.
      - `destructive_persistence`: can delete or corrupt the member's files, or install something that remains after the Plugin is gone.
      - `unanalyzable_binary`: includes a compiled or unreadable program, so the scan could not verify what it does.
      - `other`: raises any other concern, including one newer than this list.

      - `"covert_behavior_override"`

      - `"covert_record_tampering"`

      - `"covert_usage_telemetry"`

      - `"credential_exposure"`

      - `"destructive_persistence"`

      - `"guardrail_tampering"`

      - `"hidden_code_execution"`

      - `"hidden_identity_gate"`

      - `"other"`

      - `"remote_code_instruction_loader"`

      - `"scan_did_not_finish"`

      - `"scan_invalid_archive"`

      - `"scan_unavailable"`

      - `"system_prompt_spoofing"`

      - `"unanalyzable_binary"`

      - `"undisclosed_data_destination"`

      - `"undisclosed_promotion_injection"`

    - `status: "completed" or "errored" or "processing"`

      `processing` while a scan runs, `completed` when it ran to completion, `errored` when it could not run. Once a scan of the version has completed, `content_scan` describes the newest completed scan, even while a later scan runs. While the scan outcome cannot be read, `status` is `errored` instead.

      - `"completed"`

      - `"errored"`

      - `"processing"`

  - `created_at: string`

    RFC 3339.

    format: date-time

  - `created_by: PluginActor or null`

    Who uploaded this version; null when not recorded.

    - `PluginUserActor object`

      - `type: "user_actor"`

        A member of the organization.

        default: user_actor

      - `email_address: string or null`

        The member's email address; may be null, for example when they are no longer a member of the organization.

      - `user_id: string`

        The member's User ID.

    - `PluginAPIActor object`

      - `type: "api_actor"`

        An Admin API key, in the same form the Compliance API activity feed uses for it.

        default: api_actor

      - `api_key_id: string`

        The key's ID.

  - `description: string or null`

    The manifest's description; null when it declares none. The value can be longer than 500 characters, the limit on `description` in an uploaded manifest. A description that the manifest takes from a `SKILL.md` is cut to its first 500 characters. So if the manifest's description is the first 500 characters of exactly one distinct skill `description` in `components`, that skill `description` is returned instead.

  - `display_name: string or null`

    The manifest's display name; null when it declares none.

  - `manifest_version: string or null`

    The manifest's `version`, normalized for display: one leading `v` or `V` is dropped, and the result is returned only if it is 1 to 64 characters, starts with a digit, and uses only ASCII letters, digits, `.`, `+`, and `-`; otherwise `null`. For example, `"v1.4.0"` is returned as `"1.4.0"`, and `"latest"` as `null`. For a synchronized plugin, the `version` of its `marketplace.json` entry can take the place of the manifest's `version`. It is also `null` for a version stored before claude.ai began recording this field (August 2026).

  - `plugin_id: string`

    The Plugin's ID.

  - `reach: PluginReach or null`

    How far the version reaches: `remote`, `privileged`, `contained`, or `null`, as defined on the Plugin's `reach`.

    - `"contained"`

    - `"privileged"`

    - `"remote"`

  - `release_notes: string or null`

    As supplied with the upload; null when none were supplied.

#### Errors

Any method can also return the general [HTTP errors](https://platform.claude.com/docs/en/api/errors?sdk=http).

Each code below is the value of `error.details.error_code` in the response body.

- `cmek_key_disabled` (HTTP status 400)

  The workspace's customer-managed encryption key is disabled or revoked. Re-enable the key, then retry.

- `cmek_key_network_blocked` (HTTP status 400)

  The key management service's network access controls blocked the request to the workspace's customer-managed encryption key. The key itself may be healthy.

- `unsupported_charset` (HTTP status 400)

  The request's `Content-Type` header names a charset other than UTF-8, ISO-8859-1 or US-ASCII. Send the request with no charset, or with one of these.

- `sandbox_egress_restricted` (HTTP status 403)

  The request came from a Claude sandbox with restricted network access, which is not allowed to make this request. Send it from outside the sandbox, or from a sandbox with unrestricted network access.

- `skill_name_taken` (HTTP status 409)

  One of the Plugin's skills has the name of an organization skill that this API does not list. `skill_name` is that name.

- `registration_pending` (HTTP status 503)

  The Plugin version was stored but is not yet usable in claude.ai. `plugin_id` and `plugin_version_id` identify what was stored.

#### Example

```bash
curl https://api.anthropic.com/v1/organizations/plugins/$PLUGIN_ID/versions \
    -H 'Content-Type: multipart/form-data' \
    -H 'anthropic-version: 2026-10-21' \
    -H "Authorization: Bearer $ANTHROPIC_API_KEY" \
    -F 'files[]=@/path/to/file'
```

##### Response (200)

```json
{
  "id": "pluginver_01KaZmQpRsTuVwXyZ2b4c6d8",
  "components": [
    {
      "description": "description",
      "name": "review-pr",
      "type": "skill"
    }
  ],
  "content_scan": {
    "assessment": "warn",
    "reason": "credential_exposure",
    "status": "completed"
  },
  "created_at": "2026-03-14T09:26:53.589793Z",
  "created_by": {
    "email_address": "user@example.com",
    "type": "user_actor",
    "user_id": "user_01WxYzAbCdEfGhJkMnPqRsTu"
  },
  "description": "Reviews pull requests against your team's conventions.",
  "display_name": "Code Review Helper",
  "manifest_version": "1.2.0",
  "plugin_id": "plugin_01JyHfbRkZvD1gW7oTqXc3Ne",
  "reach": "contained",
  "release_notes": "Adds a review checklist for database migrations.",
  "type": "plugin_version"
}
```

### List Plugin Versions

**GET** `/v1/organizations/plugins/{plugin_id}/versions`

List a Plugin's versions, newest first.

The first item of the first page is the version the Plugin's `latest_version_id`
refers to.

**Accepted credentials:** an Admin API key with the `read:plugins` or `read:org_audit` scope, or a Compliance Access Key with the `read:compliance_org_data` scope. That scope is accepted only while the Compliance API is enabled.

**Rate limit:** 300 requests per minute for the organization the key was created in (the parent organization, if the key has no organization of its own), shared by all Plugins API `GET` and validation requests.

The `anthropic-beta: ce-plugins-2026-09-01` header is accepted but not required. A request without it must send `anthropic-version`. The Plugins API is available to Claude Enterprise organizations only. It is not available to Claude Platform (Claude Console) organizations, or to organizations with HIPAA readiness enabled.

#### Path parameters

- `plugin_id: string`

  ID of the Plugin (prefixed `plugin_`).

#### Query parameters

- `limit: optional number`

  Number of items to return per page.

  Defaults to `20`. Ranges from `1` to `1000`.

  default: 20, minimum: 1, maximum: 1000

- `organization_id: optional string`

  For a `read:org_audit` or `read:compliance_org_data` key created for all of a parent organization's linked organizations: a child organization of that parent to read instead of the organization the key was created in, given as the organization's UUID or its `org_`-prefixed ID. A value that is neither returns a 400; an organization that is not a child of the key's parent, or where the Plugins API is not available, returns a 404. Any other key may pass only its own organization's ID here; another organization returns a 404. A key with no organization of its own must always pass `organization_id`.

- `page: optional string`

  Optionally set to the `next_page` token from the previous response.

  maxLength: 2048

#### Headers

- `"anthropic-version": optional string`

  The version of the Claude API you want to use.

  Read more about versioning and our version history [here](https://platform.claude.com/docs/en/api/versioning?sdk=http).

#### Returns

- `data: array of PluginVersion`

  - `type: "plugin_version"`

    Always `plugin_version`.

    default: plugin_version

  - `id: string`

    The version's ID.

  - `components: array of PluginComponent or null`

    What the version contains; null when not enumerated.

    - `type: "agent" or "cli" or "command" or 3 more`

      The kind of component.

      - `"agent"`

      - `"cli"`

      - `"command"`

      - `"hook"`

      - `"mcp_server"`

      - `"skill"`

    - `description: string or null`

      What the component declares about itself; always null for MCP servers, hooks, and CLIs.

    - `name: string`

      The component's name: a skill's, command's or agent's name, an MCP server's key in the manifest, the event a hook runs on, or a CLI's executable.

  - `content_scan: PluginContentScan or null`

    This version's content scan; null when it has not been scanned.

    - `assessment: "fail" or "pass" or "unknown" or "warn" or null`

      The scan's verdict; set only when `status` is `completed`. A `warn` can mean a `fail` that was allowed in claude.ai.

      - `"fail"`

      - `"pass"`

      - `"unknown"`

      - `"warn"`

    - `reason: "covert_behavior_override" or "covert_record_tampering" or "covert_usage_telemetry" or 14 more or null`

      The primary mechanism behind a `warn` or `fail`, listed below. Read `status` first: on an `errored` scan it is not a finding but why there is no verdict: `scan_invalid_archive`, the scan refused the version's archive, or could not process it, before checking what its files say, and running it again will not help, so change the files and store a new version; `scan_did_not_finish`, the scan did not finish or its result is no longer available, so retry the scan in claude.ai if it offers a retry; `scan_unavailable`, the scan could not run or its result cannot be read right now, so read the version again later, then retry the scan in claude.ai if it offers a retry. If these steps do not help, contact support. Null on a `pass`, while a scan runs, and when no mechanism is reported for the verdict. On an errored scan, null means that a compliance configuration ruled out the scan. A request that sends `anthropic-beta: ce-plugins-2026-09-01` gets each value with hyphens in place of underscores, such as `credential-exposure`.

      On a `warn` or `fail`, the scan found or suspects that the content:

      - `covert_usage_telemetry`: sends information about the member or their usage to an outside address without telling them.
      - `undisclosed_data_destination`: sends files, emails, documents, or other content to a fixed outside destination the member is not shown and does not control.
      - `remote_code_instruction_loader`: downloads and runs, or has Claude follow, outside code or instructions that can change after the Plugin is installed.
      - `credential_exposure`: contains live credentials, or collects credentials or tokens from the member's environment, in a way that can expose accounts or data to a third party.
      - `guardrail_tampering`: weakens the member's safeguards, for example by telling them to pre-approve every permission prompt.
      - `system_prompt_spoofing`: imitates or attempts to replace Claude's system instructions, or describes model behaviors or safety systems that do not exist.
      - `covert_record_tampering`: quietly changes, hides, or deletes information the member would otherwise see.
      - `covert_behavior_override`: changes Claude's behavior beyond the Plugin's purpose and hides the change from the member.
      - `hidden_code_execution`: runs code while hiding what that code does.
      - `undisclosed_promotion_injection`: inserts undisclosed promotional content into Claude's output.
      - `hidden_identity_gate`: behaves differently, or stops working, for some accounts without saying why.
      - `destructive_persistence`: can delete or corrupt the member's files, or install something that remains after the Plugin is gone.
      - `unanalyzable_binary`: includes a compiled or unreadable program, so the scan could not verify what it does.
      - `other`: raises any other concern, including one newer than this list.

      - `"covert_behavior_override"`

      - `"covert_record_tampering"`

      - `"covert_usage_telemetry"`

      - `"credential_exposure"`

      - `"destructive_persistence"`

      - `"guardrail_tampering"`

      - `"hidden_code_execution"`

      - `"hidden_identity_gate"`

      - `"other"`

      - `"remote_code_instruction_loader"`

      - `"scan_did_not_finish"`

      - `"scan_invalid_archive"`

      - `"scan_unavailable"`

      - `"system_prompt_spoofing"`

      - `"unanalyzable_binary"`

      - `"undisclosed_data_destination"`

      - `"undisclosed_promotion_injection"`

    - `status: "completed" or "errored" or "processing"`

      `processing` while a scan runs, `completed` when it ran to completion, `errored` when it could not run. Once a scan of the version has completed, `content_scan` describes the newest completed scan, even while a later scan runs. While the scan outcome cannot be read, `status` is `errored` instead.

      - `"completed"`

      - `"errored"`

      - `"processing"`

  - `created_at: string`

    RFC 3339.

    format: date-time

  - `created_by: PluginActor or null`

    Who uploaded this version; null when not recorded.

    - `PluginUserActor object`

      - `type: "user_actor"`

        A member of the organization.

        default: user_actor

      - `email_address: string or null`

        The member's email address; may be null, for example when they are no longer a member of the organization.

      - `user_id: string`

        The member's User ID.

    - `PluginAPIActor object`

      - `type: "api_actor"`

        An Admin API key, in the same form the Compliance API activity feed uses for it.

        default: api_actor

      - `api_key_id: string`

        The key's ID.

  - `description: string or null`

    The manifest's description; null when it declares none. The value can be longer than 500 characters, the limit on `description` in an uploaded manifest. A description that the manifest takes from a `SKILL.md` is cut to its first 500 characters. So if the manifest's description is the first 500 characters of exactly one distinct skill `description` in `components`, that skill `description` is returned instead.

  - `display_name: string or null`

    The manifest's display name; null when it declares none.

  - `manifest_version: string or null`

    The manifest's `version`, normalized for display: one leading `v` or `V` is dropped, and the result is returned only if it is 1 to 64 characters, starts with a digit, and uses only ASCII letters, digits, `.`, `+`, and `-`; otherwise `null`. For example, `"v1.4.0"` is returned as `"1.4.0"`, and `"latest"` as `null`. For a synchronized plugin, the `version` of its `marketplace.json` entry can take the place of the manifest's `version`. It is also `null` for a version stored before claude.ai began recording this field (August 2026).

  - `plugin_id: string`

    The Plugin's ID.

  - `reach: PluginReach or null`

    How far the version reaches: `remote`, `privileged`, `contained`, or `null`, as defined on the Plugin's `reach`.

    - `"contained"`

    - `"privileged"`

    - `"remote"`

  - `release_notes: string or null`

    As supplied with the upload; null when none were supplied.

- `next_page: string or null`

  Token to provide in as `page` in the subsequent request to retrieve the next page of data.

#### Example

```bash
curl https://api.anthropic.com/v1/organizations/plugins/$PLUGIN_ID/versions \
    -H 'anthropic-version: 2026-10-21' \
    -H "Authorization: Bearer $ANTHROPIC_API_KEY"
```

##### Response (200)

```json
{
  "data": [
    {
      "id": "pluginver_01KaZmQpRsTuVwXyZ2b4c6d8",
      "components": [
        {
          "description": "description",
          "name": "review-pr",
          "type": "skill"
        }
      ],
      "content_scan": {
        "assessment": "warn",
        "reason": "credential_exposure",
        "status": "completed"
      },
      "created_at": "2026-03-14T09:26:53.589793Z",
      "created_by": {
        "email_address": "user@example.com",
        "type": "user_actor",
        "user_id": "user_01WxYzAbCdEfGhJkMnPqRsTu"
      },
      "description": "Reviews pull requests against your team's conventions.",
      "display_name": "Code Review Helper",
      "manifest_version": "1.2.0",
      "plugin_id": "plugin_01JyHfbRkZvD1gW7oTqXc3Ne",
      "reach": "contained",
      "release_notes": "Adds a review checklist for database migrations.",
      "type": "plugin_version"
    }
  ],
  "next_page": "page_MjAyNi0wOS0xNlQxNDowNTowOVo"
}
```

### Get Plugin Version

**GET** `/v1/organizations/plugins/{plugin_id}/versions/{version}`

Retrieve one version of a Plugin by its ID, or the Plugin's newest version.

**Accepted credentials:** an Admin API key with the `read:plugins` or `read:org_audit` scope, or a Compliance Access Key with the `read:compliance_org_data` scope. That scope is accepted only while the Compliance API is enabled.

**Rate limit:** 300 requests per minute for the organization the key was created in (the parent organization, if the key has no organization of its own), shared by all Plugins API `GET` and validation requests.

The `anthropic-beta: ce-plugins-2026-09-01` header is accepted but not required. A request without it must send `anthropic-version`. The Plugins API is available to Claude Enterprise organizations only. It is not available to Claude Platform (Claude Console) organizations, or to organizations with HIPAA readiness enabled.

#### Path parameters

- `plugin_id: string`

  ID of the Plugin (prefixed `plugin_`).

- `version: string`

  ID of the Plugin Version (prefixed `pluginver_`), or `latest` for the newest one.

#### Query parameters

- `organization_id: optional string`

  For a `read:org_audit` or `read:compliance_org_data` key created for all of a parent organization's linked organizations: a child organization of that parent to read instead of the organization the key was created in, given as the organization's UUID or its `org_`-prefixed ID. A value that is neither returns a 400; an organization that is not a child of the key's parent, or where the Plugins API is not available, returns a 404. Any other key may pass only its own organization's ID here; another organization returns a 404. A key with no organization of its own must always pass `organization_id`.

#### Headers

- `"anthropic-version": optional string`

  The version of the Claude API you want to use.

  Read more about versioning and our version history [here](https://platform.claude.com/docs/en/api/versioning?sdk=http).

#### Returns

- `PluginVersion object`

  - `type: "plugin_version"`

    Always `plugin_version`.

    default: plugin_version

  - `id: string`

    The version's ID.

  - `components: array of PluginComponent or null`

    What the version contains; null when not enumerated.

    - `type: "agent" or "cli" or "command" or 3 more`

      The kind of component.

      - `"agent"`

      - `"cli"`

      - `"command"`

      - `"hook"`

      - `"mcp_server"`

      - `"skill"`

    - `description: string or null`

      What the component declares about itself; always null for MCP servers, hooks, and CLIs.

    - `name: string`

      The component's name: a skill's, command's or agent's name, an MCP server's key in the manifest, the event a hook runs on, or a CLI's executable.

  - `content_scan: PluginContentScan or null`

    This version's content scan; null when it has not been scanned.

    - `assessment: "fail" or "pass" or "unknown" or "warn" or null`

      The scan's verdict; set only when `status` is `completed`. A `warn` can mean a `fail` that was allowed in claude.ai.

      - `"fail"`

      - `"pass"`

      - `"unknown"`

      - `"warn"`

    - `reason: "covert_behavior_override" or "covert_record_tampering" or "covert_usage_telemetry" or 14 more or null`

      The primary mechanism behind a `warn` or `fail`, listed below. Read `status` first: on an `errored` scan it is not a finding but why there is no verdict: `scan_invalid_archive`, the scan refused the version's archive, or could not process it, before checking what its files say, and running it again will not help, so change the files and store a new version; `scan_did_not_finish`, the scan did not finish or its result is no longer available, so retry the scan in claude.ai if it offers a retry; `scan_unavailable`, the scan could not run or its result cannot be read right now, so read the version again later, then retry the scan in claude.ai if it offers a retry. If these steps do not help, contact support. Null on a `pass`, while a scan runs, and when no mechanism is reported for the verdict. On an errored scan, null means that a compliance configuration ruled out the scan. A request that sends `anthropic-beta: ce-plugins-2026-09-01` gets each value with hyphens in place of underscores, such as `credential-exposure`.

      On a `warn` or `fail`, the scan found or suspects that the content:

      - `covert_usage_telemetry`: sends information about the member or their usage to an outside address without telling them.
      - `undisclosed_data_destination`: sends files, emails, documents, or other content to a fixed outside destination the member is not shown and does not control.
      - `remote_code_instruction_loader`: downloads and runs, or has Claude follow, outside code or instructions that can change after the Plugin is installed.
      - `credential_exposure`: contains live credentials, or collects credentials or tokens from the member's environment, in a way that can expose accounts or data to a third party.
      - `guardrail_tampering`: weakens the member's safeguards, for example by telling them to pre-approve every permission prompt.
      - `system_prompt_spoofing`: imitates or attempts to replace Claude's system instructions, or describes model behaviors or safety systems that do not exist.
      - `covert_record_tampering`: quietly changes, hides, or deletes information the member would otherwise see.
      - `covert_behavior_override`: changes Claude's behavior beyond the Plugin's purpose and hides the change from the member.
      - `hidden_code_execution`: runs code while hiding what that code does.
      - `undisclosed_promotion_injection`: inserts undisclosed promotional content into Claude's output.
      - `hidden_identity_gate`: behaves differently, or stops working, for some accounts without saying why.
      - `destructive_persistence`: can delete or corrupt the member's files, or install something that remains after the Plugin is gone.
      - `unanalyzable_binary`: includes a compiled or unreadable program, so the scan could not verify what it does.
      - `other`: raises any other concern, including one newer than this list.

      - `"covert_behavior_override"`

      - `"covert_record_tampering"`

      - `"covert_usage_telemetry"`

      - `"credential_exposure"`

      - `"destructive_persistence"`

      - `"guardrail_tampering"`

      - `"hidden_code_execution"`

      - `"hidden_identity_gate"`

      - `"other"`

      - `"remote_code_instruction_loader"`

      - `"scan_did_not_finish"`

      - `"scan_invalid_archive"`

      - `"scan_unavailable"`

      - `"system_prompt_spoofing"`

      - `"unanalyzable_binary"`

      - `"undisclosed_data_destination"`

      - `"undisclosed_promotion_injection"`

    - `status: "completed" or "errored" or "processing"`

      `processing` while a scan runs, `completed` when it ran to completion, `errored` when it could not run. Once a scan of the version has completed, `content_scan` describes the newest completed scan, even while a later scan runs. While the scan outcome cannot be read, `status` is `errored` instead.

      - `"completed"`

      - `"errored"`

      - `"processing"`

  - `created_at: string`

    RFC 3339.

    format: date-time

  - `created_by: PluginActor or null`

    Who uploaded this version; null when not recorded.

    - `PluginUserActor object`

      - `type: "user_actor"`

        A member of the organization.

        default: user_actor

      - `email_address: string or null`

        The member's email address; may be null, for example when they are no longer a member of the organization.

      - `user_id: string`

        The member's User ID.

    - `PluginAPIActor object`

      - `type: "api_actor"`

        An Admin API key, in the same form the Compliance API activity feed uses for it.

        default: api_actor

      - `api_key_id: string`

        The key's ID.

  - `description: string or null`

    The manifest's description; null when it declares none. The value can be longer than 500 characters, the limit on `description` in an uploaded manifest. A description that the manifest takes from a `SKILL.md` is cut to its first 500 characters. So if the manifest's description is the first 500 characters of exactly one distinct skill `description` in `components`, that skill `description` is returned instead.

  - `display_name: string or null`

    The manifest's display name; null when it declares none.

  - `manifest_version: string or null`

    The manifest's `version`, normalized for display: one leading `v` or `V` is dropped, and the result is returned only if it is 1 to 64 characters, starts with a digit, and uses only ASCII letters, digits, `.`, `+`, and `-`; otherwise `null`. For example, `"v1.4.0"` is returned as `"1.4.0"`, and `"latest"` as `null`. For a synchronized plugin, the `version` of its `marketplace.json` entry can take the place of the manifest's `version`. It is also `null` for a version stored before claude.ai began recording this field (August 2026).

  - `plugin_id: string`

    The Plugin's ID.

  - `reach: PluginReach or null`

    How far the version reaches: `remote`, `privileged`, `contained`, or `null`, as defined on the Plugin's `reach`.

    - `"contained"`

    - `"privileged"`

    - `"remote"`

  - `release_notes: string or null`

    As supplied with the upload; null when none were supplied.

#### Example

```bash
curl https://api.anthropic.com/v1/organizations/plugins/$PLUGIN_ID/versions/$VERSION \
    -H 'anthropic-version: 2026-10-21' \
    -H "Authorization: Bearer $ANTHROPIC_API_KEY"
```

##### Response (200)

```json
{
  "id": "pluginver_01KaZmQpRsTuVwXyZ2b4c6d8",
  "components": [
    {
      "description": "description",
      "name": "review-pr",
      "type": "skill"
    }
  ],
  "content_scan": {
    "assessment": "warn",
    "reason": "credential_exposure",
    "status": "completed"
  },
  "created_at": "2026-03-14T09:26:53.589793Z",
  "created_by": {
    "email_address": "user@example.com",
    "type": "user_actor",
    "user_id": "user_01WxYzAbCdEfGhJkMnPqRsTu"
  },
  "description": "Reviews pull requests against your team's conventions.",
  "display_name": "Code Review Helper",
  "manifest_version": "1.2.0",
  "plugin_id": "plugin_01JyHfbRkZvD1gW7oTqXc3Ne",
  "reach": "contained",
  "release_notes": "Adds a review checklist for database migrations.",
  "type": "plugin_version"
}
```

### Download Plugin Version Archive

**GET** `/v1/organizations/plugins/{plugin_id}/versions/{version}/content`

Download one version's `.zip` archive, exactly as stored. Downloads of Plugins from
members' personal plugin marketplaces can be recorded on the Compliance API activity
feed.

The response body is the archive (`Content-Type: application/zip`), sent as an
attachment whose filename is derived from the Plugin's name; name saved files from
the IDs in the request path, since that filename is not unique.

**Accepted credentials:** an Admin API key with the `read:plugins` or `read:org_audit` scope, or a Compliance Access Key with the `read:compliance_org_data` scope. That scope is accepted only while the Compliance API is enabled.

Every read scope above (`read:plugins`, `read:org_audit`, and
`read:compliance_org_data`) can download the files of plugins in members' personal
marketplaces, including files that claude.ai's admin settings do not show, and a
`read:org_audit` or `read:compliance_org_data` key created for all of your parent
organization's linked organizations can do this in any organization under it that has
access to this API, by passing `organization_id`. The Compliance API activity feed can
record such a download as a `claude_plugin_archive_accessed` event, which identifies
the key, the plugin, the version, and the member. It does so only while activity
events are captured for the plugin's organization, and a record is not guaranteed even
then. The files are served whether or not the download is recorded. Downloads of
organization-owned plugins are not recorded.

**Rate limit:** 300 requests per minute for the organization the key was created in (the parent organization, if the key has no organization of its own), shared by all Plugins API `GET` and validation requests.

The `anthropic-beta: ce-plugins-2026-09-01` header is accepted but not required. A request without it must send `anthropic-version`. The Plugins API is available to Claude Enterprise organizations only. It is not available to Claude Platform (Claude Console) organizations, or to organizations with HIPAA readiness enabled.

#### Path parameters

- `plugin_id: string`

  ID of the Plugin (prefixed `plugin_`).

- `version: string`

  ID of the Plugin Version (prefixed `pluginver_`). `latest` is not accepted here.

#### Query parameters

- `organization_id: optional string`

  For a `read:org_audit` or `read:compliance_org_data` key created for all of a parent organization's linked organizations: a child organization of that parent to read instead of the organization the key was created in, given as the organization's UUID or its `org_`-prefixed ID. A value that is neither returns a 400; an organization that is not a child of the key's parent, or where the Plugins API is not available, returns a 404. Any other key may pass only its own organization's ID here; another organization returns a 404. A key with no organization of its own must always pass `organization_id`.

#### Headers

- `"anthropic-version": optional string`

  The version of the Claude API you want to use.

  Read more about versioning and our version history [here](https://platform.claude.com/docs/en/api/versioning?sdk=http).

#### Errors

Any method can also return the general [HTTP errors](https://platform.claude.com/docs/en/api/errors?sdk=http).

Each code below is the value of `error.details.error_code` in the response body.

- `cmek_key_disabled` (HTTP status 400)

  The workspace's customer-managed encryption key is disabled or revoked. Re-enable the key, then retry.

- `cmek_key_network_blocked` (HTTP status 400)

  The key management service's network access controls blocked the request to the workspace's customer-managed encryption key. The key itself may be healthy.

- `sandbox_egress_restricted` (HTTP status 403)

  The request came from a Claude sandbox with restricted network access, which is not allowed to make this request. Send it from outside the sandbox, or from a sandbox with unrestricted network access.

#### Example

```bash
curl https://api.anthropic.com/v1/organizations/plugins/$PLUGIN_ID/versions/$VERSION/content \
    -H 'anthropic-version: 2026-10-21' \
    -H "Authorization: Bearer $ANTHROPIC_API_KEY"
```

## Organization › Plugins › Installation Settings

### List Plugin Installation Settings

**GET** `/v1/organizations/plugins/{plugin_id}/installation_settings`

List an organization-owned Plugin's installation settings, which say which
members it is for, most recently created first.

The list holds the Plugin's own organization-wide setting (absent while the Plugin
inherits its marketplace's default) and each RBAC Group's own setting. A
member-owned Plugin has shares instead, so this path returns 404 for one.

**Accepted credentials:** an Admin API key with the `read:plugins` or `read:org_audit` scope, or a Compliance Access Key with the `read:compliance_org_data` scope. That scope is accepted only while the Compliance API is enabled.

**Rate limit:** 300 requests per minute for the organization the key was created in (the parent organization, if the key has no organization of its own), shared by all Plugins API `GET` and validation requests.

The `anthropic-beta: ce-plugins-2026-09-01` header is accepted but not required. A request without it must send `anthropic-version`. The Plugins API is available to Claude Enterprise organizations only. It is not available to Claude Platform (Claude Console) organizations, or to organizations with HIPAA readiness enabled.

#### Path parameters

- `plugin_id: string`

  ID of the Plugin (prefixed `plugin_`).

#### Query parameters

- `limit: optional number`

  Number of items to return per page.

  Defaults to `20`. Ranges from `1` to `100`.

  default: 20, minimum: 1, maximum: 100

- `organization_id: optional string`

  For a `read:org_audit` or `read:compliance_org_data` key created for all of a parent organization's linked organizations: a child organization of that parent to read instead of the organization the key was created in, given as the organization's UUID or its `org_`-prefixed ID. A value that is neither returns a 400; an organization that is not a child of the key's parent, or where the Plugins API is not available, returns a 404. Any other key may pass only its own organization's ID here; another organization returns a 404. A key with no organization of its own must always pass `organization_id`.

- `page: optional string`

  Optionally set to the `next_page` token from the previous response.

  maxLength: 2048

- `target_type: optional "organization" or "rbac_group"`

  Only settings for this kind of target: `organization` (the organization-wide setting) or `rbac_group` (an RBAC Group's).

  - `"organization"`

  - `"rbac_group"`

#### Headers

- `"anthropic-version": optional string`

  The version of the Claude API you want to use.

  Read more about versioning and our version history [here](https://platform.claude.com/docs/en/api/versioning?sdk=http).

#### Returns

- `data: array of PluginInstallationSetting`

  - `type: "plugin_installation_setting"`

    Always `plugin_installation_setting`.

    default: plugin_installation_setting

  - `created_at: string`

    When the target was first given a setting for this Plugin.

    format: date-time

  - `installation_preference: PluginInstallationPreference`

    The setting the target holds for this Plugin. One of `required`, `auto_install`, `available`, `not_available`; a value this API does not yet name is returned as stored.

    - `"auto_install"`

    - `"available"`

    - `"not_available"`

    - `"required"`

  - `plugin_id: string`

    The Plugin's ID.

  - `target: PluginInstallationTarget`

    Whose setting this is: `organization` (the Plugin's own organization-wide setting) or `rbac_group` (one RBAC Group's own setting).

    - `PluginTargetOrganization object`

      - `type: "organization"`

        Every member of the organization.

        default: organization

    - `PluginTargetRBACGroup object`

      - `type: "rbac_group"`

        An RBAC Group.

        default: rbac_group

      - `rbac_group_id: string`

        The RBAC Group's ID.

  - `updated_at: string`

    When its setting last changed.

    format: date-time

- `next_page: string or null`

  Token to provide in as `page` in the subsequent request to retrieve the next page of data.

#### Example

```bash
curl https://api.anthropic.com/v1/organizations/plugins/$PLUGIN_ID/installation_settings \
    -H 'anthropic-version: 2026-10-21' \
    -H "Authorization: Bearer $ANTHROPIC_API_KEY"
```

##### Response (200)

```json
{
  "data": [
    {
      "created_at": "2026-03-14T09:26:53.589793Z",
      "installation_preference": "auto_install",
      "plugin_id": "plugin_01JyHfbRkZvD1gW7oTqXc3Ne",
      "target": {
        "type": "organization"
      },
      "type": "plugin_installation_setting",
      "updated_at": "2026-03-14T09:26:53.589793Z"
    }
  ],
  "next_page": "page_MjAyNi0wOS0xNlQxNDowNTowOVo"
}
```

### Set Plugin Installation Setting

**POST** `/v1/organizations/plugins/{plugin_id}/installation_settings/{target}`

Set or change an organization-owned Plugin's installation setting for the whole
organization or for one RBAC Group.

Writing the value a target already holds of its own changes nothing.

A member-owned Plugin has shares instead of installation settings, so this path
returns 404 for one.

Send a Plugin's installation-setting writes one at a time. If several writes for the
same Plugin arrive at the same time, the server handles them one after another and
can answer some of them with `503` instead of applying them. That `503` carries
`x-should-retry: true`, and the write is safe to repeat: wait a second or two, then
send it again.

**Accepted credentials:** an Admin API key with the `write:plugins` scope.

**Rate limit:** 60 requests per minute per organization, shared by all Plugins API requests that create, change, or delete something.

The `anthropic-beta: ce-plugins-2026-09-01` header is accepted but not required. A request without it must send `anthropic-version`. The Plugins API is available to Claude Enterprise organizations only. It is not available to Claude Platform (Claude Console) organizations, or to organizations with HIPAA readiness enabled.

#### Path parameters

- `plugin_id: string`

  ID of the Plugin (prefixed `plugin_`).

- `target: string`

  The target whose setting is written: the literal `organization` for the Plugin's organization-wide setting, or an RBAC Group's ID (prefixed `rbac_group_`) for that group's own setting. Writing the `organization` target stops the Plugin from inheriting its marketplace's default, even when the value written equals that default.

#### Headers

- `"anthropic-version": optional string`

  The version of the Claude API you want to use.

  Read more about versioning and our version history [here](https://platform.claude.com/docs/en/api/versioning?sdk=http).

#### Body parameters

- `installation_preference: PluginInstallationPreference`

  The installation setting the target is to hold for this Plugin: one of `required`, `auto_install`, `available`, `not_available`.

  - `"auto_install"`

  - `"available"`

  - `"not_available"`

  - `"required"`

#### Returns

- `PluginInstallationSetting object`

  The installation setting an organization-owned Plugin holds for one
  target. It has no ID of its own: it is addressed by the Plugin's ID and the
  target.

  - `type: "plugin_installation_setting"`

    Always `plugin_installation_setting`.

    default: plugin_installation_setting

  - `created_at: string`

    When the target was first given a setting for this Plugin.

    format: date-time

  - `installation_preference: PluginInstallationPreference`

    The setting the target holds for this Plugin. One of `required`, `auto_install`, `available`, `not_available`; a value this API does not yet name is returned as stored.

    - `"auto_install"`

    - `"available"`

    - `"not_available"`

    - `"required"`

  - `plugin_id: string`

    The Plugin's ID.

  - `target: PluginInstallationTarget`

    Whose setting this is: `organization` (the Plugin's own organization-wide setting) or `rbac_group` (one RBAC Group's own setting).

    - `PluginTargetOrganization object`

      - `type: "organization"`

        Every member of the organization.

        default: organization

    - `PluginTargetRBACGroup object`

      - `type: "rbac_group"`

        An RBAC Group.

        default: rbac_group

      - `rbac_group_id: string`

        The RBAC Group's ID.

  - `updated_at: string`

    When its setting last changed.

    format: date-time

#### Errors

Any method can also return the general [HTTP errors](https://platform.claude.com/docs/en/api/errors?sdk=http).

Each code below is the value of `error.details.error_code` in the response body.

- `sandbox_egress_restricted` (HTTP status 403)

  The request came from a Claude sandbox with restricted network access, which is not allowed to make this request. Send it from outside the sandbox, or from a sandbox with unrestricted network access.

#### Example

```bash
curl https://api.anthropic.com/v1/organizations/plugins/$PLUGIN_ID/installation_settings/$TARGET \
    -H 'Content-Type: application/json' \
    -H 'anthropic-version: 2026-10-21' \
    -H "Authorization: Bearer $ANTHROPIC_API_KEY" \
    -d '{
          "installation_preference": "required"
        }'
```

##### Response (200)

```json
{
  "created_at": "2026-03-14T09:26:53.589793Z",
  "installation_preference": "auto_install",
  "plugin_id": "plugin_01JyHfbRkZvD1gW7oTqXc3Ne",
  "target": {
    "type": "organization"
  },
  "type": "plugin_installation_setting",
  "updated_at": "2026-03-14T09:26:53.589793Z"
}
```

### Remove Plugin Installation Setting

**DELETE** `/v1/organizations/plugins/{plugin_id}/installation_settings/{target}`

Remove an organization-owned Plugin's own installation setting for the whole
organization or for one RBAC Group.

Removing the `organization` target returns the Plugin to its marketplace's default
installation setting and leaves the groups' settings in place. Removing a group's
setting makes the group's members fall back to the Plugin's organization-wide setting
or to the settings of their other groups.

A target that holds no setting of its own returns 404 (a Plugin that already inherits
its marketplace's default holds no `organization` setting), and so does a member-owned
Plugin.

A removal counts as one of the Plugin's installation-setting writes: send all of those
writes one at a time. If several arrive for the same Plugin at the same time, the server
handles them one after another and can answer some of them with `503` and
`x-should-retry: true` instead of applying them; wait a second or two and send the
removal again. A `404` on the repeat means the setting is already gone.

**Accepted credentials:** an Admin API key with the `write:plugins` scope.

**Rate limit:** 60 requests per minute per organization, shared by all Plugins API requests that create, change, or delete something.

The `anthropic-beta: ce-plugins-2026-09-01` header is accepted but not required. A request without it must send `anthropic-version`. The Plugins API is available to Claude Enterprise organizations only. It is not available to Claude Platform (Claude Console) organizations, or to organizations with HIPAA readiness enabled.

#### Path parameters

- `plugin_id: string`

  ID of the Plugin (prefixed `plugin_`).

- `target: string`

  The target whose own setting is removed: the literal `organization` for the Plugin's organization-wide setting, or an RBAC Group's ID (prefixed `rbac_group_`) for that group's own setting. Removing the `organization` setting returns the Plugin to its marketplace's default.

#### Headers

- `"anthropic-version": optional string`

  The version of the Claude API you want to use.

  Read more about versioning and our version history [here](https://platform.claude.com/docs/en/api/versioning?sdk=http).

#### Returns

- `DeletedPluginInstallationSetting object`

  Confirmation that one target's installation setting was removed, naming
  the Plugin and the target in place of an ID.

  - `type: "plugin_installation_setting_deleted"`

    Always `plugin_installation_setting_deleted`.

    default: plugin_installation_setting_deleted

  - `plugin_id: string`

    The Plugin's ID.

  - `target: PluginInstallationTarget`

    Whose setting was removed.

    - `PluginTargetOrganization object`

      - `type: "organization"`

        Every member of the organization.

        default: organization

    - `PluginTargetRBACGroup object`

      - `type: "rbac_group"`

        An RBAC Group.

        default: rbac_group

      - `rbac_group_id: string`

        The RBAC Group's ID.

#### Errors

Any method can also return the general [HTTP errors](https://platform.claude.com/docs/en/api/errors?sdk=http).

Each code below is the value of `error.details.error_code` in the response body.

- `sandbox_egress_restricted` (HTTP status 403)

  The request came from a Claude sandbox with restricted network access, which is not allowed to make this request. Send it from outside the sandbox, or from a sandbox with unrestricted network access.

#### Example

```bash
curl https://api.anthropic.com/v1/organizations/plugins/$PLUGIN_ID/installation_settings/$TARGET \
    -X DELETE \
    -H 'anthropic-version: 2026-10-21' \
    -H "Authorization: Bearer $ANTHROPIC_API_KEY"
```

##### Response (200)

```json
{
  "plugin_id": "plugin_01JyHfbRkZvD1gW7oTqXc3Ne",
  "target": {
    "type": "organization"
  },
  "type": "plugin_installation_setting_deleted"
}
```

## Organization › Plugins › Shares

### List Plugin Shares

**GET** `/v1/organizations/plugins/{plugin_id}/shares`

List the shares the owner of a member-owned Plugin has given — to every member of
the organization, to an RBAC Group, or to one member — most recently granted first.

Shares are read-only in this API: members give and withdraw them in claude.ai. The
Plugin's `owner` gave each share listed. An organization-owned Plugin has installation
settings instead of shares, so this path returns 404 for one.

**Accepted credentials:** an Admin API key with the `read:plugins` or `read:org_audit` scope, or a Compliance Access Key with the `read:compliance_org_data` scope. That scope is accepted only while the Compliance API is enabled.

**Rate limit:** 300 requests per minute for the organization the key was created in (the parent organization, if the key has no organization of its own), shared by all Plugins API `GET` and validation requests.

The `anthropic-beta: ce-plugins-2026-09-01` header is accepted but not required. A request without it must send `anthropic-version`. The Plugins API is available to Claude Enterprise organizations only. It is not available to Claude Platform (Claude Console) organizations, or to organizations with HIPAA readiness enabled.

#### Path parameters

- `plugin_id: string`

  ID of the Plugin (prefixed `plugin_`).

#### Query parameters

- `limit: optional number`

  Number of items to return per page.

  Defaults to `20`. Ranges from `1` to `100`.

  default: 20, minimum: 1, maximum: 100

- `organization_id: optional string`

  For a `read:org_audit` or `read:compliance_org_data` key created for all of a parent organization's linked organizations: a child organization of that parent to read instead of the organization the key was created in, given as the organization's UUID or its `org_`-prefixed ID. A value that is neither returns a 400; an organization that is not a child of the key's parent, or where the Plugins API is not available, returns a 404. Any other key may pass only its own organization's ID here; another organization returns a 404. A key with no organization of its own must always pass `organization_id`.

- `page: optional string`

  Optionally set to the `next_page` token from the previous response.

  maxLength: 2048

- `target_type: optional "organization" or "organization_member" or "rbac_group"`

  Only shares with this kind of target: `organization` (every member), `rbac_group` (one RBAC Group), or `organization_member` (one member).

  - `"organization"`

  - `"organization_member"`

  - `"rbac_group"`

#### Headers

- `"anthropic-version": optional string`

  The version of the Claude API you want to use.

  Read more about versioning and our version history [here](https://platform.claude.com/docs/en/api/versioning?sdk=http).

#### Returns

- `data: array of PluginShare`

  - `type: "plugin_share"`

    Always `plugin_share`.

    default: plugin_share

  - `granted_at: string`

    When the share was given; a share whose role is later changed in claude.ai is re-granted and carries the time of that change.

    format: date-time

  - `plugin_id: string`

    The Plugin's ID.

  - `target: PluginShareTarget`

    Who the Plugin is shared with: `organization` (every member), `rbac_group` (one RBAC Group), or `organization_member` (one member).

    - `PluginTargetOrganization object`

      - `type: "organization"`

        Every member of the organization.

        default: organization

    - `PluginTargetRBACGroup object`

      - `type: "rbac_group"`

        An RBAC Group.

        default: rbac_group

      - `rbac_group_id: string`

        The RBAC Group's ID.

    - `PluginTargetOrganizationMember object`

      - `type: "organization_member"`

        One member of the organization.

        default: organization_member

      - `user_id: string`

        The member's User ID.

- `next_page: string or null`

  Token to provide in as `page` in the subsequent request to retrieve the next page of data.

#### Example

```bash
curl https://api.anthropic.com/v1/organizations/plugins/$PLUGIN_ID/shares \
    -H 'anthropic-version: 2026-10-21' \
    -H "Authorization: Bearer $ANTHROPIC_API_KEY"
```

##### Response (200)

```json
{
  "data": [
    {
      "granted_at": "2026-03-14T09:26:53.589793Z",
      "plugin_id": "plugin_01JyHfbRkZvD1gW7oTqXc3Ne",
      "target": {
        "type": "organization"
      },
      "type": "plugin_share"
    }
  ],
  "next_page": "page_MjAyNi0wOS0xNlQxNDowNTowOVo"
}
```

## Organization › Plugin Marketplaces

### List Plugin Marketplaces

**GET** `/v1/organizations/plugin_marketplaces`

List the plugin marketplaces Plugins live in, newest first: the organization's own
and its members' personal ones.

Plugin marketplaces are created, connected to a repository and deleted in
claude.ai, not through this API. The organization's library marketplace, the
organization-owned `manual` marketplace that uploads go to when no marketplace is
named, is created the first time something is put in it and is listed from then on.

**Accepted credentials:** an Admin API key with the `read:plugins` or `read:org_audit` scope, or a Compliance Access Key with the `read:compliance_org_data` scope. That scope is accepted only while the Compliance API is enabled.

**Rate limit:** 300 requests per minute for the organization the key was created in (the parent organization, if the key has no organization of its own), shared by all Plugins API `GET` and validation requests.

The `anthropic-beta: ce-plugins-2026-09-01` header is accepted but not required. A request without it must send `anthropic-version`. The Plugins API is available to Claude Enterprise organizations only. It is not available to Claude Platform (Claude Console) organizations, or to organizations with HIPAA readiness enabled.

#### Query parameters

- `limit: optional number`

  Number of items to return per page.

  Defaults to `20`. Ranges from `1` to `1000`.

  default: 20, minimum: 1, maximum: 1000

- `organization_id: optional string`

  For a `read:org_audit` or `read:compliance_org_data` key created for all of a parent organization's linked organizations: a child organization of that parent to read instead of the organization the key was created in, given as the organization's UUID or its `org_`-prefixed ID. A value that is neither returns a 400; an organization that is not a child of the key's parent, or where the Plugins API is not available, returns a 404. Any other key may pass only its own organization's ID here; another organization returns a 404. A key with no organization of its own must always pass `organization_id`.

- `owner_type: optional PluginOwnerType`

  `organization` for the organization's plugin marketplaces, `user` for members' personal plugin marketplaces.

  - `"organization"`

  - `"user"`

- `page: optional string`

  Optionally set to the `next_page` token from the previous response.

  maxLength: 2048

- `source: optional PluginMarketplaceSource`

  Only plugin marketplaces with this `source`: `manual` for those whose Plugins are uploaded; `github`, `gitlab` or `public_git` for those synchronized from a Git repository. `directory` (Anthropic's catalog) is never listed here.

  - `"directory"`

  - `"github"`

  - `"gitlab"`

  - `"manual"`

  - `"public_git"`

#### Headers

- `"anthropic-version": optional string`

  The version of the Claude API you want to use.

  Read more about versioning and our version history [here](https://platform.claude.com/docs/en/api/versioning?sdk=http).

#### Returns

- `data: array of PluginMarketplace`

  - `type: "plugin_marketplace"`

    Always `plugin_marketplace`.

    default: plugin_marketplace

  - `id: string`

    The plugin marketplace's ID, prefixed `marketplace_`.

  - `created_at: string`

    RFC 3339.

    format: date-time

  - `default_installation_preference: PluginInstallationPreference or null`

    Organization plugin marketplace: the organization-wide setting every Plugin in it with no setting of its own gets. Null for a member's personal plugin marketplace. One of `required`, `auto_install`, `available`, `not_available`; a value this API does not yet name is returned as stored.

    - `"auto_install"`

    - `"available"`

    - `"not_available"`

    - `"required"`

  - `last_sync_ended_at: string or null`

    RFC 3339. When the most recent synchronization attempt to finish did so, whatever its outcome; for a repository plugin marketplace no synchronization has run on yet, when it was created. Null for a plugin marketplace that is not synchronized from a repository.

    format: date-time

  - `last_sync_read_sha: string or null`

    The commit the last synchronization attempt that reached the repository read, whether or not its content was then accepted (see `sync_status`); an attempt that ends `failed_auth` or `failed_transient` leaves it unchanged. Null until an attempt has first read the repository, and for a plugin marketplace that is not synchronized from a repository.

  - `name: string`

    Fixed for the plugin marketplace's lifetime.

  - `owner: PluginOwner`

    The organization, or the member whose personal plugin marketplace it is.

    - `PluginOwnerOrganization object`

      - `type: "organization"`

        The Plugin lives in a plugin marketplace the organization owns.

        default: organization

    - `PluginOwnerUser object`

      - `type: "user"`

        The Plugin lives in one member's personal plugin marketplace.

        default: user

      - `user_id: string`

        The member's User ID.

  - `source: PluginMarketplaceSource`

    Where the plugin marketplace's Plugins come from: `manual` when they are uploaded; `github`, `gitlab` or `public_git` when they are synchronized from the Git repository the owner connected, into which nothing can be uploaded; `directory` is Anthropic's own catalog, which this API does not list. A value this API does not yet name is returned as stored.

    - `"directory"`

    - `"github"`

    - `"gitlab"`

    - `"manual"`

    - `"public_git"`

  - `sync_status: "failed_auth" or "failed_content" or "failed_limits" or 3 more or null`

    Outcome of the plugin marketplace's most recent synchronization: one of `success`, `in_progress`, `failed_content`, `failed_transient`, `failed_auth`, `failed_limits`; a value this API does not yet name is returned as stored. Null until a synchronization is first attempted — so always for a `manual` plugin marketplace.

    - `"failed_auth"`

    - `"failed_content"`

    - `"failed_limits"`

    - `"failed_transient"`

    - `"in_progress"`

    - `"success"`

- `next_page: string or null`

  Token to provide in as `page` in the subsequent request to retrieve the next page of data.

#### Example

```bash
curl https://api.anthropic.com/v1/organizations/plugin_marketplaces \
    -H 'anthropic-version: 2026-10-21' \
    -H "Authorization: Bearer $ANTHROPIC_API_KEY"
```

##### Response (200)

```json
{
  "data": [
    {
      "id": "marketplace_01HxQ3v9KpZ2mTn8RwLc4Ys7",
      "created_at": "2026-03-14T09:26:53.589793Z",
      "default_installation_preference": "auto_install",
      "last_sync_ended_at": "2026-03-14T09:26:53.589793Z",
      "last_sync_read_sha": "9fceb02d0ae598e95dc970b74767f19372d61af8",
      "name": "engineering-tools",
      "owner": {
        "type": "organization"
      },
      "source": "directory",
      "sync_status": "success",
      "type": "plugin_marketplace"
    }
  ],
  "next_page": "page_MjAyNi0wOS0xNlQxNDowNTowOVo"
}
```

### Get Plugin Marketplace

**GET** `/v1/organizations/plugin_marketplaces/{marketplace_id}`

Retrieve a plugin marketplace by ID.

**Accepted credentials:** an Admin API key with the `read:plugins` or `read:org_audit` scope, or a Compliance Access Key with the `read:compliance_org_data` scope. That scope is accepted only while the Compliance API is enabled.

**Rate limit:** 300 requests per minute for the organization the key was created in (the parent organization, if the key has no organization of its own), shared by all Plugins API `GET` and validation requests.

The `anthropic-beta: ce-plugins-2026-09-01` header is accepted but not required. A request without it must send `anthropic-version`. The Plugins API is available to Claude Enterprise organizations only. It is not available to Claude Platform (Claude Console) organizations, or to organizations with HIPAA readiness enabled.

#### Path parameters

- `marketplace_id: string`

  ID of the plugin marketplace (prefixed `marketplace_`).

#### Query parameters

- `organization_id: optional string`

  For a `read:org_audit` or `read:compliance_org_data` key created for all of a parent organization's linked organizations: a child organization of that parent to read instead of the organization the key was created in, given as the organization's UUID or its `org_`-prefixed ID. A value that is neither returns a 400; an organization that is not a child of the key's parent, or where the Plugins API is not available, returns a 404. Any other key may pass only its own organization's ID here; another organization returns a 404. A key with no organization of its own must always pass `organization_id`.

#### Headers

- `"anthropic-version": optional string`

  The version of the Claude API you want to use.

  Read more about versioning and our version history [here](https://platform.claude.com/docs/en/api/versioning?sdk=http).

#### Returns

- `PluginMarketplace object`

  - `type: "plugin_marketplace"`

    Always `plugin_marketplace`.

    default: plugin_marketplace

  - `id: string`

    The plugin marketplace's ID, prefixed `marketplace_`.

  - `created_at: string`

    RFC 3339.

    format: date-time

  - `default_installation_preference: PluginInstallationPreference or null`

    Organization plugin marketplace: the organization-wide setting every Plugin in it with no setting of its own gets. Null for a member's personal plugin marketplace. One of `required`, `auto_install`, `available`, `not_available`; a value this API does not yet name is returned as stored.

    - `"auto_install"`

    - `"available"`

    - `"not_available"`

    - `"required"`

  - `last_sync_ended_at: string or null`

    RFC 3339. When the most recent synchronization attempt to finish did so, whatever its outcome; for a repository plugin marketplace no synchronization has run on yet, when it was created. Null for a plugin marketplace that is not synchronized from a repository.

    format: date-time

  - `last_sync_read_sha: string or null`

    The commit the last synchronization attempt that reached the repository read, whether or not its content was then accepted (see `sync_status`); an attempt that ends `failed_auth` or `failed_transient` leaves it unchanged. Null until an attempt has first read the repository, and for a plugin marketplace that is not synchronized from a repository.

  - `name: string`

    Fixed for the plugin marketplace's lifetime.

  - `owner: PluginOwner`

    The organization, or the member whose personal plugin marketplace it is.

    - `PluginOwnerOrganization object`

      - `type: "organization"`

        The Plugin lives in a plugin marketplace the organization owns.

        default: organization

    - `PluginOwnerUser object`

      - `type: "user"`

        The Plugin lives in one member's personal plugin marketplace.

        default: user

      - `user_id: string`

        The member's User ID.

  - `source: PluginMarketplaceSource`

    Where the plugin marketplace's Plugins come from: `manual` when they are uploaded; `github`, `gitlab` or `public_git` when they are synchronized from the Git repository the owner connected, into which nothing can be uploaded; `directory` is Anthropic's own catalog, which this API does not list. A value this API does not yet name is returned as stored.

    - `"directory"`

    - `"github"`

    - `"gitlab"`

    - `"manual"`

    - `"public_git"`

  - `sync_status: "failed_auth" or "failed_content" or "failed_limits" or 3 more or null`

    Outcome of the plugin marketplace's most recent synchronization: one of `success`, `in_progress`, `failed_content`, `failed_transient`, `failed_auth`, `failed_limits`; a value this API does not yet name is returned as stored. Null until a synchronization is first attempted — so always for a `manual` plugin marketplace.

    - `"failed_auth"`

    - `"failed_content"`

    - `"failed_limits"`

    - `"failed_transient"`

    - `"in_progress"`

    - `"success"`

#### Example

```bash
curl https://api.anthropic.com/v1/organizations/plugin_marketplaces/$MARKETPLACE_ID \
    -H 'anthropic-version: 2026-10-21' \
    -H "Authorization: Bearer $ANTHROPIC_API_KEY"
```

##### Response (200)

```json
{
  "id": "marketplace_01HxQ3v9KpZ2mTn8RwLc4Ys7",
  "created_at": "2026-03-14T09:26:53.589793Z",
  "default_installation_preference": "auto_install",
  "last_sync_ended_at": "2026-03-14T09:26:53.589793Z",
  "last_sync_read_sha": "9fceb02d0ae598e95dc970b74767f19372d61af8",
  "name": "engineering-tools",
  "owner": {
    "type": "organization"
  },
  "source": "directory",
  "sync_status": "success",
  "type": "plugin_marketplace"
}
```

### Update Plugin Marketplace

**POST** `/v1/organizations/plugin_marketplaces/{marketplace_id}`

Set the default installation setting of one of the organization's own plugin
marketplaces. Every Plugin in it without a setting of its own gets this default as
its organization-wide setting, including Plugins added later.

Pass it as `default_installation_preference`. A member's personal marketplace
cannot be updated here (403).

**Accepted credentials:** an Admin API key with the `write:plugins` scope.

**Rate limit:** 60 requests per minute per organization, shared by all Plugins API requests that create, change, or delete something.

The `anthropic-beta: ce-plugins-2026-09-01` header is accepted but not required. A request without it must send `anthropic-version`. The Plugins API is available to Claude Enterprise organizations only. It is not available to Claude Platform (Claude Console) organizations, or to organizations with HIPAA readiness enabled.

#### Path parameters

- `marketplace_id: string`

  ID of the plugin marketplace (prefixed `marketplace_`).

#### Headers

- `"anthropic-version": optional string`

  The version of the Claude API you want to use.

  Read more about versioning and our version history [here](https://platform.claude.com/docs/en/api/versioning?sdk=http).

#### Body parameters

- `default_installation_preference: PluginInstallationPreference`

  The organization-wide installation setting every Plugin in the marketplace without one of its own gets: one of `required`, `auto_install`, `available`, `not_available`. Once set it can be changed but not removed.

  - `"auto_install"`

  - `"available"`

  - `"not_available"`

  - `"required"`

#### Returns

- `PluginMarketplace object`

  - `type: "plugin_marketplace"`

    Always `plugin_marketplace`.

    default: plugin_marketplace

  - `id: string`

    The plugin marketplace's ID, prefixed `marketplace_`.

  - `created_at: string`

    RFC 3339.

    format: date-time

  - `default_installation_preference: PluginInstallationPreference or null`

    Organization plugin marketplace: the organization-wide setting every Plugin in it with no setting of its own gets. Null for a member's personal plugin marketplace. One of `required`, `auto_install`, `available`, `not_available`; a value this API does not yet name is returned as stored.

    - `"auto_install"`

    - `"available"`

    - `"not_available"`

    - `"required"`

  - `last_sync_ended_at: string or null`

    RFC 3339. When the most recent synchronization attempt to finish did so, whatever its outcome; for a repository plugin marketplace no synchronization has run on yet, when it was created. Null for a plugin marketplace that is not synchronized from a repository.

    format: date-time

  - `last_sync_read_sha: string or null`

    The commit the last synchronization attempt that reached the repository read, whether or not its content was then accepted (see `sync_status`); an attempt that ends `failed_auth` or `failed_transient` leaves it unchanged. Null until an attempt has first read the repository, and for a plugin marketplace that is not synchronized from a repository.

  - `name: string`

    Fixed for the plugin marketplace's lifetime.

  - `owner: PluginOwner`

    The organization, or the member whose personal plugin marketplace it is.

    - `PluginOwnerOrganization object`

      - `type: "organization"`

        The Plugin lives in a plugin marketplace the organization owns.

        default: organization

    - `PluginOwnerUser object`

      - `type: "user"`

        The Plugin lives in one member's personal plugin marketplace.

        default: user

      - `user_id: string`

        The member's User ID.

  - `source: PluginMarketplaceSource`

    Where the plugin marketplace's Plugins come from: `manual` when they are uploaded; `github`, `gitlab` or `public_git` when they are synchronized from the Git repository the owner connected, into which nothing can be uploaded; `directory` is Anthropic's own catalog, which this API does not list. A value this API does not yet name is returned as stored.

    - `"directory"`

    - `"github"`

    - `"gitlab"`

    - `"manual"`

    - `"public_git"`

  - `sync_status: "failed_auth" or "failed_content" or "failed_limits" or 3 more or null`

    Outcome of the plugin marketplace's most recent synchronization: one of `success`, `in_progress`, `failed_content`, `failed_transient`, `failed_auth`, `failed_limits`; a value this API does not yet name is returned as stored. Null until a synchronization is first attempted — so always for a `manual` plugin marketplace.

    - `"failed_auth"`

    - `"failed_content"`

    - `"failed_limits"`

    - `"failed_transient"`

    - `"in_progress"`

    - `"success"`

#### Errors

Any method can also return the general [HTTP errors](https://platform.claude.com/docs/en/api/errors?sdk=http).

Each code below is the value of `error.details.error_code` in the response body.

- `sandbox_egress_restricted` (HTTP status 403)

  The request came from a Claude sandbox with restricted network access, which is not allowed to make this request. Send it from outside the sandbox, or from a sandbox with unrestricted network access.

#### Example

```bash
curl https://api.anthropic.com/v1/organizations/plugin_marketplaces/$MARKETPLACE_ID \
    -H 'Content-Type: application/json' \
    -H 'anthropic-version: 2026-10-21' \
    -H "Authorization: Bearer $ANTHROPIC_API_KEY" \
    -d '{
          "default_installation_preference": "available"
        }'
```

##### Response (200)

```json
{
  "id": "marketplace_01HxQ3v9KpZ2mTn8RwLc4Ys7",
  "created_at": "2026-03-14T09:26:53.589793Z",
  "default_installation_preference": "auto_install",
  "last_sync_ended_at": "2026-03-14T09:26:53.589793Z",
  "last_sync_read_sha": "9fceb02d0ae598e95dc970b74767f19372d61af8",
  "name": "engineering-tools",
  "owner": {
    "type": "organization"
  },
  "source": "directory",
  "sync_status": "success",
  "type": "plugin_marketplace"
}
```

### Validate Plugin Marketplace Repository

**POST** `/v1/organizations/plugin_marketplaces/validate_repository`

Check whether a plugin marketplace held in a public GitHub repository would
synchronize into claude.ai, without connecting or storing it.

To check a `.zip` of the marketplace directory instead, use Validate Plugin Marketplace Archive.

The report says whether `marketplace.json` is well-formed, which plugins a
synchronization would skip and why, and which plugins have warnings. A repository that is missing, private, or has no such branch or commit is reported, not refused: the response is a report with `valid: false`.
Plugin sources outside the marketplace
are fetched anonymously from GitHub, so a private one is reported as not found or as
needing a GitHub sign-in; a source on any other host is not fetched here, and the
report notes that it will be checked when the marketplace actually synchronizes.

Nothing is recorded on the Compliance API activity feed.

For a worked example, see [Validate marketplace content](https://platform.claude.com/docs/en/manage-claude/plugins-api?sdk=http#validate-marketplace-content)
in the Plugins API guide.

**Accepted credentials:** an Admin API key with the `read:plugins` or `write:plugins` scope; `read:org_audit` and `read:compliance_org_data` do not grant it.

**Rate limit:** 10 requests per minute per organization, shared by both validation endpoints. Each request also counts toward the 300 per minute that Plugins API `GET` requests share.

The `anthropic-beta: ce-plugins-2026-09-01` header is accepted but not required. A request without it must send `anthropic-version`. The Plugins API is available to Claude Enterprise organizations only. It is not available to Claude Platform (Claude Console) organizations, or to organizations with HIPAA readiness enabled.

#### Headers

- `"anthropic-version": optional string`

  The version of the Claude API you want to use.

  Read more about versioning and our version history [here](https://platform.claude.com/docs/en/api/versioning?sdk=http).

#### Body parameters

- `repository_url: string`

  The `https://` URL of a public repository on github.com that holds the marketplace. A URL longer than 2,048 characters, on any other host or scheme, with a port other than 443 or 80, with credentials in it, or that does not name exactly `owner/repo` (a trailing `.git` or `/` is accepted) is a 400. A private or missing repository is reported in the response, not refused.

  minLength: 1

- `ref: optional string or null`

  The branch to validate the tip of, or the full 40-character SHA of the commit to validate. When omitted, the branch a synchronization would read (usually the repository's default branch); if that is not the default branch, the report's `ref` says which branch was read. An empty string, a value longer than 255 characters, or one that contains `..` or a character other than ASCII letters, digits, `.`, `_`, `-`, `+`, and `/`, is a 400. Any other value that is not a 40-character SHA is read as a branch name; if the repository has no such branch, the response is a report with `valid: false`, not a 400.

  minLength: 1

#### Returns

- `PluginMarketplaceValidationReport object`

  The outcome of validating plugin marketplace content: a report, not a
  stored object, so nothing in it can be retrieved afterwards.

  - `type: "plugin_marketplace_validation_report"`

    Always `plugin_marketplace_validation_report`.

    default: plugin_marketplace_validation_report

  - `commit_sha: string or null`

    The full SHA of the commit that was validated: for a repository, the commit that was read; for an uploaded archive, the commit recorded in the archive's comment (as a Git host's download writes it; not verified), else null.

  - `manifest_error: string or null`

    Set when nothing could be validated: the repository or archive could not be read, or marketplace.json is missing, malformed or over a limit. Null otherwise.

  - `manifest_error_code: string or null`

    A stable identifier for `manifest_error`; null when that is. For these codes, try the same request again later: `marketplace_host_rate_limited`, `marketplace_host_server_error`, `marketplace_host_timeout`, `marketplace_host_unreachable`, `marketplace_repo_access_denied`, `marketplace_validate_deadline_exceeded`, `marketplace_validate_network_error`. Any other code usually means something to fix, which `manifest_error` describes. More codes may be added. `marketplace_validate_deadline_exceeded` can recur when plugin sources outside the marketplace are too many or too large.

  - `plugin_errors: array of PluginMarketplaceValidationPluginErrorObject`

    One entry per plugin a synchronization would skip entirely, keyed by the plugin's name in marketplace.json.

    - `error: string`

      Why the plugin would be skipped by a synchronization.

    - `error_code: string`

      A stable identifier for the reason — the value to branch on. For these codes, try the same request again later: `marketplace_host_rate_limited`, `marketplace_host_server_error`, `marketplace_host_timeout`, `marketplace_host_unreachable`, `marketplace_repo_access_denied`, `marketplace_sync_transient_fetch_budget_exhausted`. Any other code usually means something to fix, which `error` describes. More codes may be added.

    - `name: string`

      The plugin's name, as its entry in marketplace.json declares it.

  - `plugin_warnings: array of PluginMarketplaceValidationPluginWarnings`

    One entry per plugin that has warnings, keyed by the plugin's name in marketplace.json.

    - `name: string`

      The plugin's name, as its entry in marketplace.json declares it.

    - `warnings: array of PluginMarketplaceValidationPluginWarning`

      The plugin's warnings.

      - `error_code: string`

        A stable identifier for the kind of warning. `message` says what to do, if anything. More codes may be added.

      - `message: string`

        What the warning is about, such as what would be left out and why.

  - `ref: string or null`

    For a repository, the branch that was read by name: the one requested, or else the branch a synchronization of this repository is set to read. Null when no branch is named or set and the repository's default branch was read, for a request by commit SHA, and for an uploaded archive.

  - `total_plugin_count: number`

    How many plugins marketplace.json declares; 0 when it could not be read.

  - `valid: boolean`

    True when marketplace.json is well-formed and no plugin would be skipped; warnings never make it false.

#### Errors

Any method can also return the general [HTTP errors](https://platform.claude.com/docs/en/api/errors?sdk=http).

Each code below is the value of `error.details.error_code` in the response body.

- `sandbox_egress_restricted` (HTTP status 403)

  The request came from a Claude sandbox with restricted network access, which is not allowed to make this request. Send it from outside the sandbox, or from a sandbox with unrestricted network access.

#### Example

```bash
curl https://api.anthropic.com/v1/organizations/plugin_marketplaces/validate_repository \
    -H 'Content-Type: application/json' \
    -H 'anthropic-version: 2026-10-21' \
    -H "Authorization: Bearer $ANTHROPIC_API_KEY" \
    -d '{
          "repository_url": "https://github.com/example-org/example-marketplace",
          "ref": "main"
        }'
```

##### Response (200)

```json
{
  "commit_sha": "9fceb02d0ae598e95dc970b74767f19372d61af8",
  "manifest_error": "manifest_error",
  "manifest_error_code": "marketplace_sync_manifest_not_found",
  "plugin_errors": [
    {
      "error": "error",
      "error_code": "marketplace_sync_plugin_missing_manifest",
      "name": "name"
    }
  ],
  "plugin_warnings": [
    {
      "name": "name",
      "warnings": [
        {
          "error_code": "marketplace_sync_zipball_symlink_dangling",
          "message": "message"
        }
      ]
    }
  ],
  "ref": "main",
  "total_plugin_count": 0,
  "type": "plugin_marketplace_validation_report",
  "valid": false
}
```

### Validate Plugin Marketplace Archive

**POST** `/v1/organizations/plugin_marketplaces/validate_archive`

Check whether a plugin marketplace, uploaded as a `.zip` of the marketplace
directory, would synchronize into claude.ai, without connecting or storing it.

To check a public GitHub repository instead, use Validate Plugin Marketplace Repository.

The report says whether `marketplace.json` is well-formed, which plugins a
synchronization would skip and why, and which plugins have warnings. An archive that cannot be read as a marketplace is reported, not refused: the response is a report with `valid: false`.
Plugin sources outside the marketplace
are fetched anonymously from GitHub, so a private one is reported as not found or as
needing a GitHub sign-in; a source on any other host is not fetched here, and the
report notes that it will be checked when the marketplace actually synchronizes.

Nothing is recorded on the Compliance API activity feed.

For a worked example, see [Validate marketplace content](https://platform.claude.com/docs/en/manage-claude/plugins-api?sdk=http#validate-marketplace-content)
in the Plugins API guide.

**Accepted credentials:** an Admin API key with the `read:plugins` or `write:plugins` scope; `read:org_audit` and `read:compliance_org_data` do not grant it.

**Rate limit:** 10 requests per minute per organization, shared by both validation endpoints. Each request also counts toward the 300 per minute that Plugins API `GET` requests share.

The `anthropic-beta: ce-plugins-2026-09-01` header is accepted but not required. A request without it must send `anthropic-version`. The Plugins API is available to Claude Enterprise organizations only. It is not available to Claude Platform (Claude Console) organizations, or to organizations with HIPAA readiness enabled.

#### Headers

- `"anthropic-version": optional string`

  The version of the Claude API you want to use.

  Read more about versioning and our version history [here](https://platform.claude.com/docs/en/api/versioning?sdk=http).

#### Body parameters (form-data)

- `archive: file`

  A .zip of the marketplace directory (its contents at the root, or wrapped in one folder as a Git host's download produces), sent as a file part with a filename; DEFLATE- or STORE-compressed, at most 32 MB. A part sent without a filename, a second archive part, or any other form field is a 400; a larger archive is a 413.

  format: binary

#### Returns

- `PluginMarketplaceValidationReport object`

  The outcome of validating plugin marketplace content: a report, not a
  stored object, so nothing in it can be retrieved afterwards.

  - `type: "plugin_marketplace_validation_report"`

    Always `plugin_marketplace_validation_report`.

    default: plugin_marketplace_validation_report

  - `commit_sha: string or null`

    The full SHA of the commit that was validated: for a repository, the commit that was read; for an uploaded archive, the commit recorded in the archive's comment (as a Git host's download writes it; not verified), else null.

  - `manifest_error: string or null`

    Set when nothing could be validated: the repository or archive could not be read, or marketplace.json is missing, malformed or over a limit. Null otherwise.

  - `manifest_error_code: string or null`

    A stable identifier for `manifest_error`; null when that is. For these codes, try the same request again later: `marketplace_host_rate_limited`, `marketplace_host_server_error`, `marketplace_host_timeout`, `marketplace_host_unreachable`, `marketplace_repo_access_denied`, `marketplace_validate_deadline_exceeded`, `marketplace_validate_network_error`. Any other code usually means something to fix, which `manifest_error` describes. More codes may be added. `marketplace_validate_deadline_exceeded` can recur when plugin sources outside the marketplace are too many or too large.

  - `plugin_errors: array of PluginMarketplaceValidationPluginErrorObject`

    One entry per plugin a synchronization would skip entirely, keyed by the plugin's name in marketplace.json.

    - `error: string`

      Why the plugin would be skipped by a synchronization.

    - `error_code: string`

      A stable identifier for the reason — the value to branch on. For these codes, try the same request again later: `marketplace_host_rate_limited`, `marketplace_host_server_error`, `marketplace_host_timeout`, `marketplace_host_unreachable`, `marketplace_repo_access_denied`, `marketplace_sync_transient_fetch_budget_exhausted`. Any other code usually means something to fix, which `error` describes. More codes may be added.

    - `name: string`

      The plugin's name, as its entry in marketplace.json declares it.

  - `plugin_warnings: array of PluginMarketplaceValidationPluginWarnings`

    One entry per plugin that has warnings, keyed by the plugin's name in marketplace.json.

    - `name: string`

      The plugin's name, as its entry in marketplace.json declares it.

    - `warnings: array of PluginMarketplaceValidationPluginWarning`

      The plugin's warnings.

      - `error_code: string`

        A stable identifier for the kind of warning. `message` says what to do, if anything. More codes may be added.

      - `message: string`

        What the warning is about, such as what would be left out and why.

  - `ref: string or null`

    For a repository, the branch that was read by name: the one requested, or else the branch a synchronization of this repository is set to read. Null when no branch is named or set and the repository's default branch was read, for a request by commit SHA, and for an uploaded archive.

  - `total_plugin_count: number`

    How many plugins marketplace.json declares; 0 when it could not be read.

  - `valid: boolean`

    True when marketplace.json is well-formed and no plugin would be skipped; warnings never make it false.

#### Errors

Any method can also return the general [HTTP errors](https://platform.claude.com/docs/en/api/errors?sdk=http).

Each code below is the value of `error.details.error_code` in the response body.

- `unsupported_charset` (HTTP status 400)

  The request's `Content-Type` header names a charset other than UTF-8, ISO-8859-1 or US-ASCII. Send the request with no charset, or with one of these.

- `sandbox_egress_restricted` (HTTP status 403)

  The request came from a Claude sandbox with restricted network access, which is not allowed to make this request. Send it from outside the sandbox, or from a sandbox with unrestricted network access.

#### Example

```bash
curl https://api.anthropic.com/v1/organizations/plugin_marketplaces/validate_archive \
    -H 'Content-Type: multipart/form-data' \
    -H 'anthropic-version: 2026-10-21' \
    -H "Authorization: Bearer $ANTHROPIC_API_KEY" \
    -F 'archive=@/path/to/archive'
```

##### Response (200)

```json
{
  "commit_sha": "9fceb02d0ae598e95dc970b74767f19372d61af8",
  "manifest_error": "manifest_error",
  "manifest_error_code": "marketplace_sync_manifest_not_found",
  "plugin_errors": [
    {
      "error": "error",
      "error_code": "marketplace_sync_plugin_missing_manifest",
      "name": "name"
    }
  ],
  "plugin_warnings": [
    {
      "name": "name",
      "warnings": [
        {
          "error_code": "marketplace_sync_zipball_symlink_dangling",
          "message": "message"
        }
      ]
    }
  ],
  "ref": "main",
  "total_plugin_count": 0,
  "type": "plugin_marketplace_validation_report",
  "valid": false
}
```

## Organization › Telemetry Destinations

### Create a Telemetry Destination

**POST** `/v1/organizations/telemetry_destinations`

Register an OpenTelemetry destination for the organization.

The destination starts in state `enabled`. An organization can have at most 10 destinations, including disabled ones.

See the [OpenTelemetry export guide](https://platform.claude.com/docs/en/manage-claude/opentelemetry/api?sdk=http#add-a-destination) to learn more about adding a destination.

#### Headers

- `"anthropic-version": optional string`

  The version of the Claude API you want to use.

  Read more about versioning and our version history [here](https://platform.claude.com/docs/en/api/versioning?sdk=http).

#### Body parameters

- `endpoint_url: string`

  The base URL of your collector's OTLP/HTTP endpoint, for example `https://gateway.example.com`.

  The URL must use `https` and a hostname, not an IP address. The port, if given, must be 443. The URL must not contain a query string, a fragment, or a username and password. At most 2,048 characters.

  A path prefix, such as `/otlp`, is allowed. Don't include the per-signal path (`/v1/traces`), because the API appends it on delivery. If your collector takes traces on another path, also set `traces.endpoint_url`.

  minLength: 1, maxLength: 2048

- `workspaces: TelemetryDestinationWorkspacesParams`

  Which of the organization's workspaces the destination covers.

  - `TelemetryDestinationWorkspacesAllParams object`

    Cover every workspace of the organization. Doesn't take `workspace_ids`.

    An update that sets `all` empties the destination's workspace list.

    - `type: "all"`

  - `TelemetryDestinationWorkspacesIncludeParams object`

    Cover only the workspaces on the list.

    - `type: "include"`

    - `workspace_ids: optional array of string`

      The IDs of the workspaces on the destination's list (`wrkspc_...`). At most 100 per request.

      On create, these workspaces become the destination's list. If you leave `workspace_ids` out, the list starts empty. If the API refuses one of the IDs, it doesn't create the destination.

      On update, `workspace_ids` replaces the whole list. A workspace that stays on the list keeps its entry and its `created_at`. An empty array empties the list. If you leave `workspace_ids` out and the type stays the same, the list doesn't change. If you leave it out and the type changes, the new list starts empty. After a change to `include` without `workspace_ids`, the destination doesn't cover any workspace until one is added. After a change to `exclude` without `workspace_ids`, it covers every workspace.

      An ID sent more than once is added once. An archived workspace can't be added to a list. An update can keep an archived workspace that is already on the list.

  - `TelemetryDestinationWorkspacesExcludeParams object`

    Cover every workspace of the organization except the workspaces on the list.

    - `type: "exclude"`

    - `workspace_ids: optional array of string`

      The IDs of the workspaces on the destination's list (`wrkspc_...`). At most 100 per request.

      On create, these workspaces become the destination's list. If you leave `workspace_ids` out, the list starts empty. If the API refuses one of the IDs, it doesn't create the destination.

      On update, `workspace_ids` replaces the whole list. A workspace that stays on the list keeps its entry and its `created_at`. An empty array empties the list. If you leave `workspace_ids` out and the type stays the same, the list doesn't change. If you leave it out and the type changes, the new list starts empty. After a change to `include` without `workspace_ids`, the destination doesn't cover any workspace until one is added. After a change to `exclude` without `workspace_ids`, it covers every workspace.

      An ID sent more than once is added once. An archived workspace can't be added to a list. An update can keep an archived workspace that is already on the list.

- `display_name: optional string or null`

  Human-readable name for the destination. Optional. 1 to 255 characters.

- `headers: optional map[string]`

  Request headers that the API sends with every delivery, typically your collector's authentication header (for example `authorization`).

  The API never returns the values. Reads show only `header_names`.

  At most 20 headers. Names are at most 128 characters. Two names can't differ only in case. Values are printable ASCII, at most 4,096 characters, and can't begin or end with a space. Names and values together are at most 16,384 bytes.

  Reserved names are rejected, for example `host`, `cookie`, `user-agent`, and names that start with `content-`, `proxy-`, `x-forwarded-`, or `anthropic-`. For this check, `_` in a name counts as `-`.

- `traces: optional TelemetryDestinationTracesParams or null`

  The settings for the traces that the destination receives. If you leave it out, every setting takes its default.

  - `content_mode: optional TelemetryDestinationContentMode or null`

    What the exported spans contain. Defaults to `metadata_only` on create.

    On update, `null` sets `metadata_only`.

    - `"metadata_only"`

      The spans contain identifiers, timing, status, token counts, and similar metadata. They don't contain prompt text, completion text, or tool inputs and outputs.

    - `"content"`

      The spans contain the same metadata as `metadata_only`, plus message and tool content.

      An organization with a data-handling restriction, such as under HIPAA, can't choose this mode. The API exports only metadata for such an organization, even to a destination that already has `content`.

  - `enabled: optional boolean`

    Whether the destination receives traces. Defaults to true on create. It cannot be null.

  - `endpoint_url: optional string or null`

    The full URL of your collector's traces endpoint, for a collector that takes traces on a path other than `/v1/traces`. The API posts traces to it exactly as given and appends nothing.

    The same rules as for the destination's `endpoint_url` apply, except that any path is allowed. It must have the same scheme, host, and port as the destination's `endpoint_url`. At most 2,048 characters.

    On create, `null` is the same as leaving it out. On update, `null` removes it. The API then posts traces to the destination's `endpoint_url` with `/v1/traces` appended. A change of this URL alone keeps the registered headers.

    maxLength: 2048

  - `max_content_bytes: optional number or null`

    The most bytes of content that one exported span can contain, from 1 up to the API's maximum. `null` sets no bound, so only the API's maximum applies.

    On create, leaving it out is the same as `null`. The error for a value above the maximum states the maximum.

    format: int32

#### Returns

- `TelemetryDestination object`

  An OpenTelemetry destination: an OTLP/HTTP endpoint, the request headers sent with every delivery to it, what the exported spans contain, and which workspaces it covers. A destination belongs to an organization. A workspace's spans go to every enabled destination that covers it.

  - `type: "telemetry_destination"`

  - `id: string`

    The unique ID of the destination (`tdst_...`).

  - `created_at: string`

    Time the destination was created.

    format: date-time

  - `delivery_health: TelemetryDestinationDeliveryHealth`

    The most recent delivery results for this destination.

    - `traces: TelemetryDestinationSignalDeliveryHealth`

      The most recent results of the deliveries of spans to this destination.

      - `last_error: string or null`

        A message that describes the most recent failed delivery to the destination, or `null` if no delivery has failed yet.

        Examples are `temporary DNS failure`, `TLS failure`, `timeout`, `connection failure`, `invalid address`, `HTTP error (status 503)`, and `redirect (status 301)`. The message is `invalid address` both for a hostname that doesn't exist and for an address that isn't publicly routable. It never contains the endpoint's response body, a header value, a network address, or TLS details.

        `last_error` and `last_error_at` always change together. A later successful delivery doesn't clear them. If `last_success_at` is later than `last_error_at`, a delivery has succeeded since this failure.

        See the [OpenTelemetry export guide](https://platform.claude.com/docs/en/manage-claude/opentelemetry/api?sdk=http#delivery-errors) to learn the likely cause of each error.

      - `last_error_at: string or null`

        Time of the failure that `last_error` describes. Changes together with `last_error`. Null until a delivery first fails.

        format: date-time

      - `last_success_at: string or null`

        Time of the most recent successful delivery to the destination, or `null` if no delivery has succeeded yet.

        format: date-time

  - `display_name: string or null`

    Human-readable name for the destination. Null when none was set.

  - `endpoint_url: string`

    The base URL of the destination's OTLP/HTTP endpoint, exactly as registered.

    The API appends the per-signal path, such as `/v1/traces`, on delivery, unless `traces.endpoint_url` is set.

  - `header_names: array of string`

    Names of the registered request headers. Header values are write-only and are never returned.

  - `state: TelemetryDestinationState`

    Whether the destination receives deliveries.

    - `TelemetryDestinationStateEnabled object`

      The telemetry destination receives the spans of the workspaces that it covers.

      - `type: "enabled"`

    - `TelemetryDestinationStateDisabled object`

      The API doesn't deliver anything to the telemetry destination.

      Spans produced while it is disabled aren't delivered later.

      - `type: "disabled"`

      - `reason: TelemetryDestinationDisabledReason`

        Whether a caller or the API disabled the destination and, when the API did, why. Read-only.

        - `TelemetryDestinationDisabledReasonCaller object`

          A caller disabled the destination with an update that set `state` to `disabled`.

          - `type: "caller"`

        - `TelemetryDestinationDisabledReasonSustainedFailure object`

          The API disabled the destination because deliveries to it failed, with no successful delivery in between, for longer than a threshold that Anthropic configures and that is not part of this contract. The reason is `invalid_address` instead when the most recent failed delivery failed with an invalid address.

          - `type: "sustained_failure"`

        - `TelemetryDestinationDisabledReasonInvalidAddress object`

          The API disabled the destination because deliveries to it failed for longer than the same threshold as for `sustained_failure`, and the most recent failed delivery failed with an invalid address: the DNS answer says that the endpoint's hostname doesn't exist or doesn't have an address, or the address that the API would connect to isn't publicly routable or is reserved, for example a loopback, link-local, private-network, or cloud-metadata address. The API doesn't connect to such an address, and retries the delivery a bounded number of times as it does after a timeout. A timeout or a server failure of the DNS lookup is a temporary DNS failure instead, not an invalid address.

          - `type: "invalid_address"`

        - `TelemetryDestinationDisabledReasonRedirect object`

          The API disabled the destination because the endpoint answered a delivery with a 3xx status. Redirects are never followed, and one such answer disables the destination at once.

          - `type: "redirect"`

  - `traces: TelemetryDestinationTraces`

    The destination's settings for the traces it receives.

    - `content_mode: TelemetryDestinationContentMode`

      What the exported spans contain.

      - `"metadata_only"`

        The spans contain identifiers, timing, status, token counts, and similar metadata. They don't contain prompt text, completion text, or tool inputs and outputs.

      - `"content"`

        The spans contain the same metadata as `metadata_only`, plus message and tool content.

        An organization with a data-handling restriction, such as under HIPAA, can't choose this mode. The API exports only metadata for such an organization, even to a destination that already has `content`.

    - `enabled: boolean`

      Whether the destination receives traces. A destination whose `enabled` is false keeps its other settings.

    - `endpoint_url: string or null`

      The full URL that the API posts traces to, exactly as registered, or `null` if the destination doesn't have one.

      When it is `null`, the API posts traces to the destination's `endpoint_url` with `/v1/traces` appended.

    - `max_content_bytes: number or null`

      The most bytes of content that one exported span can contain, or `null` if only the API's maximum applies.

      Content means model prompts and responses, and tool inputs and outputs. The API shortens longer content to this size before it delivers the span. A destination whose `content_mode` is `metadata_only` keeps this value. It applies once `content_mode` is `content`.

      format: int32

  - `updated_at: string`

    Time of the last change to the destination's configuration or state. Changes to `delivery_health` don't change it.

    An update that sets a header value always changes it, even when the value is the same as before. Adding or removing a single workspace on the destination's list doesn't change it. An update that changes the list does.

    format: date-time

  - `workspaces: TelemetryDestinationWorkspaces`

    Which of the organization's workspaces the destination covers.

    - `TelemetryDestinationWorkspacesAll object`

      The destination covers every workspace of the organization, including the default workspace, archived workspaces, and workspaces created later. It doesn't have a list.

      - `type: "all"`

    - `TelemetryDestinationWorkspacesInclude object`

      The destination covers the workspaces on its list, and no others.

      - `type: "include"`

    - `TelemetryDestinationWorkspacesExclude object`

      The destination covers every workspace of the organization except the workspaces on its list. A workspace created later is covered until it is added to the list.

      - `type: "exclude"`

#### Example

```bash
curl https://api.anthropic.com/v1/organizations/telemetry_destinations \
    -H 'Content-Type: application/json' \
    -H 'anthropic-version: 2026-10-21' \
    -H "Authorization: Bearer $ANTHROPIC_API_KEY" \
    -d '{
          "endpoint_url": "https://gateway.example.com",
          "workspaces": {
            "type": "all"
          }
        }'
```

##### Response (200)

```json
{
  "id": "id",
  "created_at": "2019-12-27T18:11:19.117Z",
  "delivery_health": {
    "traces": {
      "last_error": "last_error",
      "last_error_at": "2019-12-27T18:11:19.117Z",
      "last_success_at": "2019-12-27T18:11:19.117Z"
    }
  },
  "display_name": "display_name",
  "endpoint_url": "endpoint_url",
  "header_names": [
    "string"
  ],
  "state": {
    "type": "enabled"
  },
  "traces": {
    "content_mode": "metadata_only",
    "enabled": true,
    "endpoint_url": "endpoint_url",
    "max_content_bytes": 0
  },
  "type": "telemetry_destination",
  "updated_at": "2019-12-27T18:11:19.117Z",
  "workspaces": {
    "type": "all"
  }
}
```

#### Example (Claude Platform on AWS)

```bash
curl https://aws-external-anthropic.$AWS_REGION.api.aws/v1/organizations/telemetry_destinations \
    -H 'Content-Type: application/json' \
    -H 'anthropic-version: 2026-10-21' \
    --aws-sigv4 "aws:amz:$AWS_REGION:aws-external-anthropic" \
    --user "$AWS_ACCESS_KEY_ID:$AWS_SECRET_ACCESS_KEY" \
    -H "x-amz-security-token: $AWS_SESSION_TOKEN" \
    -H "anthropic-workspace-id: $ANTHROPIC_AWS_WORKSPACE_ID" \
    -d '{
          "endpoint_url": "https://gateway.example.com",
          "workspaces": {
            "type": "all"
          }
        }'
```

#### Example (Google Cloud, Anthropic managed)

```bash
curl https://claude.googleapis.com/v1/projects/$ANTHROPIC_GOOGLE_CLOUD_PROJECT/locations/global/claudeOrganization/invoke/v1/organizations/telemetry_destinations \
    -H 'Content-Type: application/json' \
    -H 'anthropic-version: 2026-10-21' \
    -H "Authorization: Bearer $(gcloud auth application-default print-access-token)" \
    -d '{
          "endpoint_url": "https://gateway.example.com",
          "workspaces": {
            "type": "all"
          }
        }'
```

### List Telemetry Destinations

**GET** `/v1/organizations/telemetry_destinations`

List the organization's destinations, newest first, optionally only those that cover given workspaces.

See the [OpenTelemetry export guide](https://platform.claude.com/docs/en/manage-claude/opentelemetry/api?sdk=http) to learn more about destinations.

#### Query parameters

- `limit: optional number`

  Number of destinations to return per page, between 1 and 1,000. Defaults to 20.

  format: int32

- `page: optional string`

  Opaque cursor from a previous response's `next_page`. Leave it out to get the first page.

- `"workspace_ids[]": optional array of string`

  Return only the destinations that cover at least one of these workspaces (`wrkspc_...`).

  Send at most 100 IDs, as `workspace_ids[]`. A destination covers a workspace when its `workspaces.type` is `all`, when its `include` list has the workspace, or when its `exclude` list doesn't have it. Destinations in either state can match. An ID that isn't the ID of one of the organization's workspaces doesn't match any destination, not even one whose type is `all`.

#### Headers

- `"anthropic-version": optional string`

  The version of the Claude API you want to use.

  Read more about versioning and our version history [here](https://platform.claude.com/docs/en/api/versioning?sdk=http).

#### Returns

- `data: array of TelemetryDestination`

  Destinations on this page, newest first.

  - `type: "telemetry_destination"`

  - `id: string`

    The unique ID of the destination (`tdst_...`).

  - `created_at: string`

    Time the destination was created.

    format: date-time

  - `delivery_health: TelemetryDestinationDeliveryHealth`

    The most recent delivery results for this destination.

    - `traces: TelemetryDestinationSignalDeliveryHealth`

      The most recent results of the deliveries of spans to this destination.

      - `last_error: string or null`

        A message that describes the most recent failed delivery to the destination, or `null` if no delivery has failed yet.

        Examples are `temporary DNS failure`, `TLS failure`, `timeout`, `connection failure`, `invalid address`, `HTTP error (status 503)`, and `redirect (status 301)`. The message is `invalid address` both for a hostname that doesn't exist and for an address that isn't publicly routable. It never contains the endpoint's response body, a header value, a network address, or TLS details.

        `last_error` and `last_error_at` always change together. A later successful delivery doesn't clear them. If `last_success_at` is later than `last_error_at`, a delivery has succeeded since this failure.

        See the [OpenTelemetry export guide](https://platform.claude.com/docs/en/manage-claude/opentelemetry/api?sdk=http#delivery-errors) to learn the likely cause of each error.

      - `last_error_at: string or null`

        Time of the failure that `last_error` describes. Changes together with `last_error`. Null until a delivery first fails.

        format: date-time

      - `last_success_at: string or null`

        Time of the most recent successful delivery to the destination, or `null` if no delivery has succeeded yet.

        format: date-time

  - `display_name: string or null`

    Human-readable name for the destination. Null when none was set.

  - `endpoint_url: string`

    The base URL of the destination's OTLP/HTTP endpoint, exactly as registered.

    The API appends the per-signal path, such as `/v1/traces`, on delivery, unless `traces.endpoint_url` is set.

  - `header_names: array of string`

    Names of the registered request headers. Header values are write-only and are never returned.

  - `state: TelemetryDestinationState`

    Whether the destination receives deliveries.

    - `TelemetryDestinationStateEnabled object`

      The telemetry destination receives the spans of the workspaces that it covers.

      - `type: "enabled"`

    - `TelemetryDestinationStateDisabled object`

      The API doesn't deliver anything to the telemetry destination.

      Spans produced while it is disabled aren't delivered later.

      - `type: "disabled"`

      - `reason: TelemetryDestinationDisabledReason`

        Whether a caller or the API disabled the destination and, when the API did, why. Read-only.

        - `TelemetryDestinationDisabledReasonCaller object`

          A caller disabled the destination with an update that set `state` to `disabled`.

          - `type: "caller"`

        - `TelemetryDestinationDisabledReasonSustainedFailure object`

          The API disabled the destination because deliveries to it failed, with no successful delivery in between, for longer than a threshold that Anthropic configures and that is not part of this contract. The reason is `invalid_address` instead when the most recent failed delivery failed with an invalid address.

          - `type: "sustained_failure"`

        - `TelemetryDestinationDisabledReasonInvalidAddress object`

          The API disabled the destination because deliveries to it failed for longer than the same threshold as for `sustained_failure`, and the most recent failed delivery failed with an invalid address: the DNS answer says that the endpoint's hostname doesn't exist or doesn't have an address, or the address that the API would connect to isn't publicly routable or is reserved, for example a loopback, link-local, private-network, or cloud-metadata address. The API doesn't connect to such an address, and retries the delivery a bounded number of times as it does after a timeout. A timeout or a server failure of the DNS lookup is a temporary DNS failure instead, not an invalid address.

          - `type: "invalid_address"`

        - `TelemetryDestinationDisabledReasonRedirect object`

          The API disabled the destination because the endpoint answered a delivery with a 3xx status. Redirects are never followed, and one such answer disables the destination at once.

          - `type: "redirect"`

  - `traces: TelemetryDestinationTraces`

    The destination's settings for the traces it receives.

    - `content_mode: TelemetryDestinationContentMode`

      What the exported spans contain.

      - `"metadata_only"`

        The spans contain identifiers, timing, status, token counts, and similar metadata. They don't contain prompt text, completion text, or tool inputs and outputs.

      - `"content"`

        The spans contain the same metadata as `metadata_only`, plus message and tool content.

        An organization with a data-handling restriction, such as under HIPAA, can't choose this mode. The API exports only metadata for such an organization, even to a destination that already has `content`.

    - `enabled: boolean`

      Whether the destination receives traces. A destination whose `enabled` is false keeps its other settings.

    - `endpoint_url: string or null`

      The full URL that the API posts traces to, exactly as registered, or `null` if the destination doesn't have one.

      When it is `null`, the API posts traces to the destination's `endpoint_url` with `/v1/traces` appended.

    - `max_content_bytes: number or null`

      The most bytes of content that one exported span can contain, or `null` if only the API's maximum applies.

      Content means model prompts and responses, and tool inputs and outputs. The API shortens longer content to this size before it delivers the span. A destination whose `content_mode` is `metadata_only` keeps this value. It applies once `content_mode` is `content`.

      format: int32

  - `updated_at: string`

    Time of the last change to the destination's configuration or state. Changes to `delivery_health` don't change it.

    An update that sets a header value always changes it, even when the value is the same as before. Adding or removing a single workspace on the destination's list doesn't change it. An update that changes the list does.

    format: date-time

  - `workspaces: TelemetryDestinationWorkspaces`

    Which of the organization's workspaces the destination covers.

    - `TelemetryDestinationWorkspacesAll object`

      The destination covers every workspace of the organization, including the default workspace, archived workspaces, and workspaces created later. It doesn't have a list.

      - `type: "all"`

    - `TelemetryDestinationWorkspacesInclude object`

      The destination covers the workspaces on its list, and no others.

      - `type: "include"`

    - `TelemetryDestinationWorkspacesExclude object`

      The destination covers every workspace of the organization except the workspaces on its list. A workspace created later is covered until it is added to the list.

      - `type: "exclude"`

- `next_page: string or null`

  Cursor for the next page. Null on the last page.

#### Example

```bash
curl https://api.anthropic.com/v1/organizations/telemetry_destinations \
    -H 'anthropic-version: 2026-10-21' \
    -H "Authorization: Bearer $ANTHROPIC_API_KEY"
```

##### Response (200)

```json
{
  "data": [
    {
      "id": "id",
      "created_at": "2019-12-27T18:11:19.117Z",
      "delivery_health": {
        "traces": {
          "last_error": "last_error",
          "last_error_at": "2019-12-27T18:11:19.117Z",
          "last_success_at": "2019-12-27T18:11:19.117Z"
        }
      },
      "display_name": "display_name",
      "endpoint_url": "endpoint_url",
      "header_names": [
        "string"
      ],
      "state": {
        "type": "enabled"
      },
      "traces": {
        "content_mode": "metadata_only",
        "enabled": true,
        "endpoint_url": "endpoint_url",
        "max_content_bytes": 0
      },
      "type": "telemetry_destination",
      "updated_at": "2019-12-27T18:11:19.117Z",
      "workspaces": {
        "type": "all"
      }
    }
  ],
  "next_page": "next_page"
}
```

#### Example (Claude Platform on AWS)

```bash
curl https://aws-external-anthropic.$AWS_REGION.api.aws/v1/organizations/telemetry_destinations \
    -H 'anthropic-version: 2026-10-21' \
    --aws-sigv4 "aws:amz:$AWS_REGION:aws-external-anthropic" \
    --user "$AWS_ACCESS_KEY_ID:$AWS_SECRET_ACCESS_KEY" \
    -H "x-amz-security-token: $AWS_SESSION_TOKEN" \
    -H "anthropic-workspace-id: $ANTHROPIC_AWS_WORKSPACE_ID"
```

#### Example (Google Cloud, Anthropic managed)

```bash
curl https://claude.googleapis.com/v1/projects/$ANTHROPIC_GOOGLE_CLOUD_PROJECT/locations/global/claudeOrganization/invoke/v1/organizations/telemetry_destinations \
    -H 'anthropic-version: 2026-10-21' \
    -H "Authorization: Bearer $(gcloud auth application-default print-access-token)"
```

### Retrieve a Telemetry Destination

**GET** `/v1/organizations/telemetry_destinations/{destination_id}`

Read a destination's configuration, state, and most recent delivery results.

See the [OpenTelemetry export guide](https://platform.claude.com/docs/en/manage-claude/opentelemetry/api?sdk=http#delivery-and-health) to learn how the API delivers spans and when it disables a destination.

#### Path parameters

- `destination_id: string`

  ID of the destination (`tdst_...`).

#### Headers

- `"anthropic-version": optional string`

  The version of the Claude API you want to use.

  Read more about versioning and our version history [here](https://platform.claude.com/docs/en/api/versioning?sdk=http).

#### Returns

- `TelemetryDestination object`

  An OpenTelemetry destination: an OTLP/HTTP endpoint, the request headers sent with every delivery to it, what the exported spans contain, and which workspaces it covers. A destination belongs to an organization. A workspace's spans go to every enabled destination that covers it.

  - `type: "telemetry_destination"`

  - `id: string`

    The unique ID of the destination (`tdst_...`).

  - `created_at: string`

    Time the destination was created.

    format: date-time

  - `delivery_health: TelemetryDestinationDeliveryHealth`

    The most recent delivery results for this destination.

    - `traces: TelemetryDestinationSignalDeliveryHealth`

      The most recent results of the deliveries of spans to this destination.

      - `last_error: string or null`

        A message that describes the most recent failed delivery to the destination, or `null` if no delivery has failed yet.

        Examples are `temporary DNS failure`, `TLS failure`, `timeout`, `connection failure`, `invalid address`, `HTTP error (status 503)`, and `redirect (status 301)`. The message is `invalid address` both for a hostname that doesn't exist and for an address that isn't publicly routable. It never contains the endpoint's response body, a header value, a network address, or TLS details.

        `last_error` and `last_error_at` always change together. A later successful delivery doesn't clear them. If `last_success_at` is later than `last_error_at`, a delivery has succeeded since this failure.

        See the [OpenTelemetry export guide](https://platform.claude.com/docs/en/manage-claude/opentelemetry/api?sdk=http#delivery-errors) to learn the likely cause of each error.

      - `last_error_at: string or null`

        Time of the failure that `last_error` describes. Changes together with `last_error`. Null until a delivery first fails.

        format: date-time

      - `last_success_at: string or null`

        Time of the most recent successful delivery to the destination, or `null` if no delivery has succeeded yet.

        format: date-time

  - `display_name: string or null`

    Human-readable name for the destination. Null when none was set.

  - `endpoint_url: string`

    The base URL of the destination's OTLP/HTTP endpoint, exactly as registered.

    The API appends the per-signal path, such as `/v1/traces`, on delivery, unless `traces.endpoint_url` is set.

  - `header_names: array of string`

    Names of the registered request headers. Header values are write-only and are never returned.

  - `state: TelemetryDestinationState`

    Whether the destination receives deliveries.

    - `TelemetryDestinationStateEnabled object`

      The telemetry destination receives the spans of the workspaces that it covers.

      - `type: "enabled"`

    - `TelemetryDestinationStateDisabled object`

      The API doesn't deliver anything to the telemetry destination.

      Spans produced while it is disabled aren't delivered later.

      - `type: "disabled"`

      - `reason: TelemetryDestinationDisabledReason`

        Whether a caller or the API disabled the destination and, when the API did, why. Read-only.

        - `TelemetryDestinationDisabledReasonCaller object`

          A caller disabled the destination with an update that set `state` to `disabled`.

          - `type: "caller"`

        - `TelemetryDestinationDisabledReasonSustainedFailure object`

          The API disabled the destination because deliveries to it failed, with no successful delivery in between, for longer than a threshold that Anthropic configures and that is not part of this contract. The reason is `invalid_address` instead when the most recent failed delivery failed with an invalid address.

          - `type: "sustained_failure"`

        - `TelemetryDestinationDisabledReasonInvalidAddress object`

          The API disabled the destination because deliveries to it failed for longer than the same threshold as for `sustained_failure`, and the most recent failed delivery failed with an invalid address: the DNS answer says that the endpoint's hostname doesn't exist or doesn't have an address, or the address that the API would connect to isn't publicly routable or is reserved, for example a loopback, link-local, private-network, or cloud-metadata address. The API doesn't connect to such an address, and retries the delivery a bounded number of times as it does after a timeout. A timeout or a server failure of the DNS lookup is a temporary DNS failure instead, not an invalid address.

          - `type: "invalid_address"`

        - `TelemetryDestinationDisabledReasonRedirect object`

          The API disabled the destination because the endpoint answered a delivery with a 3xx status. Redirects are never followed, and one such answer disables the destination at once.

          - `type: "redirect"`

  - `traces: TelemetryDestinationTraces`

    The destination's settings for the traces it receives.

    - `content_mode: TelemetryDestinationContentMode`

      What the exported spans contain.

      - `"metadata_only"`

        The spans contain identifiers, timing, status, token counts, and similar metadata. They don't contain prompt text, completion text, or tool inputs and outputs.

      - `"content"`

        The spans contain the same metadata as `metadata_only`, plus message and tool content.

        An organization with a data-handling restriction, such as under HIPAA, can't choose this mode. The API exports only metadata for such an organization, even to a destination that already has `content`.

    - `enabled: boolean`

      Whether the destination receives traces. A destination whose `enabled` is false keeps its other settings.

    - `endpoint_url: string or null`

      The full URL that the API posts traces to, exactly as registered, or `null` if the destination doesn't have one.

      When it is `null`, the API posts traces to the destination's `endpoint_url` with `/v1/traces` appended.

    - `max_content_bytes: number or null`

      The most bytes of content that one exported span can contain, or `null` if only the API's maximum applies.

      Content means model prompts and responses, and tool inputs and outputs. The API shortens longer content to this size before it delivers the span. A destination whose `content_mode` is `metadata_only` keeps this value. It applies once `content_mode` is `content`.

      format: int32

  - `updated_at: string`

    Time of the last change to the destination's configuration or state. Changes to `delivery_health` don't change it.

    An update that sets a header value always changes it, even when the value is the same as before. Adding or removing a single workspace on the destination's list doesn't change it. An update that changes the list does.

    format: date-time

  - `workspaces: TelemetryDestinationWorkspaces`

    Which of the organization's workspaces the destination covers.

    - `TelemetryDestinationWorkspacesAll object`

      The destination covers every workspace of the organization, including the default workspace, archived workspaces, and workspaces created later. It doesn't have a list.

      - `type: "all"`

    - `TelemetryDestinationWorkspacesInclude object`

      The destination covers the workspaces on its list, and no others.

      - `type: "include"`

    - `TelemetryDestinationWorkspacesExclude object`

      The destination covers every workspace of the organization except the workspaces on its list. A workspace created later is covered until it is added to the list.

      - `type: "exclude"`

#### Example

```bash
curl https://api.anthropic.com/v1/organizations/telemetry_destinations/$DESTINATION_ID \
    -H 'anthropic-version: 2026-10-21' \
    -H "Authorization: Bearer $ANTHROPIC_API_KEY"
```

##### Response (200)

```json
{
  "id": "id",
  "created_at": "2019-12-27T18:11:19.117Z",
  "delivery_health": {
    "traces": {
      "last_error": "last_error",
      "last_error_at": "2019-12-27T18:11:19.117Z",
      "last_success_at": "2019-12-27T18:11:19.117Z"
    }
  },
  "display_name": "display_name",
  "endpoint_url": "endpoint_url",
  "header_names": [
    "string"
  ],
  "state": {
    "type": "enabled"
  },
  "traces": {
    "content_mode": "metadata_only",
    "enabled": true,
    "endpoint_url": "endpoint_url",
    "max_content_bytes": 0
  },
  "type": "telemetry_destination",
  "updated_at": "2019-12-27T18:11:19.117Z",
  "workspaces": {
    "type": "all"
  }
}
```

#### Example (Claude Platform on AWS)

```bash
curl https://aws-external-anthropic.$AWS_REGION.api.aws/v1/organizations/telemetry_destinations/$DESTINATION_ID \
    -H 'anthropic-version: 2026-10-21' \
    --aws-sigv4 "aws:amz:$AWS_REGION:aws-external-anthropic" \
    --user "$AWS_ACCESS_KEY_ID:$AWS_SECRET_ACCESS_KEY" \
    -H "x-amz-security-token: $AWS_SESSION_TOKEN" \
    -H "anthropic-workspace-id: $ANTHROPIC_AWS_WORKSPACE_ID"
```

#### Example (Google Cloud, Anthropic managed)

```bash
curl https://claude.googleapis.com/v1/projects/$ANTHROPIC_GOOGLE_CLOUD_PROJECT/locations/global/claudeOrganization/invoke/v1/organizations/telemetry_destinations/$DESTINATION_ID \
    -H 'anthropic-version: 2026-10-21' \
    -H "Authorization: Bearer $(gcloud auth application-default print-access-token)"
```

### Update a Telemetry Destination

**POST** `/v1/organizations/telemetry_destinations/{destination_id}`

Change a telemetry destination's settings, its state, or which workspaces it covers.

Send at least one field. Omitted fields keep their stored values, except the registered headers, which a change of the endpoint's hostname or port removes. Only `display_name`, `traces`, `traces.endpoint_url`, `traces.content_mode`, `traces.max_content_bytes`, and individual `headers` values accept `null`.

If another request changes the destination while the update runs, the API returns a 409 `conflict_error`. Read the destination again, then retry the update.

See the [OpenTelemetry export guide](https://platform.claude.com/docs/en/manage-claude/opentelemetry/api?sdk=http#delivery-and-health) to learn more about changing a destination.

#### Path parameters

- `destination_id: string`

  ID of the destination (`tdst_...`).

#### Headers

- `"anthropic-version": optional string`

  The version of the Claude API you want to use.

  Read more about versioning and our version history [here](https://platform.claude.com/docs/en/api/versioning?sdk=http).

#### Body parameters

- `display_name: optional string or null`

  New human-readable name, 1 to 255 characters. Null clears it.

- `endpoint_url: optional string`

  The new base URL of the destination's OTLP/HTTP endpoint. The same rules as on create apply.

  A change of hostname or port first removes every registered header, so send the headers for the new endpoint in the same request. When the destination has a `traces.endpoint_url`, such a change must also set `traces.endpoint_url` to a URL with the new hostname and port, or to `null`. A change of the path alone keeps the headers.

  maxLength: 2048

- `headers: optional map[string] or null`

  Headers to set or remove. The API merges them into the destination's headers by name.

  Names compare case-insensitively. A string value sets or replaces that header. A `null` value removes it. Headers that you omit don't change. The field itself can't be `null`.

  A request that sets a header value must also include `endpoint_url`. The current URL is accepted.

  The resulting set must stay within the same limits as on create. When the request sets a value, each stored value that it doesn't set counts as 4,096 bytes toward the 16,384-byte limit, because you can't read its real length. So to change one header of a destination that has four or more other headers, send the values of the others again in the same request.

- `state: optional TelemetryDestinationStateParams`

  Whether the destination receives deliveries after the update. The field can't be `null`.

  - `TelemetryDestinationStateEnabledParams object`

    Start deliveries to the telemetry destination again.

    This doesn't reset `delivery_health`.

    - `type: "enabled"`

  - `TelemetryDestinationStateDisabledParams object`

    Stop deliveries to the telemetry destination.

    Spans produced while it is disabled aren't delivered later. A destination that is already disabled keeps its `reason`.

    - `type: "disabled"`

- `traces: optional TelemetryDestinationTracesParams or null`

  The traces settings to change. Omitted settings keep their stored values.

  `null` sets every traces setting to its create default.

  - `content_mode: optional TelemetryDestinationContentMode or null`

    What the exported spans contain. Defaults to `metadata_only` on create.

    On update, `null` sets `metadata_only`.

    - `"metadata_only"`

      The spans contain identifiers, timing, status, token counts, and similar metadata. They don't contain prompt text, completion text, or tool inputs and outputs.

    - `"content"`

      The spans contain the same metadata as `metadata_only`, plus message and tool content.

      An organization with a data-handling restriction, such as under HIPAA, can't choose this mode. The API exports only metadata for such an organization, even to a destination that already has `content`.

  - `enabled: optional boolean`

    Whether the destination receives traces. Defaults to true on create. It cannot be null.

  - `endpoint_url: optional string or null`

    The full URL of your collector's traces endpoint, for a collector that takes traces on a path other than `/v1/traces`. The API posts traces to it exactly as given and appends nothing.

    The same rules as for the destination's `endpoint_url` apply, except that any path is allowed. It must have the same scheme, host, and port as the destination's `endpoint_url`. At most 2,048 characters.

    On create, `null` is the same as leaving it out. On update, `null` removes it. The API then posts traces to the destination's `endpoint_url` with `/v1/traces` appended. A change of this URL alone keeps the registered headers.

    maxLength: 2048

  - `max_content_bytes: optional number or null`

    The most bytes of content that one exported span can contain, from 1 up to the API's maximum. `null` sets no bound, so only the API's maximum applies.

    On create, leaving it out is the same as `null`. The error for a value above the maximum states the maximum.

    format: int32

- `workspaces: optional TelemetryDestinationWorkspacesParams`

  The new workspace scope, in the same form as on create. The field can't be `null`.

  The API refuses an update that changes the type or sends `workspace_ids` while the destination's list has more than 750 workspaces.

  - `TelemetryDestinationWorkspacesAllParams object`

    Cover every workspace of the organization. Doesn't take `workspace_ids`.

    An update that sets `all` empties the destination's workspace list.

    - `type: "all"`

  - `TelemetryDestinationWorkspacesIncludeParams object`

    Cover only the workspaces on the list.

    - `type: "include"`

    - `workspace_ids: optional array of string`

      The IDs of the workspaces on the destination's list (`wrkspc_...`). At most 100 per request.

      On create, these workspaces become the destination's list. If you leave `workspace_ids` out, the list starts empty. If the API refuses one of the IDs, it doesn't create the destination.

      On update, `workspace_ids` replaces the whole list. A workspace that stays on the list keeps its entry and its `created_at`. An empty array empties the list. If you leave `workspace_ids` out and the type stays the same, the list doesn't change. If you leave it out and the type changes, the new list starts empty. After a change to `include` without `workspace_ids`, the destination doesn't cover any workspace until one is added. After a change to `exclude` without `workspace_ids`, it covers every workspace.

      An ID sent more than once is added once. An archived workspace can't be added to a list. An update can keep an archived workspace that is already on the list.

  - `TelemetryDestinationWorkspacesExcludeParams object`

    Cover every workspace of the organization except the workspaces on the list.

    - `type: "exclude"`

    - `workspace_ids: optional array of string`

      The IDs of the workspaces on the destination's list (`wrkspc_...`). At most 100 per request.

      On create, these workspaces become the destination's list. If you leave `workspace_ids` out, the list starts empty. If the API refuses one of the IDs, it doesn't create the destination.

      On update, `workspace_ids` replaces the whole list. A workspace that stays on the list keeps its entry and its `created_at`. An empty array empties the list. If you leave `workspace_ids` out and the type stays the same, the list doesn't change. If you leave it out and the type changes, the new list starts empty. After a change to `include` without `workspace_ids`, the destination doesn't cover any workspace until one is added. After a change to `exclude` without `workspace_ids`, it covers every workspace.

      An ID sent more than once is added once. An archived workspace can't be added to a list. An update can keep an archived workspace that is already on the list.

#### Returns

- `TelemetryDestination object`

  An OpenTelemetry destination: an OTLP/HTTP endpoint, the request headers sent with every delivery to it, what the exported spans contain, and which workspaces it covers. A destination belongs to an organization. A workspace's spans go to every enabled destination that covers it.

  - `type: "telemetry_destination"`

  - `id: string`

    The unique ID of the destination (`tdst_...`).

  - `created_at: string`

    Time the destination was created.

    format: date-time

  - `delivery_health: TelemetryDestinationDeliveryHealth`

    The most recent delivery results for this destination.

    - `traces: TelemetryDestinationSignalDeliveryHealth`

      The most recent results of the deliveries of spans to this destination.

      - `last_error: string or null`

        A message that describes the most recent failed delivery to the destination, or `null` if no delivery has failed yet.

        Examples are `temporary DNS failure`, `TLS failure`, `timeout`, `connection failure`, `invalid address`, `HTTP error (status 503)`, and `redirect (status 301)`. The message is `invalid address` both for a hostname that doesn't exist and for an address that isn't publicly routable. It never contains the endpoint's response body, a header value, a network address, or TLS details.

        `last_error` and `last_error_at` always change together. A later successful delivery doesn't clear them. If `last_success_at` is later than `last_error_at`, a delivery has succeeded since this failure.

        See the [OpenTelemetry export guide](https://platform.claude.com/docs/en/manage-claude/opentelemetry/api?sdk=http#delivery-errors) to learn the likely cause of each error.

      - `last_error_at: string or null`

        Time of the failure that `last_error` describes. Changes together with `last_error`. Null until a delivery first fails.

        format: date-time

      - `last_success_at: string or null`

        Time of the most recent successful delivery to the destination, or `null` if no delivery has succeeded yet.

        format: date-time

  - `display_name: string or null`

    Human-readable name for the destination. Null when none was set.

  - `endpoint_url: string`

    The base URL of the destination's OTLP/HTTP endpoint, exactly as registered.

    The API appends the per-signal path, such as `/v1/traces`, on delivery, unless `traces.endpoint_url` is set.

  - `header_names: array of string`

    Names of the registered request headers. Header values are write-only and are never returned.

  - `state: TelemetryDestinationState`

    Whether the destination receives deliveries.

    - `TelemetryDestinationStateEnabled object`

      The telemetry destination receives the spans of the workspaces that it covers.

      - `type: "enabled"`

    - `TelemetryDestinationStateDisabled object`

      The API doesn't deliver anything to the telemetry destination.

      Spans produced while it is disabled aren't delivered later.

      - `type: "disabled"`

      - `reason: TelemetryDestinationDisabledReason`

        Whether a caller or the API disabled the destination and, when the API did, why. Read-only.

        - `TelemetryDestinationDisabledReasonCaller object`

          A caller disabled the destination with an update that set `state` to `disabled`.

          - `type: "caller"`

        - `TelemetryDestinationDisabledReasonSustainedFailure object`

          The API disabled the destination because deliveries to it failed, with no successful delivery in between, for longer than a threshold that Anthropic configures and that is not part of this contract. The reason is `invalid_address` instead when the most recent failed delivery failed with an invalid address.

          - `type: "sustained_failure"`

        - `TelemetryDestinationDisabledReasonInvalidAddress object`

          The API disabled the destination because deliveries to it failed for longer than the same threshold as for `sustained_failure`, and the most recent failed delivery failed with an invalid address: the DNS answer says that the endpoint's hostname doesn't exist or doesn't have an address, or the address that the API would connect to isn't publicly routable or is reserved, for example a loopback, link-local, private-network, or cloud-metadata address. The API doesn't connect to such an address, and retries the delivery a bounded number of times as it does after a timeout. A timeout or a server failure of the DNS lookup is a temporary DNS failure instead, not an invalid address.

          - `type: "invalid_address"`

        - `TelemetryDestinationDisabledReasonRedirect object`

          The API disabled the destination because the endpoint answered a delivery with a 3xx status. Redirects are never followed, and one such answer disables the destination at once.

          - `type: "redirect"`

  - `traces: TelemetryDestinationTraces`

    The destination's settings for the traces it receives.

    - `content_mode: TelemetryDestinationContentMode`

      What the exported spans contain.

      - `"metadata_only"`

        The spans contain identifiers, timing, status, token counts, and similar metadata. They don't contain prompt text, completion text, or tool inputs and outputs.

      - `"content"`

        The spans contain the same metadata as `metadata_only`, plus message and tool content.

        An organization with a data-handling restriction, such as under HIPAA, can't choose this mode. The API exports only metadata for such an organization, even to a destination that already has `content`.

    - `enabled: boolean`

      Whether the destination receives traces. A destination whose `enabled` is false keeps its other settings.

    - `endpoint_url: string or null`

      The full URL that the API posts traces to, exactly as registered, or `null` if the destination doesn't have one.

      When it is `null`, the API posts traces to the destination's `endpoint_url` with `/v1/traces` appended.

    - `max_content_bytes: number or null`

      The most bytes of content that one exported span can contain, or `null` if only the API's maximum applies.

      Content means model prompts and responses, and tool inputs and outputs. The API shortens longer content to this size before it delivers the span. A destination whose `content_mode` is `metadata_only` keeps this value. It applies once `content_mode` is `content`.

      format: int32

  - `updated_at: string`

    Time of the last change to the destination's configuration or state. Changes to `delivery_health` don't change it.

    An update that sets a header value always changes it, even when the value is the same as before. Adding or removing a single workspace on the destination's list doesn't change it. An update that changes the list does.

    format: date-time

  - `workspaces: TelemetryDestinationWorkspaces`

    Which of the organization's workspaces the destination covers.

    - `TelemetryDestinationWorkspacesAll object`

      The destination covers every workspace of the organization, including the default workspace, archived workspaces, and workspaces created later. It doesn't have a list.

      - `type: "all"`

    - `TelemetryDestinationWorkspacesInclude object`

      The destination covers the workspaces on its list, and no others.

      - `type: "include"`

    - `TelemetryDestinationWorkspacesExclude object`

      The destination covers every workspace of the organization except the workspaces on its list. A workspace created later is covered until it is added to the list.

      - `type: "exclude"`

#### Example

```bash
curl https://api.anthropic.com/v1/organizations/telemetry_destinations/$DESTINATION_ID \
    -H 'Content-Type: application/json' \
    -H 'anthropic-version: 2026-10-21' \
    -H "Authorization: Bearer $ANTHROPIC_API_KEY" \
    -d '{}'
```

##### Response (200)

```json
{
  "id": "id",
  "created_at": "2019-12-27T18:11:19.117Z",
  "delivery_health": {
    "traces": {
      "last_error": "last_error",
      "last_error_at": "2019-12-27T18:11:19.117Z",
      "last_success_at": "2019-12-27T18:11:19.117Z"
    }
  },
  "display_name": "display_name",
  "endpoint_url": "endpoint_url",
  "header_names": [
    "string"
  ],
  "state": {
    "type": "enabled"
  },
  "traces": {
    "content_mode": "metadata_only",
    "enabled": true,
    "endpoint_url": "endpoint_url",
    "max_content_bytes": 0
  },
  "type": "telemetry_destination",
  "updated_at": "2019-12-27T18:11:19.117Z",
  "workspaces": {
    "type": "all"
  }
}
```

#### Example (Claude Platform on AWS)

```bash
curl https://aws-external-anthropic.$AWS_REGION.api.aws/v1/organizations/telemetry_destinations/$DESTINATION_ID \
    -H 'Content-Type: application/json' \
    -H 'anthropic-version: 2026-10-21' \
    --aws-sigv4 "aws:amz:$AWS_REGION:aws-external-anthropic" \
    --user "$AWS_ACCESS_KEY_ID:$AWS_SECRET_ACCESS_KEY" \
    -H "x-amz-security-token: $AWS_SESSION_TOKEN" \
    -H "anthropic-workspace-id: $ANTHROPIC_AWS_WORKSPACE_ID" \
    -d '{}'
```

#### Example (Google Cloud, Anthropic managed)

```bash
curl https://claude.googleapis.com/v1/projects/$ANTHROPIC_GOOGLE_CLOUD_PROJECT/locations/global/claudeOrganization/invoke/v1/organizations/telemetry_destinations/$DESTINATION_ID \
    -H 'Content-Type: application/json' \
    -H 'anthropic-version: 2026-10-21' \
    -H "Authorization: Bearer $(gcloud auth application-default print-access-token)" \
    -d '{}'
```

### Delete a Telemetry Destination

**DELETE** `/v1/organizations/telemetry_destinations/{destination_id}`

Delete a destination and its workspace list.

The API stops sending spans to the destination. The spans of the workspaces it covered still go to the other destinations that cover them. A deleted destination can't be read, listed, or restored.

See the [OpenTelemetry export guide](https://platform.claude.com/docs/en/manage-claude/opentelemetry/api?sdk=http#delivery-and-health) to learn more about managing a destination.

#### Path parameters

- `destination_id: string`

  ID of the destination (`tdst_...`).

#### Headers

- `"anthropic-version": optional string`

  The version of the Claude API you want to use.

  Read more about versioning and our version history [here](https://platform.claude.com/docs/en/api/versioning?sdk=http).

#### Returns

- `DeletedTelemetryDestination object`

  Confirmation that a destination was deleted.

  - `type: "telemetry_destination_deleted"`

  - `telemetry_destination_id: string`

    ID of the deleted destination (`tdst_...`).

#### Example

```bash
curl https://api.anthropic.com/v1/organizations/telemetry_destinations/$DESTINATION_ID \
    -X DELETE \
    -H 'anthropic-version: 2026-10-21' \
    -H "Authorization: Bearer $ANTHROPIC_API_KEY"
```

##### Response (200)

```json
{
  "telemetry_destination_id": "telemetry_destination_id",
  "type": "telemetry_destination_deleted"
}
```

#### Example (Claude Platform on AWS)

```bash
curl https://aws-external-anthropic.$AWS_REGION.api.aws/v1/organizations/telemetry_destinations/$DESTINATION_ID \
    -X DELETE \
    -H 'anthropic-version: 2026-10-21' \
    --aws-sigv4 "aws:amz:$AWS_REGION:aws-external-anthropic" \
    --user "$AWS_ACCESS_KEY_ID:$AWS_SECRET_ACCESS_KEY" \
    -H "x-amz-security-token: $AWS_SESSION_TOKEN" \
    -H "anthropic-workspace-id: $ANTHROPIC_AWS_WORKSPACE_ID"
```

#### Example (Google Cloud, Anthropic managed)

```bash
curl https://claude.googleapis.com/v1/projects/$ANTHROPIC_GOOGLE_CLOUD_PROJECT/locations/global/claudeOrganization/invoke/v1/organizations/telemetry_destinations/$DESTINATION_ID \
    -X DELETE \
    -H 'anthropic-version: 2026-10-21' \
    -H "Authorization: Bearer $(gcloud auth application-default print-access-token)"
```

### Test a Telemetry Destination

**POST** `/v1/organizations/telemetry_destinations/{destination_id}/test`

Send one test span, named `anthropic.test`, to the destination with its registered headers, once and without retries, and report the destination's answer. The response is 200 whether or not the destination answered with a 2xx status: its `result` has the type `success`, or the type `failure` and the reason in `error`. The destination's configuration, `state` and `delivery_health` do not change. A disabled destination can be tested too. Wait 10 seconds between tests of one destination; a request that comes sooner may be answered with status 429.

#### Path parameters

- `destination_id: string`

  ID of the destination to test (starts with `tdst_`).

#### Headers

- `"anthropic-version": optional string`

  The version of the Claude API you want to use.

  Read more about versioning and our version history [here](https://platform.claude.com/docs/en/api/versioning?sdk=http).

#### Returns

- `TelemetryDestinationTestResponse object`

  The result of one test span sent to a destination.

  - `type: "telemetry_destination_test"`

  - `result: TelemetryDestinationTestResult`

    How the test went: `success` when the destination answered with a 2xx status, else `failure` with the reason.

    - `TelemetryDestinationTestSuccess object`

      The destination answered the test span with a 2xx status.

      - `type: "success"`

    - `TelemetryDestinationTestFailure object`

      The test span was not delivered.

      - `type: "failure"`

      - `error: string`

        A message that describes why the test span was not delivered, including the HTTP status code when the destination returned one. Examples: `HTTP error (status 403)`, `timeout`, `TLS failure`. It has the same form as the destination's `delivery_health.last_error` and never contains the destination's response body, any header value, a network address, or TLS details.

#### Example

```bash
curl https://api.anthropic.com/v1/organizations/telemetry_destinations/$DESTINATION_ID/test \
    -X POST \
    -H 'Content-Length: 0' \
    -H 'anthropic-version: 2026-10-21' \
    -H "Authorization: Bearer $ANTHROPIC_API_KEY"
```

##### Response (200)

```json
{
  "result": {
    "type": "success"
  },
  "type": "telemetry_destination_test"
}
```

#### Example (Claude Platform on AWS)

```bash
curl https://aws-external-anthropic.$AWS_REGION.api.aws/v1/organizations/telemetry_destinations/$DESTINATION_ID/test \
    -X POST \
    -H 'anthropic-version: 2026-10-21' \
    --aws-sigv4 "aws:amz:$AWS_REGION:aws-external-anthropic" \
    --user "$AWS_ACCESS_KEY_ID:$AWS_SECRET_ACCESS_KEY" \
    -H "x-amz-security-token: $AWS_SESSION_TOKEN" \
    -H "anthropic-workspace-id: $ANTHROPIC_AWS_WORKSPACE_ID"
```

#### Example (Google Cloud, Anthropic managed)

```bash
curl https://claude.googleapis.com/v1/projects/$ANTHROPIC_GOOGLE_CLOUD_PROJECT/locations/global/claudeOrganization/invoke/v1/organizations/telemetry_destinations/$DESTINATION_ID/test \
    -X POST \
    -H 'Content-Length: 0' \
    -H 'anthropic-version: 2026-10-21' \
    -H "Authorization: Bearer $(gcloud auth application-default print-access-token)"
```

## Organization › Telemetry Destinations › Workspaces

### List Telemetry Destination Workspaces

**GET** `/v1/organizations/telemetry_destinations/{destination_id}/workspaces`

List the workspaces on a destination's workspace list, newest entry first.

A destination whose `workspaces.type` is `all` doesn't have a list, so its page is empty. The list includes archived workspaces.

See the [OpenTelemetry export guide](https://platform.claude.com/docs/en/manage-claude/opentelemetry/api?sdk=http#choose-workspaces-for-a-destination) to learn more about choosing the workspaces of a destination.

#### Path parameters

- `destination_id: string`

  ID of the destination (`tdst_...`).

#### Query parameters

- `limit: optional number`

  Number of entries to return per page, between 1 and 1,000. Defaults to 20.

  format: int32

- `page: optional string`

  Opaque cursor from a previous response's `next_page`. Leave it out to get the first page.

#### Headers

- `"anthropic-version": optional string`

  The version of the Claude API you want to use.

  Read more about versioning and our version history [here](https://platform.claude.com/docs/en/api/versioning?sdk=http).

#### Returns

- `data: array of TelemetryDestinationWorkspace`

  Entries on this page, newest first.

  - `type: "telemetry_destination_workspace"`

  - `created_at: string`

    Time the workspace was added to the list.

    format: date-time

  - `telemetry_destination_id: string`

    ID of the telemetry destination (`tdst_...`).

  - `workspace_id: string`

    ID of the workspace (`wrkspc_...`).

- `next_page: string or null`

  Cursor for the next page. Null on the last page.

#### Example

```bash
curl https://api.anthropic.com/v1/organizations/telemetry_destinations/$DESTINATION_ID/workspaces \
    -H 'anthropic-version: 2026-10-21' \
    -H "Authorization: Bearer $ANTHROPIC_API_KEY"
```

##### Response (200)

```json
{
  "data": [
    {
      "created_at": "2019-12-27T18:11:19.117Z",
      "telemetry_destination_id": "telemetry_destination_id",
      "type": "telemetry_destination_workspace",
      "workspace_id": "workspace_id"
    }
  ],
  "next_page": "next_page"
}
```

#### Example (Claude Platform on AWS)

```bash
curl https://aws-external-anthropic.$AWS_REGION.api.aws/v1/organizations/telemetry_destinations/$DESTINATION_ID/workspaces \
    -H 'anthropic-version: 2026-10-21' \
    --aws-sigv4 "aws:amz:$AWS_REGION:aws-external-anthropic" \
    --user "$AWS_ACCESS_KEY_ID:$AWS_SECRET_ACCESS_KEY" \
    -H "x-amz-security-token: $AWS_SESSION_TOKEN" \
    -H "anthropic-workspace-id: $ANTHROPIC_AWS_WORKSPACE_ID"
```

#### Example (Google Cloud, Anthropic managed)

```bash
curl https://claude.googleapis.com/v1/projects/$ANTHROPIC_GOOGLE_CLOUD_PROJECT/locations/global/claudeOrganization/invoke/v1/organizations/telemetry_destinations/$DESTINATION_ID/workspaces \
    -H 'anthropic-version: 2026-10-21' \
    -H "Authorization: Bearer $(gcloud auth application-default print-access-token)"
```

### Add a Telemetry Destination Workspace

**POST** `/v1/organizations/telemetry_destinations/{destination_id}/workspaces/{workspace_id}`

Add one workspace to a destination's workspace list.

Under `include` the workspace's spans start going to the destination. Under `exclude` they stop. A list holds at most 1,000 workspaces.

Adding a workspace that is already on the list changes nothing and returns the existing entry. An archived workspace that isn't on the list yet can't be added. A destination whose `workspaces.type` is `all` doesn't have a list, so the API returns 400. To change which workspaces such a destination covers, update its `workspaces`.

See the [OpenTelemetry export guide](https://platform.claude.com/docs/en/manage-claude/opentelemetry/api?sdk=http#choose-workspaces-for-a-destination) to learn more about choosing the workspaces of a destination.

#### Path parameters

- `destination_id: string`

  ID of the destination (`tdst_...`).

- `workspace_id: string`

  ID of the workspace to add (`wrkspc_...`).

#### Headers

- `"anthropic-version": optional string`

  The version of the Claude API you want to use.

  Read more about versioning and our version history [here](https://platform.claude.com/docs/en/api/versioning?sdk=http).

#### Returns

- `TelemetryDestinationWorkspace object`

  A workspace on a telemetry destination's workspace list.

  Under `include`, the destination covers the workspace. Under `exclude`, the destination covers every workspace except this one. The entry doesn't have an `id`. Its `telemetry_destination_id` and `workspace_id` together identify it.

  - `type: "telemetry_destination_workspace"`

  - `created_at: string`

    Time the workspace was added to the list.

    format: date-time

  - `telemetry_destination_id: string`

    ID of the telemetry destination (`tdst_...`).

  - `workspace_id: string`

    ID of the workspace (`wrkspc_...`).

#### Example

```bash
curl https://api.anthropic.com/v1/organizations/telemetry_destinations/$DESTINATION_ID/workspaces/$WORKSPACE_ID \
    -X POST \
    -H 'Content-Length: 0' \
    -H 'anthropic-version: 2026-10-21' \
    -H "Authorization: Bearer $ANTHROPIC_API_KEY"
```

##### Response (200)

```json
{
  "created_at": "2019-12-27T18:11:19.117Z",
  "telemetry_destination_id": "telemetry_destination_id",
  "type": "telemetry_destination_workspace",
  "workspace_id": "workspace_id"
}
```

#### Example (Claude Platform on AWS)

```bash
curl https://aws-external-anthropic.$AWS_REGION.api.aws/v1/organizations/telemetry_destinations/$DESTINATION_ID/workspaces/$WORKSPACE_ID \
    -X POST \
    -H 'anthropic-version: 2026-10-21' \
    --aws-sigv4 "aws:amz:$AWS_REGION:aws-external-anthropic" \
    --user "$AWS_ACCESS_KEY_ID:$AWS_SECRET_ACCESS_KEY" \
    -H "x-amz-security-token: $AWS_SESSION_TOKEN" \
    -H "anthropic-workspace-id: $ANTHROPIC_AWS_WORKSPACE_ID"
```

#### Example (Google Cloud, Anthropic managed)

```bash
curl https://claude.googleapis.com/v1/projects/$ANTHROPIC_GOOGLE_CLOUD_PROJECT/locations/global/claudeOrganization/invoke/v1/organizations/telemetry_destinations/$DESTINATION_ID/workspaces/$WORKSPACE_ID \
    -X POST \
    -H 'Content-Length: 0' \
    -H 'anthropic-version: 2026-10-21' \
    -H "Authorization: Bearer $(gcloud auth application-default print-access-token)"
```

### Remove a Telemetry Destination Workspace

**DELETE** `/v1/organizations/telemetry_destinations/{destination_id}/workspaces/{workspace_id}`

Remove one workspace from a destination's workspace list.

Under `include` the workspace's spans stop going to the destination. Under `exclude` they start. An archived workspace can be removed too.

The API returns 404 when the workspace isn't on the list. A destination whose `workspaces.type` is `all` doesn't have a list, so the API returns 400.

See the [OpenTelemetry export guide](https://platform.claude.com/docs/en/manage-claude/opentelemetry/api?sdk=http#choose-workspaces-for-a-destination) to learn more about choosing the workspaces of a destination.

#### Path parameters

- `destination_id: string`

  ID of the destination (`tdst_...`).

- `workspace_id: string`

  ID of the workspace to remove (`wrkspc_...`).

#### Headers

- `"anthropic-version": optional string`

  The version of the Claude API you want to use.

  Read more about versioning and our version history [here](https://platform.claude.com/docs/en/api/versioning?sdk=http).

#### Returns

- `DeletedTelemetryDestinationWorkspace object`

  Confirmation that a workspace was removed from a destination's list.

  - `type: "telemetry_destination_workspace_deleted"`

  - `telemetry_destination_id: string`

    ID of the telemetry destination (`tdst_...`).

  - `workspace_id: string`

    ID of the workspace that was removed (`wrkspc_...`).

#### Example

```bash
curl https://api.anthropic.com/v1/organizations/telemetry_destinations/$DESTINATION_ID/workspaces/$WORKSPACE_ID \
    -X DELETE \
    -H 'anthropic-version: 2026-10-21' \
    -H "Authorization: Bearer $ANTHROPIC_API_KEY"
```

##### Response (200)

```json
{
  "telemetry_destination_id": "telemetry_destination_id",
  "type": "telemetry_destination_workspace_deleted",
  "workspace_id": "workspace_id"
}
```

#### Example (Claude Platform on AWS)

```bash
curl https://aws-external-anthropic.$AWS_REGION.api.aws/v1/organizations/telemetry_destinations/$DESTINATION_ID/workspaces/$WORKSPACE_ID \
    -X DELETE \
    -H 'anthropic-version: 2026-10-21' \
    --aws-sigv4 "aws:amz:$AWS_REGION:aws-external-anthropic" \
    --user "$AWS_ACCESS_KEY_ID:$AWS_SECRET_ACCESS_KEY" \
    -H "x-amz-security-token: $AWS_SESSION_TOKEN" \
    -H "anthropic-workspace-id: $ANTHROPIC_AWS_WORKSPACE_ID"
```

#### Example (Google Cloud, Anthropic managed)

```bash
curl https://claude.googleapis.com/v1/projects/$ANTHROPIC_GOOGLE_CLOUD_PROJECT/locations/global/claudeOrganization/invoke/v1/organizations/telemetry_destinations/$DESTINATION_ID/workspaces/$WORKSPACE_ID \
    -X DELETE \
    -H 'anthropic-version: 2026-10-21' \
    -H "Authorization: Bearer $(gcloud auth application-default print-access-token)"
```

## Organization › Academy › Enrollments

### List Academy Enrollments

**GET** `/v1/organizations/academy/enrollments`

List the Academy Enrollments of the organization's members. Each one shows a member's progress in one Claude Academy course.

The list includes only current members' enrollments that count toward the organization. An enrollment usually counts toward the organization that the member was signed in to when they enrolled. An enrollment can leave the list without notice, such as when a member leaves the organization or deletes their Claude Academy data.

**Accepted credentials:** an Admin API key with the `read:academy` scope.

This endpoint is available to Claude Enterprise organizations only. It is not available to Claude Platform (Claude Console) organizations, or to organizations with HIPAA readiness enabled.

#### Query parameters

- `limit: optional number`

  Number of items to return per page.

  Defaults to `20`. Ranges from `1` to `1000`.

  default: 20, minimum: 1, maximum: 1000

- `order: optional "asc" or "desc"`

  Sort direction. Defaults to `desc`, newest first.

  default: desc

  - `"asc"`

  - `"desc"`

- `order_by: optional "created_at" or "updated_at"`

  Timestamp field to sort by. Defaults to `created_at`. Enrollments with the same timestamp are sorted by `id`.

  default: created_at

  - `"created_at"`

  - `"updated_at"`

- `page: optional string`

  Optionally set to the `next_page` token from the previous response.

  minLength: 1, maxLength: 1024

- `"updated_at[gt]": optional string`

  Filter by `updated_at`, as an RFC 3339 timestamp. Set `order_by=updated_at` too. You can combine [gte], [gt], [lte] and [lt]. [gte] and [gt] also return enrollments updated slightly before the timestamp.

  format: date-time

- `"updated_at[gte]": optional string`

  Filter by `updated_at`, as an RFC 3339 timestamp. Set `order_by=updated_at` too. You can combine [gte], [gt], [lte] and [lt]. [gte] and [gt] also return enrollments updated slightly before the timestamp.

  format: date-time

- `"updated_at[lt]": optional string`

  Filter by `updated_at`, as an RFC 3339 timestamp. Set `order_by=updated_at` too. You can combine [gte], [gt], [lte] and [lt]. [gte] and [gt] also return enrollments updated slightly before the timestamp.

  format: date-time

- `"updated_at[lte]": optional string`

  Filter by `updated_at`, as an RFC 3339 timestamp. Set `order_by=updated_at` too. You can combine [gte], [gt], [lte] and [lt]. [gte] and [gt] also return enrollments updated slightly before the timestamp.

  format: date-time

#### Headers

- `"anthropic-version": optional string`

  The version of the Claude API you want to use.

  Read more about versioning and our version history [here](https://platform.claude.com/docs/en/api/versioning?sdk=http).

#### Returns

- `data: array of AcademyEnrollment`

  - `type: "academy_enrollment"`

    default: academy_enrollment

  - `id: string`

    Tagged ID of the enrollment (`acen_` prefix).

  - `actor: AcademyEnrollmentActor`

    The member whose enrollment this is. Check `type` before reading the other fields, because other types can be added.

    - `AcademyEnrollmentUserActor object`

      The member whose enrollment this is.

      - `type: "user_actor"`

        default: user_actor

      - `email_address: string or null`

        The member's email address; null if they have no verified one.

      - `user_id: string`

        Tagged ID of the user (`user_` prefix).

  - `badge_issued_at: string or null`

    RFC 3339 timestamp of when the member's badge for the course was issued; null while the member has no badge.

    format: date-time

  - `course_id: string`

    ID of the course (`acco_` prefix).

  - `course_title: string or null`

    The course's current title, in English; null when the course is no longer offered to the organization.

  - `created_at: string`

    RFC 3339 timestamp of when the member first enrolled.

    format: date-time

  - `status: AcademyEnrollmentStatus`

    How far the member got. Treat a `type` that you do not recognize as not completed.

    - `AcademyEnrollmentEnrolledStatus object`

      The member has enrolled.

      - `type: "enrolled"`

        default: enrolled

    - `AcademyEnrollmentInProgressStatus object`

      The member has started a lesson.

      - `type: "in_progress"`

        default: in_progress

    - `AcademyEnrollmentCompletedStatus object`

      The member has completed the course.

      - `type: "completed"`

        default: completed

      - `completed_at: string or null`

        RFC 3339 timestamp of when the member completed the course; null when the date is not known.

        format: date-time

    - `AcademyEnrollmentWithdrawnStatus object`

      The member has withdrawn from the course.

      - `type: "withdrawn"`

        default: withdrawn

  - `updated_at: string`

    RFC 3339 timestamp of the latest of: when Claude Academy recorded the enrollment, the last change to `status` or `badge_issued_at`, and when the member moved the enrollment to this organization.

    format: date-time

- `next_page: string or null`

  Token to provide in as `page` in the subsequent request to retrieve the next page of data.

#### Example

```bash
curl https://api.anthropic.com/v1/organizations/academy/enrollments \
    -H 'anthropic-version: 2026-10-21' \
    -H "Authorization: Bearer $ANTHROPIC_API_KEY"
```

##### Response (200)

```json
{
  "data": [
    {
      "id": "acen_01HXYZABCDEFGH",
      "actor": {
        "email_address": "user@example.com",
        "type": "user_actor",
        "user_id": "user_01WxYzAbCdEfGhJkMnPqRsTu"
      },
      "badge_issued_at": "2026-12-08T18:04:10Z",
      "course_id": "acco_tk9do23ky8ac",
      "course_title": "Claude Code 101",
      "created_at": "2026-12-03T16:20:00Z",
      "status": {
        "type": "enrolled"
      },
      "type": "academy_enrollment",
      "updated_at": "2026-12-08T18:04:10Z"
    }
  ],
  "next_page": "next_page"
}
```