---
title: Skills
url: https://platform.claude.com/docs/en/api/skills
---

# Skills

## Create Skill

**POST** `/v1/skills`

Create Skill

### Headers

- `"anthropic-version": optional string`

  The version of the Claude API you want to use.

  Read more about versioning and our version history [here](https://platform.claude.com/docs/en/api/versioning?sdk=http).

- `"anthropic-workspace-id": optional string`

  Optional header to select the Workspace for this request. The value is a Workspace ID (for example, `wrkspc_011CZkZaBF1tNoB5wlCeusgy`).

  Only needed for credentials that can act on more than one Workspace. A credential that belongs to a specific Workspace may omit it; if sent, it must match that Workspace.

### Body parameters (form-data)

- `"files[]": array of file`

  Files to upload for the skill.

  All files must be in the same top-level directory and must include a SKILL.md file at the root of that directory.

- `display_name: optional string or null`

  Human-readable, single-line label for the Skill. Maximum 255 characters.
  Always set: derived from the SKILL.md frontmatter `name` when omitted at
  creation. Not unique.

### Returns

- `Skill object`

  - `type: "skill"`

    Object type.

    For Skills, this is always `"skill"`.

    default: skill

  - `id: string`

    Unique identifier for the skill.

    The format and length of IDs may change over time.

  - `created_at: string`

    ISO 8601 timestamp of when the skill was created.

    format: date-time

  - `display_name: string`

    Human-readable, single-line label for the Skill. Maximum 255 characters.
    Always set: derived from the SKILL.md frontmatter `name` when omitted at
    creation. Not unique.

  - `latest_version_id: string`

    ID of the newest Skill Version — what `latest` references resolve to. Always set: a Skill holds at least one version.

  - `source: SkillSource`

    Where the Skill comes from.

    Possible values:

    * `"custom"`: authored by the platform user; private to their workspace
    * `"anthropic"`: published by Anthropic; shared and read-only
    * `"anthropic_example"`: Anthropic-published sample Skill
    * `"plugin"`: resolved from an installed plugin

    - `type: "custom" or "anthropic" or "anthropic_example" or "plugin"`

      Where the Skill comes from.

      Possible values:

      * `"custom"`: authored by the platform user; private to their workspace
      * `"anthropic"`: published by Anthropic; shared and read-only
      * `"anthropic_example"`: Anthropic-published sample Skill
      * `"plugin"`: resolved from an installed plugin

      - `"custom"`

      - `"anthropic"`

      - `"anthropic_example"`

      - `"plugin"`

  - `updated_at: string`

    ISO 8601 timestamp of when the skill was last updated.

    format: date-time

### Errors

Any method can also return the general [HTTP errors](https://platform.claude.com/docs/en/api/errors?sdk=http).

Each code below is the value of `error.details.error_code` in the response body.

- `claude_code_key_creator_not_member` (HTTP status 400)

  The API key belongs to the Claude Code workspace, and the user who created it is no longer a member of the organization or of that workspace.

- `cmek_key_disabled` (HTTP status 400)

  The workspace's customer-managed encryption key is disabled or revoked. Re-enable the key, then retry.

- `cmek_key_network_blocked` (HTTP status 400)

  The key management service's network access controls blocked the request to the workspace's customer-managed encryption key. The key itself may be healthy.

- `organization_on_hold` (HTTP status 400)

  Anthropic has disabled the organization for trust and safety reasons. An organization disabled for any other reason, such as billing, does not get this code. `appeal_url`, when present, is where the organization can appeal.

- `storage_quota_exceeded` (HTTP status 400)

  The organization's file storage quota is exhausted. Delete files to free up space, then retry the upload.

- `cmek_context_unavailable` (HTTP status 503)

  The workspace's encryption settings could not be read, so the request was refused. Retry in a few minutes.

### Example

```bash
curl https://api.anthropic.com/v1/skills \
    -H 'Content-Type: multipart/form-data' \
    -H 'anthropic-version: 2026-10-21' \
    -H "Authorization: Bearer $ANTHROPIC_API_KEY" \
    -F 'files[]=@/path/to/file'
```

#### Response (200)

```json
{
  "id": "skill_01JAbcdefghijklmnopqrstuvw",
  "created_at": "2024-10-30T23:58:27.427722Z",
  "display_name": "display_name",
  "latest_version_id": "latest_version_id",
  "source": {
    "type": "custom"
  },
  "type": "skill",
  "updated_at": "2024-10-30T23:58:27.427722Z"
}
```

### Example (Claude Platform on AWS)

```bash
curl https://aws-external-anthropic.$AWS_REGION.api.aws/v1/skills \
    -H 'Content-Type: multipart/form-data' \
    -H 'anthropic-version: 2026-10-21' \
    -H "Authorization: Bearer $ANTHROPIC_AWS_API_KEY" \
    -H "anthropic-workspace-id: $ANTHROPIC_AWS_WORKSPACE_ID" \
    -F 'files[]=@/path/to/file'
```

### Example (Google Cloud, Anthropic managed)

```bash
curl https://claude.googleapis.com/v1/projects/$ANTHROPIC_GOOGLE_CLOUD_PROJECT/locations/global/workspaces/$ANTHROPIC_GOOGLE_CLOUD_WORKSPACE_ID/invoke/v1/skills \
    -H 'Content-Type: multipart/form-data' \
    -H 'anthropic-version: 2026-10-21' \
    -H "Authorization: Bearer $(gcloud auth application-default print-access-token)" \
    -F 'files[]=@/path/to/file'
```

### Example (Microsoft Foundry)

```bash
curl https://$ANTHROPIC_FOUNDRY_RESOURCE.services.ai.azure.com/anthropic/v1/skills \
    -H 'Content-Type: multipart/form-data' \
    -H 'anthropic-version: 2026-10-21' \
    -H "api-key: $ANTHROPIC_FOUNDRY_API_KEY" \
    -F 'files[]=@/path/to/file'
```

## List Skills

**GET** `/v1/skills`

List Skills

### Query parameters

- `limit: optional number`

  Number of results to return per page.

  Ranges from `1` to `1000`. Defaults to `20`.

  default: 20, minimum: 1, maximum: 1000

- `page: optional string`

  Pagination token for fetching a specific page of results.

  Pass the value from a previous response's `next_page` field to get the next page of results.

- `source: optional string`

  Filter skills by source.

  If provided, only skills from the specified source will be returned:

  * `"custom"`: only return user-created skills
  * `"anthropic"`: only return Anthropic-created skills

### Headers

- `"anthropic-version": optional string`

  The version of the Claude API you want to use.

  Read more about versioning and our version history [here](https://platform.claude.com/docs/en/api/versioning?sdk=http).

- `"anthropic-workspace-id": optional string`

  Optional header to select the Workspace for this request. The value is a Workspace ID (for example, `wrkspc_011CZkZaBF1tNoB5wlCeusgy`).

  Only needed for credentials that can act on more than one Workspace. A credential that belongs to a specific Workspace may omit it; if sent, it must match that Workspace.

### Returns

- `data: array of Skill`

  List of skills.

  - `type: "skill"`

    Object type.

    For Skills, this is always `"skill"`.

    default: skill

  - `id: string`

    Unique identifier for the skill.

    The format and length of IDs may change over time.

  - `created_at: string`

    ISO 8601 timestamp of when the skill was created.

    format: date-time

  - `display_name: string`

    Human-readable, single-line label for the Skill. Maximum 255 characters.
    Always set: derived from the SKILL.md frontmatter `name` when omitted at
    creation. Not unique.

  - `latest_version_id: string`

    ID of the newest Skill Version — what `latest` references resolve to. Always set: a Skill holds at least one version.

  - `source: SkillSource`

    Where the Skill comes from.

    Possible values:

    * `"custom"`: authored by the platform user; private to their workspace
    * `"anthropic"`: published by Anthropic; shared and read-only
    * `"anthropic_example"`: Anthropic-published sample Skill
    * `"plugin"`: resolved from an installed plugin

    - `type: "custom" or "anthropic" or "anthropic_example" or "plugin"`

      Where the Skill comes from.

      Possible values:

      * `"custom"`: authored by the platform user; private to their workspace
      * `"anthropic"`: published by Anthropic; shared and read-only
      * `"anthropic_example"`: Anthropic-published sample Skill
      * `"plugin"`: resolved from an installed plugin

      - `"custom"`

      - `"anthropic"`

      - `"anthropic_example"`

      - `"plugin"`

  - `updated_at: string`

    ISO 8601 timestamp of when the skill was last updated.

    format: date-time

- `next_page: string or null`

  Token for fetching the next page of results.

  If `null`, there are no more results available. Pass this value to the `page` parameter in the next request to get the next page.

### Errors

Any method can also return the general [HTTP errors](https://platform.claude.com/docs/en/api/errors?sdk=http).

Each code below is the value of `error.details.error_code` in the response body.

- `claude_code_key_creator_not_member` (HTTP status 400)

  The API key belongs to the Claude Code workspace, and the user who created it is no longer a member of the organization or of that workspace.

- `organization_on_hold` (HTTP status 400)

  Anthropic has disabled the organization for trust and safety reasons. An organization disabled for any other reason, such as billing, does not get this code. `appeal_url`, when present, is where the organization can appeal.

### Example

```bash
curl https://api.anthropic.com/v1/skills \
    -H 'anthropic-version: 2026-10-21' \
    -H "Authorization: Bearer $ANTHROPIC_API_KEY"
```

#### Response (200)

```json
{
  "data": [
    {
      "id": "skill_01JAbcdefghijklmnopqrstuvw",
      "created_at": "2024-10-30T23:58:27.427722Z",
      "display_name": "display_name",
      "latest_version_id": "latest_version_id",
      "source": {
        "type": "custom"
      },
      "type": "skill",
      "updated_at": "2024-10-30T23:58:27.427722Z"
    }
  ],
  "next_page": "next_page"
}
```

### Example (Claude Platform on AWS)

```bash
curl https://aws-external-anthropic.$AWS_REGION.api.aws/v1/skills \
    -H 'anthropic-version: 2026-10-21' \
    --aws-sigv4 "aws:amz:$AWS_REGION:aws-external-anthropic" \
    --user "$AWS_ACCESS_KEY_ID:$AWS_SECRET_ACCESS_KEY" \
    -H "x-amz-security-token: $AWS_SESSION_TOKEN" \
    -H "anthropic-workspace-id: $ANTHROPIC_AWS_WORKSPACE_ID"
```

### Example (Google Cloud, Anthropic managed)

```bash
curl https://claude.googleapis.com/v1/projects/$ANTHROPIC_GOOGLE_CLOUD_PROJECT/locations/global/workspaces/$ANTHROPIC_GOOGLE_CLOUD_WORKSPACE_ID/invoke/v1/skills \
    -H 'anthropic-version: 2026-10-21' \
    -H "Authorization: Bearer $(gcloud auth application-default print-access-token)"
```

### Example (Microsoft Foundry)

```bash
curl https://$ANTHROPIC_FOUNDRY_RESOURCE.services.ai.azure.com/anthropic/v1/skills \
    -H 'anthropic-version: 2026-10-21' \
    -H "api-key: $ANTHROPIC_FOUNDRY_API_KEY"
```

## Get Skill

**GET** `/v1/skills/{skill_id}`

Get Skill

### Path parameters

- `skill_id: string`

  Unique identifier for the skill.

  The format and length of IDs may change over time.

### Headers

- `"anthropic-version": optional string`

  The version of the Claude API you want to use.

  Read more about versioning and our version history [here](https://platform.claude.com/docs/en/api/versioning?sdk=http).

- `"anthropic-workspace-id": optional string`

  Optional header to select the Workspace for this request. The value is a Workspace ID (for example, `wrkspc_011CZkZaBF1tNoB5wlCeusgy`).

  Only needed for credentials that can act on more than one Workspace. A credential that belongs to a specific Workspace may omit it; if sent, it must match that Workspace.

### Returns

- `Skill object`

  - `type: "skill"`

    Object type.

    For Skills, this is always `"skill"`.

    default: skill

  - `id: string`

    Unique identifier for the skill.

    The format and length of IDs may change over time.

  - `created_at: string`

    ISO 8601 timestamp of when the skill was created.

    format: date-time

  - `display_name: string`

    Human-readable, single-line label for the Skill. Maximum 255 characters.
    Always set: derived from the SKILL.md frontmatter `name` when omitted at
    creation. Not unique.

  - `latest_version_id: string`

    ID of the newest Skill Version — what `latest` references resolve to. Always set: a Skill holds at least one version.

  - `source: SkillSource`

    Where the Skill comes from.

    Possible values:

    * `"custom"`: authored by the platform user; private to their workspace
    * `"anthropic"`: published by Anthropic; shared and read-only
    * `"anthropic_example"`: Anthropic-published sample Skill
    * `"plugin"`: resolved from an installed plugin

    - `type: "custom" or "anthropic" or "anthropic_example" or "plugin"`

      Where the Skill comes from.

      Possible values:

      * `"custom"`: authored by the platform user; private to their workspace
      * `"anthropic"`: published by Anthropic; shared and read-only
      * `"anthropic_example"`: Anthropic-published sample Skill
      * `"plugin"`: resolved from an installed plugin

      - `"custom"`

      - `"anthropic"`

      - `"anthropic_example"`

      - `"plugin"`

  - `updated_at: string`

    ISO 8601 timestamp of when the skill was last updated.

    format: date-time

### Errors

Any method can also return the general [HTTP errors](https://platform.claude.com/docs/en/api/errors?sdk=http).

Each code below is the value of `error.details.error_code` in the response body.

- `claude_code_key_creator_not_member` (HTTP status 400)

  The API key belongs to the Claude Code workspace, and the user who created it is no longer a member of the organization or of that workspace.

- `organization_on_hold` (HTTP status 400)

  Anthropic has disabled the organization for trust and safety reasons. An organization disabled for any other reason, such as billing, does not get this code. `appeal_url`, when present, is where the organization can appeal.

### Example

```bash
curl https://api.anthropic.com/v1/skills/$SKILL_ID \
    -H 'anthropic-version: 2026-10-21' \
    -H "Authorization: Bearer $ANTHROPIC_API_KEY"
```

#### Response (200)

```json
{
  "id": "skill_01JAbcdefghijklmnopqrstuvw",
  "created_at": "2024-10-30T23:58:27.427722Z",
  "display_name": "display_name",
  "latest_version_id": "latest_version_id",
  "source": {
    "type": "custom"
  },
  "type": "skill",
  "updated_at": "2024-10-30T23:58:27.427722Z"
}
```

### Example (Claude Platform on AWS)

```bash
curl https://aws-external-anthropic.$AWS_REGION.api.aws/v1/skills/$SKILL_ID \
    -H 'anthropic-version: 2026-10-21' \
    --aws-sigv4 "aws:amz:$AWS_REGION:aws-external-anthropic" \
    --user "$AWS_ACCESS_KEY_ID:$AWS_SECRET_ACCESS_KEY" \
    -H "x-amz-security-token: $AWS_SESSION_TOKEN" \
    -H "anthropic-workspace-id: $ANTHROPIC_AWS_WORKSPACE_ID"
```

### Example (Google Cloud, Anthropic managed)

```bash
curl https://claude.googleapis.com/v1/projects/$ANTHROPIC_GOOGLE_CLOUD_PROJECT/locations/global/workspaces/$ANTHROPIC_GOOGLE_CLOUD_WORKSPACE_ID/invoke/v1/skills/$SKILL_ID \
    -H 'anthropic-version: 2026-10-21' \
    -H "Authorization: Bearer $(gcloud auth application-default print-access-token)"
```

### Example (Microsoft Foundry)

```bash
curl https://$ANTHROPIC_FOUNDRY_RESOURCE.services.ai.azure.com/anthropic/v1/skills/$SKILL_ID \
    -H 'anthropic-version: 2026-10-21' \
    -H "api-key: $ANTHROPIC_FOUNDRY_API_KEY"
```

## Delete Skill

**DELETE** `/v1/skills/{skill_id}`

Delete Skill

### Path parameters

- `skill_id: string`

  Unique identifier for the skill.

  The format and length of IDs may change over time.

### Headers

- `"anthropic-version": optional string`

  The version of the Claude API you want to use.

  Read more about versioning and our version history [here](https://platform.claude.com/docs/en/api/versioning?sdk=http).

- `"anthropic-workspace-id": optional string`

  Optional header to select the Workspace for this request. The value is a Workspace ID (for example, `wrkspc_011CZkZaBF1tNoB5wlCeusgy`).

  Only needed for credentials that can act on more than one Workspace. A credential that belongs to a specific Workspace may omit it; if sent, it must match that Workspace.

### Returns

- `DeletedSkill object`

  - `type: "skill_deleted"`

    Deleted object type.

    For Skills, this is always `"skill_deleted"`.

    default: skill_deleted

  - `skill_id: string`

    ID of the deleted Skill.

  - `id: string`

    **Deprecated**: Use `skill_id` instead; `id` always has the same value.

    Unique identifier for the skill.

    The format and length of IDs may change over time.

### Errors

Any method can also return the general [HTTP errors](https://platform.claude.com/docs/en/api/errors?sdk=http).

Each code below is the value of `error.details.error_code` in the response body.

- `claude_code_key_creator_not_member` (HTTP status 400)

  The API key belongs to the Claude Code workspace, and the user who created it is no longer a member of the organization or of that workspace.

- `organization_on_hold` (HTTP status 400)

  Anthropic has disabled the organization for trust and safety reasons. An organization disabled for any other reason, such as billing, does not get this code. `appeal_url`, when present, is where the organization can appeal.

### Example

```bash
curl https://api.anthropic.com/v1/skills/$SKILL_ID \
    -X DELETE \
    -H 'anthropic-version: 2026-10-21' \
    -H "Authorization: Bearer $ANTHROPIC_API_KEY"
```

#### Response (200)

```json
{
  "id": "skill_01JAbcdefghijklmnopqrstuvw",
  "skill_id": "skill_01JAbcdefghijklmnopqrstuvw",
  "type": "skill_deleted"
}
```

### Example (Claude Platform on AWS)

```bash
curl https://aws-external-anthropic.$AWS_REGION.api.aws/v1/skills/$SKILL_ID \
    -X DELETE \
    -H 'anthropic-version: 2026-10-21' \
    --aws-sigv4 "aws:amz:$AWS_REGION:aws-external-anthropic" \
    --user "$AWS_ACCESS_KEY_ID:$AWS_SECRET_ACCESS_KEY" \
    -H "x-amz-security-token: $AWS_SESSION_TOKEN" \
    -H "anthropic-workspace-id: $ANTHROPIC_AWS_WORKSPACE_ID"
```

### Example (Google Cloud, Anthropic managed)

```bash
curl https://claude.googleapis.com/v1/projects/$ANTHROPIC_GOOGLE_CLOUD_PROJECT/locations/global/workspaces/$ANTHROPIC_GOOGLE_CLOUD_WORKSPACE_ID/invoke/v1/skills/$SKILL_ID \
    -X DELETE \
    -H 'anthropic-version: 2026-10-21' \
    -H "Authorization: Bearer $(gcloud auth application-default print-access-token)"
```

### Example (Microsoft Foundry)

```bash
curl https://$ANTHROPIC_FOUNDRY_RESOURCE.services.ai.azure.com/anthropic/v1/skills/$SKILL_ID \
    -X DELETE \
    -H 'anthropic-version: 2026-10-21' \
    -H "api-key: $ANTHROPIC_FOUNDRY_API_KEY"
```

## Domain types

### Deleted Skill

- `DeletedSkill object`

  - `type: "skill_deleted"`

    Deleted object type.

    For Skills, this is always `"skill_deleted"`.

    default: skill_deleted

  - `skill_id: string`

    ID of the deleted Skill.

  - `id: string`

    **Deprecated**: Use `skill_id` instead; `id` always has the same value.

    Unique identifier for the skill.

    The format and length of IDs may change over time.

### Skill

- `Skill object`

  - `type: "skill"`

    Object type.

    For Skills, this is always `"skill"`.

    default: skill

  - `id: string`

    Unique identifier for the skill.

    The format and length of IDs may change over time.

  - `created_at: string`

    ISO 8601 timestamp of when the skill was created.

    format: date-time

  - `display_name: string`

    Human-readable, single-line label for the Skill. Maximum 255 characters.
    Always set: derived from the SKILL.md frontmatter `name` when omitted at
    creation. Not unique.

  - `latest_version_id: string`

    ID of the newest Skill Version — what `latest` references resolve to. Always set: a Skill holds at least one version.

  - `source: SkillSource`

    Where the Skill comes from.

    Possible values:

    * `"custom"`: authored by the platform user; private to their workspace
    * `"anthropic"`: published by Anthropic; shared and read-only
    * `"anthropic_example"`: Anthropic-published sample Skill
    * `"plugin"`: resolved from an installed plugin

    - `type: "custom" or "anthropic" or "anthropic_example" or "plugin"`

      Where the Skill comes from.

      Possible values:

      * `"custom"`: authored by the platform user; private to their workspace
      * `"anthropic"`: published by Anthropic; shared and read-only
      * `"anthropic_example"`: Anthropic-published sample Skill
      * `"plugin"`: resolved from an installed plugin

      - `"custom"`

      - `"anthropic"`

      - `"anthropic_example"`

      - `"plugin"`

  - `updated_at: string`

    ISO 8601 timestamp of when the skill was last updated.

    format: date-time

### Skill Read Blocked Undecryptable Error Details

- `SkillReadBlockedUndecryptableErrorDetails object`

  - `error_code: "skill_read_blocked_undecryptable"`

### Skill Source

- `SkillSource object`

  - `type: "custom" or "anthropic" or "anthropic_example" or "plugin"`

    Where the Skill comes from.

    Possible values:

    * `"custom"`: authored by the platform user; private to their workspace
    * `"anthropic"`: published by Anthropic; shared and read-only
    * `"anthropic_example"`: Anthropic-published sample Skill
    * `"plugin"`: resolved from an installed plugin

    - `"custom"`

    - `"anthropic"`

    - `"anthropic_example"`

    - `"plugin"`

## Errors

### skill_read_blocked_undecryptable

HTTP status 409

- `error_code: "skill_read_blocked_undecryptable"`

  A custom skill the request names is stored under an encryption key state the workspace cannot currently decrypt.

  - `details: SkillReadBlockedUndecryptableErrorDetails`

    - `error_code: "skill_read_blocked_undecryptable"`

## Skills › Versions

### Create Skill Version

**POST** `/v1/skills/{skill_id}/versions`

Create Skill Version

#### Path parameters

- `skill_id: string`

  Unique identifier for the skill.

  The format and length of IDs may change over time.

#### Headers

- `"anthropic-version": optional string`

  The version of the Claude API you want to use.

  Read more about versioning and our version history [here](https://platform.claude.com/docs/en/api/versioning?sdk=http).

- `"anthropic-workspace-id": optional string`

  Optional header to select the Workspace for this request. The value is a Workspace ID (for example, `wrkspc_011CZkZaBF1tNoB5wlCeusgy`).

  Only needed for credentials that can act on more than one Workspace. A credential that belongs to a specific Workspace may omit it; if sent, it must match that Workspace.

#### Body parameters (form-data)

- `"files[]": array of file`

  Files to upload for the skill.

  All files must be in the same top-level directory and must include a SKILL.md file at the root of that directory.

#### Returns

- `SkillVersion object`

  - `type: "skill_version"`

    Object type.

    For Skill Versions, this is always `"skill_version"`.

    default: skill_version

  - `id: string`

    Unique identifier for this Skill Version. The id addresses the version in
    paths and pins it in references.

  - `created_at: string`

    ISO 8601 timestamp of when the skill was created.

    format: date-time

  - `description: string`

    Description of the skill version.

    This is extracted from the SKILL.md file in the skill upload.

  - `name: string`

    The Skill's immutable kebab-case slug, set at creation from the first
    upload's SKILL.md frontmatter `name` (or its enclosing directory). Every
    later upload must resolve to the same value. Also the top-level directory
    of the Skill's mounted files and the base name of a downloaded archive.

  - `skill_id: string`

    Unique identifier for the skill.

    The format and length of IDs may change over time.

#### Errors

Any method can also return the general [HTTP errors](https://platform.claude.com/docs/en/api/errors?sdk=http).

Each code below is the value of `error.details.error_code` in the response body.

- `claude_code_key_creator_not_member` (HTTP status 400)

  The API key belongs to the Claude Code workspace, and the user who created it is no longer a member of the organization or of that workspace.

- `cmek_key_disabled` (HTTP status 400)

  The workspace's customer-managed encryption key is disabled or revoked. Re-enable the key, then retry.

- `cmek_key_network_blocked` (HTTP status 400)

  The key management service's network access controls blocked the request to the workspace's customer-managed encryption key. The key itself may be healthy.

- `organization_on_hold` (HTTP status 400)

  Anthropic has disabled the organization for trust and safety reasons. An organization disabled for any other reason, such as billing, does not get this code. `appeal_url`, when present, is where the organization can appeal.

- `storage_quota_exceeded` (HTTP status 400)

  The organization's file storage quota is exhausted. Delete files to free up space, then retry the upload.

- `cmek_context_unavailable` (HTTP status 503)

  The workspace's encryption settings could not be read, so the request was refused. Retry in a few minutes.

#### Example

```bash
curl https://api.anthropic.com/v1/skills/$SKILL_ID/versions \
    -H 'Content-Type: multipart/form-data' \
    -H 'anthropic-version: 2026-10-21' \
    -H "Authorization: Bearer $ANTHROPIC_API_KEY" \
    -F 'files[]=@/path/to/file'
```

##### Response (200)

```json
{
  "id": "id",
  "created_at": "2024-10-30T23:58:27.427722Z",
  "description": "description",
  "name": "name",
  "skill_id": "skill_01JAbcdefghijklmnopqrstuvw",
  "type": "skill_version"
}
```

#### Example (Claude Platform on AWS)

```bash
curl https://aws-external-anthropic.$AWS_REGION.api.aws/v1/skills/$SKILL_ID/versions \
    -H 'Content-Type: multipart/form-data' \
    -H 'anthropic-version: 2026-10-21' \
    -H "Authorization: Bearer $ANTHROPIC_AWS_API_KEY" \
    -H "anthropic-workspace-id: $ANTHROPIC_AWS_WORKSPACE_ID" \
    -F 'files[]=@/path/to/file'
```

#### Example (Google Cloud, Anthropic managed)

```bash
curl https://claude.googleapis.com/v1/projects/$ANTHROPIC_GOOGLE_CLOUD_PROJECT/locations/global/workspaces/$ANTHROPIC_GOOGLE_CLOUD_WORKSPACE_ID/invoke/v1/skills/$SKILL_ID/versions \
    -H 'Content-Type: multipart/form-data' \
    -H 'anthropic-version: 2026-10-21' \
    -H "Authorization: Bearer $(gcloud auth application-default print-access-token)" \
    -F 'files[]=@/path/to/file'
```

#### Example (Microsoft Foundry)

```bash
curl https://$ANTHROPIC_FOUNDRY_RESOURCE.services.ai.azure.com/anthropic/v1/skills/$SKILL_ID/versions \
    -H 'Content-Type: multipart/form-data' \
    -H 'anthropic-version: 2026-10-21' \
    -H "api-key: $ANTHROPIC_FOUNDRY_API_KEY" \
    -F 'files[]=@/path/to/file'
```

### List Skill Versions

**GET** `/v1/skills/{skill_id}/versions`

List Skill Versions

#### Path parameters

- `skill_id: string`

  Unique identifier for the skill.

  The format and length of IDs may change over time.

#### Query parameters

- `limit: optional number`

  Number of results to return per page.

  Ranges from `1` to `1000`. Defaults to `20`.

  default: 20, minimum: 1, maximum: 1000

- `page: optional string`

  Optionally set to the `next_page` token from the previous response.

#### Headers

- `"anthropic-version": optional string`

  The version of the Claude API you want to use.

  Read more about versioning and our version history [here](https://platform.claude.com/docs/en/api/versioning?sdk=http).

- `"anthropic-workspace-id": optional string`

  Optional header to select the Workspace for this request. The value is a Workspace ID (for example, `wrkspc_011CZkZaBF1tNoB5wlCeusgy`).

  Only needed for credentials that can act on more than one Workspace. A credential that belongs to a specific Workspace may omit it; if sent, it must match that Workspace.

#### Returns

- `data: array of SkillVersion`

  List of skills.

  - `type: "skill_version"`

    Object type.

    For Skill Versions, this is always `"skill_version"`.

    default: skill_version

  - `id: string`

    Unique identifier for this Skill Version. The id addresses the version in
    paths and pins it in references.

  - `created_at: string`

    ISO 8601 timestamp of when the skill was created.

    format: date-time

  - `description: string`

    Description of the skill version.

    This is extracted from the SKILL.md file in the skill upload.

  - `name: string`

    The Skill's immutable kebab-case slug, set at creation from the first
    upload's SKILL.md frontmatter `name` (or its enclosing directory). Every
    later upload must resolve to the same value. Also the top-level directory
    of the Skill's mounted files and the base name of a downloaded archive.

  - `skill_id: string`

    Unique identifier for the skill.

    The format and length of IDs may change over time.

- `next_page: string or null`

  Token for fetching the next page of results.

  If `null`, there are no more results available. Pass this value to the `page` parameter in the next request to get the next page.

#### Errors

Any method can also return the general [HTTP errors](https://platform.claude.com/docs/en/api/errors?sdk=http).

Each code below is the value of `error.details.error_code` in the response body.

- `claude_code_key_creator_not_member` (HTTP status 400)

  The API key belongs to the Claude Code workspace, and the user who created it is no longer a member of the organization or of that workspace.

- `organization_on_hold` (HTTP status 400)

  Anthropic has disabled the organization for trust and safety reasons. An organization disabled for any other reason, such as billing, does not get this code. `appeal_url`, when present, is where the organization can appeal.

#### Example

```bash
curl https://api.anthropic.com/v1/skills/$SKILL_ID/versions \
    -H 'anthropic-version: 2026-10-21' \
    -H "Authorization: Bearer $ANTHROPIC_API_KEY"
```

##### Response (200)

```json
{
  "data": [
    {
      "id": "id",
      "created_at": "2024-10-30T23:58:27.427722Z",
      "description": "description",
      "name": "name",
      "skill_id": "skill_01JAbcdefghijklmnopqrstuvw",
      "type": "skill_version"
    }
  ],
  "next_page": "next_page"
}
```

#### Example (Claude Platform on AWS)

```bash
curl https://aws-external-anthropic.$AWS_REGION.api.aws/v1/skills/$SKILL_ID/versions \
    -H 'anthropic-version: 2026-10-21' \
    --aws-sigv4 "aws:amz:$AWS_REGION:aws-external-anthropic" \
    --user "$AWS_ACCESS_KEY_ID:$AWS_SECRET_ACCESS_KEY" \
    -H "x-amz-security-token: $AWS_SESSION_TOKEN" \
    -H "anthropic-workspace-id: $ANTHROPIC_AWS_WORKSPACE_ID"
```

#### Example (Google Cloud, Anthropic managed)

```bash
curl https://claude.googleapis.com/v1/projects/$ANTHROPIC_GOOGLE_CLOUD_PROJECT/locations/global/workspaces/$ANTHROPIC_GOOGLE_CLOUD_WORKSPACE_ID/invoke/v1/skills/$SKILL_ID/versions \
    -H 'anthropic-version: 2026-10-21' \
    -H "Authorization: Bearer $(gcloud auth application-default print-access-token)"
```

#### Example (Microsoft Foundry)

```bash
curl https://$ANTHROPIC_FOUNDRY_RESOURCE.services.ai.azure.com/anthropic/v1/skills/$SKILL_ID/versions \
    -H 'anthropic-version: 2026-10-21' \
    -H "api-key: $ANTHROPIC_FOUNDRY_API_KEY"
```

### Get Skill Version

**GET** `/v1/skills/{skill_id}/versions/{version}`

Get Skill Version

#### Path parameters

- `skill_id: string`

  Unique identifier for the skill.

  The format and length of IDs may change over time.

- `version: string`

  Identifies the skill version: a version ID, or the literal `latest` for the skill's most recent version.

  Requests carrying the `skills-2025-10-02` beta header address versions by their Unix epoch timestamp instead (e.g., "1759178010641129").

#### Headers

- `"anthropic-version": optional string`

  The version of the Claude API you want to use.

  Read more about versioning and our version history [here](https://platform.claude.com/docs/en/api/versioning?sdk=http).

- `"anthropic-workspace-id": optional string`

  Optional header to select the Workspace for this request. The value is a Workspace ID (for example, `wrkspc_011CZkZaBF1tNoB5wlCeusgy`).

  Only needed for credentials that can act on more than one Workspace. A credential that belongs to a specific Workspace may omit it; if sent, it must match that Workspace.

#### Returns

- `SkillVersion object`

  - `type: "skill_version"`

    Object type.

    For Skill Versions, this is always `"skill_version"`.

    default: skill_version

  - `id: string`

    Unique identifier for this Skill Version. The id addresses the version in
    paths and pins it in references.

  - `created_at: string`

    ISO 8601 timestamp of when the skill was created.

    format: date-time

  - `description: string`

    Description of the skill version.

    This is extracted from the SKILL.md file in the skill upload.

  - `name: string`

    The Skill's immutable kebab-case slug, set at creation from the first
    upload's SKILL.md frontmatter `name` (or its enclosing directory). Every
    later upload must resolve to the same value. Also the top-level directory
    of the Skill's mounted files and the base name of a downloaded archive.

  - `skill_id: string`

    Unique identifier for the skill.

    The format and length of IDs may change over time.

#### Errors

Any method can also return the general [HTTP errors](https://platform.claude.com/docs/en/api/errors?sdk=http).

Each code below is the value of `error.details.error_code` in the response body.

- `claude_code_key_creator_not_member` (HTTP status 400)

  The API key belongs to the Claude Code workspace, and the user who created it is no longer a member of the organization or of that workspace.

- `organization_on_hold` (HTTP status 400)

  Anthropic has disabled the organization for trust and safety reasons. An organization disabled for any other reason, such as billing, does not get this code. `appeal_url`, when present, is where the organization can appeal.

#### Example

```bash
curl https://api.anthropic.com/v1/skills/$SKILL_ID/versions/$VERSION \
    -H 'anthropic-version: 2026-10-21' \
    -H "Authorization: Bearer $ANTHROPIC_API_KEY"
```

##### Response (200)

```json
{
  "id": "id",
  "created_at": "2024-10-30T23:58:27.427722Z",
  "description": "description",
  "name": "name",
  "skill_id": "skill_01JAbcdefghijklmnopqrstuvw",
  "type": "skill_version"
}
```

#### Example (Claude Platform on AWS)

```bash
curl https://aws-external-anthropic.$AWS_REGION.api.aws/v1/skills/$SKILL_ID/versions/$VERSION \
    -H 'anthropic-version: 2026-10-21' \
    --aws-sigv4 "aws:amz:$AWS_REGION:aws-external-anthropic" \
    --user "$AWS_ACCESS_KEY_ID:$AWS_SECRET_ACCESS_KEY" \
    -H "x-amz-security-token: $AWS_SESSION_TOKEN" \
    -H "anthropic-workspace-id: $ANTHROPIC_AWS_WORKSPACE_ID"
```

#### Example (Google Cloud, Anthropic managed)

```bash
curl https://claude.googleapis.com/v1/projects/$ANTHROPIC_GOOGLE_CLOUD_PROJECT/locations/global/workspaces/$ANTHROPIC_GOOGLE_CLOUD_WORKSPACE_ID/invoke/v1/skills/$SKILL_ID/versions/$VERSION \
    -H 'anthropic-version: 2026-10-21' \
    -H "Authorization: Bearer $(gcloud auth application-default print-access-token)"
```

#### Example (Microsoft Foundry)

```bash
curl https://$ANTHROPIC_FOUNDRY_RESOURCE.services.ai.azure.com/anthropic/v1/skills/$SKILL_ID/versions/$VERSION \
    -H 'anthropic-version: 2026-10-21' \
    -H "api-key: $ANTHROPIC_FOUNDRY_API_KEY"
```

### Delete Skill Version

**DELETE** `/v1/skills/{skill_id}/versions/{version}`

Delete Skill Version

#### Path parameters

- `skill_id: string`

  Unique identifier for the skill.

  The format and length of IDs may change over time.

- `version: string`

  Identifies the skill version by its version ID.

  Requests carrying the `skills-2025-10-02` beta header address versions by their Unix epoch timestamp instead (e.g., "1759178010641129").

#### Headers

- `"anthropic-version": optional string`

  The version of the Claude API you want to use.

  Read more about versioning and our version history [here](https://platform.claude.com/docs/en/api/versioning?sdk=http).

- `"anthropic-workspace-id": optional string`

  Optional header to select the Workspace for this request. The value is a Workspace ID (for example, `wrkspc_011CZkZaBF1tNoB5wlCeusgy`).

  Only needed for credentials that can act on more than one Workspace. A credential that belongs to a specific Workspace may omit it; if sent, it must match that Workspace.

#### Returns

- `DeletedSkillVersion object`

  - `type: "skill_version_deleted"`

    Deleted object type.

    For Skill Versions, this is always `"skill_version_deleted"`.

    default: skill_version_deleted

  - `skill_version_id: string`

    ID of the deleted Skill Version.

  - `id: string`

    **Deprecated**: Use `skill_version_id` instead; `id` always has the same value.

    Unique identifier for this Skill Version. The id addresses the version in
    paths and pins it in references.

#### Errors

Any method can also return the general [HTTP errors](https://platform.claude.com/docs/en/api/errors?sdk=http).

Each code below is the value of `error.details.error_code` in the response body.

- `claude_code_key_creator_not_member` (HTTP status 400)

  The API key belongs to the Claude Code workspace, and the user who created it is no longer a member of the organization or of that workspace.

- `organization_on_hold` (HTTP status 400)

  Anthropic has disabled the organization for trust and safety reasons. An organization disabled for any other reason, such as billing, does not get this code. `appeal_url`, when present, is where the organization can appeal.

#### Example

```bash
curl https://api.anthropic.com/v1/skills/$SKILL_ID/versions/$VERSION \
    -X DELETE \
    -H 'anthropic-version: 2026-10-21' \
    -H "Authorization: Bearer $ANTHROPIC_API_KEY"
```

##### Response (200)

```json
{
  "id": "id",
  "skill_version_id": "skill_version_id",
  "type": "skill_version_deleted"
}
```

#### Example (Claude Platform on AWS)

```bash
curl https://aws-external-anthropic.$AWS_REGION.api.aws/v1/skills/$SKILL_ID/versions/$VERSION \
    -X DELETE \
    -H 'anthropic-version: 2026-10-21' \
    --aws-sigv4 "aws:amz:$AWS_REGION:aws-external-anthropic" \
    --user "$AWS_ACCESS_KEY_ID:$AWS_SECRET_ACCESS_KEY" \
    -H "x-amz-security-token: $AWS_SESSION_TOKEN" \
    -H "anthropic-workspace-id: $ANTHROPIC_AWS_WORKSPACE_ID"
```

#### Example (Google Cloud, Anthropic managed)

```bash
curl https://claude.googleapis.com/v1/projects/$ANTHROPIC_GOOGLE_CLOUD_PROJECT/locations/global/workspaces/$ANTHROPIC_GOOGLE_CLOUD_WORKSPACE_ID/invoke/v1/skills/$SKILL_ID/versions/$VERSION \
    -X DELETE \
    -H 'anthropic-version: 2026-10-21' \
    -H "Authorization: Bearer $(gcloud auth application-default print-access-token)"
```

#### Example (Microsoft Foundry)

```bash
curl https://$ANTHROPIC_FOUNDRY_RESOURCE.services.ai.azure.com/anthropic/v1/skills/$SKILL_ID/versions/$VERSION \
    -X DELETE \
    -H 'anthropic-version: 2026-10-21' \
    -H "api-key: $ANTHROPIC_FOUNDRY_API_KEY"
```