---
title: User Profiles
url: https://platform.claude.com/docs/en/api/user_profiles
---

# User Profiles

Register the end customers that your platform serves, so each request can name who it's for. To get started, see the [User profiles guide](https://platform.claude.com/docs/en/manage-claude/user-profiles?sdk=http).

## Create User Profile

**POST** `/v1/user_profiles`

Register one of your end customers and get the ID to send on the requests you make for them.

See the [User profiles guide](https://platform.claude.com/docs/en/manage-claude/user-profiles?sdk=http#create-a-profile-for-each-end-customer) for what to send.

### Headers

- `"anthropic-version": optional string`

  The version of the Claude API you want to use.

  Read more about versioning and our version history [here](https://platform.claude.com/docs/en/api/versioning?sdk=http).

- `"anthropic-workspace-id": optional string`

  Optional header to select the Workspace for this request. The value is a Workspace ID (for example, `wrkspc_011CZkZaBF1tNoB5wlCeusgy`).

  Only needed for credentials that can act on more than one Workspace. A credential that belongs to a specific Workspace may omit it; if sent, it must match that Workspace.

### Body parameters

- `access_type: optional UserProfileAccessType`

  How the platform uses the API for this entity. `application` (default): the profile represents an individual end-user of the platform's product. `passthrough`: the profile identifies a company the platform resells Claude access to.

  - `"application"`

    The user profile represents an individual end-user of a product that the platform builds on the API. New profiles get this value by default.

  - `"passthrough"`

    The user profile represents a company that the platform resells Claude access to.

- `external_user_details: optional UserProfileExternalUserDetailsParams`

  Details about the entity this profile represents, as the platform states them. Every field is optional. Not accepted under the legacy `user-profiles-2026-03-24` and `user-profiles-2026-08-18` beta headers, which take the top-level `external_id` (and, under `user-profiles-2026-08-18`, `external_user_onboarded_at`) instead.

  - `account_status: optional UserProfileExternalUserAccountStatus or null`

    The status of the entity's account on the platform: `active`, `suspended` or `blocked`.

    - `"active"`

      The platform has neither restricted nor barred the account of the entity that the user profile represents.

    - `"suspended"`

      The platform has restricted the account of the entity that the user profile represents and may restore it.

    - `"blocked"`

      The platform has barred the account of the entity that the user profile represents.

  - `country: optional string or null`

    The country of the entity (not of the platform), as the platform determines it: an ISO 3166-1 alpha-2 code in upper case, for example `US`. Only the form, two uppercase ASCII letters, is checked.

    pattern: ^[A-Z]{2}$

  - `email_hash: optional string or null`

    A hash of the entity's email address, computed by the platform. Anthropic treats it as an opaque string and does not prescribe the hash function. 1 to 255 characters.

    minLength: 1, maxLength: 255

  - `entity_type: optional UserProfileExternalUserEntityType or null`

    What kind of entity the profile represents: `individual`, `business`, `non_profit` or `government`.

    - `"individual"`

    - `"business"`

    - `"non_profit"`

    - `"government"`

  - `name_hash: optional string or null`

    A hash of the entity's name, computed by the platform. Anthropic treats it as an opaque string and does not prescribe the hash function. 1 to 255 characters.

    minLength: 1, maxLength: 255

  - `onboarded_at: optional string`

    When the entity opened its account with the platform, in RFC 3339 format: for an `application` profile, when the end-user signed up; for a `passthrough` profile, when the company became the platform's customer. Must be a complete timestamp no more than 1 minute in the future.

    format: date-time

  - `reference_id: optional string or null`

    The platform's own reference for the entity, for example the key of the end-user's row in the platform's database. Not interpreted by Anthropic and not enforced unique. 1 to 255 characters.

    minLength: 1, maxLength: 255

- `metadata: optional map[string]`

  Free-form key-value data to attach to this user profile. Maximum 16 keys, with keys up to 64 characters and values up to 512 characters. Values must be non-empty strings.

- `name: optional string or null`

  Optional for all profiles. Real-world name of the entity this profile represents (company or individual); for a company the platform resells Claude access to (`access_type` `passthrough`), that company's name where known. Maximum 255 characters.

  minLength: 1, maxLength: 255

### Returns

- `UserProfile object`

  A record of an entity that the platform serves through the API, such as an end-user of the platform's product or a company that the platform resells Claude access to.

  A Messages, Message Batches or token counting request can send a profile's `id` in the `anthropic-user-profile-id` header to attribute the request to that entity.

  - `type: "user_profile"`

    Object type. Always `user_profile`.

  - `id: string`

    Unique identifier for this user profile, prefixed `uprof_`.

  - `access_type: UserProfileAccessType`

    How the platform uses the API for this entity: `application` (default) or `passthrough`. Absent under the legacy `user-profiles-2026-03-24` beta header.

    - `"application"`

      The user profile represents an individual end-user of a product that the platform builds on the API. New profiles get this value by default.

    - `"passthrough"`

      The user profile represents a company that the platform resells Claude access to.

  - `created_at: string`

    When this user profile was created, in RFC 3339 format.

    format: date-time

  - `enforcement_actions: array of UserProfileEnforcementAction`

    The enforcement actions open on this profile; empty when none is open. Absent under the `user-profiles-2026-09-04` and earlier beta headers.

    - `UserProfileEnforcementActionRestriction object`

      Anthropic has limited how it serves the end user until the action is resolved. The end user may still be served in part.

      - `type: "restriction"`

      - `id: string`

        The action's ID (`enac_...`), stable while the action is open.

      - `action: UserProfileEnforcementActionNextStep or null`

        The next step on the action: `verify` or `null`. `verify`: the end user can clear it now by passing an identity check. `null`: there is nothing the end user can do now to clear it, including while Anthropic reviews an identity check the end user submitted.

      - `expires_at: string or null`

        When the action ends on its own, in RFC 3339 format; it stops showing once this time has passed. `null` when it has no end date, and always `null` when `reason` is `account_compromise`.

        format: date-time

      - `opened_at: string`

        When Anthropic opened the action, in RFC 3339 format.

        format: date-time

      - `reason: UserProfileEnforcementActionReason`

        Why Anthropic placed the limit: `unsupported_region`, `fraud_or_abuse`, `high_harm`, `usage_policy_violation`, `account_compromise` or `unspecified`.

        - `"unsupported_region"`

        - `"fraud_or_abuse"`

        - `"high_harm"`

        - `"usage_policy_violation"`

        - `"account_compromise"`

        - `"unspecified"`

    - `UserProfileEnforcementActionBan object`

      Anthropic has stopped serving the end user where the ban applies and does not plan to serve them there again.

      - `type: "ban"`

      - `id: string`

        The action's ID (`enac_...`), stable while the action is open.

      - `action: UserProfileEnforcementActionNextStep or null`

        Always `null`: the end user cannot clear a ban.

      - `expires_at: string or null`

        Always `null`: a ban has no end date.

        format: date-time

      - `opened_at: string`

        When Anthropic opened the action, in RFC 3339 format.

        format: date-time

      - `reason: UserProfileEnforcementActionReason`

        Why Anthropic placed the limit: `unsupported_region`, `fraud_or_abuse`, `high_harm`, `usage_policy_violation`, `account_compromise` or `unspecified`.

  - `enforcement_status: UserProfileEnforcementStatus`

    Anthropic's enforcement status of this profile, from its open enforcement actions and any identity check under review, by the first rule that applies: `banned` while any open action is a `ban`; `pending` while a restriction that an identity check can clear is open, the end user has submitted that check, Anthropic's review of it has not ended, and no open action's `reason` is `account_compromise`; `restricted` while any action is open; `unrestricted` while none is. Absent under the `user-profiles-2026-09-04` and earlier beta headers.

    - `"unrestricted"`

    - `"pending"`

    - `"restricted"`

    - `"banned"`

  - `external_user_details: UserProfileExternalUserDetails`

    Details about the entity this profile represents, as the platform states them; not verified by Anthropic. Every field is present, `null` until the platform supplies a value. Absent under the legacy `user-profiles-2026-03-24` and `user-profiles-2026-08-18` beta headers, which serve `reference_id` as the top-level `external_id` and, under `user-profiles-2026-08-18`, `onboarded_at` as `external_user_onboarded_at`.

    - `account_status: UserProfileExternalUserAccountStatus or null`

      The status of the entity's account on the platform: `active`, `suspended` or `blocked`. `null` until the platform supplies one.

      - `"active"`

        The platform has neither restricted nor barred the account of the entity that the user profile represents.

      - `"suspended"`

        The platform has restricted the account of the entity that the user profile represents and may restore it.

      - `"blocked"`

        The platform has barred the account of the entity that the user profile represents.

    - `country: string or null`

      The country the platform associates with the entity, as an ISO 3166-1 alpha-2 code. `null` until the platform supplies one.

    - `email_hash: string or null`

      The platform-computed hash of the entity's email address. `null` until the platform supplies one.

    - `entity_type: UserProfileExternalUserEntityType or null`

      What kind of entity the profile represents: `individual`, `business`, `non_profit` or `government`. `null` until the platform supplies one.

      - `"individual"`

      - `"business"`

      - `"non_profit"`

      - `"government"`

    - `name_hash: string or null`

      The platform-computed hash of the entity's name. `null` until the platform supplies one.

    - `onboarded_at: string or null`

      When the entity opened its account with the platform, as stated by the platform, in RFC 3339 format (UTC). `null` until the platform supplies one.

      format: date-time

    - `reference_id: string or null`

      The platform's own reference for the entity. `null` until the platform supplies one.

  - `metadata: map[string]`

    Arbitrary key-value metadata. Maximum 16 pairs, keys up to 64 chars, values up to 512 chars.

  - `name: string or null`

    Real-world name of the entity this profile represents (company or individual). For a company the platform resells Claude access to (`access_type` `passthrough`) this is that company's name. `null` until the platform supplies one.

  - `programs: UserProfilePrograms`

    The profile's standing in each Anthropic program, such as the Cyber Verification Program. Present when the request sends no user-profiles beta header; absent under the `user-profiles-2026-09-04` and earlier beta headers, which serve `trust_grants` instead.

    - `cyber: UserProfileCyberProgram or null`

      The profile's standing in the Cyber Verification Program. `null` when the profile has no status in it. Only retrieving the profile gives the full answer: a list or update response can show `null`, or a status other than `active`, for a profile that reads `active` when retrieved.

      - `requirements: UserProfileCyberRequirements or null`

        What a request that names the profile must allow to get the relaxed safeguards of every `active` tier. `null` when no tier is `active`, and wherever `tiers` is `{}`.

        - `data_retention: boolean`

          Whether Anthropic must be able to retain the request's inference data.

        - `human_review: boolean`

          Whether Anthropic personnel must be allowed to review the data retained from the request.

      - `status: UserProfileProgramStatus`

        `active` when at least one tier is `active`, or when the profile has the program's access to earlier models. That access is not a tier: a profile that has it alone reads `active` with every tier `inactive`, or with `tiers` `{}` on a response that does not report tiers. When nothing is `active`, `pending` means that an application or enrollment is under review, or that what Anthropic approved does not yet apply to this profile, and `rejected` means that the application or enrollment was declined.

        - `"active"`

          The profile is in the program.

        - `"pending"`

          The profile is not in the program yet, and something is still awaited.

        - `"rejected"`

          The profile is not in the program and nothing is awaited: Anthropic has declined, or has withdrawn an earlier approval.

      - `tiers: map[UserProfileCyberTier]`

        The program's tiers, keyed by tier: `a` (Specialized Access), `b` (Red Team Access) and `c` (Defense Access). A response reports either every tier or none. When it reports them, as retrieving the profile normally does, every tier has a key, whether or not it applies to the profile. When it does not, as in the list of user profiles, `tiers` is `{}`, which does not mean that the tiers are inactive. No tier implies another, so read the tier you need. Anthropic may add tiers; ignore a key you do not recognize.

        - `status: "active" or "inactive"`

          `active` when the tier applies to the profile, otherwise `inactive`. The response does not say why a tier is `inactive`: it can be in review, declined, withdrawn, never applied for, or approved but not applied to this profile.

          - `"active"`

          - `"inactive"`

    - `efs: UserProfileEfsProgram or null`

      The profile's standing in Enterprise Frontier Safeguards. `null` unless the platform's attestation for the program is in place on this profile, or the entity it represents has applied to the program. A list of user profiles does not report this program: there it reads `null` for every profile, so retrieve the profile to read it.

      - `features: map[UserProfileEfsFeature]`

        The program's features, keyed by feature: `data_retention_exemption` (use of models that normally require data retention, without the data being retained), `cmek` (customer-managed encryption keys) and `storage` (customer-owned storage). Every feature that the caller's organization may read has a key, whether or not it is approved; a missing key does not mean that the feature is inactive. Anthropic may add features; ignore a key you do not recognize.

        - `status: "active" or "inactive"`

          `active` when Anthropic has approved the entity the profile represents to use the feature, otherwise `inactive`. `active` does not mean that the feature is set up or switched on, which is a separate step.

          - `"active"`

          - `"inactive"`

      - `status: UserProfileProgramStatus`

        Anthropic's decision on the entity the profile represents: `pending` while it is awaited, `active` once Anthropic has approved the entity for the program, or `rejected` once Anthropic has declined or has removed the entity from the program. `active` does not mean that any one feature is approved: read the feature you need in `features`.

  - `updated_at: string`

    When this user profile was last modified, in RFC 3339 format. It normally also updates shortly after Anthropic gives the profile an approval or withdraws one. Other changes to the statuses that Anthropic reports do not always update it, so read the status itself rather than watching this timestamp.

    format: date-time

### Example

```bash
curl https://api.anthropic.com/v1/user_profiles \
    -H 'Content-Type: application/json' \
    -H 'anthropic-version: 2026-10-21' \
    -H "Authorization: Bearer $ANTHROPIC_API_KEY" \
    -d '{
          "external_user_details": {
            "account_status": "active",
            "country": "US",
            "entity_type": "business",
            "onboarded_at": "2024-11-02T08:15:00Z",
            "reference_id": "user_12345"
          },
          "metadata": {},
          "name": "Example User"
        }'
```

#### Response (200)

```json
{
  "id": "uprof_011CZkZCu8hGbp5mYRQgUmz9",
  "access_type": "application",
  "created_at": "2026-03-15T10:00:00Z",
  "enforcement_actions": [],
  "enforcement_status": "unrestricted",
  "external_user_details": {
    "account_status": "active",
    "country": "US",
    "email_hash": null,
    "entity_type": "business",
    "name_hash": null,
    "onboarded_at": "2024-11-02T08:15:00Z",
    "reference_id": "user_12345"
  },
  "metadata": {},
  "name": "Example User",
  "programs": {
    "cyber": {
      "requirements": null,
      "status": "active",
      "tiers": {
        "a": {
          "status": "inactive"
        },
        "b": {
          "status": "inactive"
        },
        "c": {
          "status": "inactive"
        }
      }
    },
    "efs": null
  },
  "type": "user_profile",
  "updated_at": "2026-03-15T10:00:00Z"
}
```

### Example (Claude Platform on AWS)

```bash
curl https://aws-external-anthropic.$AWS_REGION.api.aws/v1/user_profiles \
    -H 'Content-Type: application/json' \
    -H 'anthropic-version: 2026-10-21' \
    --aws-sigv4 "aws:amz:$AWS_REGION:aws-external-anthropic" \
    --user "$AWS_ACCESS_KEY_ID:$AWS_SECRET_ACCESS_KEY" \
    -H "x-amz-security-token: $AWS_SESSION_TOKEN" \
    -H "anthropic-workspace-id: $ANTHROPIC_AWS_WORKSPACE_ID" \
    -d '{
          "external_user_details": {
            "account_status": "active",
            "country": "US",
            "entity_type": "business",
            "onboarded_at": "2024-11-02T08:15:00Z",
            "reference_id": "user_12345"
          },
          "metadata": {},
          "name": "Example User"
        }'
```

### Example (Google Cloud, Anthropic managed)

```bash
curl https://claude.googleapis.com/v1/projects/$ANTHROPIC_GOOGLE_CLOUD_PROJECT/locations/global/claudeOrganization/invoke/v1/user_profiles \
    -H 'Content-Type: application/json' \
    -H 'anthropic-version: 2026-10-21' \
    -H "Authorization: Bearer $(gcloud auth application-default print-access-token)" \
    -d '{
          "external_user_details": {
            "account_status": "active",
            "country": "US",
            "entity_type": "business",
            "onboarded_at": "2024-11-02T08:15:00Z",
            "reference_id": "user_12345"
          },
          "metadata": {},
          "name": "Example User"
        }'
```

## List User Profiles

**GET** `/v1/user_profiles`

List the user profiles in your organization, newest first by default.

See the [User profiles guide](https://platform.claude.com/docs/en/manage-claude/user-profiles?sdk=http) for how to set up and manage profiles.

### Query parameters

- `"enforcement_status[]": optional array of UserProfileEnforcementStatus`

  Return only the user profiles whose `enforcement_status` is one of these values: `unrestricted`, `pending`, `restricted` or `banned`. Repeat the parameter to match any of several. With it set, a page may hold fewer than `limit` profiles, or none, and still carry a `next_page`: the service examines a bounded number of profiles per request, and only a null `next_page` means the listing is complete. Rejected with `invalid_request_error` under the `user-profiles-2026-09-04` and earlier beta headers. Fails with `overloaded_error` when a profile's enforcement actions cannot be read for the moment.

  - `"unrestricted"`

  - `"pending"`

  - `"restricted"`

  - `"banned"`

- `limit: optional number`

  The maximum number of user profiles to return, from 1 to 100. Defaults to 20.

  format: int32, maximum: 100

- `order: optional UserProfileListOrder`

  The sort direction, applied to the field that `order_by` selects. Defaults to `desc`.

  - `"asc"`

    Oldest first when `order_by` is `created_at`, or names in ascending order when `order_by` is `name`.

  - `"desc"`

    Newest first when `order_by` is `created_at`, or names in descending order when `order_by` is `name`. This is the default.

- `order_by: optional UserProfileListOrderBy`

  The field to sort user profiles by, in the direction that `order` sets. Defaults to `created_at`.

  - `"created_at"`

    Sort by when each user profile was created. This is the default.

  - `"name"`

    Sort by `name`, ignoring the case of ASCII letters. Profiles without a name come last in either direction.

- `page: optional string`

  The cursor for the page to return, taken from `next_page` in a previous response.

  Leave it out to get the first page.

### Headers

- `"anthropic-version": optional string`

  The version of the Claude API you want to use.

  Read more about versioning and our version history [here](https://platform.claude.com/docs/en/api/versioning?sdk=http).

- `"anthropic-workspace-id": optional string`

  Optional header to select the Workspace for this request. The value is a Workspace ID (for example, `wrkspc_011CZkZaBF1tNoB5wlCeusgy`).

  Only needed for credentials that can act on more than one Workspace. A credential that belongs to a specific Workspace may omit it; if sent, it must match that Workspace.

### Returns

- `data: array of UserProfile`

  User profiles on this page.

  - `type: "user_profile"`

    Object type. Always `user_profile`.

  - `id: string`

    Unique identifier for this user profile, prefixed `uprof_`.

  - `access_type: UserProfileAccessType`

    How the platform uses the API for this entity: `application` (default) or `passthrough`. Absent under the legacy `user-profiles-2026-03-24` beta header.

    - `"application"`

      The user profile represents an individual end-user of a product that the platform builds on the API. New profiles get this value by default.

    - `"passthrough"`

      The user profile represents a company that the platform resells Claude access to.

  - `created_at: string`

    When this user profile was created, in RFC 3339 format.

    format: date-time

  - `enforcement_actions: array of UserProfileEnforcementAction`

    The enforcement actions open on this profile; empty when none is open. Absent under the `user-profiles-2026-09-04` and earlier beta headers.

    - `UserProfileEnforcementActionRestriction object`

      Anthropic has limited how it serves the end user until the action is resolved. The end user may still be served in part.

      - `type: "restriction"`

      - `id: string`

        The action's ID (`enac_...`), stable while the action is open.

      - `action: UserProfileEnforcementActionNextStep or null`

        The next step on the action: `verify` or `null`. `verify`: the end user can clear it now by passing an identity check. `null`: there is nothing the end user can do now to clear it, including while Anthropic reviews an identity check the end user submitted.

      - `expires_at: string or null`

        When the action ends on its own, in RFC 3339 format; it stops showing once this time has passed. `null` when it has no end date, and always `null` when `reason` is `account_compromise`.

        format: date-time

      - `opened_at: string`

        When Anthropic opened the action, in RFC 3339 format.

        format: date-time

      - `reason: UserProfileEnforcementActionReason`

        Why Anthropic placed the limit: `unsupported_region`, `fraud_or_abuse`, `high_harm`, `usage_policy_violation`, `account_compromise` or `unspecified`.

        - `"unsupported_region"`

        - `"fraud_or_abuse"`

        - `"high_harm"`

        - `"usage_policy_violation"`

        - `"account_compromise"`

        - `"unspecified"`

    - `UserProfileEnforcementActionBan object`

      Anthropic has stopped serving the end user where the ban applies and does not plan to serve them there again.

      - `type: "ban"`

      - `id: string`

        The action's ID (`enac_...`), stable while the action is open.

      - `action: UserProfileEnforcementActionNextStep or null`

        Always `null`: the end user cannot clear a ban.

      - `expires_at: string or null`

        Always `null`: a ban has no end date.

        format: date-time

      - `opened_at: string`

        When Anthropic opened the action, in RFC 3339 format.

        format: date-time

      - `reason: UserProfileEnforcementActionReason`

        Why Anthropic placed the limit: `unsupported_region`, `fraud_or_abuse`, `high_harm`, `usage_policy_violation`, `account_compromise` or `unspecified`.

  - `enforcement_status: UserProfileEnforcementStatus`

    Anthropic's enforcement status of this profile, from its open enforcement actions and any identity check under review, by the first rule that applies: `banned` while any open action is a `ban`; `pending` while a restriction that an identity check can clear is open, the end user has submitted that check, Anthropic's review of it has not ended, and no open action's `reason` is `account_compromise`; `restricted` while any action is open; `unrestricted` while none is. Absent under the `user-profiles-2026-09-04` and earlier beta headers.

    - `"unrestricted"`

    - `"pending"`

    - `"restricted"`

    - `"banned"`

  - `external_user_details: UserProfileExternalUserDetails`

    Details about the entity this profile represents, as the platform states them; not verified by Anthropic. Every field is present, `null` until the platform supplies a value. Absent under the legacy `user-profiles-2026-03-24` and `user-profiles-2026-08-18` beta headers, which serve `reference_id` as the top-level `external_id` and, under `user-profiles-2026-08-18`, `onboarded_at` as `external_user_onboarded_at`.

    - `account_status: UserProfileExternalUserAccountStatus or null`

      The status of the entity's account on the platform: `active`, `suspended` or `blocked`. `null` until the platform supplies one.

      - `"active"`

        The platform has neither restricted nor barred the account of the entity that the user profile represents.

      - `"suspended"`

        The platform has restricted the account of the entity that the user profile represents and may restore it.

      - `"blocked"`

        The platform has barred the account of the entity that the user profile represents.

    - `country: string or null`

      The country the platform associates with the entity, as an ISO 3166-1 alpha-2 code. `null` until the platform supplies one.

    - `email_hash: string or null`

      The platform-computed hash of the entity's email address. `null` until the platform supplies one.

    - `entity_type: UserProfileExternalUserEntityType or null`

      What kind of entity the profile represents: `individual`, `business`, `non_profit` or `government`. `null` until the platform supplies one.

      - `"individual"`

      - `"business"`

      - `"non_profit"`

      - `"government"`

    - `name_hash: string or null`

      The platform-computed hash of the entity's name. `null` until the platform supplies one.

    - `onboarded_at: string or null`

      When the entity opened its account with the platform, as stated by the platform, in RFC 3339 format (UTC). `null` until the platform supplies one.

      format: date-time

    - `reference_id: string or null`

      The platform's own reference for the entity. `null` until the platform supplies one.

  - `metadata: map[string]`

    Arbitrary key-value metadata. Maximum 16 pairs, keys up to 64 chars, values up to 512 chars.

  - `name: string or null`

    Real-world name of the entity this profile represents (company or individual). For a company the platform resells Claude access to (`access_type` `passthrough`) this is that company's name. `null` until the platform supplies one.

  - `programs: UserProfilePrograms`

    The profile's standing in each Anthropic program, such as the Cyber Verification Program. Present when the request sends no user-profiles beta header; absent under the `user-profiles-2026-09-04` and earlier beta headers, which serve `trust_grants` instead.

    - `cyber: UserProfileCyberProgram or null`

      The profile's standing in the Cyber Verification Program. `null` when the profile has no status in it. Only retrieving the profile gives the full answer: a list or update response can show `null`, or a status other than `active`, for a profile that reads `active` when retrieved.

      - `requirements: UserProfileCyberRequirements or null`

        What a request that names the profile must allow to get the relaxed safeguards of every `active` tier. `null` when no tier is `active`, and wherever `tiers` is `{}`.

        - `data_retention: boolean`

          Whether Anthropic must be able to retain the request's inference data.

        - `human_review: boolean`

          Whether Anthropic personnel must be allowed to review the data retained from the request.

      - `status: UserProfileProgramStatus`

        `active` when at least one tier is `active`, or when the profile has the program's access to earlier models. That access is not a tier: a profile that has it alone reads `active` with every tier `inactive`, or with `tiers` `{}` on a response that does not report tiers. When nothing is `active`, `pending` means that an application or enrollment is under review, or that what Anthropic approved does not yet apply to this profile, and `rejected` means that the application or enrollment was declined.

        - `"active"`

          The profile is in the program.

        - `"pending"`

          The profile is not in the program yet, and something is still awaited.

        - `"rejected"`

          The profile is not in the program and nothing is awaited: Anthropic has declined, or has withdrawn an earlier approval.

      - `tiers: map[UserProfileCyberTier]`

        The program's tiers, keyed by tier: `a` (Specialized Access), `b` (Red Team Access) and `c` (Defense Access). A response reports either every tier or none. When it reports them, as retrieving the profile normally does, every tier has a key, whether or not it applies to the profile. When it does not, as in the list of user profiles, `tiers` is `{}`, which does not mean that the tiers are inactive. No tier implies another, so read the tier you need. Anthropic may add tiers; ignore a key you do not recognize.

        - `status: "active" or "inactive"`

          `active` when the tier applies to the profile, otherwise `inactive`. The response does not say why a tier is `inactive`: it can be in review, declined, withdrawn, never applied for, or approved but not applied to this profile.

          - `"active"`

          - `"inactive"`

    - `efs: UserProfileEfsProgram or null`

      The profile's standing in Enterprise Frontier Safeguards. `null` unless the platform's attestation for the program is in place on this profile, or the entity it represents has applied to the program. A list of user profiles does not report this program: there it reads `null` for every profile, so retrieve the profile to read it.

      - `features: map[UserProfileEfsFeature]`

        The program's features, keyed by feature: `data_retention_exemption` (use of models that normally require data retention, without the data being retained), `cmek` (customer-managed encryption keys) and `storage` (customer-owned storage). Every feature that the caller's organization may read has a key, whether or not it is approved; a missing key does not mean that the feature is inactive. Anthropic may add features; ignore a key you do not recognize.

        - `status: "active" or "inactive"`

          `active` when Anthropic has approved the entity the profile represents to use the feature, otherwise `inactive`. `active` does not mean that the feature is set up or switched on, which is a separate step.

          - `"active"`

          - `"inactive"`

      - `status: UserProfileProgramStatus`

        Anthropic's decision on the entity the profile represents: `pending` while it is awaited, `active` once Anthropic has approved the entity for the program, or `rejected` once Anthropic has declined or has removed the entity from the program. `active` does not mean that any one feature is approved: read the feature you need in `features`.

  - `updated_at: string`

    When this user profile was last modified, in RFC 3339 format. It normally also updates shortly after Anthropic gives the profile an approval or withdraws one. Other changes to the statuses that Anthropic reports do not always update it, so read the status itself rather than watching this timestamp.

    format: date-time

- `next_page: string or null`

  Cursor for the next page, or `null` when there are no more results.

### Example

```bash
curl https://api.anthropic.com/v1/user_profiles \
    -H 'anthropic-version: 2026-10-21' \
    -H "Authorization: Bearer $ANTHROPIC_API_KEY"
```

#### Response (200)

```json
{
  "data": [
    {
      "id": "uprof_011CZkZCu8hGbp5mYRQgUmz9",
      "access_type": "application",
      "created_at": "2026-03-15T10:00:00Z",
      "enforcement_actions": [],
      "enforcement_status": "unrestricted",
      "external_user_details": {
        "account_status": "active",
        "country": "US",
        "email_hash": null,
        "entity_type": "business",
        "name_hash": null,
        "onboarded_at": "2024-11-02T08:15:00Z",
        "reference_id": "user_12345"
      },
      "metadata": {},
      "name": "Example User",
      "programs": {
        "cyber": {
          "requirements": null,
          "status": "active",
          "tiers": {}
        },
        "efs": null
      },
      "type": "user_profile",
      "updated_at": "2026-03-15T10:00:00Z"
    }
  ],
  "next_page": "page_MjAyNS0wNS0xNFQwMDowMDowMFo="
}
```

### Example (Claude Platform on AWS)

```bash
curl https://aws-external-anthropic.$AWS_REGION.api.aws/v1/user_profiles \
    -H 'anthropic-version: 2026-10-21' \
    --aws-sigv4 "aws:amz:$AWS_REGION:aws-external-anthropic" \
    --user "$AWS_ACCESS_KEY_ID:$AWS_SECRET_ACCESS_KEY" \
    -H "x-amz-security-token: $AWS_SESSION_TOKEN" \
    -H "anthropic-workspace-id: $ANTHROPIC_AWS_WORKSPACE_ID"
```

### Example (Google Cloud, Anthropic managed)

```bash
curl https://claude.googleapis.com/v1/projects/$ANTHROPIC_GOOGLE_CLOUD_PROJECT/locations/global/claudeOrganization/invoke/v1/user_profiles \
    -H 'anthropic-version: 2026-10-21' \
    -H "Authorization: Bearer $(gcloud auth application-default print-access-token)"
```

## Get User Profile

**GET** `/v1/user_profiles/{user_profile_id}`

Get a user profile by ID to check the details stored for it.

See the [User profiles guide](https://platform.claude.com/docs/en/manage-claude/user-profiles?sdk=http) for how to set up and manage profiles.

### Path parameters

- `user_profile_id: string`

  The ID of the user profile to get (`uprof_...`).

### Headers

- `"anthropic-version": optional string`

  The version of the Claude API you want to use.

  Read more about versioning and our version history [here](https://platform.claude.com/docs/en/api/versioning?sdk=http).

- `"anthropic-workspace-id": optional string`

  Optional header to select the Workspace for this request. The value is a Workspace ID (for example, `wrkspc_011CZkZaBF1tNoB5wlCeusgy`).

  Only needed for credentials that can act on more than one Workspace. A credential that belongs to a specific Workspace may omit it; if sent, it must match that Workspace.

### Returns

- `UserProfile object`

  A record of an entity that the platform serves through the API, such as an end-user of the platform's product or a company that the platform resells Claude access to.

  A Messages, Message Batches or token counting request can send a profile's `id` in the `anthropic-user-profile-id` header to attribute the request to that entity.

  - `type: "user_profile"`

    Object type. Always `user_profile`.

  - `id: string`

    Unique identifier for this user profile, prefixed `uprof_`.

  - `access_type: UserProfileAccessType`

    How the platform uses the API for this entity: `application` (default) or `passthrough`. Absent under the legacy `user-profiles-2026-03-24` beta header.

    - `"application"`

      The user profile represents an individual end-user of a product that the platform builds on the API. New profiles get this value by default.

    - `"passthrough"`

      The user profile represents a company that the platform resells Claude access to.

  - `created_at: string`

    When this user profile was created, in RFC 3339 format.

    format: date-time

  - `enforcement_actions: array of UserProfileEnforcementAction`

    The enforcement actions open on this profile; empty when none is open. Absent under the `user-profiles-2026-09-04` and earlier beta headers.

    - `UserProfileEnforcementActionRestriction object`

      Anthropic has limited how it serves the end user until the action is resolved. The end user may still be served in part.

      - `type: "restriction"`

      - `id: string`

        The action's ID (`enac_...`), stable while the action is open.

      - `action: UserProfileEnforcementActionNextStep or null`

        The next step on the action: `verify` or `null`. `verify`: the end user can clear it now by passing an identity check. `null`: there is nothing the end user can do now to clear it, including while Anthropic reviews an identity check the end user submitted.

      - `expires_at: string or null`

        When the action ends on its own, in RFC 3339 format; it stops showing once this time has passed. `null` when it has no end date, and always `null` when `reason` is `account_compromise`.

        format: date-time

      - `opened_at: string`

        When Anthropic opened the action, in RFC 3339 format.

        format: date-time

      - `reason: UserProfileEnforcementActionReason`

        Why Anthropic placed the limit: `unsupported_region`, `fraud_or_abuse`, `high_harm`, `usage_policy_violation`, `account_compromise` or `unspecified`.

        - `"unsupported_region"`

        - `"fraud_or_abuse"`

        - `"high_harm"`

        - `"usage_policy_violation"`

        - `"account_compromise"`

        - `"unspecified"`

    - `UserProfileEnforcementActionBan object`

      Anthropic has stopped serving the end user where the ban applies and does not plan to serve them there again.

      - `type: "ban"`

      - `id: string`

        The action's ID (`enac_...`), stable while the action is open.

      - `action: UserProfileEnforcementActionNextStep or null`

        Always `null`: the end user cannot clear a ban.

      - `expires_at: string or null`

        Always `null`: a ban has no end date.

        format: date-time

      - `opened_at: string`

        When Anthropic opened the action, in RFC 3339 format.

        format: date-time

      - `reason: UserProfileEnforcementActionReason`

        Why Anthropic placed the limit: `unsupported_region`, `fraud_or_abuse`, `high_harm`, `usage_policy_violation`, `account_compromise` or `unspecified`.

  - `enforcement_status: UserProfileEnforcementStatus`

    Anthropic's enforcement status of this profile, from its open enforcement actions and any identity check under review, by the first rule that applies: `banned` while any open action is a `ban`; `pending` while a restriction that an identity check can clear is open, the end user has submitted that check, Anthropic's review of it has not ended, and no open action's `reason` is `account_compromise`; `restricted` while any action is open; `unrestricted` while none is. Absent under the `user-profiles-2026-09-04` and earlier beta headers.

    - `"unrestricted"`

    - `"pending"`

    - `"restricted"`

    - `"banned"`

  - `external_user_details: UserProfileExternalUserDetails`

    Details about the entity this profile represents, as the platform states them; not verified by Anthropic. Every field is present, `null` until the platform supplies a value. Absent under the legacy `user-profiles-2026-03-24` and `user-profiles-2026-08-18` beta headers, which serve `reference_id` as the top-level `external_id` and, under `user-profiles-2026-08-18`, `onboarded_at` as `external_user_onboarded_at`.

    - `account_status: UserProfileExternalUserAccountStatus or null`

      The status of the entity's account on the platform: `active`, `suspended` or `blocked`. `null` until the platform supplies one.

      - `"active"`

        The platform has neither restricted nor barred the account of the entity that the user profile represents.

      - `"suspended"`

        The platform has restricted the account of the entity that the user profile represents and may restore it.

      - `"blocked"`

        The platform has barred the account of the entity that the user profile represents.

    - `country: string or null`

      The country the platform associates with the entity, as an ISO 3166-1 alpha-2 code. `null` until the platform supplies one.

    - `email_hash: string or null`

      The platform-computed hash of the entity's email address. `null` until the platform supplies one.

    - `entity_type: UserProfileExternalUserEntityType or null`

      What kind of entity the profile represents: `individual`, `business`, `non_profit` or `government`. `null` until the platform supplies one.

      - `"individual"`

      - `"business"`

      - `"non_profit"`

      - `"government"`

    - `name_hash: string or null`

      The platform-computed hash of the entity's name. `null` until the platform supplies one.

    - `onboarded_at: string or null`

      When the entity opened its account with the platform, as stated by the platform, in RFC 3339 format (UTC). `null` until the platform supplies one.

      format: date-time

    - `reference_id: string or null`

      The platform's own reference for the entity. `null` until the platform supplies one.

  - `metadata: map[string]`

    Arbitrary key-value metadata. Maximum 16 pairs, keys up to 64 chars, values up to 512 chars.

  - `name: string or null`

    Real-world name of the entity this profile represents (company or individual). For a company the platform resells Claude access to (`access_type` `passthrough`) this is that company's name. `null` until the platform supplies one.

  - `programs: UserProfilePrograms`

    The profile's standing in each Anthropic program, such as the Cyber Verification Program. Present when the request sends no user-profiles beta header; absent under the `user-profiles-2026-09-04` and earlier beta headers, which serve `trust_grants` instead.

    - `cyber: UserProfileCyberProgram or null`

      The profile's standing in the Cyber Verification Program. `null` when the profile has no status in it. Only retrieving the profile gives the full answer: a list or update response can show `null`, or a status other than `active`, for a profile that reads `active` when retrieved.

      - `requirements: UserProfileCyberRequirements or null`

        What a request that names the profile must allow to get the relaxed safeguards of every `active` tier. `null` when no tier is `active`, and wherever `tiers` is `{}`.

        - `data_retention: boolean`

          Whether Anthropic must be able to retain the request's inference data.

        - `human_review: boolean`

          Whether Anthropic personnel must be allowed to review the data retained from the request.

      - `status: UserProfileProgramStatus`

        `active` when at least one tier is `active`, or when the profile has the program's access to earlier models. That access is not a tier: a profile that has it alone reads `active` with every tier `inactive`, or with `tiers` `{}` on a response that does not report tiers. When nothing is `active`, `pending` means that an application or enrollment is under review, or that what Anthropic approved does not yet apply to this profile, and `rejected` means that the application or enrollment was declined.

        - `"active"`

          The profile is in the program.

        - `"pending"`

          The profile is not in the program yet, and something is still awaited.

        - `"rejected"`

          The profile is not in the program and nothing is awaited: Anthropic has declined, or has withdrawn an earlier approval.

      - `tiers: map[UserProfileCyberTier]`

        The program's tiers, keyed by tier: `a` (Specialized Access), `b` (Red Team Access) and `c` (Defense Access). A response reports either every tier or none. When it reports them, as retrieving the profile normally does, every tier has a key, whether or not it applies to the profile. When it does not, as in the list of user profiles, `tiers` is `{}`, which does not mean that the tiers are inactive. No tier implies another, so read the tier you need. Anthropic may add tiers; ignore a key you do not recognize.

        - `status: "active" or "inactive"`

          `active` when the tier applies to the profile, otherwise `inactive`. The response does not say why a tier is `inactive`: it can be in review, declined, withdrawn, never applied for, or approved but not applied to this profile.

          - `"active"`

          - `"inactive"`

    - `efs: UserProfileEfsProgram or null`

      The profile's standing in Enterprise Frontier Safeguards. `null` unless the platform's attestation for the program is in place on this profile, or the entity it represents has applied to the program. A list of user profiles does not report this program: there it reads `null` for every profile, so retrieve the profile to read it.

      - `features: map[UserProfileEfsFeature]`

        The program's features, keyed by feature: `data_retention_exemption` (use of models that normally require data retention, without the data being retained), `cmek` (customer-managed encryption keys) and `storage` (customer-owned storage). Every feature that the caller's organization may read has a key, whether or not it is approved; a missing key does not mean that the feature is inactive. Anthropic may add features; ignore a key you do not recognize.

        - `status: "active" or "inactive"`

          `active` when Anthropic has approved the entity the profile represents to use the feature, otherwise `inactive`. `active` does not mean that the feature is set up or switched on, which is a separate step.

          - `"active"`

          - `"inactive"`

      - `status: UserProfileProgramStatus`

        Anthropic's decision on the entity the profile represents: `pending` while it is awaited, `active` once Anthropic has approved the entity for the program, or `rejected` once Anthropic has declined or has removed the entity from the program. `active` does not mean that any one feature is approved: read the feature you need in `features`.

  - `updated_at: string`

    When this user profile was last modified, in RFC 3339 format. It normally also updates shortly after Anthropic gives the profile an approval or withdraws one. Other changes to the statuses that Anthropic reports do not always update it, so read the status itself rather than watching this timestamp.

    format: date-time

### Example

```bash
curl https://api.anthropic.com/v1/user_profiles/$USER_PROFILE_ID \
    -H 'anthropic-version: 2026-10-21' \
    -H "Authorization: Bearer $ANTHROPIC_API_KEY"
```

#### Response (200)

```json
{
  "id": "uprof_011CZkZCu8hGbp5mYRQgUmz9",
  "access_type": "application",
  "created_at": "2026-03-15T10:00:00Z",
  "enforcement_actions": [],
  "enforcement_status": "unrestricted",
  "external_user_details": {
    "account_status": "active",
    "country": "US",
    "email_hash": null,
    "entity_type": "business",
    "name_hash": null,
    "onboarded_at": "2024-11-02T08:15:00Z",
    "reference_id": "user_12345"
  },
  "metadata": {},
  "name": "Example User",
  "programs": {
    "cyber": {
      "requirements": null,
      "status": "active",
      "tiers": {
        "a": {
          "status": "inactive"
        },
        "b": {
          "status": "inactive"
        },
        "c": {
          "status": "inactive"
        }
      }
    },
    "efs": null
  },
  "type": "user_profile",
  "updated_at": "2026-03-15T10:00:00Z"
}
```

### Example (Claude Platform on AWS)

```bash
curl https://aws-external-anthropic.$AWS_REGION.api.aws/v1/user_profiles/$USER_PROFILE_ID \
    -H 'anthropic-version: 2026-10-21' \
    --aws-sigv4 "aws:amz:$AWS_REGION:aws-external-anthropic" \
    --user "$AWS_ACCESS_KEY_ID:$AWS_SECRET_ACCESS_KEY" \
    -H "x-amz-security-token: $AWS_SESSION_TOKEN" \
    -H "anthropic-workspace-id: $ANTHROPIC_AWS_WORKSPACE_ID"
```

### Example (Google Cloud, Anthropic managed)

```bash
curl https://claude.googleapis.com/v1/projects/$ANTHROPIC_GOOGLE_CLOUD_PROJECT/locations/global/claudeOrganization/invoke/v1/user_profiles/$USER_PROFILE_ID \
    -H 'anthropic-version: 2026-10-21' \
    -H "Authorization: Bearer $(gcloud auth application-default print-access-token)"
```

## Update User Profile

**POST** `/v1/user_profiles/{user_profile_id}`

Change the details of a user profile, leaving the fields that you don't send as they are.

See the [User profiles guide](https://platform.claude.com/docs/en/manage-claude/user-profiles?sdk=http#update-a-profile) for how each field is updated.

### Path parameters

- `user_profile_id: string`

  The ID of the user profile to update (`uprof_...`).

### Headers

- `"anthropic-version": optional string`

  The version of the Claude API you want to use.

  Read more about versioning and our version history [here](https://platform.claude.com/docs/en/api/versioning?sdk=http).

- `"anthropic-workspace-id": optional string`

  Optional header to select the Workspace for this request. The value is a Workspace ID (for example, `wrkspc_011CZkZaBF1tNoB5wlCeusgy`).

  Only needed for credentials that can act on more than one Workspace. A credential that belongs to a specific Workspace may omit it; if sent, it must match that Workspace.

### Body parameters

- `access_type: optional UserProfileAccessType or null`

  If present, replaces the stored access type. Omit to leave unchanged.

  - `"application"`

    The user profile represents an individual end-user of a product that the platform builds on the API. New profiles get this value by default.

  - `"passthrough"`

    The user profile represents a company that the platform resells Claude access to.

- `external_user_details: optional UserProfileExternalUserDetailsParams`

  Details about the entity this profile represents, as the platform states them. Each field sent replaces the stored value; omit a field to leave it unchanged. Once set, a value cannot be cleared and `null` is rejected. Not accepted under the legacy `user-profiles-2026-03-24` and `user-profiles-2026-08-18` beta headers.

  - `account_status: optional UserProfileExternalUserAccountStatus or null`

    The status of the entity's account on the platform: `active`, `suspended` or `blocked`.

    - `"active"`

      The platform has neither restricted nor barred the account of the entity that the user profile represents.

    - `"suspended"`

      The platform has restricted the account of the entity that the user profile represents and may restore it.

    - `"blocked"`

      The platform has barred the account of the entity that the user profile represents.

  - `country: optional string or null`

    The country of the entity (not of the platform), as the platform determines it: an ISO 3166-1 alpha-2 code in upper case, for example `US`. Only the form, two uppercase ASCII letters, is checked.

    pattern: ^[A-Z]{2}$

  - `email_hash: optional string or null`

    A hash of the entity's email address, computed by the platform. Anthropic treats it as an opaque string and does not prescribe the hash function. 1 to 255 characters.

    minLength: 1, maxLength: 255

  - `entity_type: optional UserProfileExternalUserEntityType or null`

    What kind of entity the profile represents: `individual`, `business`, `non_profit` or `government`.

    - `"individual"`

    - `"business"`

    - `"non_profit"`

    - `"government"`

  - `name_hash: optional string or null`

    A hash of the entity's name, computed by the platform. Anthropic treats it as an opaque string and does not prescribe the hash function. 1 to 255 characters.

    minLength: 1, maxLength: 255

  - `onboarded_at: optional string`

    When the entity opened its account with the platform, in RFC 3339 format: for an `application` profile, when the end-user signed up; for a `passthrough` profile, when the company became the platform's customer. Must be a complete timestamp no more than 1 minute in the future.

    format: date-time

  - `reference_id: optional string or null`

    The platform's own reference for the entity, for example the key of the end-user's row in the platform's database. Not interpreted by Anthropic and not enforced unique. 1 to 255 characters.

    minLength: 1, maxLength: 255

- `metadata: optional map[string]`

  Key-value pairs to merge into the stored metadata. Keys provided overwrite existing values. To remove a key, set its value to an empty string. Keys not provided are left unchanged. Maximum 16 keys, with keys up to 64 characters and values up to 512 characters.

- `name: optional string or null`

  If present, replaces the stored name. Omit to leave unchanged. Maximum 255 characters.

  minLength: 1, maxLength: 255

### Returns

- `UserProfile object`

  A record of an entity that the platform serves through the API, such as an end-user of the platform's product or a company that the platform resells Claude access to.

  A Messages, Message Batches or token counting request can send a profile's `id` in the `anthropic-user-profile-id` header to attribute the request to that entity.

  - `type: "user_profile"`

    Object type. Always `user_profile`.

  - `id: string`

    Unique identifier for this user profile, prefixed `uprof_`.

  - `access_type: UserProfileAccessType`

    How the platform uses the API for this entity: `application` (default) or `passthrough`. Absent under the legacy `user-profiles-2026-03-24` beta header.

    - `"application"`

      The user profile represents an individual end-user of a product that the platform builds on the API. New profiles get this value by default.

    - `"passthrough"`

      The user profile represents a company that the platform resells Claude access to.

  - `created_at: string`

    When this user profile was created, in RFC 3339 format.

    format: date-time

  - `enforcement_actions: array of UserProfileEnforcementAction`

    The enforcement actions open on this profile; empty when none is open. Absent under the `user-profiles-2026-09-04` and earlier beta headers.

    - `UserProfileEnforcementActionRestriction object`

      Anthropic has limited how it serves the end user until the action is resolved. The end user may still be served in part.

      - `type: "restriction"`

      - `id: string`

        The action's ID (`enac_...`), stable while the action is open.

      - `action: UserProfileEnforcementActionNextStep or null`

        The next step on the action: `verify` or `null`. `verify`: the end user can clear it now by passing an identity check. `null`: there is nothing the end user can do now to clear it, including while Anthropic reviews an identity check the end user submitted.

      - `expires_at: string or null`

        When the action ends on its own, in RFC 3339 format; it stops showing once this time has passed. `null` when it has no end date, and always `null` when `reason` is `account_compromise`.

        format: date-time

      - `opened_at: string`

        When Anthropic opened the action, in RFC 3339 format.

        format: date-time

      - `reason: UserProfileEnforcementActionReason`

        Why Anthropic placed the limit: `unsupported_region`, `fraud_or_abuse`, `high_harm`, `usage_policy_violation`, `account_compromise` or `unspecified`.

        - `"unsupported_region"`

        - `"fraud_or_abuse"`

        - `"high_harm"`

        - `"usage_policy_violation"`

        - `"account_compromise"`

        - `"unspecified"`

    - `UserProfileEnforcementActionBan object`

      Anthropic has stopped serving the end user where the ban applies and does not plan to serve them there again.

      - `type: "ban"`

      - `id: string`

        The action's ID (`enac_...`), stable while the action is open.

      - `action: UserProfileEnforcementActionNextStep or null`

        Always `null`: the end user cannot clear a ban.

      - `expires_at: string or null`

        Always `null`: a ban has no end date.

        format: date-time

      - `opened_at: string`

        When Anthropic opened the action, in RFC 3339 format.

        format: date-time

      - `reason: UserProfileEnforcementActionReason`

        Why Anthropic placed the limit: `unsupported_region`, `fraud_or_abuse`, `high_harm`, `usage_policy_violation`, `account_compromise` or `unspecified`.

  - `enforcement_status: UserProfileEnforcementStatus`

    Anthropic's enforcement status of this profile, from its open enforcement actions and any identity check under review, by the first rule that applies: `banned` while any open action is a `ban`; `pending` while a restriction that an identity check can clear is open, the end user has submitted that check, Anthropic's review of it has not ended, and no open action's `reason` is `account_compromise`; `restricted` while any action is open; `unrestricted` while none is. Absent under the `user-profiles-2026-09-04` and earlier beta headers.

    - `"unrestricted"`

    - `"pending"`

    - `"restricted"`

    - `"banned"`

  - `external_user_details: UserProfileExternalUserDetails`

    Details about the entity this profile represents, as the platform states them; not verified by Anthropic. Every field is present, `null` until the platform supplies a value. Absent under the legacy `user-profiles-2026-03-24` and `user-profiles-2026-08-18` beta headers, which serve `reference_id` as the top-level `external_id` and, under `user-profiles-2026-08-18`, `onboarded_at` as `external_user_onboarded_at`.

    - `account_status: UserProfileExternalUserAccountStatus or null`

      The status of the entity's account on the platform: `active`, `suspended` or `blocked`. `null` until the platform supplies one.

      - `"active"`

        The platform has neither restricted nor barred the account of the entity that the user profile represents.

      - `"suspended"`

        The platform has restricted the account of the entity that the user profile represents and may restore it.

      - `"blocked"`

        The platform has barred the account of the entity that the user profile represents.

    - `country: string or null`

      The country the platform associates with the entity, as an ISO 3166-1 alpha-2 code. `null` until the platform supplies one.

    - `email_hash: string or null`

      The platform-computed hash of the entity's email address. `null` until the platform supplies one.

    - `entity_type: UserProfileExternalUserEntityType or null`

      What kind of entity the profile represents: `individual`, `business`, `non_profit` or `government`. `null` until the platform supplies one.

      - `"individual"`

      - `"business"`

      - `"non_profit"`

      - `"government"`

    - `name_hash: string or null`

      The platform-computed hash of the entity's name. `null` until the platform supplies one.

    - `onboarded_at: string or null`

      When the entity opened its account with the platform, as stated by the platform, in RFC 3339 format (UTC). `null` until the platform supplies one.

      format: date-time

    - `reference_id: string or null`

      The platform's own reference for the entity. `null` until the platform supplies one.

  - `metadata: map[string]`

    Arbitrary key-value metadata. Maximum 16 pairs, keys up to 64 chars, values up to 512 chars.

  - `name: string or null`

    Real-world name of the entity this profile represents (company or individual). For a company the platform resells Claude access to (`access_type` `passthrough`) this is that company's name. `null` until the platform supplies one.

  - `programs: UserProfilePrograms`

    The profile's standing in each Anthropic program, such as the Cyber Verification Program. Present when the request sends no user-profiles beta header; absent under the `user-profiles-2026-09-04` and earlier beta headers, which serve `trust_grants` instead.

    - `cyber: UserProfileCyberProgram or null`

      The profile's standing in the Cyber Verification Program. `null` when the profile has no status in it. Only retrieving the profile gives the full answer: a list or update response can show `null`, or a status other than `active`, for a profile that reads `active` when retrieved.

      - `requirements: UserProfileCyberRequirements or null`

        What a request that names the profile must allow to get the relaxed safeguards of every `active` tier. `null` when no tier is `active`, and wherever `tiers` is `{}`.

        - `data_retention: boolean`

          Whether Anthropic must be able to retain the request's inference data.

        - `human_review: boolean`

          Whether Anthropic personnel must be allowed to review the data retained from the request.

      - `status: UserProfileProgramStatus`

        `active` when at least one tier is `active`, or when the profile has the program's access to earlier models. That access is not a tier: a profile that has it alone reads `active` with every tier `inactive`, or with `tiers` `{}` on a response that does not report tiers. When nothing is `active`, `pending` means that an application or enrollment is under review, or that what Anthropic approved does not yet apply to this profile, and `rejected` means that the application or enrollment was declined.

        - `"active"`

          The profile is in the program.

        - `"pending"`

          The profile is not in the program yet, and something is still awaited.

        - `"rejected"`

          The profile is not in the program and nothing is awaited: Anthropic has declined, or has withdrawn an earlier approval.

      - `tiers: map[UserProfileCyberTier]`

        The program's tiers, keyed by tier: `a` (Specialized Access), `b` (Red Team Access) and `c` (Defense Access). A response reports either every tier or none. When it reports them, as retrieving the profile normally does, every tier has a key, whether or not it applies to the profile. When it does not, as in the list of user profiles, `tiers` is `{}`, which does not mean that the tiers are inactive. No tier implies another, so read the tier you need. Anthropic may add tiers; ignore a key you do not recognize.

        - `status: "active" or "inactive"`

          `active` when the tier applies to the profile, otherwise `inactive`. The response does not say why a tier is `inactive`: it can be in review, declined, withdrawn, never applied for, or approved but not applied to this profile.

          - `"active"`

          - `"inactive"`

    - `efs: UserProfileEfsProgram or null`

      The profile's standing in Enterprise Frontier Safeguards. `null` unless the platform's attestation for the program is in place on this profile, or the entity it represents has applied to the program. A list of user profiles does not report this program: there it reads `null` for every profile, so retrieve the profile to read it.

      - `features: map[UserProfileEfsFeature]`

        The program's features, keyed by feature: `data_retention_exemption` (use of models that normally require data retention, without the data being retained), `cmek` (customer-managed encryption keys) and `storage` (customer-owned storage). Every feature that the caller's organization may read has a key, whether or not it is approved; a missing key does not mean that the feature is inactive. Anthropic may add features; ignore a key you do not recognize.

        - `status: "active" or "inactive"`

          `active` when Anthropic has approved the entity the profile represents to use the feature, otherwise `inactive`. `active` does not mean that the feature is set up or switched on, which is a separate step.

          - `"active"`

          - `"inactive"`

      - `status: UserProfileProgramStatus`

        Anthropic's decision on the entity the profile represents: `pending` while it is awaited, `active` once Anthropic has approved the entity for the program, or `rejected` once Anthropic has declined or has removed the entity from the program. `active` does not mean that any one feature is approved: read the feature you need in `features`.

  - `updated_at: string`

    When this user profile was last modified, in RFC 3339 format. It normally also updates shortly after Anthropic gives the profile an approval or withdraws one. Other changes to the statuses that Anthropic reports do not always update it, so read the status itself rather than watching this timestamp.

    format: date-time

### Example

```bash
curl https://api.anthropic.com/v1/user_profiles/$USER_PROFILE_ID \
    -H 'Content-Type: application/json' \
    -H 'anthropic-version: 2026-10-21' \
    -H "Authorization: Bearer $ANTHROPIC_API_KEY" \
    -d '{
          "external_user_details": {
            "account_status": "suspended"
          }
        }'
```

#### Response (200)

```json
{
  "id": "uprof_011CZkZCu8hGbp5mYRQgUmz9",
  "access_type": "application",
  "created_at": "2026-03-15T10:00:00Z",
  "enforcement_actions": [],
  "enforcement_status": "unrestricted",
  "external_user_details": {
    "account_status": "active",
    "country": "US",
    "email_hash": null,
    "entity_type": "business",
    "name_hash": null,
    "onboarded_at": "2024-11-02T08:15:00Z",
    "reference_id": "user_12345"
  },
  "metadata": {},
  "name": "Example User",
  "programs": {
    "cyber": {
      "requirements": null,
      "status": "active",
      "tiers": {
        "a": {
          "status": "inactive"
        },
        "b": {
          "status": "inactive"
        },
        "c": {
          "status": "inactive"
        }
      }
    },
    "efs": null
  },
  "type": "user_profile",
  "updated_at": "2026-03-15T10:00:00Z"
}
```

### Example (Claude Platform on AWS)

```bash
curl https://aws-external-anthropic.$AWS_REGION.api.aws/v1/user_profiles/$USER_PROFILE_ID \
    -H 'Content-Type: application/json' \
    -H 'anthropic-version: 2026-10-21' \
    --aws-sigv4 "aws:amz:$AWS_REGION:aws-external-anthropic" \
    --user "$AWS_ACCESS_KEY_ID:$AWS_SECRET_ACCESS_KEY" \
    -H "x-amz-security-token: $AWS_SESSION_TOKEN" \
    -H "anthropic-workspace-id: $ANTHROPIC_AWS_WORKSPACE_ID" \
    -d '{
          "external_user_details": {
            "account_status": "suspended"
          }
        }'
```

### Example (Google Cloud, Anthropic managed)

```bash
curl https://claude.googleapis.com/v1/projects/$ANTHROPIC_GOOGLE_CLOUD_PROJECT/locations/global/claudeOrganization/invoke/v1/user_profiles/$USER_PROFILE_ID \
    -H 'Content-Type: application/json' \
    -H 'anthropic-version: 2026-10-21' \
    -H "Authorization: Bearer $(gcloud auth application-default print-access-token)" \
    -d '{
          "external_user_details": {
            "account_status": "suspended"
          }
        }'
```

## Delete User Profile

**DELETE** `/v1/user_profiles/{user_profile_id}`

Delete a user profile, for example when the end customer closes their account.

Stop sending the profile's ID first. See the [User profiles guide](https://platform.claude.com/docs/en/manage-claude/user-profiles?sdk=http#delete-a-profile) for what happens after a delete.

### Path parameters

- `user_profile_id: string`

  The ID of the user profile to delete (`uprof_...`).

### Headers

- `"anthropic-version": optional string`

  The version of the Claude API you want to use.

  Read more about versioning and our version history [here](https://platform.claude.com/docs/en/api/versioning?sdk=http).

- `"anthropic-workspace-id": optional string`

  Optional header to select the Workspace for this request. The value is a Workspace ID (for example, `wrkspc_011CZkZaBF1tNoB5wlCeusgy`).

  Only needed for credentials that can act on more than one Workspace. A credential that belongs to a specific Workspace may omit it; if sent, it must match that Workspace.

### Returns

- `DeletedUserProfile object`

  - `type: "user_profile_deleted"`

    Object type. Always `user_profile_deleted`.

  - `user_profile_id: string`

    Identifier of the deleted user profile, prefixed `uprof_`.

  - `id: string`

    **Deprecated**: Use `user_profile_id` instead; `id` always has the same value.

    Identifier of the deleted user profile, prefixed `uprof_`.

### Example

```bash
curl https://api.anthropic.com/v1/user_profiles/$USER_PROFILE_ID \
    -X DELETE \
    -H 'anthropic-version: 2026-10-21' \
    -H "Authorization: Bearer $ANTHROPIC_API_KEY"
```

#### Response (200)

```json
{
  "id": "uprof_011CZkZCu8hGbp5mYRQgUmz9",
  "type": "user_profile_deleted",
  "user_profile_id": "uprof_011CZkZCu8hGbp5mYRQgUmz9"
}
```

### Example (Claude Platform on AWS)

```bash
curl https://aws-external-anthropic.$AWS_REGION.api.aws/v1/user_profiles/$USER_PROFILE_ID \
    -X DELETE \
    -H 'anthropic-version: 2026-10-21' \
    --aws-sigv4 "aws:amz:$AWS_REGION:aws-external-anthropic" \
    --user "$AWS_ACCESS_KEY_ID:$AWS_SECRET_ACCESS_KEY" \
    -H "x-amz-security-token: $AWS_SESSION_TOKEN" \
    -H "anthropic-workspace-id: $ANTHROPIC_AWS_WORKSPACE_ID"
```

### Example (Google Cloud, Anthropic managed)

```bash
curl https://claude.googleapis.com/v1/projects/$ANTHROPIC_GOOGLE_CLOUD_PROJECT/locations/global/claudeOrganization/invoke/v1/user_profiles/$USER_PROFILE_ID \
    -X DELETE \
    -H 'anthropic-version: 2026-10-21' \
    -H "Authorization: Bearer $(gcloud auth application-default print-access-token)"
```

## Domain types

### Deleted User Profile

- `DeletedUserProfile object`

  - `type: "user_profile_deleted"`

    Object type. Always `user_profile_deleted`.

  - `user_profile_id: string`

    Identifier of the deleted user profile, prefixed `uprof_`.

  - `id: string`

    **Deprecated**: Use `user_profile_id` instead; `id` always has the same value.

    Identifier of the deleted user profile, prefixed `uprof_`.

### User Profile

- `UserProfile object`

  A record of an entity that the platform serves through the API, such as an end-user of the platform's product or a company that the platform resells Claude access to.

  A Messages, Message Batches or token counting request can send a profile's `id` in the `anthropic-user-profile-id` header to attribute the request to that entity.

  - `type: "user_profile"`

    Object type. Always `user_profile`.

  - `id: string`

    Unique identifier for this user profile, prefixed `uprof_`.

  - `access_type: UserProfileAccessType`

    How the platform uses the API for this entity: `application` (default) or `passthrough`. Absent under the legacy `user-profiles-2026-03-24` beta header.

    - `"application"`

      The user profile represents an individual end-user of a product that the platform builds on the API. New profiles get this value by default.

    - `"passthrough"`

      The user profile represents a company that the platform resells Claude access to.

  - `created_at: string`

    When this user profile was created, in RFC 3339 format.

    format: date-time

  - `enforcement_actions: array of UserProfileEnforcementAction`

    The enforcement actions open on this profile; empty when none is open. Absent under the `user-profiles-2026-09-04` and earlier beta headers.

    - `UserProfileEnforcementActionRestriction object`

      Anthropic has limited how it serves the end user until the action is resolved. The end user may still be served in part.

      - `type: "restriction"`

      - `id: string`

        The action's ID (`enac_...`), stable while the action is open.

      - `action: UserProfileEnforcementActionNextStep or null`

        The next step on the action: `verify` or `null`. `verify`: the end user can clear it now by passing an identity check. `null`: there is nothing the end user can do now to clear it, including while Anthropic reviews an identity check the end user submitted.

      - `expires_at: string or null`

        When the action ends on its own, in RFC 3339 format; it stops showing once this time has passed. `null` when it has no end date, and always `null` when `reason` is `account_compromise`.

        format: date-time

      - `opened_at: string`

        When Anthropic opened the action, in RFC 3339 format.

        format: date-time

      - `reason: UserProfileEnforcementActionReason`

        Why Anthropic placed the limit: `unsupported_region`, `fraud_or_abuse`, `high_harm`, `usage_policy_violation`, `account_compromise` or `unspecified`.

        - `"unsupported_region"`

        - `"fraud_or_abuse"`

        - `"high_harm"`

        - `"usage_policy_violation"`

        - `"account_compromise"`

        - `"unspecified"`

    - `UserProfileEnforcementActionBan object`

      Anthropic has stopped serving the end user where the ban applies and does not plan to serve them there again.

      - `type: "ban"`

      - `id: string`

        The action's ID (`enac_...`), stable while the action is open.

      - `action: UserProfileEnforcementActionNextStep or null`

        Always `null`: the end user cannot clear a ban.

      - `expires_at: string or null`

        Always `null`: a ban has no end date.

        format: date-time

      - `opened_at: string`

        When Anthropic opened the action, in RFC 3339 format.

        format: date-time

      - `reason: UserProfileEnforcementActionReason`

        Why Anthropic placed the limit: `unsupported_region`, `fraud_or_abuse`, `high_harm`, `usage_policy_violation`, `account_compromise` or `unspecified`.

  - `enforcement_status: UserProfileEnforcementStatus`

    Anthropic's enforcement status of this profile, from its open enforcement actions and any identity check under review, by the first rule that applies: `banned` while any open action is a `ban`; `pending` while a restriction that an identity check can clear is open, the end user has submitted that check, Anthropic's review of it has not ended, and no open action's `reason` is `account_compromise`; `restricted` while any action is open; `unrestricted` while none is. Absent under the `user-profiles-2026-09-04` and earlier beta headers.

    - `"unrestricted"`

    - `"pending"`

    - `"restricted"`

    - `"banned"`

  - `external_user_details: UserProfileExternalUserDetails`

    Details about the entity this profile represents, as the platform states them; not verified by Anthropic. Every field is present, `null` until the platform supplies a value. Absent under the legacy `user-profiles-2026-03-24` and `user-profiles-2026-08-18` beta headers, which serve `reference_id` as the top-level `external_id` and, under `user-profiles-2026-08-18`, `onboarded_at` as `external_user_onboarded_at`.

    - `account_status: UserProfileExternalUserAccountStatus or null`

      The status of the entity's account on the platform: `active`, `suspended` or `blocked`. `null` until the platform supplies one.

      - `"active"`

        The platform has neither restricted nor barred the account of the entity that the user profile represents.

      - `"suspended"`

        The platform has restricted the account of the entity that the user profile represents and may restore it.

      - `"blocked"`

        The platform has barred the account of the entity that the user profile represents.

    - `country: string or null`

      The country the platform associates with the entity, as an ISO 3166-1 alpha-2 code. `null` until the platform supplies one.

    - `email_hash: string or null`

      The platform-computed hash of the entity's email address. `null` until the platform supplies one.

    - `entity_type: UserProfileExternalUserEntityType or null`

      What kind of entity the profile represents: `individual`, `business`, `non_profit` or `government`. `null` until the platform supplies one.

      - `"individual"`

      - `"business"`

      - `"non_profit"`

      - `"government"`

    - `name_hash: string or null`

      The platform-computed hash of the entity's name. `null` until the platform supplies one.

    - `onboarded_at: string or null`

      When the entity opened its account with the platform, as stated by the platform, in RFC 3339 format (UTC). `null` until the platform supplies one.

      format: date-time

    - `reference_id: string or null`

      The platform's own reference for the entity. `null` until the platform supplies one.

  - `metadata: map[string]`

    Arbitrary key-value metadata. Maximum 16 pairs, keys up to 64 chars, values up to 512 chars.

  - `name: string or null`

    Real-world name of the entity this profile represents (company or individual). For a company the platform resells Claude access to (`access_type` `passthrough`) this is that company's name. `null` until the platform supplies one.

  - `programs: UserProfilePrograms`

    The profile's standing in each Anthropic program, such as the Cyber Verification Program. Present when the request sends no user-profiles beta header; absent under the `user-profiles-2026-09-04` and earlier beta headers, which serve `trust_grants` instead.

    - `cyber: UserProfileCyberProgram or null`

      The profile's standing in the Cyber Verification Program. `null` when the profile has no status in it. Only retrieving the profile gives the full answer: a list or update response can show `null`, or a status other than `active`, for a profile that reads `active` when retrieved.

      - `requirements: UserProfileCyberRequirements or null`

        What a request that names the profile must allow to get the relaxed safeguards of every `active` tier. `null` when no tier is `active`, and wherever `tiers` is `{}`.

        - `data_retention: boolean`

          Whether Anthropic must be able to retain the request's inference data.

        - `human_review: boolean`

          Whether Anthropic personnel must be allowed to review the data retained from the request.

      - `status: UserProfileProgramStatus`

        `active` when at least one tier is `active`, or when the profile has the program's access to earlier models. That access is not a tier: a profile that has it alone reads `active` with every tier `inactive`, or with `tiers` `{}` on a response that does not report tiers. When nothing is `active`, `pending` means that an application or enrollment is under review, or that what Anthropic approved does not yet apply to this profile, and `rejected` means that the application or enrollment was declined.

        - `"active"`

          The profile is in the program.

        - `"pending"`

          The profile is not in the program yet, and something is still awaited.

        - `"rejected"`

          The profile is not in the program and nothing is awaited: Anthropic has declined, or has withdrawn an earlier approval.

      - `tiers: map[UserProfileCyberTier]`

        The program's tiers, keyed by tier: `a` (Specialized Access), `b` (Red Team Access) and `c` (Defense Access). A response reports either every tier or none. When it reports them, as retrieving the profile normally does, every tier has a key, whether or not it applies to the profile. When it does not, as in the list of user profiles, `tiers` is `{}`, which does not mean that the tiers are inactive. No tier implies another, so read the tier you need. Anthropic may add tiers; ignore a key you do not recognize.

        - `status: "active" or "inactive"`

          `active` when the tier applies to the profile, otherwise `inactive`. The response does not say why a tier is `inactive`: it can be in review, declined, withdrawn, never applied for, or approved but not applied to this profile.

          - `"active"`

          - `"inactive"`

    - `efs: UserProfileEfsProgram or null`

      The profile's standing in Enterprise Frontier Safeguards. `null` unless the platform's attestation for the program is in place on this profile, or the entity it represents has applied to the program. A list of user profiles does not report this program: there it reads `null` for every profile, so retrieve the profile to read it.

      - `features: map[UserProfileEfsFeature]`

        The program's features, keyed by feature: `data_retention_exemption` (use of models that normally require data retention, without the data being retained), `cmek` (customer-managed encryption keys) and `storage` (customer-owned storage). Every feature that the caller's organization may read has a key, whether or not it is approved; a missing key does not mean that the feature is inactive. Anthropic may add features; ignore a key you do not recognize.

        - `status: "active" or "inactive"`

          `active` when Anthropic has approved the entity the profile represents to use the feature, otherwise `inactive`. `active` does not mean that the feature is set up or switched on, which is a separate step.

          - `"active"`

          - `"inactive"`

      - `status: UserProfileProgramStatus`

        Anthropic's decision on the entity the profile represents: `pending` while it is awaited, `active` once Anthropic has approved the entity for the program, or `rejected` once Anthropic has declined or has removed the entity from the program. `active` does not mean that any one feature is approved: read the feature you need in `features`.

  - `updated_at: string`

    When this user profile was last modified, in RFC 3339 format. It normally also updates shortly after Anthropic gives the profile an approval or withdraws one. Other changes to the statuses that Anthropic reports do not always update it, so read the status itself rather than watching this timestamp.

    format: date-time

### User Profile Access Type

- `UserProfileAccessType = "application" or "passthrough"`

  How the platform uses the API on behalf of the entity this profile represents. `application`: the platform sells a product that uses the API behind the scenes, and the profile represents an individual end-user of that product. `passthrough`: the platform resells raw inference, and the profile identifies the resold-to company.

  - `"application"`

    The user profile represents an individual end-user of a product that the platform builds on the API. New profiles get this value by default.

  - `"passthrough"`

    The user profile represents a company that the platform resells Claude access to.

### User Profile Billing Not Authorized Error Details

- `UserProfileBillingNotAuthorizedErrorDetails object`

  - `error_code: "user_profile_billing_not_authorized"`

### User Profile Cyber Program

- `UserProfileCyberProgram object`

  A user profile's standing in the Cyber Verification Program, which relaxes cyber safeguards for requests that name the profile.

  - `requirements: UserProfileCyberRequirements or null`

    What a request that names the profile must allow to get the relaxed safeguards of every `active` tier. `null` when no tier is `active`, and wherever `tiers` is `{}`.

    - `data_retention: boolean`

      Whether Anthropic must be able to retain the request's inference data.

    - `human_review: boolean`

      Whether Anthropic personnel must be allowed to review the data retained from the request.

  - `status: UserProfileProgramStatus`

    `active` when at least one tier is `active`, or when the profile has the program's access to earlier models. That access is not a tier: a profile that has it alone reads `active` with every tier `inactive`, or with `tiers` `{}` on a response that does not report tiers. When nothing is `active`, `pending` means that an application or enrollment is under review, or that what Anthropic approved does not yet apply to this profile, and `rejected` means that the application or enrollment was declined.

    - `"active"`

      The profile is in the program.

    - `"pending"`

      The profile is not in the program yet, and something is still awaited.

    - `"rejected"`

      The profile is not in the program and nothing is awaited: Anthropic has declined, or has withdrawn an earlier approval.

  - `tiers: map[UserProfileCyberTier]`

    The program's tiers, keyed by tier: `a` (Specialized Access), `b` (Red Team Access) and `c` (Defense Access). A response reports either every tier or none. When it reports them, as retrieving the profile normally does, every tier has a key, whether or not it applies to the profile. When it does not, as in the list of user profiles, `tiers` is `{}`, which does not mean that the tiers are inactive. No tier implies another, so read the tier you need. Anthropic may add tiers; ignore a key you do not recognize.

    - `status: "active" or "inactive"`

      `active` when the tier applies to the profile, otherwise `inactive`. The response does not say why a tier is `inactive`: it can be in review, declined, withdrawn, never applied for, or approved but not applied to this profile.

      - `"active"`

      - `"inactive"`

### User Profile Cyber Requirements

- `UserProfileCyberRequirements object`

  What a request that names the profile must allow to get the relaxed safeguards of the profile's `active` tiers. A field reads `true` when at least one of those tiers has the requirement and Anthropic has not waived it on that tier for the profile. A request that does not meet a requirement is still served, without the relaxed safeguards of the tiers that have it. The values differ between profiles and can change, so read them rather than assuming them.

  - `data_retention: boolean`

    Whether Anthropic must be able to retain the request's inference data.

  - `human_review: boolean`

    Whether Anthropic personnel must be allowed to review the data retained from the request.

### User Profile Cyber Tier

- `UserProfileCyberTier object`

  One tier of the Cyber Verification Program.

  - `status: "active" or "inactive"`

    `active` when the tier applies to the profile, otherwise `inactive`. The response does not say why a tier is `inactive`: it can be in review, declined, withdrawn, never applied for, or approved but not applied to this profile.

    - `"active"`

    - `"inactive"`

### User Profile Efs Feature

- `UserProfileEfsFeature object`

  One feature of Enterprise Frontier Safeguards.

  - `status: "active" or "inactive"`

    `active` when Anthropic has approved the entity the profile represents to use the feature, otherwise `inactive`. `active` does not mean that the feature is set up or switched on, which is a separate step.

    - `"active"`

    - `"inactive"`

### User Profile Efs Program

- `UserProfileEfsProgram object`

  A user profile's standing in Enterprise Frontier Safeguards, a program under which Anthropic approves the entity the profile represents and may approve any of the program's features.

  - `features: map[UserProfileEfsFeature]`

    The program's features, keyed by feature: `data_retention_exemption` (use of models that normally require data retention, without the data being retained), `cmek` (customer-managed encryption keys) and `storage` (customer-owned storage). Every feature that the caller's organization may read has a key, whether or not it is approved; a missing key does not mean that the feature is inactive. Anthropic may add features; ignore a key you do not recognize.

    - `status: "active" or "inactive"`

      `active` when Anthropic has approved the entity the profile represents to use the feature, otherwise `inactive`. `active` does not mean that the feature is set up or switched on, which is a separate step.

      - `"active"`

      - `"inactive"`

  - `status: UserProfileProgramStatus`

    Anthropic's decision on the entity the profile represents: `pending` while it is awaited, `active` once Anthropic has approved the entity for the program, or `rejected` once Anthropic has declined or has removed the entity from the program. `active` does not mean that any one feature is approved: read the feature you need in `features`.

    - `"active"`

      The profile is in the program.

    - `"pending"`

      The profile is not in the program yet, and something is still awaited.

    - `"rejected"`

      The profile is not in the program and nothing is awaited: Anthropic has declined, or has withdrawn an earlier approval.

### User Profile Enforcement Action

- `UserProfileEnforcementAction = UserProfileEnforcementActionRestriction or UserProfileEnforcementActionBan`

  A limit Anthropic has placed on the entity this profile represents and not yet resolved, discriminated by `type`: `restriction` or `ban`. More types may be added; read a `type` you do not recognize as `restriction`.

  - `UserProfileEnforcementActionRestriction object`

    Anthropic has limited how it serves the end user until the action is resolved. The end user may still be served in part.

    - `type: "restriction"`

    - `id: string`

      The action's ID (`enac_...`), stable while the action is open.

    - `action: UserProfileEnforcementActionNextStep or null`

      The next step on the action: `verify` or `null`. `verify`: the end user can clear it now by passing an identity check. `null`: there is nothing the end user can do now to clear it, including while Anthropic reviews an identity check the end user submitted.

    - `expires_at: string or null`

      When the action ends on its own, in RFC 3339 format; it stops showing once this time has passed. `null` when it has no end date, and always `null` when `reason` is `account_compromise`.

      format: date-time

    - `opened_at: string`

      When Anthropic opened the action, in RFC 3339 format.

      format: date-time

    - `reason: UserProfileEnforcementActionReason`

      Why Anthropic placed the limit: `unsupported_region`, `fraud_or_abuse`, `high_harm`, `usage_policy_violation`, `account_compromise` or `unspecified`.

      - `"unsupported_region"`

      - `"fraud_or_abuse"`

      - `"high_harm"`

      - `"usage_policy_violation"`

      - `"account_compromise"`

      - `"unspecified"`

  - `UserProfileEnforcementActionBan object`

    Anthropic has stopped serving the end user where the ban applies and does not plan to serve them there again.

    - `type: "ban"`

    - `id: string`

      The action's ID (`enac_...`), stable while the action is open.

    - `action: UserProfileEnforcementActionNextStep or null`

      Always `null`: the end user cannot clear a ban.

    - `expires_at: string or null`

      Always `null`: a ban has no end date.

      format: date-time

    - `opened_at: string`

      When Anthropic opened the action, in RFC 3339 format.

      format: date-time

    - `reason: UserProfileEnforcementActionReason`

      Why Anthropic placed the limit: `unsupported_region`, `fraud_or_abuse`, `high_harm`, `usage_policy_violation`, `account_compromise` or `unspecified`.

### User Profile Enforcement Action Ban

- `UserProfileEnforcementActionBan object`

  Anthropic has stopped serving the end user where the ban applies and does not plan to serve them there again.

  - `type: "ban"`

  - `id: string`

    The action's ID (`enac_...`), stable while the action is open.

  - `action: UserProfileEnforcementActionNextStep or null`

    Always `null`: the end user cannot clear a ban.

  - `expires_at: string or null`

    Always `null`: a ban has no end date.

    format: date-time

  - `opened_at: string`

    When Anthropic opened the action, in RFC 3339 format.

    format: date-time

  - `reason: UserProfileEnforcementActionReason`

    Why Anthropic placed the limit: `unsupported_region`, `fraud_or_abuse`, `high_harm`, `usage_policy_violation`, `account_compromise` or `unspecified`.

    - `"unsupported_region"`

    - `"fraud_or_abuse"`

    - `"high_harm"`

    - `"usage_policy_violation"`

    - `"account_compromise"`

    - `"unspecified"`

### User Profile Enforcement Action Next Step

- `UserProfileEnforcementActionNextStep = "verify"`

  The next step on this enforcement action: `verify` means the end user can clear the action by passing an identity check. More values may be added; read a value you do not recognize as `null`.

### User Profile Enforcement Action Reason

- `UserProfileEnforcementActionReason = "unsupported_region" or "fraud_or_abuse" or "high_harm" or 3 more`

  Why Anthropic placed this enforcement action: `unsupported_region`, `fraud_or_abuse`, `high_harm`, `usage_policy_violation`, `account_compromise` or `unspecified`. More values may be added; read a value you do not recognize as `unspecified`.

  - `"unsupported_region"`

  - `"fraud_or_abuse"`

  - `"high_harm"`

  - `"usage_policy_violation"`

  - `"account_compromise"`

  - `"unspecified"`

### User Profile Enforcement Action Restriction

- `UserProfileEnforcementActionRestriction object`

  Anthropic has limited how it serves the end user until the action is resolved. The end user may still be served in part.

  - `type: "restriction"`

  - `id: string`

    The action's ID (`enac_...`), stable while the action is open.

  - `action: UserProfileEnforcementActionNextStep or null`

    The next step on the action: `verify` or `null`. `verify`: the end user can clear it now by passing an identity check. `null`: there is nothing the end user can do now to clear it, including while Anthropic reviews an identity check the end user submitted.

  - `expires_at: string or null`

    When the action ends on its own, in RFC 3339 format; it stops showing once this time has passed. `null` when it has no end date, and always `null` when `reason` is `account_compromise`.

    format: date-time

  - `opened_at: string`

    When Anthropic opened the action, in RFC 3339 format.

    format: date-time

  - `reason: UserProfileEnforcementActionReason`

    Why Anthropic placed the limit: `unsupported_region`, `fraud_or_abuse`, `high_harm`, `usage_policy_violation`, `account_compromise` or `unspecified`.

    - `"unsupported_region"`

    - `"fraud_or_abuse"`

    - `"high_harm"`

    - `"usage_policy_violation"`

    - `"account_compromise"`

    - `"unspecified"`

### User Profile Enforcement Status

- `UserProfileEnforcementStatus = "unrestricted" or "pending" or "restricted" or "banned"`

  Anthropic's enforcement status of this profile: `unrestricted`, `pending`, `restricted` or `banned`. More values may be added; read a value you do not recognize as `restricted`.

  - `"unrestricted"`

  - `"pending"`

  - `"restricted"`

  - `"banned"`

### User Profile External User Account Status

- `UserProfileExternalUserAccountStatus = "active" or "suspended" or "blocked"`

  The status of the entity's account on the platform, as the platform states it: `active`; `suspended`, when the platform has restricted the account and may restore it; or `blocked`, when the platform has barred it. It records the platform's decision only. The statuses that Anthropic itself reports for the profile, such as its status in a program, are Anthropic's decisions and do not change with it.

  - `"active"`

    The platform has neither restricted nor barred the account of the entity that the user profile represents.

  - `"suspended"`

    The platform has restricted the account of the entity that the user profile represents and may restore it.

  - `"blocked"`

    The platform has barred the account of the entity that the user profile represents.

### User Profile External User Details

- `UserProfileExternalUserDetails object`

  Details about the entity this profile represents, as the platform states them. Anthropic does not verify them. Every field is present, `null` until the platform supplies a value.

  - `account_status: UserProfileExternalUserAccountStatus or null`

    The status of the entity's account on the platform: `active`, `suspended` or `blocked`. `null` until the platform supplies one.

    - `"active"`

      The platform has neither restricted nor barred the account of the entity that the user profile represents.

    - `"suspended"`

      The platform has restricted the account of the entity that the user profile represents and may restore it.

    - `"blocked"`

      The platform has barred the account of the entity that the user profile represents.

  - `country: string or null`

    The country the platform associates with the entity, as an ISO 3166-1 alpha-2 code. `null` until the platform supplies one.

  - `email_hash: string or null`

    The platform-computed hash of the entity's email address. `null` until the platform supplies one.

  - `entity_type: UserProfileExternalUserEntityType or null`

    What kind of entity the profile represents: `individual`, `business`, `non_profit` or `government`. `null` until the platform supplies one.

    - `"individual"`

    - `"business"`

    - `"non_profit"`

    - `"government"`

  - `name_hash: string or null`

    The platform-computed hash of the entity's name. `null` until the platform supplies one.

  - `onboarded_at: string or null`

    When the entity opened its account with the platform, as stated by the platform, in RFC 3339 format (UTC). `null` until the platform supplies one.

    format: date-time

  - `reference_id: string or null`

    The platform's own reference for the entity. `null` until the platform supplies one.

### User Profile External User Details Params

- `UserProfileExternalUserDetailsParams object`

  - `account_status: optional UserProfileExternalUserAccountStatus or null`

    The status of the entity's account on the platform: `active`, `suspended` or `blocked`.

    - `"active"`

      The platform has neither restricted nor barred the account of the entity that the user profile represents.

    - `"suspended"`

      The platform has restricted the account of the entity that the user profile represents and may restore it.

    - `"blocked"`

      The platform has barred the account of the entity that the user profile represents.

  - `country: optional string or null`

    The country of the entity (not of the platform), as the platform determines it: an ISO 3166-1 alpha-2 code in upper case, for example `US`. Only the form, two uppercase ASCII letters, is checked.

    pattern: ^[A-Z]{2}$

  - `email_hash: optional string or null`

    A hash of the entity's email address, computed by the platform. Anthropic treats it as an opaque string and does not prescribe the hash function. 1 to 255 characters.

    minLength: 1, maxLength: 255

  - `entity_type: optional UserProfileExternalUserEntityType or null`

    What kind of entity the profile represents: `individual`, `business`, `non_profit` or `government`.

    - `"individual"`

    - `"business"`

    - `"non_profit"`

    - `"government"`

  - `name_hash: optional string or null`

    A hash of the entity's name, computed by the platform. Anthropic treats it as an opaque string and does not prescribe the hash function. 1 to 255 characters.

    minLength: 1, maxLength: 255

  - `onboarded_at: optional string`

    When the entity opened its account with the platform, in RFC 3339 format: for an `application` profile, when the end-user signed up; for a `passthrough` profile, when the company became the platform's customer. Must be a complete timestamp no more than 1 minute in the future.

    format: date-time

  - `reference_id: optional string or null`

    The platform's own reference for the entity, for example the key of the end-user's row in the platform's database. Not interpreted by Anthropic and not enforced unique. 1 to 255 characters.

    minLength: 1, maxLength: 255

### User Profile External User Entity Type

- `UserProfileExternalUserEntityType = "individual" or "business" or "non_profit" or "government"`

  What kind of entity the profile represents, as the platform states it: `individual`, `business`, `non_profit` or `government`.

  - `"individual"`

  - `"business"`

  - `"non_profit"`

  - `"government"`

### User Profile List Order

- `UserProfileListOrder = "asc" or "desc"`

  The direction that a list of user profiles is sorted in.

  - `"asc"`

    Oldest first when `order_by` is `created_at`, or names in ascending order when `order_by` is `name`.

  - `"desc"`

    Newest first when `order_by` is `created_at`, or names in descending order when `order_by` is `name`. This is the default.

### User Profile List Order By

- `UserProfileListOrderBy = "created_at" or "name"`

  Sort field for listing user profiles: `created_at` (default) or `name` (case-insensitive; profiles without a name sort last).

  - `"created_at"`

    Sort by when each user profile was created. This is the default.

  - `"name"`

    Sort by `name`, ignoring the case of ASCII letters. Profiles without a name come last in either direction.

### User Profile Not Billable Error Details

- `UserProfileNotBillableErrorDetails object`

  - `error_code: "user_profile_not_billable"`

### User Profile Not Found Error Details

- `UserProfileNotFoundErrorDetails object`

  - `error_code: "user_profile_not_found"`

### User Profile Program Status

- `UserProfileProgramStatus = "active" or "pending" or "rejected"`

  A user profile's status in a program. Each program's `status` field says what the values mean there.

  - `"active"`

    The profile is in the program.

  - `"pending"`

    The profile is not in the program yet, and something is still awaited.

  - `"rejected"`

    The profile is not in the program and nothing is awaited: Anthropic has declined, or has withdrawn an earlier approval.

### User Profile Programs

- `UserProfilePrograms object`

  A user profile's standing in each program. A program is a set of capabilities or exemptions that Anthropic approves for the entity the profile represents. A program reads `null` when the profile has no status in it, when the caller's organization is not entitled to read programs, or when the response does not report that program. Retrieving the profile reports every program. Anthropic may add programs; ignore a key you do not recognize.

  - `cyber: UserProfileCyberProgram or null`

    The profile's standing in the Cyber Verification Program. `null` when the profile has no status in it. Only retrieving the profile gives the full answer: a list or update response can show `null`, or a status other than `active`, for a profile that reads `active` when retrieved.

    - `requirements: UserProfileCyberRequirements or null`

      What a request that names the profile must allow to get the relaxed safeguards of every `active` tier. `null` when no tier is `active`, and wherever `tiers` is `{}`.

      - `data_retention: boolean`

        Whether Anthropic must be able to retain the request's inference data.

      - `human_review: boolean`

        Whether Anthropic personnel must be allowed to review the data retained from the request.

    - `status: UserProfileProgramStatus`

      `active` when at least one tier is `active`, or when the profile has the program's access to earlier models. That access is not a tier: a profile that has it alone reads `active` with every tier `inactive`, or with `tiers` `{}` on a response that does not report tiers. When nothing is `active`, `pending` means that an application or enrollment is under review, or that what Anthropic approved does not yet apply to this profile, and `rejected` means that the application or enrollment was declined.

      - `"active"`

        The profile is in the program.

      - `"pending"`

        The profile is not in the program yet, and something is still awaited.

      - `"rejected"`

        The profile is not in the program and nothing is awaited: Anthropic has declined, or has withdrawn an earlier approval.

    - `tiers: map[UserProfileCyberTier]`

      The program's tiers, keyed by tier: `a` (Specialized Access), `b` (Red Team Access) and `c` (Defense Access). A response reports either every tier or none. When it reports them, as retrieving the profile normally does, every tier has a key, whether or not it applies to the profile. When it does not, as in the list of user profiles, `tiers` is `{}`, which does not mean that the tiers are inactive. No tier implies another, so read the tier you need. Anthropic may add tiers; ignore a key you do not recognize.

      - `status: "active" or "inactive"`

        `active` when the tier applies to the profile, otherwise `inactive`. The response does not say why a tier is `inactive`: it can be in review, declined, withdrawn, never applied for, or approved but not applied to this profile.

        - `"active"`

        - `"inactive"`

  - `efs: UserProfileEfsProgram or null`

    The profile's standing in Enterprise Frontier Safeguards. `null` unless the platform's attestation for the program is in place on this profile, or the entity it represents has applied to the program. A list of user profiles does not report this program: there it reads `null` for every profile, so retrieve the profile to read it.

    - `features: map[UserProfileEfsFeature]`

      The program's features, keyed by feature: `data_retention_exemption` (use of models that normally require data retention, without the data being retained), `cmek` (customer-managed encryption keys) and `storage` (customer-owned storage). Every feature that the caller's organization may read has a key, whether or not it is approved; a missing key does not mean that the feature is inactive. Anthropic may add features; ignore a key you do not recognize.

      - `status: "active" or "inactive"`

        `active` when Anthropic has approved the entity the profile represents to use the feature, otherwise `inactive`. `active` does not mean that the feature is set up or switched on, which is a separate step.

        - `"active"`

        - `"inactive"`

    - `status: UserProfileProgramStatus`

      Anthropic's decision on the entity the profile represents: `pending` while it is awaited, `active` once Anthropic has approved the entity for the program, or `rejected` once Anthropic has declined or has removed the entity from the program. `active` does not mean that any one feature is approved: read the feature you need in `features`.

### User Profile Required Error Details

- `UserProfileRequiredErrorDetails object`

  - `error_code: "user_profile_required"`

## Errors

### user_profile_not_found

HTTP status 400

- `error_code: "user_profile_not_found"`

  The request depends on a user profile that does not exist in the organization or is no longer active. The request either names this user profile by ID, or names a resource, such as an External Key, that is bound to it.

  - `details: UserProfileNotFoundErrorDetails`

    - `error_code: "user_profile_not_found"`

### user_profile_required

HTTP status 400

- `error_code: "user_profile_required"`

  The request sets `billing_policy.bill_to` to `"user_profile"` but names no user profile. Name the profile to bill in the `anthropic-user-profile-id` header.

  - `details: UserProfileRequiredErrorDetails`

    - `error_code: "user_profile_required"`

### user_profile_billing_not_authorized

HTTP status 403

- `error_code: "user_profile_billing_not_authorized"`

  The customer that the request's user profile represents has not authorized the caller to bill them, or the authorization that the request's credential uses has ended. The response does not say which applies.

  - `details: UserProfileBillingNotAuthorizedErrorDetails`

    - `error_code: "user_profile_billing_not_authorized"`

### user_profile_not_billable

HTTP status 403

- `error_code: "user_profile_not_billable"`

  The request's user profile cannot be billed. The response gives no more specific error code and does not say what the reason is.

  - `details: UserProfileNotBillableErrorDetails`

    - `error_code: "user_profile_not_billable"`

## User Profiles › Action URLs

### Create Action URL

**POST** `/v1/user_profiles/{user_profile_id}/action_urls`

Create a link that sends the profile's end customer to the Verification Portal.

See [Send an end customer a link to the Verification Portal](https://platform.claude.com/docs/en/manage-claude/user-profiles-verification-portal?sdk=http) for when to create the link and what the end customer sees.

#### Path parameters

- `user_profile_id: string`

  The ID of the user profile the action is for (`uprof_...`).

#### Headers

- `"anthropic-version": optional string`

  The version of the Claude API you want to use.

  Read more about versioning and our version history [here](https://platform.claude.com/docs/en/api/versioning?sdk=http).

- `"anthropic-workspace-id": optional string`

  Optional header to select the Workspace for this request. The value is a Workspace ID (for example, `wrkspc_011CZkZaBF1tNoB5wlCeusgy`).

  Only needed for credentials that can act on more than one Workspace. A credential that belongs to a specific Workspace may omit it; if sent, it must match that Workspace.

#### Body parameters

- `action: UserProfileAction`

  The action that the person who opens the URL takes.

  - `UserProfileEnrollEndUserAction object`

    The end-user that the profile represents enrolls in a program.

    - `type: "enroll_end_user"`

#### Returns

- `UserProfileActionURL object`

  A URL to give to the person who takes the requested action.

  - `type: "user_profile_action_url"`

    Object type. Always `user_profile_action_url`.

  - `expires_at: string`

    When the URL stops working, in RFC 3339 format.

    format: date-time

  - `url: string`

    The URL to give to the person who takes the action. Anyone who holds it can open it until `expires_at`.

#### Example

```bash
curl https://api.anthropic.com/v1/user_profiles/$USER_PROFILE_ID/action_urls \
    -H 'Content-Type: application/json' \
    -H 'anthropic-version: 2026-10-21' \
    -H "Authorization: Bearer $ANTHROPIC_API_KEY" \
    -d '{
          "action": {
            "type": "enroll_end_user"
          }
        }'
```

##### Response (200)

```json
{
  "expires_at": "2026-03-15T10:15:00Z",
  "type": "user_profile_action_url",
  "url": "https://platform.claude.com/user-profiles/enrollment/M3J0bGJxZ2ppMnptbnB1"
}
```

#### Example (Google Cloud, Anthropic managed)

```bash
curl https://claude.googleapis.com/v1/projects/$ANTHROPIC_GOOGLE_CLOUD_PROJECT/locations/global/claudeOrganization/invoke/v1/user_profiles/$USER_PROFILE_ID/action_urls \
    -H 'Content-Type: application/json' \
    -H 'anthropic-version: 2026-10-21' \
    -H "Authorization: Bearer $(gcloud auth application-default print-access-token)" \
    -d '{
          "action": {
            "type": "enroll_end_user"
          }
        }'
```